---
title: API overview
url: https://platform.claude.com/docs/en/api/overview
description: Understand the Claude API's available endpoints, authentication headers, client SDKs, pagination, rate limits, and cloud platform access options.
---

The Claude API is a RESTful API at `https://api.anthropic.com` that lets your own code use Claude models and Claude Managed Agents. For example, your code can send messages to Claude or run agent sessions in managed cloud sandboxes.

<Note>
  **New to Claude?** For direct model access, start with [Get started with Claude](https://platform.claude.com/docs/en/get-started) and [Using the Messages API](https://platform.claude.com/docs/en/build-with-claude/working-with-messages). For managed agent infrastructure, see [Get started with Claude Managed Agents](https://platform.claude.com/docs/en/managed-agents/quickstart).
</Note>

## Prerequisites

To use the Claude API, you need:

* A [Claude Console account](https://platform.claude.com/)
* A way to authenticate (see [Authentication](https://platform.claude.com/docs/en/manage-claude/authentication))

For step-by-step setup instructions, see [Get started with Claude](https://platform.claude.com/docs/en/get-started). To try the API in your browser first, use [playground in the Claude Console](https://platform.claude.com/playground) (`platform.claude.com/playground`).

## Available APIs

The Claude API includes the following APIs:

* **[Messages API](https://platform.claude.com/docs/en/api/messages/create):** Send messages to Claude for conversational interactions (`POST /v1/messages`)
* **[Message Batches API](https://platform.claude.com/docs/en/api/messages/batches/create):** Process large volumes of Messages requests asynchronously with a 50 percent cost reduction (`POST /v1/messages/batches`)
* **[Token Counting API](https://platform.claude.com/docs/en/api/messages/count_tokens):** Count tokens in a message before sending to manage costs and rate limits (`POST /v1/messages/count_tokens`)
* **[Models API](https://platform.claude.com/docs/en/api/models/list):** List available Claude models and their details (`GET /v1/models`)
* **[Files API](https://platform.claude.com/docs/en/api/files/upload):** Upload and manage files for use across multiple API calls (`POST /v1/files`, `GET /v1/files`)
* **[Skills API](https://platform.claude.com/docs/en/api/skills/create):** Create and manage custom agent skills (`POST /v1/skills`, `GET /v1/skills`)

The following APIs are in beta:

* **[Agents API](https://platform.claude.com/docs/en/managed-agents/agent-setup):** Define reusable, versioned agent configurations for Claude Managed Agents (`POST /v1/agents`, `GET /v1/agents`)
* **[Sessions API](https://platform.claude.com/docs/en/managed-agents/sessions):** Run stateful agent sessions in managed cloud sandboxes (`POST /v1/sessions`, `GET /v1/sessions/{id}/events/stream`)
* **[Environments API](https://platform.claude.com/docs/en/managed-agents/environments):** Configure sandbox templates for agent sessions (`POST /v1/environments`, `GET /v1/environments`)

For the complete API reference with all endpoints, parameters, and response schemas, explore the API reference pages listed in the navigation. To access beta features, see [Beta headers](https://platform.claude.com/docs/en/api/beta-headers).

## Authentication

Choose how to authenticate by where your code runs:

* **On your own computer:** [Sign in with the CLI](https://platform.claude.com/docs/en/manage-claude/authentication#sign-in-with-the-cli) by running `ant auth login`. For a direct HTTP request, that section of the Authentication page shows how to get an access token and send it.
* **In CI or on a server with an identity provider:** Use [Workload Identity Federation](https://platform.claude.com/docs/en/manage-claude/workload-identity-federation). For a direct HTTP request, that page’s [Construct the SDK client](https://platform.claude.com/docs/en/manage-claude/workload-identity-federation#construct-the-sdk-client) section shows how to get an access token and send it.
* **Anywhere else:** For other methods, such as App Attest for an iOS or macOS app or a Developer API key, see [Authentication](https://platform.claude.com/docs/en/manage-claude/authentication). To create a key, see [Get your Claude API key](https://platform.claude.com/docs/en/get-api-key).

To manage an organization through the Admin API or the Compliance API, see [Admin API keys and tokens](https://platform.claude.com/docs/en/manage-claude/admin-api-keys).

For direct HTTP requests that call Claude, send these headers:

| Header | Value | Required |
| ----- | ----- | ----- |
| `Authorization` | `Bearer <token>`, where `<token>` is an access token or a Developer API key | Yes, unless `x-api-key` is set |
| `x-api-key` | A Developer API key. Legacy fallback for `Authorization`. Access tokens don’t go in this header. | No |
| `anthropic-workspace-id` | ID of the workspace the request runs in (for example, `wrkspc_01AbCdEfGhJkLmNpQrStUvWx`). See [Select a workspace](https://platform.claude.com/docs/en/manage-claude/api-keys#select-a-workspace) on the Developer API keys page. | With a Developer API key scoped to the organization |
| `anthropic-version` | API version (for example, `2026-10-21`) | Yes |
| `content-type` | `application/json` | Yes |

If you use the [client SDK](https://platform.claude.com/docs/en/api/overview#client-sdks), it sends the authentication, version, and content-type headers for you. With a Developer API key scoped to the organization, pass `anthropic-workspace-id` yourself.

For API versioning details, see [API versions](https://platform.claude.com/docs/en/api/versioning).

On a [cloud platform](https://platform.claude.com/docs/en/api/overview#claude-api-vs-cloud-platforms), use that platform’s own credentials.

## Client SDKs

Anthropic provides official SDKs that simplify API integration by handling authentication, request formatting, error handling, and more.

**Benefits:**

* Automatic header management (authentication, `anthropic-version`, `content-type`)
* Type-safe request and response handling
* Built-in retry logic and error handling
* Streaming support
* Request timeouts and connection management

For a list of client SDKs, see [SDKs, CLI, and libraries](https://platform.claude.com/docs/en/cli-sdks-libraries/overview).

## Claude API versus cloud platforms

Claude is available through the first-party Claude API and through cloud platforms. Choose based on your infrastructure, feature availability, compliance requirements, and pricing preferences.

### Claude API

* **Direct access** to the latest models and features
* **Anthropic billing and support**
* **Best for:** New integrations, full feature access, direct relationship with Anthropic

### Cloud platform APIs

Access Claude through AWS, Google Cloud, or Microsoft Azure:

* **Integrated** with cloud provider billing and IAM
* **Feature availability varies by platform:** Anthropic-operated platforms include [Claude Platform on AWS](https://platform.claude.com/docs/en/build-with-claude/claude-platform-on-aws), [Claude Models on Google Cloud (Anthropic managed)](https://platform.claude.com/docs/en/build-with-claude/claude-models-on-google-cloud/anthropic-managed), and [Microsoft Foundry](https://platform.claude.com/docs/en/build-with-claude/claude-in-microsoft-foundry); partner-operated platforms include Claude Models on Google Cloud (Google managed) and Amazon Bedrock. See each platform’s page for feature availability and timing.
* **Best for:** Existing cloud commitments, specific compliance requirements, consolidated cloud billing

| Platform | Provider | Documentation |
| ----- | ----- | ----- |
| Claude Models on Google Cloud (Google managed) | Google Cloud | [Claude Models on Google Cloud (Google managed)](https://platform.claude.com/docs/en/build-with-claude/claude-models-on-google-cloud/google-managed) |
| Amazon Bedrock | AWS | [Claude in Amazon Bedrock (`bedrock-mantle`)](https://platform.claude.com/docs/en/build-with-claude/claude-in-amazon-bedrock) and [Claude on Amazon Bedrock (`bedrock-runtime`)](https://platform.claude.com/docs/en/build-with-claude/claude-on-amazon-bedrock-legacy) |
| Claude Platform on AWS | AWS (Anthropic-operated) | [Claude Platform on AWS](https://platform.claude.com/docs/en/build-with-claude/claude-platform-on-aws) |
| Claude Models on Google Cloud (Anthropic managed) | Google Cloud (Anthropic-operated) | [Claude Models on Google Cloud (Anthropic managed)](https://platform.claude.com/docs/en/build-with-claude/claude-models-on-google-cloud/anthropic-managed) |
| Microsoft Foundry | Microsoft Azure (Anthropic-operated) | [Claude in Microsoft Foundry](https://platform.claude.com/docs/en/build-with-claude/claude-in-microsoft-foundry) |

<Note>
  Claude Managed Agents is available through the first-party Claude API, [Amazon Bedrock](https://platform.claude.com/docs/en/managed-agents/amazon-bedrock), [Claude Platform on AWS](https://platform.claude.com/docs/en/build-with-claude/claude-platform-on-aws), and [Claude Models on Google Cloud (Anthropic managed)](https://platform.claude.com/docs/en/build-with-claude/claude-models-on-google-cloud/anthropic-managed). For feature availability across platforms, see the [Features overview](https://platform.claude.com/docs/en/build-with-claude/overview).
</Note>

## Request and response format

### Request size limits

The first-party Claude API enforces these request size limits:

| Endpoint | Maximum request size |
| ----- | ----- |
| Messages, Token Counting | 128 MB |
| Message Batches API (see [Batch processing](https://platform.claude.com/docs/en/build-with-claude/batch-processing)) | 256 MB |
| [Files API](https://platform.claude.com/docs/en/build-with-claude/files) | 500 MB |
| Sessions, Agents, Environments | 32 MB |

If you exceed these limits, you’ll receive a 413 `request_too_large` error.

<Note>
  Partner-operated platforms have their own request size limits: Bedrock limits requests to 20 MB, and Claude Models on Google Cloud (Google managed) limits requests to 30 MB. Claude Platform on AWS, Claude Models on Google Cloud (Anthropic managed), and Microsoft Foundry support Messages and Token Counting requests of up to 32 MB. Consult your platform’s documentation for current values.
</Note>

### Response headers

The Claude API includes the following headers in its responses:

| Header | Description |
| ----- | ----- |
| `request-id` | A globally unique identifier for the request, such as `req_018EeWyXxfu5pfWkrYcMdjWG`. Include it when you contact support about a specific request. See [Request ID](https://platform.claude.com/docs/en/api/errors#request-id). |
| `anthropic-organization-id` | The ID of the organization that the request’s credential belongs to. |
| `anthropic-workspace-id` | The ID of the workspace that the request’s credential resolved to, such as `wrkspc_01AbCdEfGhJkLmNpQrStUvWx`. |

The `anthropic-workspace-id` header is present even when the workspace is your organization’s default workspace.

For the rate limit headers, see [Response headers](https://platform.claude.com/docs/en/api/rate-limits#response-headers) in Rate limits. For examples that read a response header by name with each SDK, see [Identify the workspace behind an API response](https://platform.claude.com/docs/en/manage-claude/workspaces#identify-the-workspace-behind-an-api-response) on the Workspaces page.

<Note>
  Claude Platform on AWS adds an AWS request ID (`x-amzn-requestid`) alongside the standard `request-id` header. See [Request IDs](https://platform.claude.com/docs/en/build-with-claude/claude-platform-on-aws#request-ids) for the dual-ID handling pattern.
</Note>

## Pagination

List endpoints return results in pages. Each response holds one page of results in a `data` array. Many list endpoints use the `page` and `next_page` cursors described in the following table.

| Name | Location | Description |
| ----- | ----- | ----- |
| `limit` | Query parameter | Maximum number of items to return per page. |
| `page` | Query parameter | Opaque cursor from a previous response. Pass a `next_page` or `prev_page` value here to fetch the adjacent page. |
| `order` | Query parameter | Sort direction for the results (`asc` or `desc`), on list endpoints that support sorting. A `page` cursor is only valid with the `order` it was created with. |
| `next_page` | Response field | Cursor for the next page or `null` if there are no more results. |
| `prev_page` | Response field | Cursor for the previous page or `null` on the first page. Only `GET /v1/sessions` returns this field. |

For an example that pages forward and back through `GET /v1/sessions`, see [Listing sessions](https://platform.claude.com/docs/en/managed-agents/session-operations#listing-sessions).

The SDK provides an auto-paginating iterator that follows `next_page` for you. For example, `for session in client.beta.sessions.list()` (typescript: `for await (const session of client.beta.sessions.list())`; go: `client.Beta.Sessions.ListAutoPaging()`; java: `client.beta().sessions().list().autoPager()`; csharp: `(await client.Beta.Sessions.List()).Paginate()`; php: `$client->beta->sessions->list()->pagingEachItem()`; ruby: `client.beta.sessions.list.auto_paging_each`) walks through every session. SDK auto-pagination is forward-only; to go back a page, read `prev_page` from the response and pass it back as the `page` parameter yourself. See [SDKs, CLI, and libraries](https://platform.claude.com/docs/en/cli-sdks-libraries/overview) for details.

<Note>
  Some list endpoints use a different cursor scheme. The Message Batches API (see [Batch processing](https://platform.claude.com/docs/en/build-with-claude/batch-processing)), the [Models API](https://platform.claude.com/docs/en/api/models/list), and several [Admin API](https://platform.claude.com/docs/en/manage-claude/admin-api) endpoints take `after_id` and `before_id` query parameters instead of `page`. Their responses return `has_more`, `first_id`, and `last_id` instead of `next_page`. See the reference page for each endpoint for its exact pagination fields.
</Note>

## Rate limits and availability

### Rate limits

The API enforces rate limits and spend limits to prevent misuse and manage capacity. Limits are organized into usage tiers; your organization is placed on a tier automatically and can move to a higher tier over time. Each tier has:

* **Spend limits:** Maximum monthly cost for API usage
* **Rate limits:** Maximum number of requests per minute (RPM) and tokens per minute (TPM)

To check or raise your limits:

* **View rate limits:** Go to [Rate limits in the Claude Console](https://platform.claude.com/spending/rate-limits).
* **View spend limits:** Go to [Spend limits in the Claude Console](https://platform.claude.com/spending/spend-limits).
* **Request higher limits:** See [Requesting higher limits](https://platform.claude.com/docs/en/api/rate-limits#requesting-higher-limits).

For detailed information about limits, tiers, and the token bucket algorithm used for rate limiting, see [Rate limits](https://platform.claude.com/docs/en/api/rate-limits).

### Availability

The Claude API is available in [many countries and regions](https://platform.claude.com/docs/en/api/supported-regions) worldwide. Check the supported regions page to confirm availability in your location.

## Next steps

<CardGroup cols={2}>
  <Card title="Messages API reference" icon="book" href="https://platform.claude.com/docs/en/api/messages/create">
    Complete API specification for direct model interactions
  </Card>

  <Card title="Claude Managed Agents reference" icon="brain" href="https://platform.claude.com/docs/en/managed-agents/sessions">
    Agents, Sessions, and Environments endpoints
  </Card>

  <Card title="Client SDKs" icon="code" href="https://platform.claude.com/docs/en/cli-sdks-libraries/overview">
    Python, TypeScript, C#, Go, Java, PHP, Ruby, and Rust (in beta)
  </Card>

  <Card title="Rate limits" icon="gauge" href="https://platform.claude.com/docs/en/api/rate-limits">
    Usage tiers, requesting higher limits, and the token bucket algorithm
  </Card>
</CardGroup>