---
title: Beta headers
url: https://platform.claude.com/docs/en/api/beta-headers
description: Access experimental features before they become part of the standard API with the `anthropic-beta` header or the SDK's `betas` parameter.
---

Beta headers allow you to access experimental features and new model capabilities before they become part of the standard API.

<Info>
  The [client SDK](https://platform.claude.com/docs/en/cli-sdks-libraries/overview) exposes a `client.beta` (csharp, go: `client.Beta`; java, rust: `client.beta()`; php: `$client->beta`) namespace for calling the API with beta features enabled.
</Info>

## How to use beta headers

To access beta features, include the `anthropic-beta` header in your API requests:

```http
POST /v1/messages
Authorization: Bearer YOUR_API_KEY
anthropic-version: 2026-10-21
anthropic-beta: BETA_FEATURE_NAME
content-type: application/json
```

Each feature’s documentation states the exact beta name to send. The [API overview](https://platform.claude.com/docs/en/api/overview) lists the APIs in beta.

The following example sends a request with the [context editing](https://platform.claude.com/docs/en/build-with-claude/context-editing) beta. The SDK takes beta names through `betas` (csharp, go: `Betas`; java: `.addBeta()`; rust: `.add_beta()`) and sends the `anthropic-beta` header for you:

<CodeGroup>
  ```bash cURL
  curl https://api.anthropic.com/v1/messages \
    -H "x-api-key: $ANTHROPIC_API_KEY" \
    -H "anthropic-version: 2026-10-21" \
    -H "anthropic-beta: context-management-2025-06-27" \
    -H "content-type: application/json" \
    -d '{
      "model": "claude-opus-5-6",
      "max_tokens": 1024,
      "messages": [
        {"role": "user", "content": "Hello, Claude"}
      ]
    }'
  ```

  ```bash CLI
  ant beta:messages create \
    --beta context-management-2025-06-27 \
    --model claude-opus-5-6 \
    --max-tokens 1024 \
    --message '{role: user, content: "Hello, Claude"}'
  ```

  ```python Python
  client = Anthropic()

  response = client.beta.messages.create(
      model="claude-opus-5-6",
      max_tokens=1024,
      messages=[{"role": "user", "content": "Hello, Claude"}],
      betas=["context-management-2025-06-27"],
  )

  print(response.content)
  ```

  ```typescript TypeScript
  const client = new Anthropic();

  const msg = await client.beta.messages.create({
    model: "claude-opus-5-6",
    max_tokens: 1024,
    messages: [{ role: "user", content: "Hello, Claude" }],
    betas: ["context-management-2025-06-27"]
  });

  console.log(msg.content);
  ```

  ```csharp C#
  var client = new AnthropicClient();

  var message = await client.Beta.Messages.Create(
      new MessageCreateParams
      {
          Model = Model.ClaudeOpus5_6,
          MaxTokens = 1024,
          Messages = [new BetaUserMessageParam { Content = "Hello, Claude" }],
          Betas = ["context-management-2025-06-27"],
      }
  );

  Console.WriteLine(string.Join("\n", message.Content));
  ```

  ```go Go
  client := anthropic.NewClient()

  message, err := client.Beta.Messages.New(context.TODO(), anthropic.BetaMessageNewParams{
  	Model:     anthropic.ModelClaudeOpus5_6,
  	MaxTokens: 1024,
  	Messages: []anthropic.BetaMessageParam{
  		anthropic.NewBetaUserMessage(anthropic.NewBetaTextBlock("Hello, Claude")),
  	},
  	Betas: []anthropic.AnthropicBeta{anthropic.AnthropicBetaContextManagement2025_06_27},
  })
  if err != nil {
  	panic(err)
  }

  fmt.Printf("%+v\n", message.Content)
  ```

  ```java Java
  AnthropicClient client = AnthropicOkHttpClient.fromEnv();

  MessageCreateParams params = MessageCreateParams.builder()
      .model(Model.CLAUDE_OPUS_5_6)
      .maxTokens(1024)
      .addUserMessage("Hello, Claude")
      .addBeta(AnthropicBeta.CONTEXT_MANAGEMENT_2025_06_27)
      .build();

  BetaMessage message = client.beta().messages().create(params);
  System.out.println(message.content());
  ```

  ```php PHP
  $client = new Client();

  $message = $client->beta->messages->create(
      maxTokens: 1024,
      messages: [['role' => 'user', 'content' => 'Hello, Claude']],
      model: Model::CLAUDE_OPUS_5_6,
      betas: ['context-management-2025-06-27'],
  );

  echo $message;
  ```

  ```ruby Ruby
  client = Anthropic::Client.new

  message = client.beta.messages.create(
    model: Anthropic::Model::CLAUDE_OPUS_5_6,
    max_tokens: 1024,
    messages: [{role: "user", content: "Hello, Claude"}],
    betas: ["context-management-2025-06-27"]
  )

  puts(message.content)
  ```

  ```rust Rust
  let client = Client::from_env()?;

  let question = BetaMessageParam::user("Hello, Claude");
  let params = MessageCreateParams::builder()
      .model(Model::ClaudeOpus5_6)
      .max_tokens(1024)
      .messages([question])
      .add_beta(AnthropicBeta::ContextManagement2025_06_27)
      .build();
  let response = client.beta().messages().create(params).await?;

  println!("{:#?}", response.content);
  ```
</CodeGroup>

<Warning>
  Beta features are experimental and may:

  * Have breaking changes with notice
  * Be deprecated or removed
  * Have different rate limits or pricing
  * Not be available in all regions
</Warning>

### Multiple beta features

To use multiple beta features in a single request, include all feature names in the header separated by commas:

```http
anthropic-beta: feature1,feature2,feature3
```

You can also send the `anthropic-beta` header more than once in the same request. The Claude API reads every `anthropic-beta` header, so the following is equivalent to the previous example:

```http
anthropic-beta: feature1
anthropic-beta: feature2
anthropic-beta: feature3
```

With the SDK, list each feature (for example, `betas=["feature1", "feature2"]` (typescript, ruby: `betas: ["feature1", "feature2"]`; php: `betas: ['feature1', 'feature2']`; csharp: `Betas = ["feature1", "feature2"]`; go: `Betas: []anthropic.AnthropicBeta{"feature1", "feature2"}`; java: `.addBeta("feature1").addBeta("feature2")`; rust: `.betas(["feature1", "feature2"])`)). With the CLI, pass a single `--beta` flag with the feature names separated by commas (for example, `--beta feature1,feature2`). You can also repeat the flag (for example, `--beta feature1 --beta feature2`).

### Beta features on other platforms

Beta names are the same on every platform that accepts them, but not every platform accepts every beta. These platforms take beta names in the `anthropic-beta` header, as the Claude API does:

* [Claude Platform on AWS](https://platform.claude.com/docs/en/build-with-claude/claude-platform-on-aws)
* [Claude Models on Google Cloud (Anthropic managed)](https://platform.claude.com/docs/en/build-with-claude/claude-models-on-google-cloud/anthropic-managed)
* [Claude Models on Google Cloud (Google managed)](https://platform.claude.com/docs/en/build-with-claude/claude-models-on-google-cloud/google-managed)
* [Claude in Microsoft Foundry](https://platform.claude.com/docs/en/build-with-claude/claude-in-microsoft-foundry)

To send several betas, put their names in one header, separated by commas. Claude Models on Google Cloud (Google managed) reads only one `anthropic-beta` header and ignores the rest, so betas in the other headers don’t take effect.

On Amazon Bedrock, where beta names go depends on the API you call:

* [Claude in Amazon Bedrock](https://platform.claude.com/docs/en/build-with-claude/claude-in-amazon-bedrock) (`bedrock-mantle` endpoints) takes them in the `anthropic-beta` header.
* The [InvokeModel API](https://platform.claude.com/docs/en/build-with-claude/claude-on-amazon-bedrock-legacy) reads them from the request body, not from a header. List them in the body’s `anthropic_beta` array, one name for each element, for example `"anthropic_beta": ["feature1", "feature2"]`.

### Endpoint-specific headers

Some beta APIs are scoped to specific endpoints and require a feature-specific beta header on every request:

| Endpoints | Beta header |
| ----- | ----- |
| `/v1/agents`, `/v1/sessions`, `/v1/environments` | `managed-agents-2026-04-01` |
| `/v1/tunnels` | `mcp-tunnels-2026-06-22` |
| `/v1/memory_stores` and sub-resources | `agent-memory-2026-07-22` |

The SDK’s `client.beta` (csharp, go: `client.Beta`; java, rust: `client.beta()`; php: `$client->beta`) namespace adds these headers automatically. Add them yourself only when making raw HTTP requests. See the [Claude Managed Agents overview](https://platform.claude.com/docs/en/managed-agents/overview), [Using agent memory](https://platform.claude.com/docs/en/managed-agents/memory), and the [MCP tunnels reference](https://platform.claude.com/docs/en/agents-and-tools/mcp-tunnels/reference#tunnels-api) for details.

Endpoint-specific headers that apply to the same endpoint aren’t always combinable. On memory store endpoints, `agent-memory-2026-07-22` replaces `managed-agents-2026-04-01`: sending both on the same request returns a `400` error. The SDK sends the correct header for each endpoint automatically.

On [Claude Managed Agents for Amazon Bedrock](https://platform.claude.com/docs/en/managed-agents/amazon-bedrock), memory store endpoints take `managed-agents-2026-04-01` instead.

### Version naming conventions

Beta feature names typically follow the pattern `feature-name-YYYY-MM-DD`, where the date indicates when the beta was released. Always use the exact beta feature name as documented.

## Error handling

If you use an invalid beta name, or a beta your organization doesn’t have access to, you’ll receive a `400` error response:

```json Output
{
  "type": "error",
  "error": {
    "type": "invalid_request_error",
    "message": "Unexpected value(s) `invalid-beta-name` for the `anthropic-beta` header. Please consult our documentation at platform.claude.com/docs or try again without the header."
  },
  "request_id": "req_011CcnGfC9fELffo2EALu4Wd"
}
```

## Getting help

For updates to beta features, see the [release notes](https://platform.claude.com/docs/en/release-notes/overview). For help with production issues, contact [support](https://support.claude.com/).

## Next steps

<CardGroup cols={2}>
  <Card title="Errors" icon="info" href="https://platform.claude.com/docs/en/api/errors">
    Understand the HTTP status codes, error response shape, and request IDs the Claude API returns, and handle errors with the SDK’s typed exceptions.
  </Card>

  <Card title="API overview" icon="compass" href="https://platform.claude.com/docs/en/api/overview">
    Explore the Claude API’s features, including the APIs in beta.
  </Card>
</CardGroup>