---
title: Claude API errors
url: https://platform.claude.com/docs/en/api/errors
description: Understand the HTTP status codes, error response shape, and request IDs the Claude API returns, and handle errors with the SDK's typed exceptions.
---

To find the SDK error that an API error becomes, see [SDK error types](https://platform.claude.com/docs/en/api/errors#sdk-error-types). To catch it in your code, see [Handle errors](https://platform.claude.com/docs/en/api/handle-errors). For TLS failures, see [TLS handshake errors](https://platform.claude.com/docs/en/api/errors#tls-handshake-errors).

## HTTP errors

The API follows a predictable HTTP error code format:

* 400 - `invalid_request_error`: There’s an issue with the format or content of your request. The API might also use this error type for other 4XX status codes not listed in this section. The API also returns a 400 when usage reaches an organization or workspace [spend limit you set](https://platform.claude.com/docs/en/api/rate-limits#setting-your-own-spend-limit). Limits on the [Claude Code workspace](https://platform.claude.com/docs/en/manage-claude/workspaces#claude-code-workspace) are the exception: they can return a 429 instead. If the message names a problem with your request, look for it in [Common validation errors](https://platform.claude.com/docs/en/api/errors#common-validation-errors).

* 401 - `authentication_error`: There’s an issue with your credential (for example, an API key that’s malformed, revoked, or expired; see [Key expiration](https://platform.claude.com/docs/en/manage-claude/api-keys#key-expiration)). On Claude Platform on AWS, this can also indicate a problem with your AWS credentials or SigV4 signature. For the credentials you can send, see [Authentication](https://platform.claude.com/docs/en/manage-claude/authentication). To create a key, see [Get your Claude API key](https://platform.claude.com/docs/en/get-api-key).

  On Claude Models on Google Cloud (Anthropic managed), a 401 can mean a problem with your [Google Cloud credentials](https://platform.claude.com/docs/en/build-with-claude/claude-models-on-google-cloud/anthropic-managed#authentication).

  A 401 whose message begins `CORS requests are not allowed for this Organization` is not a problem with your credential. The request includes an `Origin` header, which browsers add, and a setting on your organization or workspace blocks requests sent directly from a browser. The message continues `because of custom retention settings` or `because of its settings`. The first ending appears only for data retention arrangements, such as zero data retention (ZDR). The second appears for every other setting that blocks browser requests. No change to the browser request fixes it, so send the request from your own back end; see [Browser-based applications](https://platform.claude.com/docs/en/manage-claude/authentication#browser-based-applications).

* 402 - `billing_error`: There’s an issue with your billing or payment information. Check your payment details in the [Claude Console](https://platform.claude.com), or in AWS Marketplace if you’re using Claude Platform on AWS.

* 403 - `permission_error`: Your API key does not have permission to use the specified resource. Check your organization’s access and workspace settings in the [Claude Console](https://platform.claude.com).

  In Claude Code and the Claude Agent SDK, continuing a conversation from another organization can cause a 403. For the fix, see [A 403 error for a conversation from another organization](https://platform.claude.com/docs/en/build-with-claude/preserved-thinking#another-organization-403).

  On Claude Models on Google Cloud (Anthropic managed), Google Cloud checks each request before forwarding it to Anthropic. To fix a 403, do the following:

  * Check that `claude.googleapis.com` is enabled on your project.
  * Check that the caller’s [IAM role](https://platform.claude.com/docs/en/build-with-claude/claude-models-on-google-cloud/anthropic-managed#iam-roles) allows the request.
  * If the 403 says `Permission 'UNKNOWN' denied`, check the request’s path. Google Cloud doesn’t offer that route, so no IAM role fixes it.

* 404 - `not_found_error`: The requested resource was not found. Check the endpoint path and any resource IDs in the request URL.

* 409 - `conflict_error`: The request conflicts with the current state of a resource. For example, the resource was modified concurrently, or a value that must be unique is already in use. Resolve the conflict, then retry the request.

* 413 - `request_too_large`: Request exceeds the maximum allowed number of bytes. See [Request size limits](https://platform.claude.com/docs/en/api/errors#request-size-limits) for per-endpoint maximums.

* 429 - `rate_limit_error`: Your organization has hit a [rate limit](https://platform.claude.com/docs/en/api/rate-limits), reached its usage tier’s monthly spend cap, or reached a spend limit on the Claude Code workspace. A tier spend-cap 429 has no `retry-after` header and keeps failing until access resumes; see [Reaching your spend cap](https://platform.claude.com/docs/en/api/rate-limits#reaching-your-spend-cap) for how to recognize it. A sharp increase in usage can also cause a 429 even while you’re under your rate limits; see [Ramp limits](https://platform.claude.com/docs/en/api/rate-limits#ramp-limits).

  To tell the spend cap from a rate limit in code, check the [error code](https://platform.claude.com/docs/en/api/errors#error-codes).

  A 429 can also have the error code `schema_compilation_rate_limit_exceeded`. It means that your organization used up its share of the time to compile JSON output schemas. Retry later, or send fewer different schemas. See [Schema compilation](https://platform.claude.com/docs/en/build-with-claude/structured-outputs/schema-rules#schema-compilation) in Structured outputs schema rules.

* 500 - `api_error`: An unexpected error has occurred internal to Anthropic’s systems. Don’t retry if the response’s `x-should-retry` header is `false` (see [Retries](https://platform.claude.com/docs/en/api/errors#retries)). If the error persists, contact support with the [request ID](https://platform.claude.com/docs/en/api/errors#request-id). If the error type is `timeout_error` instead, see the 504 entry.

* 504 - `timeout_error`: The request timed out while processing. The API also returns `timeout_error` with other status codes, such as a 500 when a request reaches the server’s time limit before the response starts. For long-running Messages API requests, use the [streaming Messages API](https://platform.claude.com/docs/en/build-with-claude/streaming). See [Long requests](https://platform.claude.com/docs/en/api/errors#long-requests) for more options.

* 529 - `overloaded_error`: The API is temporarily overloaded.

  <Warning>
    A 529 error can occur when the API experiences high traffic across all users.
  </Warning>

  A 529 can also mean that the API can’t compile your JSON output schema right now. Retry later. See [Schema compilation](https://platform.claude.com/docs/en/build-with-claude/structured-outputs/schema-rules#schema-compilation) in Structured outputs schema rules.

When receiving a [streaming](https://platform.claude.com/docs/en/build-with-claude/streaming) response over server-sent events (SSE), an error can occur after the API returns a 200 response. In that case, error handling doesn’t follow these standard mechanisms. See [Error events](https://platform.claude.com/docs/en/build-with-claude/streaming#error-events) for the shape of mid-stream errors.

The SDK doesn’t retry an error in a stream. To catch one, see [Handle an error in a stream](https://platform.claude.com/docs/en/api/handle-errors#handle-an-error-in-a-stream).

### Retries

By default, the SDK retries a failed request up to two times (three attempts in all). To change the number of retries, set `max_retries` (typescript, php: `maxRetries`; java: `.maxRetries()`; csharp: `MaxRetries`; go: `option.WithMaxRetries()`; rust: `.max_retries()`) on the client. A value of `0` turns retries off.

For each failed attempt, the SDK determines two things:

* **Whether the SDK retries:** If the response has an `x-should-retry` header (`true` or `false`), the SDK follows it. Otherwise, the SDK retries connection errors, timeouts, and the statuses 408, 409, 429, and 500 and above.
* **How long the SDK waits:** If the response has a `retry-after` header, the SDK waits as long as the header says. Otherwise, it uses exponential backoff from 0.5 to 8 seconds.

The Go SDK retries some create methods in fewer cases. See [Retries for create methods in the Go SDK](https://platform.claude.com/docs/en/cli-sdks-libraries/sdks/go#retries-for-create-methods).

Without the SDK, follow `x-should-retry` and `retry-after` in your own code and use backoff and a retry limit.

## Request size limits

The first-party Claude API enforces these request size limits. For other platforms, see the [API overview](https://platform.claude.com/docs/en/api/overview#request-size-limits).

| Endpoint type | Maximum request size |
| ----- | ----- |
| Messages API | 128 MB |
| Token Counting API | 128 MB |
| [Batch API](https://platform.claude.com/docs/en/build-with-claude/batch-processing) | 256 MB |
| [Files API](https://platform.claude.com/docs/en/build-with-claude/files) | 500 MB |

If you exceed these limits, you’ll receive a 413 `request_too_large` error. On the first-party Claude API, Cloudflare returns this error before the request reaches the API servers.

## Error shapes

The API always returns errors as JSON, with a top-level `error` object that always includes a `type` and `message` value. The response also includes a `request_id` field for easier tracking and debugging. For example:

```json JSON
{
  "type": "error",
  "error": {
    "type": "not_found_error",
    "message": "The requested resource could not be found."
  },
  "request_id": "req_011CSHoEeqs5C35K2UUqR7Fy"
}
```

Under the [API versioning policy](https://platform.claude.com/docs/en/api/versioning), the values within these objects can expand, and new `type` values can appear.

### Error codes

Some errors also have an error code in `error.details.error_code`. One `type` can cover several causes, and a code names one of them.

For example, hitting a rate limit and reaching your [monthly spend cap](https://platform.claude.com/docs/en/api/rate-limits#reaching-your-spend-cap) both cause a 429 `rate_limit_error`. On the Messages API, the spend-cap response adds a code:

```json JSON
{
  "type": "error",
  "error": {
    "type": "rate_limit_error",
    "message": "You have reached your API usage limits: ...",
    "details": { "error_code": "enforced_spend_limit_reached" }
  },
  "request_id": "req_018EeWyXxfu5pfWkrYcMdjWG"
}
```

Other APIs that return this 429, such as Claude Managed Agents, don’t add the code. There, only the `message` tells the two causes apart, and you shouldn’t match it in code. A spend-cap 429 keeps failing until access resumes, so limit your retries after a 429.

The set of codes can grow. If an error has no code or has a code that you don’t recognize, handle it by its `type` or HTTP status.

For the full list of codes, see [`ErrorDetails`](https://platform.claude.com/docs/en/api/$shared#error_details) in the API reference. To find the codes that a method can return, see [Handle a specific error code](https://platform.claude.com/docs/en/api/handle-errors#handle-a-specific-error-code).

## SDK error types

This section lists what to catch or check in the SDK for each kind of error. To write a handler, see [Handle errors](https://platform.claude.com/docs/en/api/handle-errors).

<Tabs>
  <Tab title="Python">
    These classes are in the `anthropic` package unless a row names another. A class also catches its subclasses, so put the narrower class first. For example, `RateLimitError` also catches `EnforcedSpendLimitReachedError`.

    | To handle | Catch |
    | ----- | ----- |
    | One [error code](https://platform.claude.com/docs/en/api/errors#error-codes) | Its own class, such as `anthropic.EnforcedSpendLimitReachedError` (see [Handle a specific error code](https://platform.claude.com/docs/en/api/handle-errors#handle-a-specific-error-code)) |
    | 400 | `BadRequestError` |
    | 401 | `AuthenticationError` |
    | 403 | `PermissionDeniedError` |
    | 404 | `NotFoundError` |
    | 409 | `ConflictError` |
    | 413 | `ContentTooLargeError` |
    | 422 | `UnprocessableEntityError` |
    | 429 | `RateLimitError` |
    | 504 | `GatewayTimeoutError` |
    | 529 | `OverloadedError` |
    | Every 5xx, such as 500, 504, and 529 | `InternalServerError` |
    | Every error response | `APIStatusError` |
    | An error event in a stream | `APIStatusError` |
    | A client timeout (the SDK stopped waiting) | `APITimeoutError` |
    | Every connection failure before a response arrives (including a client timeout) | `APIConnectionError` |
    | A connection that drops or stalls in mid-stream | `httpx2.TransportError` (`httpx2` is the SDK’s HTTP library) |
    | Every error in this table except a dropped stream | `APIError` |

    For a status that has no row, such as 402, catch `APIStatusError` and compare its `status_code`.

    To reach the underlying exception or the raw response, see [Handling errors in Python](https://platform.claude.com/docs/en/cli-sdks-libraries/sdks/python#handling-errors).
  </Tab>

  <Tab title="TypeScript">
    These classes are properties of `Anthropic` unless a row says otherwise. A class also catches its subclasses, so put the narrower class first. For example, `RateLimitError` also catches `EnforcedSpendLimitReachedError`.

    | To handle | Catch |
    | ----- | ----- |
    | One [error code](https://platform.claude.com/docs/en/api/errors#error-codes) | Its own class, such as `Anthropic.EnforcedSpendLimitReachedError` (see [Handle a specific error code](https://platform.claude.com/docs/en/api/handle-errors#handle-a-specific-error-code)) |
    | 400 | `BadRequestError` |
    | 401 | `AuthenticationError` |
    | 403 | `PermissionDeniedError` |
    | 404 | `NotFoundError` |
    | 409 | `ConflictError` |
    | 413 | `ContentTooLargeError` |
    | 422 | `UnprocessableEntityError` |
    | 429 | `RateLimitError` |
    | 504 | `GatewayTimeoutError` |
    | 529 | `OverloadedError` |
    | Every 5xx, such as 500, 504, and 529 | `InternalServerError` |
    | A client timeout (the SDK stopped waiting) | `APIConnectionTimeoutError` |
    | Every connection failure before a response arrives (including a client timeout) | `APIConnectionError` |
    | A connection that drops in mid-stream | `AnthropicError` from `client.messages.stream()`. With `stream: true`, catch the runtime’s own error, such as `TypeError`. |
    | An error event in a stream | `APIError` |
    | Every error in this table except a dropped stream | `APIError` |

    For a status that has no row, such as 402, catch `APIError` and compare its `status`.

    To read the response headers, see [Handling errors in TypeScript](https://platform.claude.com/docs/en/cli-sdks-libraries/sdks/typescript#handling-errors).
  </Tab>

  <Tab title="C#">
    These classes are in the `Anthropic.Exceptions` namespace unless a row names another. A class also catches its subclasses, so put the narrower class first. For example, `AnthropicRateLimitException` also catches `AnthropicEnforcedSpendLimitReachedException`.

    | To handle | Catch |
    | ----- | ----- |
    | One [error code](https://platform.claude.com/docs/en/api/errors#error-codes) | Its own class, such as `Anthropic.Models.AnthropicEnforcedSpendLimitReachedException` (see [Handle a specific error code](https://platform.claude.com/docs/en/api/handle-errors#handle-a-specific-error-code)) |
    | 400 | `AnthropicBadRequestException` |
    | 401 | `AnthropicUnauthorizedException` |
    | 403 | `AnthropicForbiddenException` |
    | 404 | `AnthropicNotFoundException` |
    | 409 | `AnthropicConflictException` |
    | 413 | `AnthropicContentTooLargeException` |
    | 422 | `AnthropicUnprocessableEntityException` |
    | 429 | `AnthropicRateLimitException` |
    | 504 | `AnthropicGatewayTimeoutException` |
    | 529 | `AnthropicOverloadedException` |
    | Every 4xx | `Anthropic4xxException` |
    | Every 5xx, such as 500, 504, and 529 | `Anthropic5xxException` |
    | Every error response | `AnthropicApiException` |
    | An error event in a stream | `AnthropicSseException` |
    | Every error response and every error event in a stream | `AnthropicServiceException` |
    | A connection failure before a response arrives | `AnthropicIOException` |
    | A connection that drops in mid-stream | .NET’s own `IOException` in `System.IO` |
    | A client timeout (the SDK stopped waiting) | .NET’s own `TaskCanceledException` in `System.Threading.Tasks` |
    | Every error in this table except a client timeout and a dropped stream | `AnthropicException` |

    For a status that has no row of its own, such as 402, catch `Anthropic4xxException` and compare its `StatusCode`.
  </Tab>

  <Tab title="Go">
    The Go SDK has one error type, `*anthropic.Error`. You compare its fields instead of catching a class. In this table, `apierr` is a `*anthropic.Error` variable that `errors.As()` fills.

    | To handle | Check |
    | ----- | ----- |
    | One [error code](https://platform.claude.com/docs/en/api/errors#error-codes) | `apierr.ErrorCode() == anthropic.ErrorCodeEnforcedSpendLimitReached` |
    | One HTTP status | `apierr.StatusCode == http.StatusTooManyRequests` |
    | Every error response | `errors.As(err, &apierr)` |
    | An error event in a stream | `errors.As(stream.Err(), &apierr)` |
    | A connection failure, a client timeout, or a connection that drops in mid-stream | Any other `err` that isn’t `nil` |

    Each error code has its own constant (see [Handle a specific error code](https://platform.claude.com/docs/en/api/handle-errors#handle-a-specific-error-code)).

    To print the raw request and response of a `*anthropic.Error`, see [Error handling in Go](https://platform.claude.com/docs/en/cli-sdks-libraries/sdks/go#error-handling).
  </Tab>

  <Tab title="Java">
    These classes are in the `com.anthropic.errors` package unless a row names another. A class also catches its subclasses, so put the narrower class first. For example, `RateLimitException` also catches `EnforcedSpendLimitReachedException`.

    | To handle | Catch |
    | ----- | ----- |
    | One [error code](https://platform.claude.com/docs/en/api/errors#error-codes) | Its own class, such as `com.anthropic.models.EnforcedSpendLimitReachedException` (see [Handle a specific error code](https://platform.claude.com/docs/en/api/handle-errors#handle-a-specific-error-code)) |
    | 400 | `BadRequestException` |
    | 401 | `UnauthorizedException` |
    | 403 | `PermissionDeniedException` |
    | 404 | `NotFoundException` |
    | 409 | `ConflictException` |
    | 413 | `ContentTooLargeException` |
    | 422 | `UnprocessableEntityException` |
    | 429 | `RateLimitException` |
    | 504 | `GatewayTimeoutException` |
    | 529 | `OverloadedException` |
    | Every 5xx, such as 500, 504, and 529 | `InternalServerException` |
    | An error event in a stream | `SseException` |
    | Every error response and every error event in a stream | `AnthropicServiceException` |
    | A connection failure, a client timeout, or a connection that drops in mid-stream | `AnthropicIoException` |
    | Every error in this table | `AnthropicException` |

    For a status that has no row, such as 402, catch `AnthropicServiceException` and compare its `statusCode()`.

    The error’s `errorCode()` and `type()` each return an `Optional`.

    To read the response headers, see [Error handling in Java](https://platform.claude.com/docs/en/cli-sdks-libraries/sdks/java#error-handling).
  </Tab>

  <Tab title="PHP">
    These classes are in the `Anthropic\Core\Exceptions` namespace unless a row names another. A class also catches its subclasses, so put the narrower class first. For example, `RateLimitException` also catches `EnforcedSpendLimitReachedException`.

    | To handle | Catch |
    | ----- | ----- |
    | One [error code](https://platform.claude.com/docs/en/api/errors#error-codes) | Its own class, such as `Anthropic\EnforcedSpendLimitReachedException` (see [Handle a specific error code](https://platform.claude.com/docs/en/api/handle-errors#handle-a-specific-error-code)) |
    | 400 | `BadRequestException` |
    | 401 | `AuthenticationException` |
    | 403 | `PermissionDeniedException` |
    | 404 | `NotFoundException` |
    | 409 | `ConflictException` |
    | 413 | `ContentTooLargeException` |
    | 422 | `UnprocessableEntityException` |
    | 429 | `RateLimitException` |
    | 504 | `GatewayTimeoutException` |
    | 529 | `OverloadedException` |
    | Every 5xx, such as 500, 504, and 529 | `InternalServerException` |
    | Every error response | `APIStatusException` |
    | An error event in a stream | `APIStatusException` |
    | A connection failure before a response arrives or a client timeout | `APIConnectionException` |
    | A connection that drops in mid-stream | The HTTP client’s own exception or none (see the paragraph after this table). With Guzzle 7, a connection reset raises PHP’s `\RuntimeException`. |
    | Every error in this table except a dropped stream | `APIException` |

    If the server closes the connection in mid-stream, the stream ends with no error. Check that a `message_stop` event arrived.

    For a status that has no row, such as 402, catch `APIStatusException` and compare its `status`.

    To reach the underlying exception, see [Error handling in PHP](https://platform.claude.com/docs/en/cli-sdks-libraries/sdks/php#error-handling).
  </Tab>

  <Tab title="Ruby">
    These classes are in the `Anthropic::Errors` module unless a row names another. A class also catches its subclasses, so put the narrower class first. For example, `RateLimitError` also catches `EnforcedSpendLimitReachedError`.

    | To handle | Catch |
    | ----- | ----- |
    | One [error code](https://platform.claude.com/docs/en/api/errors#error-codes) | Its own class, such as `Anthropic::EnforcedSpendLimitReachedError` (see [Handle a specific error code](https://platform.claude.com/docs/en/api/handle-errors#handle-a-specific-error-code)) |
    | 400 | `BadRequestError` |
    | 401 | `AuthenticationError` |
    | 403 | `PermissionDeniedError` |
    | 404 | `NotFoundError` |
    | 409 | `ConflictError` |
    | 413 | `ContentTooLargeError` |
    | 422 | `UnprocessableEntityError` |
    | 429 | `RateLimitError` |
    | 504 | `GatewayTimeoutError` |
    | 529 | `OverloadedError` |
    | Every 5xx, such as 500, 504, and 529 | `InternalServerError` |
    | Every error response | `APIStatusError` |
    | An error event in a stream | `APIStatusError` |
    | A client timeout (the SDK stopped waiting) | `APITimeoutError` |
    | Every connection failure (including a client timeout and a connection that drops in mid-stream) | `APIConnectionError` |
    | Every error in this table | `APIError` |

    For a status that has no row, such as 402, catch `APIStatusError` and compare its `status`.

    The error’s `error_code` and `type` are symbols.

    To reach the underlying exception, see [Handling errors in Ruby](https://platform.claude.com/docs/en/cli-sdks-libraries/sdks/ruby#handling-errors).
  </Tab>

  <Tab title="Rust">
    A failed call returns a `CallError`, and a stream that fails after it starts returns a `StreamError`. These types are in the `anthropic` crate’s root, and `ErrorCode` is in `anthropic::error`. The first arm that matches wins, so put the narrower pattern first.

    | To handle | Match |
    | ----- | ----- |
    | One [error code](https://platform.claude.com/docs/en/api/errors#error-codes) | `CallError::Api(error) if error.error_code() == Some(&ErrorCode::EnforcedSpendLimitReached)` (see [Handle a specific error code](https://platform.claude.com/docs/en/api/handle-errors#handle-a-specific-error-code)) |
    | One HTTP status, such as 429 | `CallError::Api(error) if error.kind() == ApiErrorKind::RateLimit` |
    | Every 4xx | `CallError::Api(error) if error.is_client_error()` |
    | Every 5xx, such as 500, 504, and 529 | `CallError::Api(error) if error.is_server_error()` |
    | Every error response | `CallError::Api(error)` |
    | An error event in a stream | `StreamError::Event(error)` |
    | A client timeout (the SDK stopped waiting) | `CallError::Timeout(error)`, or `StreamError::Timeout(error)` in mid-stream |
    | A connection failure | `CallError::Connection(error)`, or `StreamError::Connection(error)` in mid-stream |

    For a status that has no `ApiErrorKind` variant, compare `error.status()`.

    For more, see [Handling errors in Rust](https://platform.claude.com/docs/en/cli-sdks-libraries/sdks/rust#handling-errors).
  </Tab>
</Tabs>

The table goes by HTTP status and error code, not by `error.type`:

* A 503 with `overloaded_error` counts as a 5xx, not as a 529.
* An error event in a stream never matches a status row or a code’s class. Its HTTP status is the stream’s 200 or is missing.

To go by `error.type` instead, check the error’s `type` (csharp: `Type`; go: `Type()`; java: `type()`; php: `getType()`; rust: `error_type()`) as in [Handle an error in a stream](https://platform.claude.com/docs/en/api/handle-errors#handle-an-error-in-a-stream).

## Request ID

Every API response includes a unique `request-id` header. This header contains a value such as `req_018EeWyXxfu5pfWkrYcMdjWG`. The same identifier appears as the `request_id` field in [error response bodies](https://platform.claude.com/docs/en/api/errors#error-shapes). When contacting support about a specific request, include this ID to help quickly resolve your issue.

On [Claude Platform on AWS](https://platform.claude.com/docs/en/build-with-claude/claude-platform-on-aws), responses include two request IDs: the AWS request ID (`x-amzn-requestid`, primary, indexed in CloudTrail) and the Anthropic request ID (`request-id`, secondary). Use the AWS request ID for CloudTrail lookups and the Anthropic request ID for Anthropic support tickets.

When the API returns an error response, read the ID from the SDK error in `request_id` (typescript: `requestID`; csharp, go: `RequestID`; java: `requestId()`; php: `getRequestID()`; rust: `request_id()`). For a sample, see [Catch errors by kind](https://platform.claude.com/docs/en/api/handle-errors#catch-errors-by-kind). When a request succeeds, read the ID from the response.

The Python, TypeScript, and Rust SDKs expose the request ID on top-level response objects, as `_request_id` (rust: `request_id()`). The C#, Go, Java, and PHP SDKs expose it through their raw-response accessors, and the Ruby SDK through [middleware](https://platform.claude.com/docs/en/cli-sdks-libraries/middleware). In every SDK except Ruby, use `with_raw_response` (typescript: `.withResponse()`; java: `.withRawResponse()`; csharp: `WithRawResponse`; go: `option.WithResponseInto()`; php: `->raw`; rust: `.with_response()`) to read any other [response header](https://platform.claude.com/docs/en/api/overview#response-headers), such as `anthropic-organization-id` and [`anthropic-workspace-id`](https://platform.claude.com/docs/en/manage-claude/workspaces#identify-the-workspace-behind-an-api-response). In Ruby, use the same middleware. On Claude Platform on AWS, use the raw-response accessor to read the AWS request ID (`x-amzn-requestid`) as well:

<CodeGroup>
  ```bash cURL
  # -i prints the response headers, including request-id, before the body
  curl -sS -i https://api.anthropic.com/v1/messages \
    -H "x-api-key: $ANTHROPIC_API_KEY" \
    -H "anthropic-version: 2026-10-21" \
    -H "content-type: application/json" \
    -d '{
      "model": "claude-sonnet-5",
      "max_tokens": 1024,
      "messages": [{"role": "user", "content": "Hello, Claude"}]
    }'
  ```

  ```bash CLI
  # The request-id header is printed to stderr with --debug:
  ant --debug messages create \
    --model claude-sonnet-5 \
    --max-tokens 1024 \
    --message '{role: user, content: "Hello, Claude"}'
  ```

  ```python Python
  client = anthropic.Anthropic()

  message = client.messages.create(
      model="claude-sonnet-5",
      max_tokens=1024,
      messages=[{"role": "user", "content": "Hello, Claude"}],
  )
  print(f"Request ID: {message._request_id}")
  ```

  ```typescript TypeScript
  const client = new Anthropic();

  const message = await client.messages.create({
    model: "claude-sonnet-5",
    max_tokens: 1024,
    messages: [{ role: "user", content: "Hello, Claude" }]
  });
  console.log("Request ID:", message._request_id);
  ```

  ```csharp C#
  AnthropicClient client = new();

  using var response = await client.WithRawResponse.Messages.Create(new MessageCreateParams
  {
      Model = Model.ClaudeSonnet5,
      MaxTokens = 1024,
      Messages = [new UserMessageParam { Content = "Hello, Claude" }]
  });
  Console.WriteLine($"Request ID: {response.RequestID}");
  ```

  ```go Go
  client := anthropic.NewClient()

  var response *http.Response
  _, err := client.Messages.New(
  	context.Background(),
  	anthropic.MessageNewParams{
  		Model:     anthropic.ModelClaudeSonnet5,
  		MaxTokens: 1024,
  		Messages: []anthropic.MessageParam{
  			anthropic.NewUserMessage(anthropic.NewTextBlock("Hello, Claude")),
  		},
  	},
  	option.WithResponseInto(&response),
  )
  if err != nil {
  	panic(err)
  }

  fmt.Println("Request ID:", response.Header.Get("request-id"))
  ```

  ```java Java
  import com.anthropic.client.AnthropicClient;
  import com.anthropic.client.okhttp.AnthropicOkHttpClient;
  import com.anthropic.core.http.HttpResponseFor;
  import com.anthropic.models.messages.Message;
  import com.anthropic.models.messages.MessageCreateParams;
  import com.anthropic.models.messages.Model;

  void main() {
      AnthropicClient client = AnthropicOkHttpClient.fromEnv();

      HttpResponseFor<Message> response = client.messages().withRawResponse().create(
          MessageCreateParams.builder()
              .model(Model.CLAUDE_SONNET_5)
              .maxTokens(1024)
              .addUserMessage("Hello, Claude")
              .build()
      );

      IO.println("Request ID: " + response.requestId().orElse(null));
  }
  ```

  ```php PHP
  $client = new Client();

  $response = $client->messages->raw->create([
      'model' => 'claude-sonnet-5',
      'maxTokens' => 1024,
      'messages' => [['role' => 'user', 'content' => 'Hello, Claude']],
  ]);
  echo 'Request ID: ' . $response->getHeaderLine('request-id') . "\n";
  ```

  ```ruby Ruby
  client = Anthropic::Client.new

  # Read response headers in per-request middleware, which receives the
  # raw HTTP response before the SDK parses it
  request_id = nil
  read_request_id = lambda do |request, call_next|
    response = call_next.call(request)
    # Keys in response.headers are lowercase
    request_id = response.headers["request-id"]
    response
  end

  client.messages.create(
    model: Anthropic::Model::CLAUDE_SONNET_5,
    max_tokens: 1024,
    messages: [{ role: "user", content: "Hello, Claude" }],
    request_options: { middleware: [read_request_id] }
  )
  puts "Request ID: #{request_id}"
  ```

  ```python Python (Claude Platform on AWS)
  from anthropic import AnthropicAWS

  client = AnthropicAWS(aws_region="us-west-2")

  response = client.messages.with_raw_response.create(
      model="claude-opus-5-6",
      max_tokens=1024,
      messages=[{"role": "user", "content": "Hello, Claude"}],
  )
  print(f"AWS request ID: {response.headers.get('x-amzn-requestid')}")
  message = response.parse()
  print(f"Anthropic request ID: {message._request_id}")
  ```

  ```typescript TypeScript (Claude Platform on AWS)
  import AnthropicAws from "@anthropic-ai/aws-sdk";

  const client = new AnthropicAws({ awsRegion: "us-west-2" });

  const { response: raw, request_id } = await client.messages
    .create({
      model: "claude-opus-5-6",
      max_tokens: 1024,
      messages: [{ role: "user", content: "Hello, Claude" }]
    })
    .withResponse();
  console.log("AWS request ID:", raw.headers.get("x-amzn-requestid"));
  console.log("Anthropic request ID:", request_id);
  ```

  ```rust Rust
  let client = Client::from_env()?;

  let question = MessageParam::user("Hello, Claude");
  let params = MessageCreateParams::builder()
      .model(Model::ClaudeSonnet5)
      .max_tokens(1024)
      .messages([question])
      .build();
  let message = client.messages().create(params).await?;
  println!("Request ID: {}", message.request_id().unwrap_or_default());
  ```
</CodeGroup>

For Claude Platform on AWS request-ID examples in other languages, see [Request IDs](https://platform.claude.com/docs/en/build-with-claude/claude-platform-on-aws#request-ids).

## Long requests

<Warning>
  Consider using the [streaming Messages API](https://platform.claude.com/docs/en/build-with-claude/streaming) or [Message Batches API](https://platform.claude.com/docs/en/api/messages/batches/create) for long-running requests, especially those over 10 minutes.
</Warning>

Avoid setting a large `max_tokens` value without using the [streaming Messages API](https://platform.claude.com/docs/en/build-with-claude/streaming) or [Message Batches API](https://platform.claude.com/docs/en/api/messages/batches/create):

* Some networks might drop idle connections after a variable period of time, which can cause the request to fail or time out without receiving a response from Anthropic.
* Networks differ in reliability. The [Message Batches API](https://platform.claude.com/docs/en/api/messages/batches/create) can help you manage the risk of network issues by allowing you to poll for results rather than requiring an uninterrupted network connection.

If you are building a direct API integration, setting a [TCP socket keep-alive](https://tldp.org/HOWTO/TCP-Keepalive-HOWTO/programming.html) can reduce the impact of idle connection timeouts on some networks.

The [Anthropic SDK](https://platform.claude.com/docs/en/cli-sdks-libraries/overview) validates that your non-streaming Messages API requests are not expected to exceed a 10-minute timeout. It also sets a socket option for TCP keep-alive.

If you don’t need to process events incrementally, the SDK can consume the stream for you and return the complete `Message` object, identical to what a non-streaming call returns:

<CodeGroup exclude="shell:cURL">
  <CodeGroupItem language="cURL">
    A curl request prints the raw stream events and can’t combine them into the final message. To get the complete `Message` object from a stream, use the [Anthropic SDK](https://platform.claude.com/docs/en/cli-sdks-libraries/overview).
  </CodeGroupItem>

  ```bash CLI
  # The CLI streams events; --format jsonl emits one event on each line
  ant messages create --stream --format jsonl <<'YAML'
  model: claude-sonnet-5
  max_tokens: 128000
  messages:
    - role: user
      content: Write a detailed analysis...
  YAML
  ```

  ```python Python
  client = anthropic.Anthropic()

  with client.messages.stream(
      max_tokens=128000,
      messages=[{"role": "user", "content": "Write a detailed analysis..."}],
      model="claude-sonnet-5",
  ) as stream:
      message = stream.get_final_message()

  print(next(block.text for block in message.content if block.type == "text"))
  ```

  ```typescript TypeScript
  const client = new Anthropic();

  const stream = client.messages.stream({
    max_tokens: 128000,
    messages: [{ role: "user", content: "Write a detailed analysis..." }],
    model: "claude-sonnet-5"
  });

  const message = await stream.finalMessage();
  const textBlock = message.content.find((block) => block.type === "text");
  if (textBlock && textBlock.type === "text") {
    console.log(textBlock.text);
  }
  ```

  ```csharp C#
  AnthropicClient client = new();

  var parameters = new MessageCreateParams
  {
      Model = Model.ClaudeSonnet5,
      MaxTokens = 128000,
      Messages = [new UserMessageParam { Content = "Write a detailed analysis..." }]
  };

  var message = await client.Messages.CreateStreaming(parameters).Aggregate();
  Console.WriteLine(message);
  ```

  ```go Go
  client := anthropic.NewClient()

  stream := client.Messages.NewStreaming(context.TODO(), anthropic.MessageNewParams{
  	Model:     anthropic.ModelClaudeSonnet5,
  	MaxTokens: 128000,
  	Messages: []anthropic.MessageParam{
  		anthropic.NewUserMessage(anthropic.NewTextBlock("Write a detailed analysis...")),
  	},
  })

  message := anthropic.Message{}
  for stream.Next() {
  	event := stream.Current()
  	if err := message.Accumulate(event); err != nil {
  		log.Fatal(err)
  	}
  }
  if err := stream.Err(); err != nil {
  	log.Fatal(err)
  }

  for _, block := range message.Content {
  	if textBlock, ok := block.AsAny().(anthropic.TextBlock); ok {
  		fmt.Println(textBlock.Text)
  		break
  	}
  }
  ```

  ```java Java
  import com.anthropic.client.AnthropicClient;
  import com.anthropic.client.okhttp.AnthropicOkHttpClient;
  import com.anthropic.helpers.MessageAccumulator;
  import com.anthropic.models.messages.ContentBlock;
  import com.anthropic.models.messages.Message;
  import com.anthropic.models.messages.MessageCreateParams;
  import com.anthropic.models.messages.Model;

  void main() {
      AnthropicClient client = AnthropicOkHttpClient.fromEnv();

      MessageCreateParams params = MessageCreateParams.builder()
          .model(Model.CLAUDE_SONNET_5)
          .maxTokens(128000L)
          .addUserMessage("Write a detailed analysis...")
          .build();

      MessageAccumulator accumulator = MessageAccumulator.create();
      try (var streamResponse = client.messages().createStreaming(params)) {
          streamResponse.stream().forEach(accumulator::accumulate);
      }

      Message message = accumulator.message();
      message.content().stream()
          .filter(ContentBlock::isText)
          .findFirst()
          .flatMap(ContentBlock::text)
          .ifPresent(textBlock -> IO.println(textBlock.text()));
  }
  ```

  ```php PHP
  use Anthropic\Lib\Streaming\MessageAccumulator;

  $client = new Client();

  $stream = $client->messages->createStream(
      model: 'claude-sonnet-5',
      maxTokens: 128000,
      messages: [['role' => 'user', 'content' => 'Write a detailed analysis...']],
  );

  $accumulator = MessageAccumulator::forMessages();
  foreach ($stream as $event) {
      $accumulator->accumulate($event);
  }

  echo array_find($accumulator->message()->content, static fn ($block): bool => $block->type === 'text')->text;
  ```

  ```ruby Ruby
  client = Anthropic::Client.new

  message = client.messages.stream(
    model: Anthropic::Model::CLAUDE_SONNET_5,
    max_tokens: 128000,
    messages: [{ role: "user", content: "Write a detailed analysis..." }]
  ).accumulated_message

  puts message.content.find { it.type == :text }.text
  ```

  ```rust Rust
  let client = Client::from_env()?;

  let question = MessageParam::user("Write a detailed analysis...");
  let params = MessageCreateParams::builder()
      .model(Model::ClaudeSonnet5)
      .max_tokens(128_000)
      .messages([question])
      .build();
  let stream = client.messages().create_stream(params).accumulate().await?;
  let message = stream.final_message().await?;

  println!("{}", message.text());
  ```
</CodeGroup>

See [Get the final message without handling events](https://platform.claude.com/docs/en/build-with-claude/streaming#get-the-final-message-without-handling-events) for more details.

If a request can reach the server’s time limit, you can enable Resumable Messages, which are in beta. A request that reaches the limit then ends in a 200 response with `stop_reason: "server_timeout"` instead of a `timeout_error`. To enable them, see [Resumable Messages](https://platform.claude.com/docs/en/build-with-claude/resumption). For the limit and the exceptions, see [Server timeout](https://platform.claude.com/docs/en/build-with-claude/resumption-requests#server-timeout).

## Common validation errors

### Prefill not supported

Claude 4.6 and later models and [Claude Mythos Preview](https://anthropic.com/glasswing) do not support prefilling assistant messages. Sending a request with a prefilled last assistant message to any of these models returns a 400 `invalid_request_error`:

```json
{
  "type": "error",
  "error": {
    "type": "invalid_request_error",
    "message": "This model does not support assistant message prefill. The conversation must end with a user message."
  }
}
```

Use [structured outputs](https://platform.claude.com/docs/en/build-with-claude/structured-outputs) on models that support it, system prompt instructions, or [`output_config.format`](https://platform.claude.com/docs/en/build-with-claude/structured-outputs#usage) instead.

### Thinking blocks cannot be modified

If thinking blocks in the request don’t match what the API returned, the request can get a 400 `invalid_request_error`. The error message starts with the position of the offending block (for example, `messages.1.content.0`) and contains:

```text wrap
`thinking` or `redacted_thinking` blocks in the latest assistant message cannot be modified. These blocks must remain as they were in the original response.
```

With tool use, pass back every `thinking` and `redacted_thinking` block from the assistant turn exactly as received, including blocks whose `thinking` field is empty. If your application filters content blocks by type before resending, include both `thinking` and `redacted_thinking`. This is a different failure from the [prefix check](https://platform.claude.com/docs/en/build-with-claude/preserved-thinking/prefix-checks#prefix-check), whose error says that a block is bound to a different conversation. Setting `prefix_mismatch_behavior` might not clear it. See the [fix for modified thinking blocks](https://platform.claude.com/docs/en/build-with-claude/thinking-troubleshooting#error-thinking-blocks-modified) in Thinking troubleshooting.

### Extended thinking not supported

Claude 4.7 and later models don’t support extended thinking. Sending `thinking: {"type": "enabled"}` to any of these models returns a 400 `invalid_request_error`:

```text wrap
"thinking.type.enabled" is not supported for this model. Use "thinking.type.adaptive" and "output_config.effort" to control thinking behavior.
```

Use [adaptive thinking](https://platform.claude.com/docs/en/build-with-claude/thinking/adaptive) instead. For the parameter mapping, see [Extended thinking migration](https://platform.claude.com/docs/en/build-with-claude/extended-thinking/migration). To fix the error from its symptom, see [Extended thinking not supported](https://platform.claude.com/docs/en/build-with-claude/extended-thinking/troubleshooting#extended-thinking-not-supported) in Extended thinking troubleshooting.

### Adaptive thinking not supported

Models that support only extended thinking (Claude 4.5 and earlier models) reject `thinking: {"type": "adaptive"}` with a 400 `invalid_request_error`:

```text wrap
adaptive thinking is not supported on this model
```

Use `thinking: {"type": "enabled", "budget_tokens": N}` on these models; see [Extended thinking](https://platform.claude.com/docs/en/build-with-claude/extended-thinking) for the configuration and the [symptom-first fix for the adaptive thinking error](https://platform.claude.com/docs/en/build-with-claude/thinking-troubleshooting#error-thinking-type-adaptive) in Thinking troubleshooting.

### Thinking cannot be disabled

Sending `thinking: {"type": "disabled"}` to a [model with thinking always on](https://platform.claude.com/docs/en/build-with-claude/thinking/reference/configuration#thinking-types-by-model) returns a 400 `invalid_request_error`:

```text wrap
"thinking.type.disabled" is not supported for this model. Use "thinking.type.adaptive" and to minimize thinking, set "output_config.effort" to "low".
```

Omit the `thinking` (csharp, go: `Thinking`) field to use adaptive thinking. To reduce cost or latency, lower the [effort](https://platform.claude.com/docs/en/build-with-claude/effort) level. If your goal is to hide the thinking text, always-on models already [omit it by default](https://platform.claude.com/docs/en/build-with-claude/thinking/reference/configuration#display-defaults-by-model).

On [Claude Mythos Preview](https://anthropic.com/glasswing), the only always-on model that accepts extended thinking, the fix is the same, but the message reads:

```text wrap
"thinking.type.disabled" is not supported for this model. Thinking defaults to adaptive mode when not specified; use "thinking.type.enabled" with "budget_tokens" for extended thinking.
```

Claude Sonnet 5.5 also rejects `"disabled"`, with this message:

```text wrap
To turn thinking off on this model, send "thinking": {"type": "between_tools"} instead of {"type": "disabled"}. The model does not think before responding. The short updates it writes between tool calls come back as thinking blocks.
```

To turn off up-front thinking on Claude Sonnet 5.5, send `thinking: {"type": "between_tools"}` at `high` effort or below.

### Effort not supported while thinking is off

[Some models limit effort](https://platform.claude.com/docs/en/build-with-claude/thinking/turn-off/troubleshooting#effort-too-high) when you turn thinking off with `"disabled"` or `"between_tools"`. Setting [effort](https://platform.claude.com/docs/en/build-with-claude/effort) to `xhigh` or `max` then returns a 400 `invalid_request_error`:

```text wrap
output_config.effort 'xhigh' is not supported when thinking is disabled on this model. Use effort 'high' or below, or enable thinking.
```

On these models, [changing effort mid-conversation](https://platform.claude.com/docs/en/build-with-claude/thinking/turn-off/troubleshooting#effort-changed-during-the-conversation) with thinking off also returns a 400 error. The error names the position of the message that set the new level:

```text wrap
messages.N: output_config.effort 'low' differs from the 'high' in effect before it; effort cannot change when thinking is disabled on this model. Use effort 'high', or enable thinking.
```

Both errors have the same fixes:

* **To keep thinking off:** Stay at one effort level, `high` or below.
* **To use higher effort or change it between turns:** Omit the `thinking` (csharp, go: `Thinking`) field or send `thinking: {"type": "adaptive"}`. Don’t send `"enabled"`, which these models reject.

### `between_tools` not supported

Sending `thinking: {"type": "between_tools"}` to any model other than Claude Sonnet 5.5 returns a 400 `invalid_request_error` whose message starts with:

```text wrap
"thinking.type.between_tools" is not supported for this model.
```

Omit the `thinking` (csharp, go: `Thinking`) field or send a [value that your model accepts](https://platform.claude.com/docs/en/build-with-claude/thinking/reference/configuration#thinking-types-by-model). To minimize thinking on a model where it’s always on, set [effort](https://platform.claude.com/docs/en/build-with-claude/effort) to `low`. If you’re moving to Claude Sonnet 5.6, see the [`between_tools` error](https://platform.claude.com/docs/en/build-with-claude/thinking/turn-off/troubleshooting#between-tools-not-supported) in Turn off thinking troubleshooting.

### Forced tool use not supported

[Models that don’t support forced tool use](https://platform.claude.com/docs/en/agents-and-tools/tool-use/define-tools#forcing-tool-use) reject `tool_choice: {"type": "any"}` and `tool_choice: {"type": "tool", "name": "..."}`, including on the [token counting endpoint](https://platform.claude.com/docs/en/build-with-claude/token-counting). The request returns a 400 `invalid_request_error`:

```text wrap
tool_choice: type "tool" and "any" are not supported for this model.
```

These models accept `auto` (the default) and `none`. To replace a forced call, use `auto` with the approach that fits your goal:

* **To steer Claude to a tool:** Ask for the tool in a `user` message, and check that Claude calls it.
* **To keep tool inputs schema-valid:** Use [strict tool use](https://platform.claude.com/docs/en/agents-and-tools/tool-use/strict-tool-use).
* **To get the response itself in a fixed JSON shape:** Use [structured outputs](https://platform.claude.com/docs/en/build-with-claude/structured-outputs).

### Computer use tool version not supported

Sending a [computer use](https://platform.claude.com/docs/en/agents-and-tools/tool-use/computer-use-tool) tool version that the model doesn’t accept returns a 400 error, even with that version’s beta header. For example, with Claude Opus 5.5 on the Claude API, the `invalid_request_error` message starts with:

```text wrap
'claude-opus-5-5' does not support tool types: computer_20251124.
```

Send a version that your model accepts:

* **The computer use toolset:** On a [model that supports it](https://platform.claude.com/docs/en/agents-and-tools/tool-use/computer-use-tool#feature-availability), replace `computer_20251124` or `computer_20250124` with `computer_toolset_20260801`. Then, make the other changes in [Migrate from `computer_20251124`](https://platform.claude.com/docs/en/agents-and-tools/tool-use/computer-use-tool#migrate-from-computer-20251124).
* **An earlier version:** Use the [earlier tool version](https://platform.claude.com/docs/en/agents-and-tools/tool-use/computer-use-tool#earlier-tool-versions) listed for your model and platform, if there is one.

The Claude API returns the same message for any Anthropic-defined tool type that the model doesn’t support. The message lists the accepted types after `Did you mean one of`.

### Thinking block bound to a different conversation

This 400 `invalid_request_error` means a thinking block you sent back failed the [prefix check](https://platform.claude.com/docs/en/build-with-claude/preserved-thinking/prefix-checks#prefix-check). Compare `system`, `tools`, and the messages before the block with what you sent when the model produced it. For which changes matter, see [What counts as a change](https://platform.claude.com/docs/en/build-with-claude/preserved-thinking/prefix-checks#what-counts-as-an-edit). The error message starts with the position of the first failing block:

```text wrap
messages.{i}.content.{j}: Invalid `signature` in `thinking` block. The block is bound to a different conversation. Remove the block, or set `thinking.block_binding.prefix_mismatch_behavior` to "drop_block".
```

Resending the same history fails the same way. Fixing the code that made the edit doesn’t help this conversation if the edit is still in its history. To continue, do one of the following:

* Send the `thinking-binding-controls-2026-08-01` beta header and set `thinking.block_binding.prefix_mismatch_behavior` to `"drop_block"`, on the retry and on every later request in that conversation. On Claude Sonnet 5.5 and Claude Haiku 5.5, `block_binding` works only with `thinking: {"type": "adaptive"}`.
* Strip the block the error names and every `thinking` and `redacted_thinking` block after it, in that message and in every later message. Retry, and leave the stripped blocks out of later requests.

To stop new conversations from failing, [keep the history append-only](https://platform.claude.com/docs/en/build-with-claude/preserved-thinking/prefix-checks#what-to-check). See the [fix for an invalid thinking block signature](https://platform.claude.com/docs/en/build-with-claude/thinking-troubleshooting#error-thinking-block-signature) in Thinking troubleshooting.

Sending `thinking.block_binding` without the `thinking-binding-controls-2026-08-01` [beta header](https://platform.claude.com/docs/en/api/beta-headers) returns a 400 `invalid_request_error` whose message ends in:

```text wrap
block_binding: Extra inputs are not permitted
```

Add the header, turn thinking on, or remove the field.

### Data retention required

Some [models require 30-day data retention](https://platform.claude.com/docs/en/manage-claude/api-and-data-retention#model-specific-data-retention-requirements). If your [legacy zero data retention (Legacy ZDR)](https://platform.claude.com/docs/en/manage-claude/api-and-data-retention#zero-data-retention-zdr-scope) arrangement doesn’t cover the one you call, the Claude API returns a 400 `invalid_request_error`:

```text wrap
In order to access this model, your organization or workspace must have data retention enabled.
```

For Claude Mythos models, the error is a 404 `not_found_error` instead. A 404 can also mean that you don’t have access to the model, so ask your account team to confirm your access before you turn on retention.

To use the model with data retention, call it from a [workspace with 30-day retention enabled](https://platform.claude.com/docs/en/manage-claude/api-and-data-retention#enable-30-day-retention-for-a-workspace). That setting covers the workspace’s requests to every model.

To keep zero data retention, do one of the following:

* Use [Enterprise Frontier Safeguards](https://platform.claude.com/docs/en/manage-claude/enterprise-frontier-safeguards/overview), if your organization qualifies for it.
* For Claude Opus 5.6, check whether your organization can [become eligible under Legacy ZDR](https://platform.claude.com/docs/en/manage-claude/api-and-data-retention#legacy-zdr-eligibility).
* Use a model that doesn’t require data retention, such as Claude Opus 5.5.

### Outbound web identity federation disabled (Claude Platform on AWS)

If every request to [Claude Platform on AWS](https://platform.claude.com/docs/en/build-with-claude/claude-platform-on-aws) returns `"Outbound web identity federation is disabled for your account"`, run `aws iam enable-outbound-web-identity-federation` once for each AWS account. See [Enable outbound web identity federation](https://platform.claude.com/docs/en/build-with-claude/claude-platform-on-aws#enable-outbound-web-identity-federation) for details.

## TLS handshake errors

The certificates for `api.anthropic.com`, `platform.claude.com`, and `claude.ai` are changing to P-384 keys. Most clients need no changes. Check now that your client or proxy supports P-384, and remove any leaf or intermediate certificate pins.

### Test for P-384 support

Request `https://code.claude.com/docs`, which uses P-384, with the same client, proxy, and TLS settings that you use for Claude. If the handshake fails with an error such as `wrong curve`, enable TLS 1.3 (recommended) or the P-384 curve (`secp384r1`). The Claude API will require TLS 1.3 in the future.

On a proxy or gateway, apply either fix to its outgoing connections. Keep your existing TLS versions and curves enabled, because turning them off can break connections.

## Next steps

<CardGroup cols={3}>
  <Card title="Thinking troubleshooting" icon="wrench" href="https://platform.claude.com/docs/en/build-with-claude/thinking-troubleshooting">
    Fix empty or missing thinking blocks, cut-off answers, lost cache hits, and errors about thinking blocks.
  </Card>

  <Card title="Rate limits" icon="gauge" href="https://platform.claude.com/docs/en/api/rate-limits">
    To mitigate misuse and manage capacity on the API, limits are in place on how much an organization can use the Claude API.
  </Card>

  <Card title="Handle errors" icon="code" href="https://platform.claude.com/docs/en/api/handle-errors">
    Use the SDK to catch Claude API errors by error code, HTTP status, or connection failure and to handle an error that arrives in a stream.
  </Card>
</CardGroup>