---
title: Handle errors
url: https://platform.claude.com/docs/en/api/handle-errors
description: Use the SDK to catch Claude API errors by error code, HTTP status, or connection failure and to handle an error that arrives in a stream.
---

Use the SDK to catch Claude API errors by error code, HTTP status, or connection failure and to handle an error that arrives in a stream. To learn what each error means or to call the API without the SDK, see [Claude API errors](https://platform.claude.com/docs/en/api/errors).

<Note>
  The examples on this page need the [latest version of the SDK](https://platform.claude.com/docs/en/cli-sdks-libraries/overview#latest-versions).
</Note>

## Catch errors by kind

This example handles one [error code](https://platform.claude.com/docs/en/api/errors#error-codes), one HTTP status, a connection failure, and every other error response:

<CodeGroup exclude="shell:cURL, shell:CLI">
  ```python Python
  client = anthropic.Anthropic()

  try:
      client.messages.create(
          model="claude-opus-5-6",
          max_tokens=1024,
          messages=[{"role": "user", "content": "Hello, Claude"}],
      )
  except anthropic.EnforcedSpendLimitReachedError as e:
      # One error code: enforced_spend_limit_reached
      print("Monthly spend cap reached:", e.api_message)
  except anthropic.RateLimitError as e:
      # One HTTP status: any other 429
      print("Rate limited. Request ID:", e.request_id)
  except anthropic.APIConnectionError:
      # An error with no response, such as a network failure or a timeout
      print("Connection failed")
  except anthropic.APIStatusError as e:
      # Every other error response
      print(e.status_code)  # HTTP status
      print(e.type)  # error.type
      print(e.api_message)  # error.message
      print(e.error_code)  # error.details.error_code if any
      print(e.details)  # error.details if any
      print(e.request_id)  # request_id
  ```

  ```typescript TypeScript
  const client = new Anthropic();

  try {
    await client.messages.create({
      model: "claude-opus-5-6",
      max_tokens: 1024,
      messages: [{ role: "user", content: "Hello, Claude" }]
    });
  } catch (err) {
    if (err instanceof Anthropic.EnforcedSpendLimitReachedError) {
      // One error code: enforced_spend_limit_reached
      console.log("Monthly spend cap reached:", err.apiMessage);
    } else if (err instanceof Anthropic.RateLimitError) {
      // One HTTP status: any other 429
      console.log("Rate limited. Request ID:", err.requestID);
    } else if (err instanceof Anthropic.APIConnectionError) {
      // An error with no response, such as a network failure or a timeout
      console.log("Connection failed");
    } else if (err instanceof Anthropic.APIError) {
      // Every other error response
      console.log(err.status); // HTTP status
      console.log(err.type); // error.type
      console.log(err.apiMessage); // error.message
      console.log(err.errorCode); // error.details.error_code if any
      console.log(err.details); // error.details if any
      console.log(err.requestID); // request_id
    } else {
      throw err;
    }
  }
  ```

  ```csharp C#
  using Anthropic.Exceptions;
  using Anthropic.Models;
  using Anthropic.Models.Messages;

  AnthropicClient client = new();

  try
  {
      await client.Messages.Create(new MessageCreateParams
      {
          Model = Model.ClaudeOpus5_6,
          MaxTokens = 1024,
          Messages = [new UserMessageParam { Content = "Hello, Claude" }]
      });
  }
  catch (AnthropicEnforcedSpendLimitReachedException e)
  {
      // One error code: enforced_spend_limit_reached
      Console.WriteLine($"Monthly spend cap reached: {e.ApiMessage}");
  }
  catch (AnthropicRateLimitException e)
  {
      // One HTTP status: any other 429
      Console.WriteLine($"Rate limited. Request ID: {e.RequestID}");
  }
  catch (Exception e) when (e is AnthropicIOException or TaskCanceledException)
  {
      // An error with no response, such as a network failure or a timeout
      Console.WriteLine("Connection failed");
  }
  catch (AnthropicApiException e)
  {
      // Every other error response
      Console.WriteLine((int)e.StatusCode); // HTTP status
      Console.WriteLine(e.Type?.Raw()); // error.type
      Console.WriteLine(e.ApiMessage); // error.message
      Console.WriteLine(e.ErrorCode); // error.details.error_code if any
      Console.WriteLine(e.Details); // error.details if any
      Console.WriteLine(e.RequestID); // request_id
  }
  ```

  ```go Go
  client := anthropic.NewClient()

  _, err := client.Messages.New(context.TODO(), anthropic.MessageNewParams{
  	Model:     anthropic.ModelClaudeOpus5_6,
  	MaxTokens: 1024,
  	Messages: []anthropic.MessageParam{
  		anthropic.NewUserMessage(anthropic.NewTextBlock("Hello, Claude")),
  	},
  })

  // The Go SDK has one error type. Branch on the error's code and status.
  var apierr *anthropic.Error
  if errors.As(err, &apierr) {
  	switch {
  	case apierr.ErrorCode() == anthropic.ErrorCodeEnforcedSpendLimitReached:
  		// One error code: enforced_spend_limit_reached
  		fmt.Println("Monthly spend cap reached:", apierr.Message)
  	case apierr.StatusCode == http.StatusTooManyRequests:
  		// One HTTP status: any other 429
  		fmt.Println("Rate limited. Request ID:", apierr.RequestID)
  	default:
  		// Every other error response
  		fmt.Println(apierr.StatusCode)        // HTTP status
  		fmt.Println(apierr.Type())            // error.type
  		fmt.Println(apierr.Message)           // error.message
  		fmt.Println(apierr.ErrorCode())       // error.details.error_code if any
  		fmt.Println(apierr.Details.RawJSON()) // error.details if any
  		fmt.Println(apierr.RequestID)         // request_id
  	}
  } else if err != nil {
  	// Any other error, such as a network failure or a timeout
  	fmt.Println("Connection failed")
  }
  ```

  ```java Java
  import com.anthropic.client.AnthropicClient;
  import com.anthropic.client.okhttp.AnthropicOkHttpClient;
  import com.anthropic.errors.AnthropicIoException;
  import com.anthropic.errors.AnthropicServiceException;
  import com.anthropic.errors.RateLimitException;
  import com.anthropic.models.EnforcedSpendLimitReachedException;
  import com.anthropic.models.messages.MessageCreateParams;
  import com.anthropic.models.messages.Model;

  void main() {
      AnthropicClient client = AnthropicOkHttpClient.fromEnv();

      MessageCreateParams params = MessageCreateParams.builder()
          .model(Model.CLAUDE_OPUS_5_6)
          .maxTokens(1024L)
          .addUserMessage("Hello, Claude")
          .build();

      try {
          client.messages().create(params);
      } catch (EnforcedSpendLimitReachedException e) {
          // One error code: enforced_spend_limit_reached
          IO.println("Monthly spend cap reached: " + e.apiMessage().orElse(""));
      } catch (RateLimitException e) {
          // One HTTP status: any other 429
          IO.println("Rate limited. Request ID: " + e.requestId().orElse(""));
      } catch (AnthropicIoException e) {
          // An error with no response, such as a network failure or a timeout
          IO.println("Connection failed");
      } catch (AnthropicServiceException e) {
          // Every other error response
          IO.println(e.statusCode()); // HTTP status
          IO.println(e.type().orElse(null)); // error.type
          IO.println(e.apiMessage().orElse(null)); // error.message
          IO.println(e.errorCode().orElse(null)); // error.details.error_code if any
          IO.println(e.errorDetails().orElse(null)); // error.details if any
          IO.println(e.requestId().orElse(null)); // request_id
      }
  }
  ```

  ```php PHP
  use Anthropic\Core\Exceptions\APIConnectionException;
  use Anthropic\Core\Exceptions\APIStatusException;
  use Anthropic\Core\Exceptions\RateLimitException;
  use Anthropic\EnforcedSpendLimitReachedException;
  use Anthropic\Messages\Model;

  $client = new Client();

  try {
      $client->messages->create(
          model: Model::CLAUDE_OPUS_5_6,
          maxTokens: 1024,
          messages: [['role' => 'user', 'content' => 'Hello, Claude']],
      );
  } catch (EnforcedSpendLimitReachedException $e) {
      // One error code: enforced_spend_limit_reached
      echo 'Monthly spend cap reached: ', $e->getAPIMessage(), PHP_EOL;
  } catch (RateLimitException $e) {
      // One HTTP status: any other 429
      echo 'Rate limited. Request ID: ', $e->getRequestID(), PHP_EOL;
  } catch (APIConnectionException) {
      // An error with no response, such as a network failure or a timeout
      echo 'Connection failed', PHP_EOL;
  } catch (APIStatusException $e) {
      // Every other error response
      echo $e->status, PHP_EOL; // HTTP status
      echo $e->getType(), PHP_EOL; // error.type
      echo $e->getAPIMessage(), PHP_EOL; // error.message
      echo $e->getErrorCode(), PHP_EOL; // error.details.error_code if any
      echo json_encode($e->getDetails()), PHP_EOL; // error.details if any
      echo $e->getRequestID(), PHP_EOL; // request_id
  }
  ```

  ```ruby Ruby
  client = Anthropic::Client.new

  begin
    client.messages.create(
      model: Anthropic::Model::CLAUDE_OPUS_5_6,
      max_tokens: 1024,
      messages: [{ role: "user", content: "Hello, Claude" }]
    )
  rescue Anthropic::EnforcedSpendLimitReachedError => e
    # One error code: enforced_spend_limit_reached
    puts "Monthly spend cap reached: #{e.api_message}"
  rescue Anthropic::Errors::RateLimitError => e
    # One HTTP status: any other 429
    puts "Rate limited. Request ID: #{e.request_id}"
  rescue Anthropic::Errors::APIConnectionError
    # An error with no response, such as a network failure or a timeout
    puts "Connection failed"
  rescue Anthropic::Errors::APIStatusError => e
    # Every other error response
    puts e.status # HTTP status
    puts e.type # error.type as a symbol
    puts e.api_message # error.message
    puts e.error_code # error.details.error_code as a symbol if any
    puts e.details # error.details if any
    puts e.request_id # request_id
  end
  ```

  ```rust Rust
  use anthropic::{
      ApiErrorKind, CallError, Client,
      error::ErrorCode,
      types::messages::{MessageCreateParams, MessageParam, Model},
  };

  #[tokio::main]
  async fn main() -> anthropic::Result<()> {
      let client = Client::from_env()?;

      let question = MessageParam::user("Hello, Claude");
      let params = MessageCreateParams::builder()
          .model(Model::ClaudeOpus5_6)
          .max_tokens(1024)
          .messages([question])
          .build();
      match client.messages().create(params).await {
          Ok(_) => {}
          Err(CallError::Api(error))
              if error.error_code() == Some(&ErrorCode::EnforcedSpendLimitReached) =>
          {
              // One error code: enforced_spend_limit_reached
              let message = error.message().unwrap_or_default();
              println!("Monthly spend cap reached: {message}");
          }
          Err(CallError::Api(error)) if error.kind() == ApiErrorKind::RateLimit => {
              // One HTTP status: any other 429
              let request_id = error.request_id().unwrap_or_default();
              println!("Rate limited. Request ID: {request_id}");
          }
          Err(CallError::Connection(_) | CallError::Timeout(_)) => {
              // An error with no response, such as a network failure or a timeout
              println!("Connection failed");
          }
          Err(CallError::Api(error)) => {
              // Every other error response
              println!("{}", error.status()); // HTTP status
              let error_type = error.error_type().map_or("none", |kind| kind.as_str());
              println!("{error_type}"); // error.type
              println!("{}", error.message().unwrap_or("none")); // error.message
              let error_code = error.error_code().map_or("none", |code| code.as_str());
              println!("{error_code}"); // error.details.error_code if any
              println!("{:?}", error.details()); // error.details if any
              println!("{}", error.request_id().unwrap_or("none")); // request_id
          }
          Err(error) => return Err(error.into()),
      }
      Ok(())
  }
  ```
</CodeGroup>

An error reaches your code after the SDK’s own retries, if any, have failed (see [Retries](https://platform.claude.com/docs/en/api/errors#retries)). For what each status means, see [HTTP errors](https://platform.claude.com/docs/en/api/errors#http-errors).

Keep a narrow case before a broad one. The Messages API returns `enforced_spend_limit_reached`, the code for the [monthly spend cap](https://platform.claude.com/docs/en/api/rate-limits#reaching-your-spend-cap), with a 429. If the branch for a 429 came first, it would catch that code too.

To handle another case, such as a 404, see [SDK error types](https://platform.claude.com/docs/en/api/errors#sdk-error-types).

## Handle a specific error code

To handle another error code, add its branch to [Catch errors by kind](https://platform.claude.com/docs/en/api/handle-errors#catch-errors-by-kind) before any broader branch.

Each code has its own class or constant named after the code, such as `anthropic.EnforcedSpendLimitReachedError` (typescript: `Anthropic.EnforcedSpendLimitReachedError`; ruby: `Anthropic::EnforcedSpendLimitReachedError`; java: `com.anthropic.models.EnforcedSpendLimitReachedException`; php: `Anthropic\EnforcedSpendLimitReachedException`; csharp: `Anthropic.Models.AnthropicEnforcedSpendLimitReachedException`; go: `anthropic.ErrorCodeEnforcedSpendLimitReached`; rust: `ErrorCode::EnforcedSpendLimitReached`). Classes for other codes might sit in other namespaces. To find one, search the SDK’s source for the class name. A method’s doc comment lists the class or constant for each code that the method can return.

For the full list of codes, see [`ErrorDetails`](https://platform.claude.com/docs/en/api/$shared#error_details) in the API reference.

## Handle an error in a stream

After a stream starts, the API has already returned a 200, so it sends an error as an [error event](https://platform.claude.com/docs/en/build-with-claude/streaming#error-events). The SDK doesn’t retry the request.

Every error event reaches you as `APIStatusError` (typescript: `APIError`; csharp: `AnthropicSseException`; java: `SseException`; php: `APIStatusException`; go: `*anthropic.Error`; rust: `StreamError::Event`). Its HTTP status is the stream’s 200 or is missing. So a branch for one status or for one code’s class doesn’t catch it. Instead, check its `error.type` for one of the types in [HTTP errors](https://platform.claude.com/docs/en/api/errors#http-errors):

<CodeGroup exclude="shell:cURL, shell:CLI">
  ```python Python
  client = anthropic.Anthropic()

  try:
      with client.messages.stream(
          model="claude-opus-5-6",
          max_tokens=1024,
          messages=[{"role": "user", "content": "Hello, Claude"}],
      ) as stream:
          for text in stream.text_stream:
              print(text, end="", flush=True)
  except anthropic.APIStatusError as e:
      if e.type == "overloaded_error":
          # One error.type: overloaded_error
          print("\nOverloaded:", e.api_message)
      else:
          raise
  ```

  ```typescript TypeScript
  const client = new Anthropic();

  try {
    await client.messages
      .stream({
        model: "claude-opus-5-6",
        max_tokens: 1024,
        messages: [{ role: "user", content: "Hello, Claude" }]
      })
      .on("text", (text) => {
        process.stdout.write(text);
      })
      .finalMessage();
  } catch (err) {
    if (err instanceof Anthropic.APIError && err.type === "overloaded_error") {
      // One error.type: overloaded_error
      console.log("\nOverloaded:", err.apiMessage);
    } else {
      throw err;
    }
  }
  ```

  ```csharp C#
  using Anthropic.Exceptions;
  using Anthropic.Models.Messages;

  AnthropicClient client = new();

  var parameters = new MessageCreateParams
  {
      Model = Model.ClaudeOpus5_6,
      MaxTokens = 1024,
      Messages = [new UserMessageParam { Content = "Hello, Claude" }]
  };

  try
  {
      await foreach (var streamEvent in client.Messages.CreateStreaming(parameters))
      {
          if (
              streamEvent.TryPickContentBlockDelta(out var deltaEvent)
              && deltaEvent.Delta.TryPickText(out var textDelta)
          )
          {
              Console.Write(textDelta.Text);
          }
      }
  }
  // The base class of AnthropicSseException (error events)
  // and AnthropicApiException (error responses)
  catch (AnthropicServiceException e) when (e.Type?.Raw() == "overloaded_error")
  {
      // One error.type: overloaded_error
      Console.WriteLine($"\nOverloaded: {e.ApiMessage}");
  }
  ```

  ```go Go
  client := anthropic.NewClient()

  stream := client.Messages.NewStreaming(context.TODO(), anthropic.MessageNewParams{
  	Model:     anthropic.ModelClaudeOpus5_6,
  	MaxTokens: 1024,
  	Messages: []anthropic.MessageParam{
  		anthropic.NewUserMessage(anthropic.NewTextBlock("Hello, Claude")),
  	},
  })

  for stream.Next() {
  	event := stream.Current()
  	switch eventVariant := event.AsAny().(type) {
  	case anthropic.ContentBlockDeltaEvent:
  		switch deltaVariant := eventVariant.Delta.AsAny().(type) {
  		case anthropic.TextDelta:
  			fmt.Print(deltaVariant.Text)
  		}
  	}
  }

  err := stream.Err()
  var apierr *anthropic.Error
  if errors.As(err, &apierr) && apierr.Type() == anthropic.ErrorTypeOverloadedError {
  	// One error.type: overloaded_error
  	fmt.Println("\nOverloaded:", apierr.Message)
  } else if err != nil {
  	log.Fatal(err)
  }
  ```

  ```java Java
  import com.anthropic.client.AnthropicClient;
  import com.anthropic.client.okhttp.AnthropicOkHttpClient;
  import com.anthropic.errors.AnthropicServiceException;
  import com.anthropic.models.ErrorType;
  import com.anthropic.models.messages.MessageCreateParams;
  import com.anthropic.models.messages.Model;

  void main() {
      AnthropicClient client = AnthropicOkHttpClient.fromEnv();

      MessageCreateParams params = MessageCreateParams.builder()
          .model(Model.CLAUDE_OPUS_5_6)
          .maxTokens(1024L)
          .addUserMessage("Hello, Claude")
          .build();

      try (var streamResponse = client.messages().createStreaming(params)) {
          streamResponse.stream().forEach(event -> {
              event.contentBlockDelta().ifPresent(deltaEvent ->
                  deltaEvent.delta().text().ifPresent(textDelta ->
                      IO.print(textDelta.text())
                  )
              );
          });
      } catch (AnthropicServiceException e) {
          // Catches error events (SseException) and error responses
          if (ErrorType.OVERLOADED_ERROR.equals(e.type().orElse(null))) {
              // One error.type: overloaded_error
              IO.println("\nOverloaded: " + e.apiMessage().orElse(""));
          } else {
              throw e;
          }
      }
  }
  ```

  ```php PHP
  use Anthropic\Core\Exceptions\APIStatusException;
  use Anthropic\Messages\Model;
  use Anthropic\Messages\RawContentBlockDeltaEvent;
  use Anthropic\Messages\TextDelta;

  $client = new Client();

  try {
      $stream = $client->messages->createStream(
          model: Model::CLAUDE_OPUS_5_6,
          maxTokens: 1024,
          messages: [['role' => 'user', 'content' => 'Hello, Claude']],
      );

      foreach ($stream as $event) {
          if (
              $event instanceof RawContentBlockDeltaEvent
              && $event->delta instanceof TextDelta
          ) {
              echo $event->delta->text;
          }
      }
  } catch (APIStatusException $e) {
      if ($e->getType() === 'overloaded_error') {
          // One error.type: overloaded_error
          echo PHP_EOL, 'Overloaded: ', $e->getAPIMessage(), PHP_EOL;
      } else {
          throw $e;
      }
  }
  ```

  ```ruby Ruby
  client = Anthropic::Client.new

  begin
    stream = client.messages.stream(
      model: Anthropic::Model::CLAUDE_OPUS_5_6,
      max_tokens: 1024,
      messages: [{ role: "user", content: "Hello, Claude" }]
    )

    stream.text.each { |text| print(text) }
  rescue Anthropic::Errors::APIStatusError => e
    if e.type == :overloaded_error
      # One error.type: overloaded_error
      puts "\nOverloaded: #{e.api_message}"
    else
      raise
    end
  end
  ```

  ```rust Rust
  use std::io::{Write, stdout};

  use anthropic::{
      Client, ErrorType, StreamError,
      types::messages::{MessageCreateParams, MessageParam, Model},
  };

  #[tokio::main]
  async fn main() -> anthropic::Result<()> {
      let client = Client::from_env()?;

      let question = MessageParam::user("Hello, Claude");
      let params = MessageCreateParams::builder()
          .model(Model::ClaudeOpus5_6)
          .max_tokens(1024)
          .messages([question])
          .build();
      let mut stream = client.messages().create_stream(params).await?;
      while let Some(event) = stream.try_next().await.transpose() {
          match event {
              Ok(event) => {
                  if let Some(text) = event.text_delta() {
                      print!("{text}");
                      stdout().flush()?;
                  }
              }
              Err(StreamError::Event(error))
                  if error.error_type() == Some(&ErrorType::Overloaded) =>
              {
                  // One error.type: overloaded_error
                  println!("\nOverloaded: {}", error.message().unwrap_or_default());
                  break;
              }
              Err(error) => return Err(error.into()),
          }
      }
      Ok(())
  }
  ```
</CodeGroup>

An error event can also have an [error code](https://platform.claude.com/docs/en/api/errors#error-codes). Read it from `error_code` (typescript: `errorCode`; csharp: `ErrorCode`; java: `errorCode().orElse(null)`; php: `getErrorCode()`; go: `ErrorCode()`; rust: `error_code()`) and compare it with the code that you want to handle, such as `"enforced_spend_limit_reached"` (ruby: `:enforced_spend_limit_reached`; go: `anthropic.ErrorCodeEnforcedSpendLimitReached`; rust: `ErrorCode::EnforcedSpendLimitReached`).

A stream can fail in two other ways:

* **The request fails before the stream starts:** You get the errors in [Catch errors by kind](https://platform.claude.com/docs/en/api/handle-errors#catch-errors-by-kind).
* **The connection drops in mid-stream:** No error event arrives, and the connection branch in [Catch errors by kind](https://platform.claude.com/docs/en/api/handle-errors#catch-errors-by-kind) might not catch the error. To find what does, see [SDK error types](https://platform.claude.com/docs/en/api/errors#sdk-error-types).

To continue the response after a stream fails, see [Error recovery](https://platform.claude.com/docs/en/build-with-claude/streaming#error-recovery).
