---
title: API versions
url: https://platform.claude.com/docs/en/api/versioning
description: "When making API requests, you must send an `anthropic-version` request header. For example, `anthropic-version: 2026-10-21`. If you are using the [client SDK](https://platform.claude.com/docs/en/cli-sdks-libraries/overview), it sets this header for you."
---

For any given API version, Anthropic preserves:

* Existing input parameters
* Existing output parameters

However, Anthropic may do the following:

* Add additional optional inputs
* Add additional values to the output
* Change conditions for specific error types
* Add new variants to enum-like output values (for example, streaming event types)

Generally, if you are using the API as documented in this reference, Anthropic will not break your usage.

## Version history

Anthropic recommends using the latest API version whenever possible.

* `2026-10-21`

  * [Migrating to API version 2026-10-21](https://platform.claude.com/docs/en/api/migration-2026-10-21) shows how to upgrade.

  * Available on the Claude API, [Claude Platform on AWS](https://platform.claude.com/docs/en/build-with-claude/claude-platform-on-aws), [Claude Models on Google Cloud (Anthropic managed)](https://platform.claude.com/docs/en/build-with-claude/claude-models-on-google-cloud/anthropic-managed), [Claude Models on Google Cloud (Google managed)](https://platform.claude.com/docs/en/build-with-claude/claude-models-on-google-cloud/google-managed), and [Microsoft Foundry](https://platform.claude.com/docs/en/build-with-claude/claude-in-microsoft-foundry). On Amazon Bedrock, it’s available for Claude 4.7 and later models. For earlier Claude models on Bedrock, [keep the API version that you use today](https://platform.claude.com/docs/en/api/migration-2026-10-21#availability).

  * Messages API:

    * A request that places a `document` block directly in an `assistant` message returns a 400 error.
    * Sending a `text` block with a non-empty `citations` array in a `user` message, directly or inside a `search_result` block, returns a 400 error.
    * The `temperature`, `top_p`, and `top_k` request parameters are removed. A request that sends any of them returns a 400 error on every model.

  * Admin API:

    * [RBAC groups](https://platform.claude.com/docs/en/api/beta/organization/rbac_groups/list) no longer return `roles`. Use `role_ids` instead.
    * [RBAC group members](https://platform.claude.com/docs/en/api/beta/organization/rbac_groups/members/list), and the response to removing one, no longer return `group_id`. Use `rbac_group_id` instead.
    * [RBAC roles](https://platform.claude.com/docs/en/api/beta/organization/rbac_roles/list) no longer return `name`. Use `display_name` instead.
    * [Organization](https://platform.claude.com/docs/en/api/organization/rate_limits/list) and [workspace](https://platform.claude.com/docs/en/api/organization/workspaces/rate_limits/list) rate-limit entries, and the response to [setting a workspace’s rate limits](https://platform.claude.com/docs/en/api/organization/workspaces/rate_limits/update), no longer return `group_type`. Use `group.type` instead.
    * [API keys](https://platform.claude.com/docs/en/api/organization/api_keys/list) no longer return `workspace_id`. Use `scope.workspace_id` instead. It holds the ID of the key’s workspace, the default workspace included. A key scoped to the organization has no `scope.workspace_id`.

  * Claude Enterprise Analytics API:

    * The per-user [usage](https://platform.claude.com/docs/en/api/beta/organization/analytics/user_usage_report/list) and [cost](https://platform.claude.com/docs/en/api/beta/organization/analytics/user_cost_report/list) reports no longer have `actor.email`. Use `actor.email_address` instead.
    * The [activity summaries](https://platform.claude.com/docs/en/api/beta/organization/analytics/summaries/list) response no longer has `summaries`. Use `data` instead.

* `2023-06-01`

  * New format for [streaming](https://platform.claude.com/docs/en/build-with-claude/streaming) server-sent events (SSE):

    * Completions are incremental. For example, `" Hello"`, `" my"`, `" name"`, `" is"`, `" Claude." `instead of `" Hello"`, `" Hello my"`, `" Hello my name"`, `" Hello my name is"`, `" Hello my name is Claude."`.
    * All events are [named events](https://developer.mozilla.org/en-US/Web/API/Server-sent%5Fevents/Using%5Fserver-sent%5Fevents#named%5Fevents), rather than [data-only events](https://developer.mozilla.org/en-US/Web/API/Server-sent%5Fevents/Using%5Fserver-sent%5Fevents#data-only%5Fmessages).
    * Removed unnecessary `data: [DONE]` event.

  * Removed legacy `exception` and `truncated` values in responses.

* `2023-01-01`: Initial release.