---
title: IAM actions for Claude Platform on AWS
url: https://platform.claude.com/docs/en/api/claude-platform-on-aws-iam-actions
description: IAM action reference for controlling access to Claude Platform on AWS through AWS policies.
---

Claude Platform on AWS uses AWS IAM for access control. Every API route maps to an IAM action in the `aws-external-anthropic` namespace. This page lists all actions, the routes each action authorizes, and the managed policies available for common access patterns. For platform setup and authentication, see [Claude Platform on AWS](https://platform.claude.com/docs/en/build-with-claude/claude-platform-on-aws).

## Service details

| Attribute | Value |
| ----- | ----- |
| **IAM service prefix** | `aws-external-anthropic` |
| **Resource types** | `workspace` |

Workspace ARN format:

```text wrap
arn:aws:aws-external-anthropic:{region}:{account-id}:workspace/{workspace-id}
```

The ARN region is always populated and matches the region the workspace is bound to. The resource segment is the tagged workspace ID (`wrkspc_...`), the same value you pass in the `anthropic-workspace-id` header.

## Actions

Actions follow the AWS `VerbNoun` convention and use verb discipline so that `Get*` and `List*` wildcards produce a clean read-only boundary.

### Inference

| Action | Routes authorized |
| ----- | ----- |
| `CreateInference` | `POST /v1/messages` |
| `CountTokens` | `POST /v1/messages/count_tokens` |

### Batch processing

| Action | Routes authorized |
| ----- | ----- |
| `CreateBatchInference` | `POST /v1/messages/batches` |
| `GetBatchInference` | `GET /v1/messages/batches/{id}`<br />`GET /v1/messages/batches/{id}/results` |
| `ListBatchInferences` | `GET /v1/messages/batches` |
| `CancelBatchInference` | `POST /v1/messages/batches/{id}/cancel` |
| `DeleteBatchInference` | `DELETE /v1/messages/batches/{id}` |

<Note>
  `GetBatchInference` authorizes both reading batch metadata and downloading batch results. The `AnthropicReadOnlyAccess`, `AnthropicInferenceAccess`, and `AnthropicLimitedAccess` policies’ `Get*` wildcards include this action.
</Note>

### Models

| Action | Routes authorized |
| ----- | ----- |
| `GetModel` | `GET /v1/models/{id}` |
| `ListModels` | `GET /v1/models` |

### Files

| Action | Routes authorized |
| ----- | ----- |
| `CreateFile` | `POST /v1/files` |
| `GetFile` | `GET /v1/files/{id}`<br />`GET /v1/files/{id}/content` |
| `ListFiles` | `GET /v1/files` |
| `DeleteFile` | `DELETE /v1/files/{id}` |

<Note>
  `GetFile` authorizes both metadata and content download. A principal with read-only access can download file bytes, not just list files.
</Note>

### Skills

| Action | Routes authorized |
| ----- | ----- |
| `CreateSkill` | `POST /v1/skills` |
| `GetSkill` | `GET /v1/skills/{id}`<br />`GET /v1/skills/{id}/versions`<br />`GET /v1/skills/{id}/versions/{version}`<br />`GET /v1/skills/{id}/versions/{version}/content` |
| `ListSkills` | `GET /v1/skills` |
| `UpdateSkill` | `POST /v1/skills/{id}/versions`<br />`DELETE /v1/skills/{id}/versions/{version}` |
| `DeleteSkill` | `DELETE /v1/skills/{id}` |

<Note>
  `GetSkill` authorizes both skill metadata and skill-content download. A principal with read-only access can download skill bytes, not just list skills.
</Note>

<Note>
  Creating or deleting an individual skill version maps to `UpdateSkill`, not `CreateSkill` or `DeleteSkill`. A policy that denies `aws-external-anthropic:Delete*` still allows version deletion, and a policy that denies `aws-external-anthropic:Create*` still allows version creation. To block every write route under `/v1/skills`, deny `CreateSkill`, `UpdateSkill`, and `DeleteSkill`.
</Note>

### Agents

| Action | Routes authorized |
| ----- | ----- |
| `CreateAgent` | `POST /v1/agents` |
| `GetAgent` | `GET /v1/agents/{id}`<br />`GET /v1/agents/{id}/versions` |
| `ListAgents` | `GET /v1/agents` |
| `UpdateAgent` | `POST /v1/agents/{id}` |
| `ArchiveAgent` | `POST /v1/agents/{id}/archive` |

<Note>
  Agents support only archive, not hard delete. A policy that denies `aws-external-anthropic:Delete*` does not block `ArchiveAgent`. To block every write route under `/v1/agents`, deny `CreateAgent`, `UpdateAgent`, and `ArchiveAgent`.
</Note>

### Sessions

| Action | Routes authorized |
| ----- | ----- |
| `CreateSession` | `POST /v1/sessions` |
| `GetSession` | `GET /v1/sessions/{id}`<br />`GET /v1/sessions/{id}/events`<br />`GET /v1/sessions/{id}/events/stream`<br />`GET /v1/sessions/{id}/resources`<br />`GET /v1/sessions/{id}/resources/{id}`<br />`GET /v1/sessions/{id}/threads`<br />`GET /v1/sessions/{id}/threads/{id}`<br />`GET /v1/sessions/{id}/threads/{id}/events`<br />`GET /v1/sessions/{id}/threads/{id}/stream` |
| `ListSessions` | `GET /v1/sessions` |
| `UpdateSession` | `POST /v1/sessions/{id}`<br />`POST /v1/sessions/{id}/events`<br />`POST /v1/sessions/{id}/resources`<br />`POST /v1/sessions/{id}/resources/{id}`<br />`DELETE /v1/sessions/{id}/resources/{id}`<br />`POST /v1/sessions/{id}/threads/{id}/archive` |
| `ArchiveSession` | `POST /v1/sessions/{id}/archive` |
| `DeleteSession` | `DELETE /v1/sessions/{id}` |

<Note>
  `GetSession` authorizes reading session metadata, the event stream (conversation history), session resources, and [session threads](https://platform.claude.com/docs/en/managed-agents/session-threads), including each thread’s events. The `AnthropicReadOnlyAccess`, `AnthropicInferenceAccess`, and `AnthropicLimitedAccess` policies’ `Get*` wildcards include this action, and the `AnthropicSelfHostedEnvironmentAccess` policy grants it explicitly.
</Note>

<Note>
  Every route that writes to an existing session’s events, resources, or threads maps to `UpdateSession`, not `CreateSession`, `DeleteSession`, or `ArchiveSession`. A policy that denies `aws-external-anthropic:Create*`, `Delete*`, or `Archive*` still allows sending events, adding or deleting session resources, and archiving session threads. To block every write route under `/v1/sessions`, deny `CreateSession`, `UpdateSession`, `ArchiveSession`, and `DeleteSession`. A principal with `ProcessEnvironmentWork` can still [stop a session](https://platform.claude.com/docs/en/managed-agents/self-hosted-sandboxes-operations#stop-a-session-gracefully) that runs in a self-hosted environment.
</Note>

### Environments

| Action | Routes authorized |
| ----- | ----- |
| `CreateEnvironment` | `POST /v1/environments` |
| `GetEnvironment` | `GET /v1/environments/{id}`<br />`GET /v1/environments/{id}/work`<br />`GET /v1/environments/{id}/work/{work_id}`<br />`GET /v1/environments/{id}/work/stats` |
| `ListEnvironments` | `GET /v1/environments` |
| `UpdateEnvironment` | `POST /v1/environments/{id}` |
| `ArchiveEnvironment` | `POST /v1/environments/{id}/archive` |
| `DeleteEnvironment` | `DELETE /v1/environments/{id}` |
| `ProcessEnvironmentWork` | `GET /v1/environments/{id}/work/poll`<br />`POST /v1/environments/{id}/work/{work_id}`<br />`POST /v1/environments/{id}/work/{work_id}/ack`<br />`POST /v1/environments/{id}/work/{work_id}/heartbeat`<br />`POST /v1/environments/{id}/work/{work_id}/stop` |

<Note>
  A policy that denies `aws-external-anthropic:Delete*` does not block `ArchiveEnvironment`. `ProcessEnvironmentWork` is not matched by `Create*`, `Update*`, `Delete*`, or `Archive*` wildcards. To block every write route under `/v1/environments`, deny `CreateEnvironment`, `UpdateEnvironment`, `ArchiveEnvironment`, `DeleteEnvironment`, and `ProcessEnvironmentWork`.
</Note>

<Note>
  `ProcessEnvironmentWork` authorizes a [self-hosted sandbox](https://platform.claude.com/docs/en/managed-agents/self-hosted-sandboxes) worker to poll for, acknowledge, heartbeat, stop, and post results on environment work items. Grant it only to principals that run self-hosted environment workers. The `AnthropicSelfHostedEnvironmentAccess` managed policy includes this action.
</Note>

### Vaults

| Action | Routes authorized |
| ----- | ----- |
| `CreateVault` | `POST /v1/vaults` |
| `GetVault` | `GET /v1/vaults/{id}`<br />`GET /v1/vaults/{id}/credentials`<br />`GET /v1/vaults/{id}/credentials/{id}` |
| `ListVaults` | `GET /v1/vaults` |
| `UpdateVault` | `POST /v1/vaults/{id}`<br />`POST /v1/vaults/{id}/credentials`<br />`POST /v1/vaults/{id}/credentials/{id}`<br />`POST /v1/vaults/{id}/credentials/{id}/archive`<br />`DELETE /v1/vaults/{id}/credentials/{id}` |
| `ArchiveVault` | `POST /v1/vaults/{id}/archive` |
| `DeleteVault` | `DELETE /v1/vaults/{id}` |

<Note>
  Creating, updating, archiving, or deleting an individual vault credential maps to `UpdateVault`. Reading a credential maps to `GetVault`. Vault credential secrets are not exposed: secret fields are write-only and are never returned by `GetVault` (see [Authenticate with vaults](https://platform.claude.com/docs/en/managed-agents/vaults)). A policy that denies `aws-external-anthropic:Create*`, `Delete*`, or `Archive*` still allows creating, deleting, and archiving credentials. To block every write route under `/v1/vaults`, deny `CreateVault`, `UpdateVault`, `ArchiveVault`, and `DeleteVault`.
</Note>

### Memory stores

| Action | Routes authorized |
| ----- | ----- |
| `CreateMemoryStore` | `POST /v1/memory_stores` |
| `GetMemoryStore` | `GET /v1/memory_stores/{id}`<br />`GET /v1/memory_stores/{id}/memories`<br />`GET /v1/memory_stores/{id}/memories/{id}`<br />`GET /v1/memory_stores/{id}/memory_versions`<br />`GET /v1/memory_stores/{id}/memory_versions/{id}` |
| `ListMemoryStores` | `GET /v1/memory_stores` |
| `UpdateMemoryStore` | `POST /v1/memory_stores/{id}`<br />`POST /v1/memory_stores/{id}/memories`<br />`POST /v1/memory_stores/{id}/memories/{id}`<br />`DELETE /v1/memory_stores/{id}/memories/{id}`<br />`POST /v1/memory_stores/{id}/memory_versions/{id}/redact` |
| `ArchiveMemoryStore` | `POST /v1/memory_stores/{id}/archive` |
| `DeleteMemoryStore` | `DELETE /v1/memory_stores/{id}` |

<Note>
  `GetMemoryStore` authorizes reading store metadata, all memories, and memory version history. The `AnthropicReadOnlyAccess`, `AnthropicInferenceAccess`, and `AnthropicLimitedAccess` policies’ `Get*` wildcards include this action.
</Note>

<Note>
  Creating, updating, or deleting an individual memory and redacting a memory version both map to `UpdateMemoryStore`, not `CreateMemoryStore` or `DeleteMemoryStore`. A policy that denies `aws-external-anthropic:Delete*` still allows individual-memory deletion and memory-version redaction, and a policy that denies `aws-external-anthropic:Create*` still allows individual-memory creation. To block every write route under `/v1/memory_stores`, deny `CreateMemoryStore`, `UpdateMemoryStore`, `ArchiveMemoryStore`, and `DeleteMemoryStore`. A principal with `CreateSession` can still [attach a store to a session](https://platform.claude.com/docs/en/managed-agents/memory#attach-a-memory-store-to-a-session) with `read_write` access, the default. That session’s agent can then write to the store.
</Note>

### Webhooks

| Action | Routes authorized |
| ----- | ----- |
| `CreateWebhook` | `POST /v1/webhooks` |
| `GetWebhook` | `GET /v1/webhooks/{id}` |
| `ListWebhooks` | `GET /v1/webhooks` |
| `UpdateWebhook` | `POST /v1/webhooks/{id}` |
| `DeleteWebhook` | `DELETE /v1/webhooks/{id}` |
| `RotateWebhookSecret` | `POST /v1/webhooks/{id}/regenerate_signing_secret` |

<Note>
  Webhook signing secrets are write-only. `GetWebhook` returns webhook metadata only; it does not return the signing secret.
</Note>

<Note>
  `RotateWebhookSecret` is not matched by `aws-external-anthropic:Create*`, `Update*`, or `Delete*` wildcards. A policy that denies those patterns still allows secret rotation. To block every write route under `/v1/webhooks`, deny `CreateWebhook`, `UpdateWebhook`, `DeleteWebhook`, and `RotateWebhookSecret`.
</Note>

### User profiles

| Action | Routes authorized |
| ----- | ----- |
| `CreateUserProfile` | `POST /v1/user_profiles` |
| `GetUserProfile` | `GET /v1/user_profiles/{id}` |
| `ListUserProfiles` | `GET /v1/user_profiles` |
| `UpdateUserProfile` | `POST /v1/user_profiles/{id}` |
| `DeleteUserProfile` | `DELETE /v1/user_profiles/{id}` |
| `CreateUserProfileEnrollmentUrl` | `POST /v1/user_profiles/{id}/enrollment_url` |

<Note>
  The user profile actions are account-scoped, like `ListWorkspaces`. A statement whose `Resource` is a workspace ARN does not grant them; use `Resource: "*"`.
</Note>

<Warning>
  IAM action matching is case-insensitive. The wildcard `aws-external-anthropic:*File` matches `CreateFile`, `GetFile`, and `DeleteFile`, but does not match `ListFiles` (which ends in “files”, not “file”). It also over-matches `CreateUserProfile`, `GetUserProfile`, `UpdateUserProfile`, and `DeleteUserProfile` because “Profile” ends in “file”. If you intend to grant or deny only Files API actions, enumerate them explicitly (`CreateFile`, `GetFile`, `ListFiles`, `DeleteFile`) rather than using a `*File` suffix pattern.
</Warning>

### Workspaces

| Action | Routes authorized |
| ----- | ----- |
| `CreateWorkspace` | `POST /v1/organizations/workspaces` |
| `GetWorkspace` | `GET /v1/organizations/workspaces/{id}` |
| `ListWorkspaces` | `GET /v1/organizations/workspaces` |
| `UpdateWorkspace` | `POST /v1/organizations/workspaces/{id}` |
| `ArchiveWorkspace` | `POST /v1/organizations/workspaces/{id}/archive` |

<Note>
  Workspaces support only archive, not hard delete. A policy that denies `aws-external-anthropic:Delete*` does not block `ArchiveWorkspace`. To block every write route under `/v1/organizations/workspaces`, deny `CreateWorkspace`, `UpdateWorkspace`, and `ArchiveWorkspace`.
</Note>

### Encryption keys

| Action | Routes authorized |
| ----- | ----- |
| `RegisterKey` | `POST /v1/organizations/external_keys` |
| `GetKey` | `GET /v1/organizations/external_keys/{id}` |
| `ListKeys` | `GET /v1/organizations/external_keys` |
| `UpdateKey` | `POST /v1/organizations/external_keys/{id}` |
| `DisableKey` | `DELETE /v1/organizations/external_keys/{id}` |

<Note>
  These actions manage your organization’s [customer-managed encryption key (CMEK)](https://platform.claude.com/docs/en/manage-claude/cmek-claude-platform-on-aws) registrations, the record of which AWS KMS key ARNs are registered. They do not create, change, or disable the keys in AWS KMS. `DisableKey` removes a registration and is rejected while any workspace still uses the key. `RegisterKey` and `DisableKey` are not matched by `Create*`, `Update*`, or `Delete*` wildcards. To block every write route under `/v1/organizations/external_keys`, deny `RegisterKey`, `UpdateKey`, and `DisableKey`. In these routes, `{id}` is the URL-encoded KMS key ARN. Attaching a registered key to a workspace is a workspace operation, authorized by `CreateWorkspace` or `UpdateWorkspace`; the principal that attaches a key also needs `kms:DescribeKey`, `kms:Encrypt`, and `kms:Decrypt` on that key (see the [prerequisites](https://platform.claude.com/docs/en/manage-claude/cmek-claude-platform-on-aws#prerequisites)). External key actions are account-scoped: specifying a workspace ARN on them has no effect; use `Resource: "*"`.
</Note>

### Compliance

| Action | Routes authorized |
| ----- | ----- |
| `ListComplianceActivities` | `GET /v1/compliance/activities` |

`ListComplianceActivities` authorizes reading the [Activity Feed](https://platform.claude.com/docs/en/manage-claude/compliance-activity-feed) of the [Compliance API](https://platform.claude.com/docs/en/manage-claude/compliance-api). The feed is the organization-wide audit log that includes access transparency events. The route returns an error until you [set up the Compliance API](https://platform.claude.com/docs/en/manage-claude/compliance-api-access) for your organization.

The action is account-scoped, so use `Resource: "*"`. A workspace ARN has no effect. Managed policies with the [`List*` wildcard](https://platform.claude.com/docs/en/api/claude-platform-on-aws-iam-actions#what-the-read-wildcards-grant) include the action.

#### Safety Cases

These actions authorize the [Safety Cases API](https://platform.claude.com/docs/en/manage-claude/enterprise-frontier-safeguards/safety-cases-api?cloud=aws#get-access), which your team uses to review messages that automated safety monitoring flagged:

| Action | Routes authorized |
| ----- | ----- |
| `RevealAccountComplianceReviewCases` | `GET /v1/compliance/review/cases`<br />`GET /v1/compliance/review/cases/{id}` |
| `RevealAccountComplianceReviewNotices` | `GET /v1/compliance/review/notices` |
| `RevealAccountComplianceReviewItem` | `GET /v1/compliance/review/items/{id}` |
| `RespondToAccountComplianceReviewCase` | `POST /v1/compliance/review/cases/{id}/respond` |

When you grant these actions, consider the following:

* **Message content:** Only `RevealAccountComplianceReviewItem` authorizes reading the prompts and responses of flagged messages.
* **Responses:** `RespondToAccountComplianceReviewCase` authorizes responding to a Safety Case, which closes it.
* **Scope:** The actions are account-scoped, so use `Resource: "*"`. You cannot limit them to the Safety Cases of one workspace or region. Grant them only to principals you trust with all of your organization’s Safety Cases and flagged messages.
* **Wildcards:** `Get*` and `List*` do not match the actions in an `Allow` or a `Deny` statement.
* **Managed policies:** Only `AnthropicFullAccess` includes the actions.

### Telemetry destinations

| Action | Routes authorized |
| ----- | ----- |
| `CreateAccountTelemetryDestination` | `POST /v1/organizations/telemetry_destinations` |
| `GetAccountTelemetryDestination` | `GET /v1/organizations/telemetry_destinations/{id}` |
| `ListAccountTelemetryDestinations` | `GET /v1/organizations/telemetry_destinations` |
| `UpdateAccountTelemetryDestination` | `POST /v1/organizations/telemetry_destinations/{id}` |
| `DeleteAccountTelemetryDestination` | `DELETE /v1/organizations/telemetry_destinations/{id}` |
| `TestAccountTelemetryDestination` | `POST /v1/organizations/telemetry_destinations/{id}/test` |
| `ListAccountTelemetryDestinationWorkspaces` | `GET /v1/organizations/telemetry_destinations/{id}/workspaces` |
| `AddTelemetryDestinationWorkspace` | `POST /v1/organizations/telemetry_destinations/{id}/workspaces/{workspace_id}` |
| `RemoveTelemetryDestinationWorkspace` | `DELETE /v1/organizations/telemetry_destinations/{id}/workspaces/{workspace_id}` |

<Note>
  All of these actions except `AddTelemetryDestinationWorkspace` and `RemoveTelemetryDestinationWorkspace` are account-scoped, so a workspace ARN on them has no effect. Use `Resource: "*"`. A destination can export telemetry from every workspace in the organization, in every region. Grant `CreateAccountTelemetryDestination` and `UpdateAccountTelemetryDestination` only to principals you trust with all of that telemetry.
</Note>

<Note>
  `AddTelemetryDestinationWorkspace` and `RemoveTelemetryDestinationWorkspace` apply to the workspace in the route, and only on a destination whose **Workspaces** option is **Selected**. To change an **All except** list, use `UpdateAccountTelemetryDestination`. A policy that denies `aws-external-anthropic:Create*`, `Update*`, or `Delete*` still allows adding and removing workspaces. To block every write route under `/v1/organizations/telemetry_destinations`, deny `CreateAccountTelemetryDestination`, `UpdateAccountTelemetryDestination`, `DeleteAccountTelemetryDestination`, `TestAccountTelemetryDestination`, `AddTelemetryDestinationWorkspace`, and `RemoveTelemetryDestinationWorkspace`.
</Note>

### Usage and cost

| Action | Routes authorized |
| ----- | ----- |
| `ListAccountUsage` | `GET /v1/organizations/analytics/usage` |
| `ListAccountCost` | `GET /v1/organizations/analytics/cost` |

<Note>
  These actions authorize the [Usage and Cost Analytics API](https://platform.claude.com/docs/en/manage-claude/usage-cost-analytics-api). Both are account-scoped. Specifying a workspace ARN on these actions has no effect; use `Resource: "*"`.
</Note>

### Authentication

| Action | Routes authorized |
| ----- | ----- |
| `CallWithBearerToken` | (none) |

`CallWithBearerToken` is an authentication-layer permission that authorizes a principal to authenticate through an API key (bearer token) rather than AWS SigV4. It does not map to a route. Grant it alongside the route-mapped actions you want the API key holder to perform.

### Console access

| Action | Routes authorized |
| ----- | ----- |
| `AssumeConsole` | (none) |

`AssumeConsole` authorizes a principal to open the Claude Console for its Claude Platform on AWS organization through the AWS Console federation flow. It does not map to a route or bind to a workspace ARN, so a statement that grants it needs `Resource: "*"`. Grant it to principals who should be able to sign in to the Claude Console from the Claude Platform on AWS service page in the AWS Console. See [Using the Claude Console](https://platform.claude.com/docs/en/build-with-claude/claude-platform-on-aws#using-the-claude-console) for the sign-in flow and what each Claude Console role (Admin or Developer) can do.

A Claude Console session covers the whole organization, not one workspace, and some Claude Console pages bypass IAM action checks. On those pages, a principal with either Claude Console role can see the whole organization’s usage, cost, and rate limits, whatever its IAM policies allow. With the Admin role, it can also see request metadata on the **Logs** page. An Admin session can also change settings outside IAM, such as spend limits for the organization and each workspace. Grant `AssumeConsole` only to principals who may see and act on the whole organization. [Claude Console pages available on Claude Platform on AWS](https://platform.claude.com/docs/en/build-with-claude/claude-platform-on-aws#available-pages) shows which pages check IAM actions and which bypass them.

On the **Rate limits** page, viewing limits bypasses IAM action checks, but **Request higher limits** does not. `ListAccountRateLimitIncreaseRequests` authorizes seeing the button, and `CreateAccountRateLimitIncreaseRequest` authorizes sending a request. The button also needs the Admin role. Both actions are account-scoped. A statement whose `Resource` is a workspace ARN does not grant them; use `Resource: "*"`. They have no public API route, so the tables in [Route-to-action mapping](https://platform.claude.com/docs/en/api/claude-platform-on-aws-iam-actions#route-to-action-mapping) don’t list them. See [Rate limits and quotas](https://platform.claude.com/docs/en/build-with-claude/claude-platform-on-aws#rate-limits-and-quotas).

## Route-to-action mapping

The following tables list the public API routes on Claude Platform on AWS and the IAM action required to call each one. Each IAM action also authorizes requests that use the `anthropic-beta` header; beta variants of a route do not require a separate IAM action.

CloudTrail classifies each action as either a Data event (high-volume, data-plane operations) or a Management event (control-plane operations). It classifies vault and webhook actions as Management events because they hold secrets (vault credentials and webhook signing secrets) and benefit from default-on audit logging. It also classifies workspace, external key, telemetry destination, compliance, and rate limit increase request actions as Management events. These actions are organization-scoped control-plane operations. CloudTrail classifies all other actions as Data events. These include inference, batch, model, file, skill, user profile, usage and cost, and the remaining Claude Managed Agents actions.

| Method | Route | IAM action | CloudTrail event type |
| ----- | ----- | ----- | ----- |
| `POST` | `/v1/messages` | `CreateInference` | Data |
| `POST` | `/v1/messages/count_tokens` | `CountTokens` | Data |
| `POST` | `/v1/messages/batches` | `CreateBatchInference` | Data |
| `GET` | `/v1/messages/batches` | `ListBatchInferences` | Data |
| `GET` | `/v1/messages/batches/{id}` | `GetBatchInference` | Data |
| `GET` | `/v1/messages/batches/{id}/results` | `GetBatchInference` | Data |
| `POST` | `/v1/messages/batches/{id}/cancel` | `CancelBatchInference` | Data |
| `DELETE` | `/v1/messages/batches/{id}` | `DeleteBatchInference` | Data |
| `GET` | `/v1/models` | `ListModels` | Data |
| `GET` | `/v1/models/{id}` | `GetModel` | Data |
| `POST` | `/v1/files` | `CreateFile` | Data |
| `GET` | `/v1/files` | `ListFiles` | Data |
| `GET` | `/v1/files/{id}` | `GetFile` | Data |
| `GET` | `/v1/files/{id}/content` | `GetFile` | Data |
| `DELETE` | `/v1/files/{id}` | `DeleteFile` | Data |
| `POST` | `/v1/skills` | `CreateSkill` | Data |
| `GET` | `/v1/skills` | `ListSkills` | Data |
| `GET` | `/v1/skills/{id}` | `GetSkill` | Data |
| `DELETE` | `/v1/skills/{id}` | `DeleteSkill` | Data |
| `POST` | `/v1/skills/{id}/versions` | `UpdateSkill` | Data |
| `GET` | `/v1/skills/{id}/versions` | `GetSkill` | Data |
| `GET` | `/v1/skills/{id}/versions/{version}` | `GetSkill` | Data |
| `GET` | `/v1/skills/{id}/versions/{version}/content` | `GetSkill` | Data |
| `DELETE` | `/v1/skills/{id}/versions/{version}` | `UpdateSkill` | Data |
| `POST` | `/v1/user_profiles` | `CreateUserProfile` | Data |
| `GET` | `/v1/user_profiles` | `ListUserProfiles` | Data |
| `GET` | `/v1/user_profiles/{id}` | `GetUserProfile` | Data |
| `POST` | `/v1/user_profiles/{id}` | `UpdateUserProfile` | Data |
| `DELETE` | `/v1/user_profiles/{id}` | `DeleteUserProfile` | Data |
| `POST` | `/v1/user_profiles/{id}/enrollment_url` | `CreateUserProfileEnrollmentUrl` | Data |
| `POST` | `/v1/organizations/workspaces` | `CreateWorkspace` | Management |
| `GET` | `/v1/organizations/workspaces` | `ListWorkspaces` | Management |
| `GET` | `/v1/organizations/workspaces/{id}` | `GetWorkspace` | Management |
| `POST` | `/v1/organizations/workspaces/{id}` | `UpdateWorkspace` | Management |
| `POST` | `/v1/organizations/workspaces/{id}/archive` | `ArchiveWorkspace` | Management |
| `POST` | `/v1/organizations/external_keys` | `RegisterKey` | Management |
| `GET` | `/v1/organizations/external_keys` | `ListKeys` | Management |
| `GET` | `/v1/organizations/external_keys/{id}` | `GetKey` | Management |
| `POST` | `/v1/organizations/external_keys/{id}` | `UpdateKey` | Management |
| `DELETE` | `/v1/organizations/external_keys/{id}` | `DisableKey` | Management |
| `POST` | `/v1/organizations/telemetry_destinations` | `CreateAccountTelemetryDestination` | Management |
| `GET` | `/v1/organizations/telemetry_destinations` | `ListAccountTelemetryDestinations` | Management |
| `GET` | `/v1/organizations/telemetry_destinations/{id}` | `GetAccountTelemetryDestination` | Management |
| `POST` | `/v1/organizations/telemetry_destinations/{id}` | `UpdateAccountTelemetryDestination` | Management |
| `DELETE` | `/v1/organizations/telemetry_destinations/{id}` | `DeleteAccountTelemetryDestination` | Management |
| `POST` | `/v1/organizations/telemetry_destinations/{id}/test` | `TestAccountTelemetryDestination` | Management |
| `GET` | `/v1/organizations/telemetry_destinations/{id}/workspaces` | `ListAccountTelemetryDestinationWorkspaces` | Management |
| `POST` | `/v1/organizations/telemetry_destinations/{id}/workspaces/{workspace_id}` | `AddTelemetryDestinationWorkspace` | Management |
| `DELETE` | `/v1/organizations/telemetry_destinations/{id}/workspaces/{workspace_id}` | `RemoveTelemetryDestinationWorkspace` | Management |
| `GET` | `/v1/compliance/activities` | `ListComplianceActivities` | Management |
| `GET` | `/v1/compliance/review/cases` | `RevealAccountComplianceReviewCases` | Management |
| `GET` | `/v1/compliance/review/cases/{id}` | `RevealAccountComplianceReviewCases` | Management |
| `POST` | `/v1/compliance/review/cases/{id}/respond` | `RespondToAccountComplianceReviewCase` | Management |
| `GET` | `/v1/compliance/review/notices` | `RevealAccountComplianceReviewNotices` | Management |
| `GET` | `/v1/compliance/review/items/{id}` | `RevealAccountComplianceReviewItem` | Management |
| `POST` | `/v1/agents` | `CreateAgent` | Data |
| `GET` | `/v1/agents` | `ListAgents` | Data |
| `GET` | `/v1/agents/{id}` | `GetAgent` | Data |
| `POST` | `/v1/agents/{id}` | `UpdateAgent` | Data |
| `POST` | `/v1/agents/{id}/archive` | `ArchiveAgent` | Data |
| `GET` | `/v1/agents/{id}/versions` | `GetAgent` | Data |
| `POST` | `/v1/sessions` | `CreateSession` | Data |
| `GET` | `/v1/sessions` | `ListSessions` | Data |
| `GET` | `/v1/sessions/{id}` | `GetSession` | Data |
| `POST` | `/v1/sessions/{id}` | `UpdateSession` | Data |
| `POST` | `/v1/sessions/{id}/archive` | `ArchiveSession` | Data |
| `DELETE` | `/v1/sessions/{id}` | `DeleteSession` | Data |
| `GET` | `/v1/sessions/{id}/events` | `GetSession` | Data |
| `POST` | `/v1/sessions/{id}/events` | `UpdateSession` | Data |
| `GET` | `/v1/sessions/{id}/events/stream` | `GetSession` | Data |
| `GET` | `/v1/sessions/{id}/resources` | `GetSession` | Data |
| `GET` | `/v1/sessions/{id}/resources/{id}` | `GetSession` | Data |
| `POST` | `/v1/sessions/{id}/resources` | `UpdateSession` | Data |
| `POST` | `/v1/sessions/{id}/resources/{id}` | `UpdateSession` | Data |
| `DELETE` | `/v1/sessions/{id}/resources/{id}` | `UpdateSession` | Data |
| `GET` | `/v1/sessions/{id}/threads` | `GetSession` | Data |
| `GET` | `/v1/sessions/{id}/threads/{id}` | `GetSession` | Data |
| `GET` | `/v1/sessions/{id}/threads/{id}/events` | `GetSession` | Data |
| `GET` | `/v1/sessions/{id}/threads/{id}/stream` | `GetSession` | Data |
| `POST` | `/v1/sessions/{id}/threads/{id}/archive` | `UpdateSession` | Data |
| `POST` | `/v1/environments` | `CreateEnvironment` | Data |
| `GET` | `/v1/environments` | `ListEnvironments` | Data |
| `GET` | `/v1/environments/{id}` | `GetEnvironment` | Data |
| `POST` | `/v1/environments/{id}` | `UpdateEnvironment` | Data |
| `POST` | `/v1/environments/{id}/archive` | `ArchiveEnvironment` | Data |
| `DELETE` | `/v1/environments/{id}` | `DeleteEnvironment` | Data |
| `GET` | `/v1/environments/{id}/work` | `GetEnvironment` | Data |
| `GET` | `/v1/environments/{id}/work/poll` | `ProcessEnvironmentWork` | Data |
| `GET` | `/v1/environments/{id}/work/{work_id}` | `GetEnvironment` | Data |
| `GET` | `/v1/environments/{id}/work/stats` | `GetEnvironment` | Data |
| `POST` | `/v1/environments/{id}/work/{work_id}` | `ProcessEnvironmentWork` | Data |
| `POST` | `/v1/environments/{id}/work/{work_id}/ack` | `ProcessEnvironmentWork` | Data |
| `POST` | `/v1/environments/{id}/work/{work_id}/heartbeat` | `ProcessEnvironmentWork` | Data |
| `POST` | `/v1/environments/{id}/work/{work_id}/stop` | `ProcessEnvironmentWork` | Data |
| `POST` | `/v1/vaults` | `CreateVault` | Management |
| `GET` | `/v1/vaults` | `ListVaults` | Management |
| `GET` | `/v1/vaults/{id}` | `GetVault` | Management |
| `POST` | `/v1/vaults/{id}` | `UpdateVault` | Management |
| `POST` | `/v1/vaults/{id}/archive` | `ArchiveVault` | Management |
| `DELETE` | `/v1/vaults/{id}` | `DeleteVault` | Management |
| `GET` | `/v1/vaults/{id}/credentials` | `GetVault` | Management |
| `POST` | `/v1/vaults/{id}/credentials` | `UpdateVault` | Management |
| `GET` | `/v1/vaults/{id}/credentials/{id}` | `GetVault` | Management |
| `POST` | `/v1/vaults/{id}/credentials/{id}` | `UpdateVault` | Management |
| `POST` | `/v1/vaults/{id}/credentials/{id}/archive` | `UpdateVault` | Management |
| `DELETE` | `/v1/vaults/{id}/credentials/{id}` | `UpdateVault` | Management |
| `POST` | `/v1/memory_stores` | `CreateMemoryStore` | Data |
| `GET` | `/v1/memory_stores` | `ListMemoryStores` | Data |
| `GET` | `/v1/memory_stores/{id}` | `GetMemoryStore` | Data |
| `POST` | `/v1/memory_stores/{id}` | `UpdateMemoryStore` | Data |
| `POST` | `/v1/memory_stores/{id}/archive` | `ArchiveMemoryStore` | Data |
| `DELETE` | `/v1/memory_stores/{id}` | `DeleteMemoryStore` | Data |
| `POST` | `/v1/memory_stores/{id}/memories` | `UpdateMemoryStore` | Data |
| `GET` | `/v1/memory_stores/{id}/memories` | `GetMemoryStore` | Data |
| `GET` | `/v1/memory_stores/{id}/memories/{id}` | `GetMemoryStore` | Data |
| `POST` | `/v1/memory_stores/{id}/memories/{id}` | `UpdateMemoryStore` | Data |
| `DELETE` | `/v1/memory_stores/{id}/memories/{id}` | `UpdateMemoryStore` | Data |
| `GET` | `/v1/memory_stores/{id}/memory_versions` | `GetMemoryStore` | Data |
| `GET` | `/v1/memory_stores/{id}/memory_versions/{id}` | `GetMemoryStore` | Data |
| `POST` | `/v1/memory_stores/{id}/memory_versions/{id}/redact` | `UpdateMemoryStore` | Data |
| `GET` | `/v1/webhooks` | `ListWebhooks` | Management |
| `GET` | `/v1/webhooks/{id}` | `GetWebhook` | Management |
| `POST` | `/v1/webhooks` | `CreateWebhook` | Management |
| `POST` | `/v1/webhooks/{id}` | `UpdateWebhook` | Management |
| `DELETE` | `/v1/webhooks/{id}` | `DeleteWebhook` | Management |
| `POST` | `/v1/webhooks/{id}/regenerate_signing_secret` | `RotateWebhookSecret` | Management |

| Method | Route | IAM action | CloudTrail event type |
| ----- | ----- | ----- | ----- |
| `GET` | `/v1/organizations/analytics/usage` | `ListAccountUsage` | Data |
| `GET` | `/v1/organizations/analytics/cost` | `ListAccountCost` | Data |

Public API routes not in these tables are not available on Claude Platform on AWS. The gateway denies them.

<Note>
  Workspace, external key, telemetry destination, and Usage and Cost Analytics API routes are the only Admin API routes available on Claude Platform on AWS. You can also create, update, or archive workspaces in the AWS Console or, with the Admin role, in the Claude Console. Encryption keys can also be registered and attached in the Claude Console.
</Note>

## Managed policies

AWS provides five managed policies for Claude Platform on AWS. All managed policies apply to `Resource: "*"`.

| Policy | Grants |
| ----- | ----- |
| `AnthropicFullAccess` | `aws-external-anthropic:*` |
| `AnthropicReadOnlyAccess` | `Get*`, `List*`, `CallWithBearerToken` |
| `AnthropicInferenceAccess` | `Get*`, `List*`, `CreateInference`, `CreateBatchInference`, `CancelBatchInference`, `DeleteBatchInference`, `CountTokens`, `CallWithBearerToken` |
| `AnthropicLimitedAccess` | All `AnthropicInferenceAccess` actions, plus all Claude Managed Agents actions (agents, sessions, environments, vaults, memory stores, webhooks, and self-hosted environment work) and [conditional `AssumeConsole`](https://platform.claude.com/docs/en/api/claude-platform-on-aws-iam-actions#policies-for-the-claude-console) |
| `AnthropicSelfHostedEnvironmentAccess` | `GetEnvironment`, `ProcessEnvironmentWork`, `GetSession`, `UpdateSession`, `GetSkill`, `CallWithBearerToken` |

### What the read wildcards grant

`AnthropicReadOnlyAccess`, `AnthropicInferenceAccess`, and `AnthropicLimitedAccess` include the `Get*` and `List*` wildcards. A principal with any of these policies can read every API resource except those under [Safety Cases](https://platform.claude.com/docs/en/api/claude-platform-on-aws-iam-actions#safety-cases). To limit what a principal can read, replace the managed policy with a custom policy that lists only the actions it needs.

The wildcards grant read access to all content in every workspace:

* [File contents](https://platform.claude.com/docs/en/api/claude-platform-on-aws-iam-actions#files)
* [Skill contents](https://platform.claude.com/docs/en/api/claude-platform-on-aws-iam-actions#skills)
* [Batch results](https://platform.claude.com/docs/en/api/claude-platform-on-aws-iam-actions#batch-processing)
* [Session conversation history](https://platform.claude.com/docs/en/api/claude-platform-on-aws-iam-actions#sessions)
* [Memory store contents](https://platform.claude.com/docs/en/api/claude-platform-on-aws-iam-actions#memory-stores)

They also grant read access to settings and records, including these:

| Resource | What a principal can read |
| ----- | ----- |
| [Agents](https://platform.claude.com/docs/en/api/claude-platform-on-aws-iam-actions#agents) and [environments](https://platform.claude.com/docs/en/api/claude-platform-on-aws-iam-actions#environments) | Each agent and environment |
| [Vaults](https://platform.claude.com/docs/en/api/claude-platform-on-aws-iam-actions#vaults) and [webhooks](https://platform.claude.com/docs/en/api/claude-platform-on-aws-iam-actions#webhooks) | Each vault and webhook, but never credential secrets or signing secrets |
| [User profiles](https://platform.claude.com/docs/en/api/claude-platform-on-aws-iam-actions#user-profiles) | Every user profile in the account |
| [Encryption keys](https://platform.claude.com/docs/en/api/claude-platform-on-aws-iam-actions#encryption-keys) | Registered key ARNs and metadata, but never key material |
| [Compliance](https://platform.claude.com/docs/en/api/claude-platform-on-aws-iam-actions#compliance) | The organization’s Activity Feed, if the Compliance API is on |
| [Telemetry destinations](https://platform.claude.com/docs/en/api/claude-platform-on-aws-iam-actions#telemetry-destinations) | The organization’s destinations, but never their header values |
| [Usage and cost](https://platform.claude.com/docs/en/api/claude-platform-on-aws-iam-actions#usage-and-cost) | The organization’s usage and cost data |

### Policies for inference

`AnthropicInferenceAccess` is the narrowest managed policy sufficient to run inference. It covers both synchronous and batch inference, and it includes the [read wildcards](https://platform.claude.com/docs/en/api/claude-platform-on-aws-iam-actions#what-the-read-wildcards-grant). It does not grant the following:

* File creation or deletion
* Skill management
* User profile management
* Workspace mutation
* Encryption key management
* Telemetry destination management
* Any Claude Managed Agents write action (create, update, archive, delete, process, or rotate)

To run inference and also use every Claude Managed Agents action, attach `AnthropicLimitedAccess`.

To prevent all model calls, deny both `CreateInference` and `CreateBatchInference`. They are separate actions, so denying one does not block the other.

### Policy for self-hosted sandboxes

`AnthropicSelfHostedEnvironmentAccess` is the narrowest managed policy sufficient to run a [self-hosted sandbox](https://platform.claude.com/docs/en/managed-agents/self-hosted-sandboxes) worker. Attach it to the principal your environment worker authenticates as.

### Policies for the Claude Console

To open the Claude Console, a principal needs `AssumeConsole` (see [Console access](https://platform.claude.com/docs/en/api/claude-platform-on-aws-iam-actions#console-access)). `AnthropicFullAccess` allows it through `aws-external-anthropic:*`. `AnthropicLimitedAccess` allows it only under a condition (see [AnthropicLimitedAccess in the AWS Managed Policy Reference](https://docs.aws.amazon.com/aws-managed-policy/latest/reference/AnthropicLimitedAccess.html)). A custom policy can also grant `aws-external-anthropic:AssumeConsole`.

## Example policies

### Synchronous inference on a single workspace

Grants the minimal permissions for an IAM principal that runs inference against one production workspace:

```json
{
  "Version": "2012-10-17",
  "Statement": [
    {
      "Effect": "Allow",
      "Action": [
        "aws-external-anthropic:CreateInference",
        "aws-external-anthropic:CountTokens",
        "aws-external-anthropic:GetModel",
        "aws-external-anthropic:ListModels",
        "aws-external-anthropic:GetWorkspace"
      ],
      "Resource": "arn:aws:aws-external-anthropic:us-west-2:123456789012:workspace/wrkspc_01AbCdEf23GhIj"
    }
  ]
}
```

<Note>
  `ListWorkspaces` is account-scoped (see [Provisioning automation](https://platform.claude.com/docs/en/api/claude-platform-on-aws-iam-actions#provisioning-automation)). If your service account needs to enumerate workspaces, add a separate `Allow` statement for `ListWorkspaces` with `Resource: "*"`.

  This policy assumes AWS SigV4 authentication. If the principal authenticates with an API key, add a separate `Allow` statement for `aws-external-anthropic:CallWithBearerToken` with `Resource: "*"`. `CallWithBearerToken` is a route-less action that does not bind to a workspace ARN. See [Per-customer workspace isolation](https://platform.claude.com/docs/en/api/claude-platform-on-aws-iam-actions#per-customer-workspace-isolation) for the two-statement pattern.
</Note>

### Per-customer workspace isolation

Restricts a role to a single workspace:

```json
{
  "Version": "2012-10-17",
  "Statement": [
    {
      "Effect": "Allow",
      "Action": "aws-external-anthropic:*",
      "Resource": "arn:aws:aws-external-anthropic:us-west-2:123456789012:workspace/wrkspc_01AbCdEf23GhIj"
    },
    {
      "Effect": "Allow",
      "Action": "aws-external-anthropic:CallWithBearerToken",
      "Resource": "*"
    }
  ]
}
```

The second statement grants `CallWithBearerToken` on `Resource: "*"` so the role can authenticate with an API key. That action does not bind to a workspace ARN, so the first statement does not grant it. Omit the second statement if the role uses SigV4 only.

The `aws-external-anthropic:*` wildcard in the first statement includes account-scoped actions, such as `CreateWorkspace` and `ListWorkspaces`. The workspace ARN constraint silently filters them out.

The [encryption key actions](https://platform.claude.com/docs/en/api/claude-platform-on-aws-iam-actions#encryption-keys) and the account-scoped [telemetry destination actions](https://platform.claude.com/docs/en/api/claude-platform-on-aws-iam-actions#telemetry-destinations) are among those filtered out. The role can still attach an already-registered encryption key to its own workspace through `UpdateWorkspace`. Given a telemetry destination’s ID, it can also add its own workspace to that destination or remove the workspace from it.

Like `CallWithBearerToken`, `AssumeConsole` does not bind to a workspace ARN, so the first statement does not grant it. No statement grants `AssumeConsole`; see [Console access](https://platform.claude.com/docs/en/api/claude-platform-on-aws-iam-actions#console-access) for why a role limited to one workspace should not have it.

### Feature lockdown for a ZDR-sensitive workspace

Blocks batch processing and file upload on a specific workspace while leaving synchronous inference available. Useful when a workspace handles [Zero Data Retention (ZDR)](https://platform.claude.com/docs/en/manage-claude/api-and-data-retention) data that must not persist server-side. Attach this policy alongside an Allow policy such as `AnthropicInferenceAccess` or the [single-workspace example](https://platform.claude.com/docs/en/api/claude-platform-on-aws-iam-actions#synchronous-inference-on-a-single-workspace); on its own, a Deny-only policy grants no permissions:

```json
{
  "Version": "2012-10-17",
  "Statement": [
    {
      "Effect": "Deny",
      "Action": [
        "aws-external-anthropic:CreateBatchInference",
        "aws-external-anthropic:CreateFile"
      ],
      "Resource": "arn:aws:aws-external-anthropic:us-west-2:123456789012:workspace/wrkspc_01AbCdEf23GhIj"
    }
  ]
}
```

<Note>
  This deny blocks creation only. Other file and batch actions are not denied unless you list them as well. For a complete lockdown where the workspace must never hold files or batches, also deny `aws-external-anthropic:GetFile`, `aws-external-anthropic:ListFiles`, `aws-external-anthropic:DeleteFile`, `aws-external-anthropic:GetBatchInference`, `aws-external-anthropic:ListBatchInferences`, `aws-external-anthropic:CancelBatchInference`, and `aws-external-anthropic:DeleteBatchInference`.
</Note>

### Provisioning automation

<Note>
  Besides the Admin API, you can create, update, or archive workspaces in the AWS Console or, with the Admin role, in the Claude Console.
</Note>

Grants a CI/CD role the actions needed to create and manage workspaces, without any inference permissions:

```json
{
  "Version": "2012-10-17",
  "Statement": [
    {
      "Effect": "Allow",
      "Action": [
        "aws-external-anthropic:CreateWorkspace",
        "aws-external-anthropic:GetWorkspace",
        "aws-external-anthropic:ListWorkspaces",
        "aws-external-anthropic:UpdateWorkspace",
        "aws-external-anthropic:ArchiveWorkspace"
      ],
      "Resource": "*"
    }
  ]
}
```

`CreateWorkspace` and `ListWorkspaces` are account-scoped operations. Specifying a workspace ARN on these actions has no effect; use `Resource: "*"`.

## See also

* [Claude Platform on AWS](https://platform.claude.com/docs/en/build-with-claude/claude-platform-on-aws) for setup, authentication, and platform overview
* [AWS IAM User Guide](https://docs.aws.amazon.com/IAM/latest/UserGuide/introduction.html) for IAM policy syntax and evaluation logic
* [AWS CloudTrail User Guide](https://docs.aws.amazon.com/awscloudtrail/latest/userguide/) for audit logging configuration