---
title: IAM permissions for Claude Models on Google Cloud (Anthropic managed)
url: https://platform.claude.com/docs/en/api/claude-models-on-google-cloud-anthropic-managed-iam-permissions
description: Look up Google Cloud IAM permissions, predefined roles, and audit log types for Claude Models on Google Cloud (Anthropic managed).
---

Claude Models on Google Cloud (Anthropic managed) uses Google Cloud IAM for access control. Every API route needs one permission from the `claude.googleapis.com` service. If the caller doesn’t hold that permission, Google Cloud returns an HTTP 403 error. Three predefined roles bundle the permissions. For setup and authentication, see [Claude Models on Google Cloud (Anthropic managed)](https://platform.claude.com/docs/en/build-with-claude/claude-models-on-google-cloud/anthropic-managed).

## Service details

The following table describes the Google Cloud service for Claude Models on Google Cloud (Anthropic managed).

| Attribute | Value |
| ----- | ----- |
| **Service** | `claude.googleapis.com` |
| **Where permissions are checked** | A workspace or the Anthropic organization |
| **Audit log types** | Data Access, Admin Activity<br />To turn on Data Access logs, see [Monitoring and logging](https://platform.claude.com/docs/en/build-with-claude/claude-models-on-google-cloud/anthropic-managed#monitoring-and-logging). |

Grant roles on the Google Cloud project. For how projects, organizations, and workspaces relate, see [Workspaces](https://platform.claude.com/docs/en/build-with-claude/claude-models-on-google-cloud/anthropic-managed#workspaces).

Permissions on this page are in the short form `resource.verb`, such as `messages.create`.

## Predefined roles

The following table lists the predefined roles for Claude Models on Google Cloud (Anthropic managed).

| Role | Display name | Permissions |
| ----- | ----- | ----- |
| `roles/claude.viewer` | Claude Viewer | Every `get` and `list` permission on workspace resources. |
| `roles/claude.user` | Claude User | Everything in `roles/claude.viewer`, plus every other permission on workspace resources.<br />For example, `messages.create`, `messages.countTokens`, and `environments.processWork`. |
| `roles/claude.admin` | Claude Admin | Everything in `roles/claude.user`, plus the permissions checked on your Anthropic organization.<br />For example, `externalKeys.*` and `usageAnalytics.list`. |

In the following tables, **Admin**, **User**, and **Viewer** stand for these three roles.

## Permissions

The following tables list 74 permissions across 118 routes.

The `get` and `list` permissions are the read-only ones.

Unless a section says otherwise, each route’s audit log type is Data Access.

`roles/claude.viewer` can’t send messages or count tokens. Sending a message needs `messages.create`. Counting tokens needs `messages.countTokens`.

Some routes in the following tables might not be available to your organization. To check which features are available, see [Feature support](https://platform.claude.com/docs/en/build-with-claude/claude-models-on-google-cloud/anthropic-managed#feature-support).

### Messages

| Permission | Roles | Routes authorized |
| ----- | ----- | ----- |
| `messages.create` | Admin, User | `POST /v1/messages` |
| `messages.countTokens` | Admin, User | `POST /v1/messages/count_tokens` |

### Message batches

| Permission | Roles | Routes authorized |
| ----- | ----- | ----- |
| `messageBatches.create` | Admin, User | `POST /v1/messages/batches` |
| `messageBatches.get` | Admin, User, Viewer | `GET /v1/messages/batches/{message_batch_id}`<br />`GET /v1/messages/batches/{message_batch_id}/results` |
| `messageBatches.list` | Admin, User, Viewer | `GET /v1/messages/batches` |
| `messageBatches.delete` | Admin, User | `DELETE /v1/messages/batches/{message_batch_id}` |
| `messageBatches.cancel` | Admin, User | `POST /v1/messages/batches/{message_batch_id}/cancel` |

`roles/claude.viewer` can read batch results. `messageBatches.get` authorizes both reading a batch’s metadata and downloading its results.

### Models

| Permission | Roles | Routes authorized |
| ----- | ----- | ----- |
| `models.get` | Admin, User, Viewer | `GET /v1/models/{model_id}` |
| `models.list` | Admin, User, Viewer | `GET /v1/models` |

### Files

| Permission | Roles | Routes authorized |
| ----- | ----- | ----- |
| `files.create` | Admin, User | `POST /v1/files` |
| `files.get` | Admin, User, Viewer | `GET /v1/files/{file_id}`<br />`GET /v1/files/{file_id}/content` |
| `files.list` | Admin, User, Viewer | `GET /v1/files` |
| `files.delete` | Admin, User | `DELETE /v1/files/{file_id}` |

`roles/claude.viewer` can download files. `files.get` authorizes both reading a file’s metadata and downloading its content.

### Skills

| Permission | Roles | Routes authorized |
| ----- | ----- | ----- |
| `skills.create` | Admin, User | `POST /v1/skills` |
| `skills.get` | Admin, User, Viewer | `GET /v1/skills/{skill_id}`<br />`GET /v1/skills/{skill_id}/versions`<br />`GET /v1/skills/{skill_id}/versions/{version}`<br />`GET /v1/skills/{skill_id}/versions/{version}/content` |
| `skills.list` | Admin, User, Viewer | `GET /v1/skills` |
| `skills.update` | Admin, User | `POST /v1/skills/{skill_id}/versions`<br />`DELETE /v1/skills/{skill_id}/versions/{version}` |
| `skills.delete` | Admin, User | `DELETE /v1/skills/{skill_id}` |

Creating or deleting a skill version needs `skills.update`, not `skills.create` or `skills.delete`.

### Agents

| Permission | Roles | Routes authorized |
| ----- | ----- | ----- |
| `agents.create` | Admin, User | `POST /v1/agents` |
| `agents.get` | Admin, User, Viewer | `GET /v1/agents/{agent_id}`<br />`GET /v1/agents/{agent_id}/versions` |
| `agents.list` | Admin, User, Viewer | `GET /v1/agents` |
| `agents.update` | Admin, User | `POST /v1/agents/{agent_id}` |
| `agents.archive` | Admin, User | `POST /v1/agents/{agent_id}/archive` |

You can archive an agent but not delete it.

### Sessions

| Permission | Roles | Routes authorized |
| ----- | ----- | ----- |
| `sessions.create` | Admin, User | `POST /v1/sessions` |
| `sessions.get` | Admin, User, Viewer | `GET /v1/sessions/{session_id}`<br />`GET /v1/sessions/{session_id}/events`<br />`GET /v1/sessions/{session_id}/events/stream`<br />`GET /v1/sessions/{session_id}/resources`<br />`GET /v1/sessions/{session_id}/resources/{resource_id}`<br />`GET /v1/sessions/{session_id}/threads`<br />`GET /v1/sessions/{session_id}/threads/{thread_id}`<br />`GET /v1/sessions/{session_id}/threads/{thread_id}/events`<br />`GET /v1/sessions/{session_id}/threads/{thread_id}/stream` |
| `sessions.list` | Admin, User, Viewer | `GET /v1/sessions` |
| `sessions.update` | Admin, User | `POST /v1/sessions/{session_id}`<br />`POST /v1/sessions/{session_id}/events`<br />`POST /v1/sessions/{session_id}/resources`<br />`POST /v1/sessions/{session_id}/resources/{resource_id}`<br />`DELETE /v1/sessions/{session_id}/resources/{resource_id}` |
| `sessions.archive` | Admin, User | `POST /v1/sessions/{session_id}/archive`<br />`POST /v1/sessions/{session_id}/threads/{thread_id}/archive` |
| `sessions.delete` | Admin, User | `DELETE /v1/sessions/{session_id}` |

`sessions.get` authorizes reading the session, its event history and event stream, its resources, and its threads. As a result, `roles/claude.viewer` can read every session’s full event history.

Other session operations need the following permissions:

* Sending events: `sessions.update`
* Adding, changing, or removing session resources: `sessions.update`
* Archiving a thread: `sessions.archive`

### Environments

| Permission | Roles | Routes authorized |
| ----- | ----- | ----- |
| `environments.create` | Admin, User | `POST /v1/environments` |
| `environments.get` | Admin, User, Viewer | `GET /v1/environments/{environment_id}`<br />`GET /v1/environments/{environment_id}/work`<br />`GET /v1/environments/{environment_id}/work/stats`<br />`GET /v1/environments/{environment_id}/work/{work_id}` |
| `environments.list` | Admin, User, Viewer | `GET /v1/environments` |
| `environments.update` | Admin, User | `POST /v1/environments/{environment_id}` |
| `environments.archive` | Admin, User | `POST /v1/environments/{environment_id}/archive` |
| `environments.delete` | Admin, User | `DELETE /v1/environments/{environment_id}` |
| `environments.processWork` | Admin, User | `GET /v1/environments/{environment_id}/work/poll`<br />`POST /v1/environments/{environment_id}/work/{work_id}`<br />`POST /v1/environments/{environment_id}/work/{work_id}/ack`<br />`POST /v1/environments/{environment_id}/work/{work_id}/heartbeat`<br />`POST /v1/environments/{environment_id}/work/{work_id}/stop` |

`roles/claude.user` and `roles/claude.admin` include every permission that a [self-hosted sandbox](https://platform.claude.com/docs/en/managed-agents/self-hosted-sandboxes) worker needs. `environments.processWork` authorizes these worker actions:

* Polling for work
* Acknowledging work items
* Sending heartbeats for work items
* Stopping work items
* Updating work items

This permission is separate from `environments.update`. Reading the work queue and its statistics needs only `environments.get`.

Besides `environments.processWork`, a worker needs other permissions to run a session. For example, it needs `sessions.get` to read the session and its events, `sessions.update` to send tool results, and `skills.get` to download the agent’s skills.

### Vaults

| Permission | Roles | Routes authorized |
| ----- | ----- | ----- |
| `vaults.create` | Admin, User | `POST /v1/vaults` |
| `vaults.get` | Admin, User, Viewer | `GET /v1/vaults/{vault_id}`<br />`GET /v1/vaults/{vault_id}/credentials`<br />`GET /v1/vaults/{vault_id}/credentials/{credential_id}` |
| `vaults.list` | Admin, User, Viewer | `GET /v1/vaults` |
| `vaults.update` | Admin, User | `POST /v1/vaults/{vault_id}`<br />`POST /v1/vaults/{vault_id}/credentials`<br />`POST /v1/vaults/{vault_id}/credentials/{credential_id}`<br />`DELETE /v1/vaults/{vault_id}/credentials/{credential_id}` |
| `vaults.archive` | Admin, User | `POST /v1/vaults/{vault_id}/archive`<br />`POST /v1/vaults/{vault_id}/credentials/{credential_id}/archive` |
| `vaults.delete` | Admin, User | `DELETE /v1/vaults/{vault_id}` |
| `vaults.verify` | Admin, User | `POST /v1/vaults/{vault_id}/credentials/{credential_id}/mcp_oauth_validate` |

Credential operations need the following permissions:

* Creating, changing, or deleting a credential: `vaults.update`
* Archiving a credential: `vaults.archive`
* Reading a credential: `vaults.get`
* Checking a stored MCP OAuth credential: `vaults.verify`

With `vaults.get`, `roles/claude.viewer` can list a vault’s credentials. Claude Models on Google Cloud (Anthropic managed) never returns a credential’s secret fields. To learn more, see [Authenticate with vaults](https://platform.claude.com/docs/en/managed-agents/vaults).

### Memory stores

| Permission | Roles | Routes authorized |
| ----- | ----- | ----- |
| `memoryStores.create` | Admin, User | `POST /v1/memory_stores` |
| `memoryStores.get` | Admin, User, Viewer | `GET /v1/memory_stores/{memory_store_id}`<br />`GET /v1/memory_stores/{memory_store_id}/memories`<br />`GET /v1/memory_stores/{memory_store_id}/memories/{memory_id}`<br />`GET /v1/memory_stores/{memory_store_id}/memory_versions`<br />`GET /v1/memory_stores/{memory_store_id}/memory_versions/{memory_version_id}` |
| `memoryStores.list` | Admin, User, Viewer | `GET /v1/memory_stores` |
| `memoryStores.update` | Admin, User | `POST /v1/memory_stores/{memory_store_id}`<br />`POST /v1/memory_stores/{memory_store_id}/memories`<br />`POST /v1/memory_stores/{memory_store_id}/memories/{memory_id}`<br />`DELETE /v1/memory_stores/{memory_store_id}/memories/{memory_id}`<br />`POST /v1/memory_stores/{memory_store_id}/memory_versions/{memory_version_id}/redact` |
| `memoryStores.archive` | Admin, User | `POST /v1/memory_stores/{memory_store_id}/archive` |
| `memoryStores.delete` | Admin, User | `DELETE /v1/memory_stores/{memory_store_id}` |

Memory store operations need the following permissions:

* Reading the store, its memories, or its version history: `memoryStores.get`
* Creating, changing, or deleting a memory: `memoryStores.update`
* Redacting a memory version: `memoryStores.update`

### Deployments

| Permission | Roles | Routes authorized |
| ----- | ----- | ----- |
| `deployments.create` | Admin, User | `POST /v1/deployments` |
| `deployments.get` | Admin, User, Viewer | `GET /v1/deployment_runs`<br />`GET /v1/deployment_runs/{deployment_run_id}`<br />`GET /v1/deployments/{deployment_id}` |
| `deployments.list` | Admin, User, Viewer | `GET /v1/deployments` |
| `deployments.update` | Admin, User | `POST /v1/deployments/{deployment_id}` |
| `deployments.archive` | Admin, User | `POST /v1/deployments/{deployment_id}/archive` |
| `deployments.run` | Admin, User | `POST /v1/deployments/{deployment_id}/run` |
| `deployments.pause` | Admin, User | `POST /v1/deployments/{deployment_id}/pause` |
| `deployments.unpause` | Admin, User | `POST /v1/deployments/{deployment_id}/unpause` |

Reading deployment runs needs `deployments.get`.

### Dreams

| Permission | Roles | Routes authorized |
| ----- | ----- | ----- |
| `dreams.create` | Admin, User | `POST /v1/dreams` |
| `dreams.get` | Admin, User, Viewer | `GET /v1/dreams/{dream_id}` |
| `dreams.list` | Admin, User, Viewer | `GET /v1/dreams` |
| `dreams.archive` | Admin, User | `POST /v1/dreams/{dream_id}/archive` |
| `dreams.cancel` | Admin, User | `POST /v1/dreams/{dream_id}/cancel` |

Dreams is a research preview feature. To request access, see [Dreams](https://platform.claude.com/docs/en/managed-agents/dreams).

### Encryption keys

Google Cloud records these routes in Admin Activity audit logs.

| Permission | Roles | Routes authorized |
| ----- | ----- | ----- |
| `externalKeys.create` | Admin | `POST /v1/organizations/external_keys` |
| `externalKeys.get` | Admin | `GET /v1/organizations/external_keys/{external_key_id}` |
| `externalKeys.list` | Admin | `GET /v1/organizations/external_keys` |
| `externalKeys.update` | Admin | `POST /v1/organizations/external_keys/{external_key_id}` |
| `externalKeys.delete` | Admin | `DELETE /v1/organizations/external_keys/{external_key_id}` |

These permissions manage your organization’s encryption key registrations. Of the three predefined roles, only `roles/claude.admin` includes them.

### Compliance

These permissions authorize the [Safety Cases API](https://platform.claude.com/docs/en/manage-claude/enterprise-frontier-safeguards/safety-cases-api?cloud=gcp#get-access) for every workspace in your organization. Of the three predefined roles, only `roles/claude.admin` includes them.

| Permission | Roles | Routes authorized |
| ----- | ----- | ----- |
| `complianceReviewCases.get` | Admin | `GET /v1/compliance/review/cases/{id}` |
| `complianceReviewCases.list` | Admin | `GET /v1/compliance/review/cases` |
| `complianceReviewCases.update` | Admin | `POST /v1/compliance/review/cases/{id}/respond` |
| `complianceReviewNotices.list` | Admin | `GET /v1/compliance/review/notices` |
| `complianceReviewItems.get` | Admin | `GET /v1/compliance/review/items/{id}` |

`complianceReviewItems.get` authorizes reading the prompts and responses of flagged messages. `complianceReviewCases.update` authorizes responding to a Safety Case, which closes it.

Google Cloud records the `respond` route in Admin Activity audit logs. It records the read routes in Data Access logs, which are off by default. To turn them on, see [Monitoring and logging](https://platform.claude.com/docs/en/build-with-claude/claude-models-on-google-cloud/anthropic-managed#monitoring-and-logging).

### Usage reports

| Permission | Roles | Routes authorized |
| ----- | ----- | ----- |
| `usageAnalytics.list` | Admin | `GET /v1/organizations/usage_report/messages`<br />`GET /v1/organizations/analytics/usage` |
| `costAnalytics.list` | Admin | `GET /v1/organizations/analytics/cost` |

Of the three predefined roles, only `roles/claude.admin` includes `usageAnalytics.list` and `costAnalytics.list`.

## See also

* [Claude Models on Google Cloud (Anthropic managed)](https://platform.claude.com/docs/en/build-with-claude/claude-models-on-google-cloud/anthropic-managed)
* [IAM roles](https://platform.claude.com/docs/en/build-with-claude/claude-models-on-google-cloud/anthropic-managed#iam-roles)
* [Monitoring and logging](https://platform.claude.com/docs/en/build-with-claude/claude-models-on-google-cloud/anthropic-managed#monitoring-and-logging)