---
title: IP addresses
url: https://platform.claude.com/docs/en/api/ip-addresses
description: Anthropic services use fixed IP addresses for outbound and inbound connections. These addresses don't change without notice. Some traffic uses other addresses.
---

This page groups Anthropic’s IP addresses by the direction of traffic, from Anthropic’s point of view:

* **[Outbound IP addresses](https://platform.claude.com/docs/en/api/ip-addresses#outbound-ip-addresses):** Anthropic connects to your systems, such as an MCP server, from these addresses.
* **[Inbound IP addresses](https://platform.claude.com/docs/en/api/ip-addresses#inbound-ip-addresses):** Your network connects to these addresses to reach the Claude API, Claude Console, and claude.ai (including Team and Enterprise plans).

If you use Claude Models on Google Cloud (Anthropic managed) or Claude Platform on AWS, your API requests go to the cloud provider’s endpoint. See [Cloud platforms](https://platform.claude.com/docs/en/api/ip-addresses#cloud-platforms).

This page also lists [phased-out outbound addresses](https://platform.claude.com/docs/en/api/ip-addresses#phased-out-ip-addresses) to remove from your firewall or IP allowlist.

## Outbound IP addresses

Anthropic sends requests to your systems from these fixed IP addresses (for example, tool calls to your MCP server). For your network, these requests are incoming traffic. Allow these addresses only if your firewall or an IP allowlist restricts connections from Anthropic services, such as MCP connectors. Otherwise, you don’t need to change anything.

To allow connections from your network to the Claude API, Claude Console, or claude.ai, see [Inbound IP addresses](https://platform.claude.com/docs/en/api/ip-addresses#inbound-ip-addresses) instead.

All Anthropic customers share these outbound addresses. A request from them shows that it came through Anthropic, not which customer sent it, so don’t use them as your only access control.

On Claude Platform on AWS, [OpenTelemetry trace deliveries](https://platform.claude.com/docs/en/manage-claude/opentelemetry/api#delivery-and-health) come from other addresses, which can change.

### IPv4

```text wrap
160.79.104.0/21
153.61.208.0/20
```

Don’t identify these requests by their TLS fingerprint, such as JA3 or JA4. A software update on Anthropic’s side can change the fingerprint at any time.

### Which traffic uses which range

`160.79.104.0/21` carries a mix of traffic. `153.61.208.0/20` contains two smaller ranges, `153.61.208.0/21` and `153.61.216.0/21`. A rule for the `/20` covers both. A rule for `160.79.104.0/21` alone doesn’t cover them.

Each kind of traffic can come from either range listed for it.

* **From `160.79.104.0/21` or `153.61.216.0/21`:**

  * Git hosts
  * Connectors
  * Webhooks
  * Inference hooks
  * Encryption key services
  * Identity federation
  * OpenTelemetry trace deliveries
  * Claude Tag’s connected services

* **File downloads:** `160.79.104.0/21` or `153.61.208.0/21`.

This list doesn’t cover every kind of traffic.

Claude’s hosted browser uses the addresses listed under `Claude-Agent` at [claude.com/.well-known/sail](https://claude.com/.well-known/sail), which can change over time. For details, see [how Anthropic-hosted browsers identify themselves](https://support.claude.com/en/articles/18234133-how-do-anthropic-hosted-browsers-identify-themselves-when-they-browse-the-web-on-a-user-s-behalf).

On Claude Platform on AWS and some other clouds and regions, some calls come from unlisted addresses, which can change.

## Inbound IP addresses

To reach the Claude API, Claude Console, and claude.ai (including Team and Enterprise plans), your network connects to these IP addresses. If your network restricts outgoing traffic, allow connections to these addresses.

Claude Console and claude.ai also load resources from other hosts that these addresses don’t cover. For example, sign-in loads a browser check from hCaptcha and can fail if the check is blocked. To let the check load, also allow `hcaptcha.com` and `*.hcaptcha.com`.

If you use Claude Models on Google Cloud (Anthropic managed) or Claude Platform on AWS, these addresses don’t apply to your API requests. See the [Cloud platforms](https://platform.claude.com/docs/en/api/ip-addresses#cloud-platforms) section.

### IPv4

```text wrap
160.79.104.0/23
153.61.224.0/22
```

The inbound range 160.79.104.0/23 is part of the outbound range 160.79.104.0/21. That’s intended, and a firewall rule for one direction doesn’t cover the other.

### IPv6

```text wrap
2607:6bc0::/48
```

## Cloud platforms

On the following platforms, your API requests go to the cloud provider’s endpoint, not to Anthropic’s inbound IP addresses:

* **[Claude Platform on AWS](https://platform.claude.com/docs/en/build-with-claude/claude-platform-on-aws):** The endpoint (`aws-external-anthropic.{region}.api.aws`) resolves to [AWS IP address ranges](https://docs.aws.amazon.com/vpc/latest/userguide/aws-ip-ranges.html). Replace `{region}` with your workspace’s AWS region (see [Workspace scoping](https://platform.claude.com/docs/en/build-with-claude/claude-platform-on-aws#workspace-scoping)).
* **[Claude Models on Google Cloud (Anthropic managed)](https://platform.claude.com/docs/en/build-with-claude/claude-models-on-google-cloud/anthropic-managed):** Requests go to Google Cloud’s gateway at `claude.googleapis.com`, which forwards them to Anthropic.

## Phased-out IP addresses

Anthropic no longer uses the following outbound IP addresses. If you allowlisted them, remove them from your firewall rules or IP allowlist.

```text wrap
34.162.46.92/32
34.162.102.82/32
34.162.136.91/32
34.162.142.92/32
34.162.183.95/32
```