---
title: Migrating to API version 2026-10-21
url: https://platform.claude.com/docs/en/api/migration-2026-10-21
description: "Upgrade a Claude API integration from API version 2023-06-01 to 2026-10-21: the SDK version to install and the code changes to make."
---

This guide lists the code changes for moving from API version `2023-06-01` to `2026-10-21`. The [upgrade steps](https://platform.claude.com/docs/en/api/migration-2026-10-21#migration-checklist) say what to do, in order.

The easiest way to upgrade your code

```text
/claude-api api-version
```

## Upgrade steps

<Steps>
  <Step title="Switch to 2026-10-21">
    If you use an SDK, your requests use the API version that was current when your SDK’s major version was released. The versions shown for your language are the first to use `2026-10-21`, so upgrade to them. If you call the API without an SDK, set the `anthropic-version` header to `2026-10-21`.

    <Tabs>
      <Tab title="cURL">
        Set the `anthropic-version` header to `2026-10-21`:

        ```bash
        curl https://api.anthropic.com/v1/messages \
          -H "x-api-key: $ANTHROPIC_API_KEY" \
          -H "anthropic-version: 2026-10-21" \
          -H "content-type: application/json" \
          -d '{
            "model": "claude-opus-5-6",
            "max_tokens": 1024,
            "messages": [{"role": "user", "content": "Hello, Claude"}]
          }'
        ```
      </Tab>

      <Tab title="CLI">
        Upgrade the `ant` CLI to version 2.0.0. The Homebrew command and the release downloads stay the same.

        Go requires the path of a module at major version 2 or later to end in that version, so the CLI’s module path is now `github.com/anthropics/anthropic-cli/v2`. If you install with `go install`, add `/v2` to the path:

        ```bash
        # Before
        go install 'github.com/anthropics/anthropic-cli/cmd/ant@latest'

        # After
        go install 'github.com/anthropics/anthropic-cli/v2/cmd/ant@latest'
        ```

        The old path keeps installing the latest v1 release, with no error or warning.
      </Tab>

      <Tab title="Python">
        Upgrade the `anthropic` package to version 2.0.0.
      </Tab>

      <Tab title="TypeScript">
        Upgrade the `@anthropic-ai/sdk` package to version 1.0.0.

        v1 of `@anthropic-ai/bedrock-sdk`, `@anthropic-ai/vertex-sdk`, `@anthropic-ai/foundry-sdk`, `@anthropic-ai/aws-sdk`, and `@anthropic-ai/google-cloud-sdk` needs v1 of `@anthropic-ai/sdk`, and their earlier versions need a version below 1. If you use one of them, move it to v1 in the same upgrade. Otherwise your package manager installs a second, older copy of `@anthropic-ai/sdk` for it.
      </Tab>

      <Tab title="C#">
        Upgrade the `Anthropic` package to version 13.0.0.

        Version 1.0.0 of `Anthropic.Bedrock`, `Anthropic.Vertex`, `Anthropic.Foundry`, `Anthropic.Aws`, `Anthropic.GoogleCloud`, and `Anthropic.Mcp` needs version 13.0.0 of `Anthropic`. If you use one of them, move it to 1.0.0 in the same upgrade. An earlier version still installs next to 13.0.0, but it can fail when it runs.
      </Tab>

      <Tab title="Go">
        Upgrade to version 2.0.0 of the Go SDK, whose module path is `github.com/anthropics/anthropic-sdk-go/v2`. A new major version of a Go module has a new import path, so change each import of `github.com/anthropics/anthropic-sdk-go`, and of its packages such as `github.com/anthropics/anthropic-sdk-go/option`, to start with `github.com/anthropics/anthropic-sdk-go/v2`. Then run `go get github.com/anthropics/anthropic-sdk-go/v2`.
      </Tab>

      <Tab title="Java">
        Upgrade the `com.anthropic:anthropic-java` artifact to version 3.0.0.

        Version 3.0.0 of `anthropic-java-bedrock`, `anthropic-java-vertex`, `anthropic-java-aws`, `anthropic-java-foundry`, `anthropic-java-google-cloud`, and `anthropic-java-mcp` goes with `anthropic-java` 3.0.0. If you use one of them, move it to 3.0.0 in the same upgrade.
      </Tab>

      <Tab title="PHP">
        Run `composer require "anthropic-ai/sdk"` to upgrade the package to version 1.0.0. `composer update` alone stays within your current version constraint.
      </Tab>

      <Tab title="Ruby">
        Upgrade the `anthropic` gem to version 2.0.0.
      </Tab>
    </Tabs>

    <Warning>
      On Amazon Bedrock, `2026-10-21` is available only for Claude 4.7 and later models. You might call a model numbered 4.6 or lower on Bedrock (see [Claude on Amazon Bedrock (`bedrock-runtime`)](https://platform.claude.com/docs/en/build-with-claude/claude-on-amazon-bedrock-legacy)). If so, keep those calls on the API version they use today. If you use an SDK, stay on the SDK version you use today. If you set the API version yourself, keep sending the version you send today. To move those calls to `2026-10-21`, first switch them to a Claude 4.7 or later model.
    </Warning>

    Release the upgrade together with your fixes from the next step.
  </Step>

  <Step title="Update your code for the breaking changes">
    Go through the [breaking changes](https://platform.claude.com/docs/en/api/migration-2026-10-21#breaking-changes), and update your code for each one that affects you. Also make the [code changes that the new SDK or CLI version needs](https://platform.claude.com/docs/en/api/migration-2026-10-21#sdk-changes).
  </Step>

  <Step title="Test against 2026-10-21">
    Test your integration against `2026-10-21` before you release.
  </Step>
</Steps>

## Breaking changes

### Messages API

These changes apply to requests to the Messages API (`POST /v1/messages`), to [token counting](https://platform.claude.com/docs/en/build-with-claude/token-counting), and to each request in a [Message Batch](https://platform.claude.com/docs/en/build-with-claude/batch-processing) created with `2026-10-21`.

#### Document blocks in assistant messages return an error

Affects you if you send `document` blocks directly in `assistant` messages.

In `2026-10-21`, a request that places a `document` block directly in an `assistant` message returns a 400 error. Send documents in `user` messages instead. A document nested inside another block, such as a web fetch tool result that Claude returned, is still accepted.

#### Citations in user messages return an error

Affects you if you send `citations` on `text` blocks in `user` messages, including inside `search_result` blocks.

In `2026-10-21`, a request that sends a `text` block with a non-empty `citations` array in a `user` message returns a 400 error. Remove `citations` from those blocks. Citations on `text` blocks in `assistant` messages, such as Claude’s earlier replies that you send back, are still accepted, and so is the `"citations": {"enabled": true}` setting on documents and search results.

#### Sampling parameters are removed

Affects you if you send `temperature`, `top_p`, or `top_k` in Messages requests or Message Batch requests.

In `2026-10-21`, a request that sends `temperature`, `top_p`, or `top_k` returns a 400 error, even at the parameter’s default value.

Remove the three parameters from your requests.

As of the latest major versions, the SDK and the CLI no longer have the three parameters.

Without these parameters, a request samples with their defaults, including a `temperature` of 1.0, the same as a `2023-06-01` request that leaves them out. Models that already accept only the defaults, such as Claude 4.7 and later models, sample as before. On models that accept other values, such as Claude Sonnet 4.6, a request that lowered `temperature` for more consistent output loses that effect. No other setting replaces it. If a request relies on a non-default value, either stop sending the parameter, or keep that request on `2023-06-01`.

### Admin API and Claude Enterprise Analytics API

Affects you if your code reads the Admin API or Claude Enterprise Analytics API response fields in the following tables.

In `2026-10-21`, responses from the Admin API and the [Claude Enterprise Analytics API](https://platform.claude.com/docs/en/manage-claude/analytics-api) no longer include the old names of renamed fields. Use the new names instead.

Admin API:

| Endpoints | Old name | New name |
| ----- | ----- | ----- |
| [RBAC groups](https://platform.claude.com/docs/en/api/beta/organization/rbac_groups/list): create, list, retrieve, and update | `roles` | `role_ids` |
| [RBAC group members](https://platform.claude.com/docs/en/api/beta/organization/rbac_groups/members/list): list and add, and the response to [removing a member](https://platform.claude.com/docs/en/api/beta/organization/rbac_groups/members/remove) | `group_id` | `rbac_group_id` |
| [RBAC roles](https://platform.claude.com/docs/en/api/beta/organization/rbac_roles/list): list and retrieve | `name` | `display_name` |
| [Organization](https://platform.claude.com/docs/en/api/organization/rate_limits/list) and [workspace](https://platform.claude.com/docs/en/api/organization/workspaces/rate_limits/list) rate limits: list, and the response to [setting a workspace’s rate limits](https://platform.claude.com/docs/en/api/organization/workspaces/rate_limits/update) | `group_type` | `group.type` |
| [API keys](https://platform.claude.com/docs/en/api/organization/api_keys/list): list, retrieve, and update | `workspace_id` | `scope` (different values; see [`workspace_id` on API keys](https://platform.claude.com/docs/en/api/migration-2026-10-21#api-key-workspace-id)) |

Claude Enterprise Analytics API:

| Endpoints | Old name | New name |
| ----- | ----- | ----- |
| Per-user [usage](https://platform.claude.com/docs/en/api/beta/organization/analytics/user_usage_report/list) and [cost](https://platform.claude.com/docs/en/api/beta/organization/analytics/user_cost_report/list) reports | `actor.email` | `actor.email_address` |
| [Activity summaries](https://platform.claude.com/docs/en/api/beta/organization/analytics/summaries/list) | `summaries` | `data` |

The `group_type` query parameter on the rate-limit list endpoints and the `workspace_id` filter on the API key list endpoint are unchanged.

#### `workspace_id` on API keys

Affects you if your code reads `workspace_id` on API keys.

In `2023-06-01`, an API key’s `workspace_id` is the ID of the workspace the key is scoped to. It’s `null` for a key scoped to the default workspace and for a key scoped to the organization.

In `2026-10-21`, `workspace_id` is removed. Read `scope` instead:

* For a key scoped to a workspace, including the default workspace, `scope.workspace_id` is that workspace’s real ID.
* A key scoped to the organization has a `scope` of `{"type": "organization"}`, with no `workspace_id`.

If your code treated a `null` `workspace_id` as the Default Workspace, compare `scope.workspace_id` with your Default Workspace’s ID instead. To find that ID, call [List Workspaces](https://platform.claude.com/docs/en/api/organization/workspaces/list) with `include_default=true` and take the workspace named `"Default"`.

## SDK and CLI changes

Earlier SDK and CLI versions sent `anthropic-version: 2023-06-01` with every request. The versions under [Switch to 2026-10-21](https://platform.claude.com/docs/en/api/migration-2026-10-21#upgrade) send `2026-10-21`, including their Amazon Bedrock and Google Cloud clients. The changes in [Breaking changes](https://platform.claude.com/docs/en/api/migration-2026-10-21#breaking-changes) apply to them too: the removed parameters and the old field names are also gone from the SDK’s types and from the CLI’s flags and output.

### `MessageParam` is a union with one type for each role

In earlier versions, `MessageParam` was one type for all roles. Each role now has a type of its own: `UserMessageParam`, `AssistantMessageParam`, and `SystemMessageParam`. `BetaMessageParam` is split the same way, into `BetaUserMessageParam`, `BetaAssistantMessageParam`, and `BetaSystemMessageParam`. The requests that the SDK sends have the same fields and values as before.

<Tabs exclude="shell">
  <Tab title="Python">
    A message written as a dict literal, such as `{"role": "user", "content": "Hello"}`, needs no change.

    In v1, `anthropic.types.MessageParam` was one `TypedDict`. In v2 it is a union of the three types, and `anthropic.types.beta.BetaMessageParam` is a union of its three. Both names still work in annotations, such as `list[MessageParam]`.

    Calling either name now raises a `TypeError`, and a type checker flags it. Write the message as a dict:

    ```python
    # Before
    message = MessageParam(role="user", content="Hello")

    # After
    message: MessageParam = {"role": "user", "content": "Hello"}
    ```

    Subclassing either name also raises a `TypeError`. Subclass the type for the role, such as `UserMessageParam`.

    The remaining changes affect type checking only. A dict whose `role` is a variable that can hold more than one role matches no type in the union, so build the dict for one role at a time:

    ```python
    # Before
    def to_message(role: Literal["user", "assistant"], text: str) -> MessageParam:
        return {"role": role, "content": text}


    # After
    def to_message(role: Literal["user", "assistant"], text: str) -> MessageParam:
        if role == "user":
            return {"role": "user", "content": text}
        return {"role": "assistant", "content": text}
    ```

    Two more apply to `BetaMessageParam` only:

    * `clear_at` and `output_config` are keys of `BetaSystemMessageParam`, so a user or assistant message can’t have them.
    * `content` is optional in `BetaSystemMessageParam`, so pyright reports `message["content"]`. Read it with `message.get("content")`, or check first that `message["role"]` is not `"system"`.
  </Tab>

  <Tab title="TypeScript">
    `MessageParam` was one interface. It is now `UserMessageParam | AssistantMessageParam | SystemMessageParam`, and `BetaMessageParam` is the same union of its three types. Only the types changed. A message literal that names its role, such as `{ role: "user", content: "Hello, Claude" }`, type-checks as it did, so most code needs no change.

    The system type differs from the other two. Its `content` is a string or text blocks, plus `tool_addition` and `tool_removal` blocks in `beta`, so an image block there no longer compiles. In `beta`, only it has `clear_at` and `output_config`, and its `content` is optional.

    Code that handles a message of any role has to check `role` before it replaces or adds content blocks, and before it reads `clear_at` or `output_config`:

    ```typescript
    // Before
    const copy: Anthropic.MessageParam = { ...message, content: blocks };

    // After
    const copy: Anthropic.MessageParam =
      message.role === "system" ? message : { ...message, content: blocks };
    ```

    The `content` of a `BetaMessageParam` can be `undefined`:

    ```typescript
    // Before
    const types =
      typeof message.content === "string" ? [] : message.content.map((block) => block.type);

    // After
    const types = Array.isArray(message.content) ? message.content.map((block) => block.type) : [];
    ```

    The type `BetaMessageParam["content"]` includes `undefined` too. For the content of a user or assistant message, use `BetaMessageContentParam`.

    An interface can’t extend a union, and a class can’t implement one. Use a type alias, or name the type of one role instead.

    ```typescript
    // Before
    interface StoredMessage extends Anthropic.MessageParam {
      id: string;
    }

    // After
    type StoredMessage = Anthropic.MessageParam & { id: string };
    ```
  </Tab>

  <Tab title="C#">
    In v12, `MessageParam` and `BetaMessageParam` were classes whose `Role` and `Content` you set. In v13 each is a union of the three classes for its roles, and the `Role` enums in `Anthropic.Models.Messages` and `Anthropic.Models.Beta.Messages` are gone.

    When you build a message, name the class for its role and delete `Role`. Each class converts to the union implicitly:

    ```csharp
    // Before
    Messages = [new() { Role = Role.User, Content = "Hello, Claude" }],

    // After
    Messages = [new UserMessageParam { Content = "Hello, Claude" }],
    ```

    `new UserMessageParam("Hello, Claude")` works too.

    The classes that hold `Content` change as well:

    * `MessageParamContent` is now `MessageContentParam`, and `BetaMessageParamContent` is now `BetaMessageContentParam`.
    * A system message has a content class of its own. A `SystemMessageParamContent` holds a string or a list of `TextBlockParam`, and a `BetaSystemMessageParamContent` holds a string or a list of `SystemMessageContentBlock`. A `List<ContentBlockParam>` or a `List<BetaContentBlockParam>` no longer converts to it.
    * `ClearAt` and `OutputConfig` are on `BetaSystemMessageParam` only.

    When you read a message, the union still has `Role` and `Content`, but you can’t set them, so a `with` expression goes on the class for the role. `Role` now holds a `MessageParamRole` or a `BetaMessageParamRole`. `BetaMessageParam.Content` can be `null`, because `Content` is optional on `BetaSystemMessageParam`.

    ```csharp
    // Before
    if (message.Role.Value() == Role.Assistant) { }

    // After
    if (message.Role.Value() == MessageParamRole.Assistant) { }
    ```

    `TryPickUser`, `TryPickAssistant`, `TryPickSystem`, `Switch`, and `Match` give you the class for the role.
  </Tab>

  <Tab title="Go">
    In v1, `MessageParam` was one struct with a `Role` and a `Content` field. In v2 it is a union: `OfUser` holds a `*UserMessageParam`, `OfAssistant` an `*AssistantMessageParam`, and `OfSystem` a `*SystemMessageParam`. `BetaMessageParam` changes in the same way. The SDK sends the same JSON as before, apart from the order of the keys in a beta system message.

    `NewUserMessage`, `NewAssistantMessage`, `NewBetaUserMessage`, and the `ToParam` methods of `Message` and `BetaMessage` work as before, so code that builds its messages with them needs no change.

    A struct literal names the type for its role. Leave `Role` out, because each type marshals its own:

    ```go
    // Before
    anthropic.MessageParam{
    	Role:    anthropic.MessageParamRoleAssistant,
    	Content: blocks,
    }

    // After
    anthropic.MessageParam{OfAssistant: &anthropic.AssistantMessageParam{
    	Content: blocks,
    }}
    ```

    Code that reads a message checks which field is set:

    ```go
    // Before
    if message.Role == anthropic.MessageParamRoleUser {
    	blocks = message.Content
    }

    // After
    if message.OfUser != nil {
    	blocks = message.OfUser.Content
    }
    ```

    * The `MessageParamRole` and `BetaMessageParamRole` types and their constants are gone. `message.GetRole()` returns a pointer to the role as a `string`, or `nil` when no field is set.
    * `ClearAt` and `OutputConfig` moved from `BetaMessageParam` to `BetaSystemMessageParam`. The names of the `BetaMessageParamClearAt` type and its constants now start with `BetaSystemMessageParamClearAt`.
    * `SystemMessageParam.Content` is a `[]TextBlockParam`. `BetaSystemMessageParam.Content` is a `[]BetaSystemMessageParamContentUnion`, which holds `text`, `tool_addition`, and `tool_removal` blocks. `NewBetaSystemMessage` takes blocks of that type, so `anthropic.NewBetaTextBlock("Be brief.")` becomes `anthropic.BetaSystemMessageParamContentUnion{OfText: &anthropic.BetaTextBlockParam{Text: "Be brief."}}`.
    * A copy of a `MessageParam` points to the same message as the original. Setting `duplicate.OfUser.Content` changes both, where setting `duplicate.Content` in v1 changed only the copy.
    * `mcp.ToMessage` returns an `*mcp.UnsupportedValueError` for a role other than `user` or `assistant`. v1 copied any role into the message.
  </Tab>

  <Tab title="Java">
    In v2, `MessageParam` was a single class with a `role` and a `content`. In v3 it is a union of the three classes, and `MessageParam.Content` is now the top-level `MessageContentParam`. `BetaMessageParam` changes the same way, and its classes have the same names with a `Beta` prefix. The JSON that the SDK sends is the same, except that a beta system message now has `role` before `content`.

    `addUserMessage`, `addAssistantMessage`, and `addSystemMessage` with a `String`, `addMessage` with a `Message` or a `MessageParam`, and `Message.toParam()` don’t change.

    `MessageParam.builder()` and `toBuilder()` are gone. Call the factory method for the role, which is `ofUser`, `ofAssistant`, or `ofSystem`:

    ```java
    // Before
    MessageParam message = MessageParam.builder()
        .role(MessageParam.Role.USER)
        .content("Hello, Claude")
        .build();

    // After
    MessageParam message = MessageParam.ofUser("Hello, Claude");
    ```

    The methods that take a list of content blocks have new names on the builders of `MessageCreateParams`, `StructuredMessageCreateParams`, `MessageCountTokensParams`, and `BatchCreateParams.Request.Params`:

    | v2 | v2 beta | v3 |
    | ----- | ----- | ----- |
    | `addUserMessageOfBlockParams` | `addUserMessageOfBetaContentBlockParams` | `addUserMessageOfContentBlockParams` |
    | `addAssistantMessageOfBlockParams` | `addAssistantMessageOfBetaContentBlockParams` | `addAssistantMessageOfContentBlockParams` |
    | `addSystemMessageOfBlockParams` | `addSystemMessageOfBetaContentBlockParams` | `addSystemMessageOfBlocks` |

    On the content class, `BlockParams` (`BetaContentBlockParams` in beta) becomes `ContentBlockParams` in `ofBlockParams`, `blockParams()`, `isBlockParams()`, `asBlockParams()`, and the visitor’s `visitBlockParams`.

    A system message has its own content class, `SystemMessageParam.Content`, which `addSystemMessage` now takes. Its blocks are `TextBlockParam`, not `ContentBlockParam`. In beta they are `BetaSystemMessageParam.Content.SystemMessageContentBlock`, which has `ofText`, `ofToolAddition`, and `ofToolRemoval`.

    ```java
    // Before
    builder.addSystemMessageOfBlockParams(List.of(ContentBlockParam.ofText(textBlock)));

    // After
    builder.addSystemMessageOfBlocks(List.of(textBlock));
    ```

    When you read a message, `role()` doesn’t change. `content()` returns a `MessageContentParam`, or an `Optional<BetaMessageContentParam>` in beta, where a system message can have no content. `_role()`, `_content()`, and `_additionalProperties()` are now on the class for the role, which `asUser()`, `asAssistant()`, or `asSystem()` returns.
  </Tab>

  <Tab title="PHP">
    The classes are in `Anthropic\Messages`, and the beta classes in `Anthropic\Beta\Messages`. Messages you write as arrays don’t change, and still need their `'role'`.

    `MessageParam::with()` and `BetaMessageParam::with()` remain, and return the class that goes with `role`. A call with named arguments needs no change. `role` is now the first parameter, so in a positional call swap `content` and `role`, or call `with()` on the role’s class, which takes no `role`. For arguments in the old order PHP throws `UnhandledMatchError`, which PHPStan does not warn about, or a `TypeError` if `content` is a list or `role` is an enum case.

    ```php
    // Before
    MessageParam::with('Hello, Claude', 'user');

    // After
    UserMessageParam::with('Hello, Claude');
    ```

    No object is a `MessageParam` any more: `instanceof MessageParam` is false, and PHP throws a `TypeError` where a parameter or return type names it. Name the three classes instead:

    ```php
    // Before
    function send(MessageParam $message): void {}

    // After
    function send(UserMessageParam|AssistantMessageParam|SystemMessageParam $message): void {}
    ```

    * `MessageParam::fromArray()` and `(new MessageParam())->withContent()` throw “Call to undefined method”. Call them on the role’s class, which sets `role` itself.
    * `withRole()` takes only the string now: PHP throws a `TypeError` for a `Role` case. To give a message another role, build that role’s class.
    * `clearAt` and `outputConfig` exist only on `BetaSystemMessageParam`, and `BetaMessageParam::with()` drops them for the other two roles. The `BetaMessageParam\ClearAt` enum is now `BetaSystemMessageParam\ClearAt`.
    * `MessageParam\Content` is now `MessageContentParam`, and `BetaMessageParam\Content` is now `BetaMessageContentParam`. Their PHPStan types take the new name too: `ContentShape` is now `MessageContentParamShape`.
    * An array whose `'role'` is a `Role` case still works, but PHPStan now reports it. Write the string.
  </Tab>

  <Tab title="Ruby">
    Messages you write as hashes don’t change.

    In v2, `Anthropic::MessageParam` is a union of `Anthropic::UserMessageParam`, `Anthropic::AssistantMessageParam`, and `Anthropic::SystemMessageParam`. In the same way, `Anthropic::Beta::BetaMessageParam` is a union of its three classes.

    `Anthropic::MessageParam.new(role: :user, content: "Hello, Claude")` still works, and returns an instance of the class for that role. You can also build that class yourself, with no `role:`, as `Anthropic::UserMessageParam.new(content: "Hello, Claude")`. Four things change for code that builds or inspects these instances:

    * `MessageParam.new` takes keywords only, so pass a hash as `MessageParam.new(**hash)`. It raises an `ArgumentError` when `role:` is missing or isn’t one of the three roles.
    * `message.is_a?(Anthropic::MessageParam)` is `false`. A `when Anthropic::MessageParam` branch and `messages.grep(Anthropic::MessageParam)` still match.
    * An instance built with `.new` has no `:role` in its `to_h`, and `message[:role]` is `nil`. `message.role` still returns the role.
    * Only `BetaSystemMessageParam` has `clear_at` and `output_config`. On a user or assistant message they returned `nil`, and now raise a `NoMethodError`.

    ```ruby
    # Before
    typed = messages.select { _1.is_a?(Anthropic::MessageParam) }
    roles = typed.map { _1[:role] }

    # After
    typed = messages.grep(Anthropic::MessageParam)
    roles = typed.map(&:role)
    ```

    The `Role` enum modules stay. These constants moved. The names that start with `Beta` are under `Anthropic::Beta`, and the others are under `Anthropic`:

    | Removed | Use instead |
    | ----- | ----- |
    | `MessageParam::Content` | `MessageContentParam`, or `SystemMessageParam::Content` for a system message |
    | `BetaMessageParam::Content` | `BetaMessageContentParam`, or `BetaSystemMessageParam::Content` for a system message |
    | `BetaMessageParam::ClearAt` | `BetaSystemMessageParam::ClearAt` |

    If you type-check with Sorbet, `MessageParam::OrHash` is gone, and `Anthropic::MessageParam` as a type no longer accepts an instance. Use `Anthropic::MessageParam::Variants` for the three classes, each of which has its own `OrHash`. In RBS, a value typed `Anthropic::MessageParam` has no `role` or `content`. Use the `Anthropic::Models::message_param` alias, which was the hash form of a message and is now the union of the three classes. The beta names are `BetaMessageParam::Variants` and `Anthropic::Models::Beta::beta_message_param`.
  </Tab>
</Tabs>

### One-value enums are constants

This affects the C#, Go, Java, PHP, and Ruby SDKs and one CLI flag. In earlier versions, a required field that can hold only one value had an enum type of its own with a single member. These fields are now constants, and the enum types are gone. The JSON that the SDK sends and reads is the same.

<Tabs exclude="shell:cURL, python, typescript">
  <Tab title="CLI">
    `--type` is optional on `ant beta:sessions:resources add`. `file` is the only value `--type` can take there, so v2 sends it for you. Commands that still pass `--type file` keep working, so there is nothing to change.
  </Tab>

  <Tab title="C#">
    In v12, such a `required` property had an enum with a single member, such as `BetaManagedAgentsTextBlockType.Text`. Nearly all of them are the `Type` property of a class under `Anthropic.Models.Beta`: `Agents`, `DeploymentRuns`, `Deployments`, `Dreams`, `Environments`, `MemoryStores`, `Sessions`, `UserProfiles`, and `Vaults`. In v13 these properties are a `JsonElement` that the constructor fills in, as `TextBlockParam.Type` already was.

    An optional property, such as `BetaManagedAgentsGlobToolConfigParams.Type`, keeps its enum. Two of those enums have a new name:

    | v12 | v13 |
    | ----- | ----- |
    | `BetaManagedAgentsBashToolConfigParamsType` | `Anthropic.Models.Beta.Agents.Type` |
    | `BetaPackagesType` | `Anthropic.Models.Beta.Environments.Type` |

    When you build an object, delete the property:

    ```csharp
    // Before
    new BetaManagedAgentsTextBlock
    {
        Type = BetaManagedAgentsTextBlockType.Text,
        Text = "Hello Claude!",
    };

    // After
    new BetaManagedAgentsTextBlock { Text = "Hello Claude!" };
    ```

    A class that is left with one required property also gains a constructor that takes it, so `new BetaManagedAgentsTextBlock("Hello Claude!")` works too. A class that is left with none is built with `new BetaManagedAgentsAlwaysAllowPolicy()`.

    When you read one, compare the string:

    ```csharp
    // Before
    if (message.Type.Value() == BetaManagedAgentsAgentMessageEventType.AgentMessage) { }

    // After
    if (message.Type.GetString() == "agent.message") { }
    ```

    To tell the variants of a union apart, keep using its `TryPick*`, `Switch`, and `Match` methods, which don’t change.
  </Tab>

  <Tab title="Go">
    An example of such an enum type and its constant is `BetaManagedAgentsTextBlockType` and `BetaManagedAgentsTextBlockTypeText`. Nearly all of them are the `Type` field of a struct under `client.Beta`: Agents, Deployments, Deployment Runs, Dreams, Environments, Memory Stores, Sessions, User Profiles, and Vaults. In v2 these fields use a type from the `shared/constant` package, as `TextBlockParam.Type` already did. An optional field, such as `BetaManagedAgentsBashToolConfigParams.Type`, keeps its enum.

    In a request, delete the field. It marshals as its one value when you leave it out:

    ```go
    // Before
    anthropic.BetaManagedAgentsTextBlockParam{
    	Type: anthropic.BetaManagedAgentsTextBlockTypeText,
    	Text: "Hello Claude!",
    }

    // After
    anthropic.BetaManagedAgentsTextBlockParam{
    	Text: "Hello Claude!",
    }
    ```

    A struct whose only field was that `Type` now has a constructor, such as `NewBetaManagedAgentsAlwaysAllowPolicyParam()`. As a union member, a pointer to the empty struct works too: `OfAlwaysAllow: &anthropic.BetaManagedAgentsAlwaysAllowPolicyParam{}`.

    In a response, compare with the string:

    ```go
    // Before
    switch event.Type {
    case string(anthropic.BetaManagedAgentsAgentMessageEventTypeAgentMessage):
    }

    // After
    switch event.Type {
    case "agent.message":
    }
    ```

    A variable, field, or parameter of yours that was declared with one of the removed types takes the new type of the field, such as `constant.AgentMessage`. `constant.ValueOf[constant.AgentMessage]()` returns its value.

    The union constructors change with the fields. These five lose their `type_` argument:

    * `BetaManagedAgentsEventParamsOfUserToolConfirmation`
    * `BetaManagedAgentsEventParamsOfUserDefineOutcome`
    * `BetaManagedAgentsDeploymentInitialEventParamsOfUserDefineOutcome`
    * `BetaManagedAgentsMultiagentRosterEntryParamsOfBetaManagedAgentsAgents` (`BetaManagedAgentsMultiagentRosterEntryParamsOfBetaManagedAgentsAgent` in the latest version)
    * `BetaManagedAgentsMultiagentRosterEntryParamsOfBetaManagedAgentsAdvisors` (`BetaManagedAgentsMultiagentRosterEntryParamsOfBetaManagedAgentsAdvisor` in the latest version)

    These four took no other argument, so they are gone. Set the union’s field to a pointer to the empty struct, such as `BetaManagedAgentsEventParamsUnion{OfUserInterrupt: &anthropic.BetaManagedAgentsUserInterruptEventParams{}}`:

    * `BetaManagedAgentsEventParamsOfUserInterrupt`
    * `BetaManagedAgentsMultiagentRosterEntryParamsOfBetaManagedAgentsMultiagentSelfs`
    * `BetaManagedAgentsCredentialNetworkingParamsOfUnrestricted`
    * `BetaOutputBehaviorParamOfCreateNew`

    The [latest version of the Go SDK](https://platform.claude.com/docs/en/cli-sdks-libraries/sdks/go#installation) drops a stray `s` from the six beta union field names below, and from the constructors named after the first two. The other four have no constructor in v2. Older v2 versions keep the `s`, so if Go reports one of these names as `undefined` or as an `unknown field`, try the other spelling.

    * `OfBetaManagedAgentsAgents` becomes `OfBetaManagedAgentsAgent`.
    * `OfBetaManagedAgentsAdvisors` becomes `OfBetaManagedAgentsAdvisor`.
    * `OfBetaManagedAgentsMultiagentSelfs` becomes `OfBetaManagedAgentsMultiagentSelf`.
    * `OfBetaManagedAgentsAgentWithOverridess` becomes `OfBetaManagedAgentsAgentWithOverrides`.
    * `OfBetaManagedAgentsModelConfigsEffortBetaManagedAgentsEffortLevel` becomes `OfBetaManagedAgentsModelConfigEffortBetaManagedAgentsEffortLevel`.
    * `OfContainers` becomes `OfContainer` in the beta unions. `MessageCreateParamsContainerUnion` keeps `OfContainers`.
  </Tab>

  <Tab title="Java">
    An example of such an enum is the nested class `BetaManagedAgentsTextBlock.Type`, with its one member `TEXT`. Nearly all of them are the `type` of a class under `com.anthropic.models.beta`: `agents`, `deploymentruns`, `deployments`, `dreams`, `environments`, `memorystores`, `sessions`, `userprofiles`, and `vaults`. In v3 these fields are a `JsonValue` that the builder fills in, as `TextBlockParam`’s already was. An optional field, such as the `type` of `BetaManagedAgentsBashToolConfigParams`, keeps its enum.

    When you build an object, delete the call:

    ```java
    // Before
    BetaManagedAgentsTextBlock block = BetaManagedAgentsTextBlock.builder()
        .type(BetaManagedAgentsTextBlock.Type.TEXT)
        .text("Hello Claude!")
        .build();

    // After
    BetaManagedAgentsTextBlock block = BetaManagedAgentsTextBlock.builder()
        .text("Hello Claude!")
        .build();
    ```

    A class that is left with one required field also gains a factory method that takes it, so `BetaManagedAgentsTextBlock.of("Hello Claude!")` works too. A class that is left with none loses `of(type)`, and its unions lose the overload that took the enum, such as `ofAlwaysAllow(type)`. Build it with `BetaManagedAgentsAlwaysAllowPolicy.builder().build()`.

    When you read one, `type()` is gone and `_type()` returns the `com.anthropic.core.JsonValue`:

    ```java
    // Before
    if (message.type().equals(BetaManagedAgentsAgentMessageEvent.Type.AGENT_MESSAGE)) {}

    // After
    if (message._type().equals(JsonValue.from("agent.message"))) {}
    ```

    To tell the variants of a union apart, keep using its `is*()` and `as*()` methods and its visitor, which don’t change.
  </Tab>

  <Tab title="PHP">
    An example of such an enum case is `Anthropic\Beta\Sessions\Events\ManagedAgentsTextBlock\Type::TEXT`. Nearly all of them are the `type` of a Managed Agents class under `Anthropic\Beta`. These properties are now a string with that one value as their default, as the `type` of `Anthropic\Messages\TextBlockParam` already was. An optional property, such as the `type` of `Anthropic\Beta\Environments\BetaPackages`, keeps its enum.

    `with()` no longer takes `type`. Remove it: PHP throws “Unknown named parameter” for a leftover `type:`, and in a positional call the arguments after it move up by one.

    ```php
    // Before
    ManagedAgentsTextBlock::with(text: 'Hello Claude!', type: Type::TEXT);

    // After
    ManagedAgentsTextBlock::with(text: 'Hello Claude!');
    ```

    Where you compared with an enum case, compare with the string:

    ```php
    // Before
    $event->type === Type::AGENT_MESSAGE->value;

    // After
    $event->type === 'agent.message';
    ```

    * `withType()` and the `type` argument of `$client->beta->sessions->resources->add()` take only the string now. In `add()` it defaults to `'file'`, so you can leave it out.
    * Requests you write as arrays don’t change, and still need their `'type'`.
  </Tab>

  <Tab title="Ruby">
    An example of such an enum constant is `Anthropic::Beta::Sessions::BetaManagedAgentsTextBlock::Type::TEXT`. Nearly all of them are the `type` of a Managed Agents class under `Anthropic::Beta`. In v2 these fields are declared as a constant, as the `type` of `Anthropic::TextBlockParam` already was. An optional field, such as the `type` of `Anthropic::Beta::BetaManagedAgentsGlobToolConfigParams`, keeps its enum.

    Replace a removed constant with its symbol:

    ```ruby
    # Before
    event.type == Anthropic::Beta::Sessions::BetaManagedAgentsAgentMessageEvent::Type::AGENT_MESSAGE

    # After
    event.type == :"agent.message"
    ```

    Requests you write as hashes don’t change, and still need their `type`:

    ```ruby
    client.beta.sessions.events.send_(
      session.id,
      events: [{type: "user.message", content: [{type: "text", text: "Hello Claude!"}]}]
    )
    ```

    When you build a model instance, `type:` now has a default, so you can leave it out: `Anthropic::Beta::Sessions::BetaManagedAgentsTextBlock.new(text: "Hello Claude!")`. The same goes for the `type:` keyword of `client.beta.sessions.resources.add`.

    If you type-check with Sorbet, the `Type::OrSymbol` and `Type::TaggedSymbol` aliases of these modules are gone with them, and the fields are a `Symbol`. `OrSymbol` also allowed a `String`, so `.new(type: "text")` no longer type-checks. Drop the keyword or pass `:text`. In RBS, the `type_` alias of each class is gone, and the field is the literal, such as `:text`.
  </Tab>
</Tabs>

### Client-side compaction is removed from the tool runner

This affects the TypeScript and Ruby SDKs. Client-side compaction in the tool runner is removed in favor of server-side compaction, which summarizes the conversation inside the API instead of with an extra request from the client.

<Tabs exclude="shell, python, csharp, go, java, php">
  <Tab title="TypeScript">
    The `compactionControl` option and the `@anthropic-ai/sdk/lib/tools/CompactionControl` module are gone. The option stopped working in v0.129.0, where passing it threw an `AnthropicError`. It isn’t in the tool runner’s parameters type, so TypeScript reports it as an unknown property.

    To keep compacting automatically at a token threshold:

    ```typescript
    // Before
    const runner = client.beta.messages.toolRunner({
      // ...
      compactionControl: { enabled: true, contextTokenThreshold: 100_000 }
    });

    // After
    const runner = client.beta.messages.toolRunner({
      // ...
      betas: ["compact-2026-01-12"],
      context_management: {
        edits: [{ type: "compact_20260112", trigger: { type: "input_tokens", value: 100_000 } }]
      }
    });
    ```

    To decide yourself when the conversation is compacted, call [`runner.compactBeforeNextTurn()`](https://github.com/anthropics/anthropic-sdk-typescript/blob/main/helpers.md#compaction).
  </Tab>

  <Tab title="Ruby">
    The `compaction_control:` option is gone. It stopped working in v1.74.0, where passing it raised an `ArgumentError`.

    To keep compacting automatically at a token threshold:

    ```ruby
    # Before
    runner = client.beta.messages.tool_runner(
      # ...
      compaction_control: {enabled: true, context_token_threshold: 100_000}
    )

    # After
    runner = client.beta.messages.tool_runner(
      # ...
      betas: ["compact-2026-01-12"],
      context_management: {
        edits: [{type: :compact_20260112, trigger: {type: :input_tokens, value: 100_000}}]
      }
    )
    ```

    To decide yourself when the conversation is compacted, call [`#compact_before_next_turn`](https://github.com/anthropics/anthropic-sdk-ruby/blob/main/helpers.md#compact_before_next_turn---compact-the-conversation) on the runner.
  </Tab>
</Tabs>

The trigger threshold must be at least 50,000 tokens. See [compaction](https://platform.claude.com/docs/en/build-with-claude/compaction-threshold) for the other options (`pause_after_compaction`, custom `instructions`).

### Text Completions is removed

The legacy Text Completions API is removed from the TypeScript, Go, Java, and Ruby SDKs and from the CLI. Newer models and features don’t support it. Use the [Messages API](https://platform.claude.com/docs/en/build-with-claude/working-with-messages) instead.

### `betas` is removed from the non-beta Models methods

The non-beta Models methods no longer take `betas` (csharp, go: `Betas`; java: `.addBeta()`), and the `ant models` commands no longer take `--beta`. To send beta headers, call the same methods on `client.beta.models` (csharp, go: `client.Beta.Models`; java: `client.beta().models()`; php: `$client->beta->models`), or `ant beta:models` in the CLI. In the SDK, those methods return `BetaModelInfo` (ruby: `Anthropic::Beta::BetaModelInfo`) where the non-beta ones return `ModelInfo` (ruby: `Anthropic::ModelInfo`).

<Tabs exclude="shell:cURL">
  <Tab title="CLI">
    ```bash
    # Before
    ant models list --beta "$BETA"

    # After
    ant beta:models list --beta "$BETA"
    ```
  </Tab>

  <Tab title="Python">
    `client.models.retrieve()` and `client.models.list()` no longer take `betas` (passing it is a `TypeError`, and a type checker flags it), and `anthropic.types.ModelListParams` no longer has a `betas` key.

    ```python
    # Before
    page = client.models.list(betas=[beta])

    # After
    page = client.beta.models.list(betas=[beta])
    ```
  </Tab>

  <Tab title="TypeScript">
    `Anthropic.ModelRetrieveParams` and `Anthropic.ModelListParams` no longer have a `betas` property.

    ```typescript
    // Before
    const page = await client.models.list({ betas: [beta] });

    // After
    const page = await client.beta.models.list({ betas: [beta] });
    ```
  </Tab>

  <Tab title="C#">
    `ModelRetrieveParams` and `ModelListParams` in `Anthropic.Models.Models` no longer have a `Betas` property. The methods on `client.Beta.Models` take the classes of the same names in `Anthropic.Models.Beta.Models`.

    ```csharp
    // Before
    using Anthropic.Models.Models;

    var page = await client.Models.List(new ModelListParams { Betas = [beta] });

    // After
    using Anthropic.Models.Beta.Models;

    var page = await client.Beta.Models.List(new ModelListParams { Betas = [beta] });
    ```
  </Tab>

  <Tab title="Go">
    `ModelGetParams` and `ModelListParams` no longer have a `Betas` field.

    ```go
    // Before
    page, err := client.Models.List(ctx, anthropic.ModelListParams{
    	Betas: []anthropic.AnthropicBeta{beta},
    })

    // After
    page, err := client.Beta.Models.List(ctx, anthropic.BetaModelListParams{
    	Betas: []anthropic.AnthropicBeta{beta},
    })
    ```
  </Tab>

  <Tab title="Java">
    `ModelRetrieveParams` and `ModelListParams` in `com.anthropic.models.models` no longer have `betas()`, and their builders no longer have `betas` and `addBeta`. The methods on `client.beta().models()` take the classes of the same names in `com.anthropic.models.beta.models`.

    ```java
    // Before
    import com.anthropic.models.models.ModelListPage;
    import com.anthropic.models.models.ModelListParams;

    ModelListPage page = client.models().list(ModelListParams.builder()
        .addBeta(beta)
        .build());

    // After
    import com.anthropic.models.beta.models.ModelListPage;
    import com.anthropic.models.beta.models.ModelListParams;

    ModelListPage page = client.beta().models().list(ModelListParams.builder()
        .addBeta(beta)
        .build());
    ```
  </Tab>

  <Tab title="PHP">
    `$client->models->retrieve()` and `$client->models->list()` no longer take `betas` (passing it throws `Error: Unknown named parameter $betas`), and `Anthropic\Models\ModelRetrieveParams` and `Anthropic\Models\ModelListParams` no longer have a `betas` property.

    ```php
    // Before
    $page = $client->models->list(betas: [$beta]);

    // After
    $page = $client->beta->models->list(betas: [$beta]);
    ```

    If you pass arguments by position, `workspaceID` and `requestOptions` each move up one place in both methods.
  </Tab>

  <Tab title="Ruby">
    `client.models.retrieve` and `client.models.list` no longer take `betas:`, and `Anthropic::ModelRetrieveParams` and `Anthropic::ModelListParams` no longer have a `betas` field.

    ```ruby
    # Before
    page = client.models.list(betas: [beta])

    # After
    page = client.beta.models.list(betas: [beta])
    ```

    Passing `betas:` to `client.models` does not raise, but it no longer sets the `anthropic-beta` header.
  </Tab>
</Tabs>

### API keys are sent as `Authorization: Bearer`

The SDK and the CLI send your API key as `Authorization: Bearer <key>` instead of in the `X-Api-Key` header, so change any proxy or gateway that reads or sets `X-Api-Key` to use `Authorization`, or [send the key in `X-Api-Key` yourself](https://platform.claude.com/docs/en/api/migration-2026-10-21#sdk-proxy-x-api-key). Also change code in your own program that reads `X-Api-Key`, such as middleware, a log filter, or a test stub. The Claude API accepts a key in either header.

```text wrap
# Before
X-Api-Key: <key>

# After
Authorization: Bearer <key>
```

<Tabs>
  <Tab title="CLI">
    This applies to a key in `ANTHROPIC_API_KEY` and to one piped to `--api-key-stdin`.

    With `--debug`, the request log now shows `Authorization: Bearer <REDACTED>` where it showed `X-Api-Key: <REDACTED>`.
  </Tab>

  <Tab title="Python">
    `Authorization` is the header `auth_token` already uses.

    This applies to the `api_key` argument and the `ANTHROPIC_API_KEY` environment variable of `Anthropic` and `AsyncAnthropic`, and to `api_key` and `ANTHROPIC_AWS_API_KEY` of `AnthropicAWS`. `AnthropicFoundry` still sends its key as `x-api-key`, and `AnthropicBedrockMantle` already sent a bearer token.
  </Tab>

  <Tab title="TypeScript">
    `Authorization` is the header the `authToken` option already uses.

    This applies to the `apiKey` option, the `ANTHROPIC_API_KEY` environment variable, and `apiKey` and `ANTHROPIC_AWS_API_KEY` in `@anthropic-ai/aws-sdk`. `apiKey` in `@anthropic-ai/foundry-sdk` still goes out as `X-Api-Key`, and `apiKey` in `@anthropic-ai/bedrock-sdk` was already a bearer token.
  </Tab>

  <Tab title="C#">
    `Authorization` is the header `AuthToken` already uses.

    This applies to `ApiKey` on `AnthropicClient` and `ClientOptions` and to the `ANTHROPIC_API_KEY` environment variable. In the `Anthropic.Aws` release that depends on v13, it also applies to `ApiKey` in `AwsClientOptions` and to `ANTHROPIC_AWS_API_KEY`. `AnthropicFoundryApiKeyCredentials` still sends its key as `x-api-key`, and `ApiKey` in `MantleAwsClientOptions` was already a bearer token.
  </Tab>

  <Tab title="Go">
    This applies to `option.WithAPIKey`, the `ANTHROPIC_API_KEY` environment variable, and `APIKey` in `aws.ClientConfig` (or `ANTHROPIC_AWS_API_KEY`). `APIKey` in `foundry.ClientConfig` (or `ANTHROPIC_FOUNDRY_API_KEY`) still goes out as `X-Api-Key`, and `APIKey` in `bedrock.MantleClientConfig` was already a bearer token.
  </Tab>

  <Tab title="Java">
    `Authorization` is the header `authToken` already uses.

    This applies to `apiKey` on the `AnthropicOkHttpClient`, `AnthropicOkHttpClientAsync`, and `AnthropicBackend` builders, the `ANTHROPIC_API_KEY` environment variable, and the `anthropic.apiKey` system property. `apiKey` on the `FoundryBackend` builder still goes out as `x-api-key`. `apiKey` on the `AwsBackend`, `BedrockBackend`, and `BedrockMantleBackend` builders was already a bearer token.
  </Tab>

  <Tab title="PHP">
    `Authorization` is the header `authToken` already uses.

    This applies to the `apiKey` argument and the `ANTHROPIC_API_KEY` environment variable of `Anthropic\Client`, and to `apiKey` and `ANTHROPIC_AWS_API_KEY` of `Anthropic\Aws\Client`. `Anthropic\Foundry\Client` still sends its key as `x-api-key`, and `Anthropic\Bedrock\MantleClient` already sent a bearer token.
  </Tab>

  <Tab title="Ruby">
    `Authorization` is the header `auth_token:` already uses.

    This applies to the `api_key:` argument and the `ANTHROPIC_API_KEY` environment variable of `Anthropic::Client`, and to `api_key:` and `ANTHROPIC_AWS_API_KEY` of `Anthropic::AWSClient`. `Anthropic::FoundryClient` sends its key as `x-api-key`, and `Anthropic::BedrockMantleClient` already sent a bearer token.

    The SDK drops `Authorization` when it follows a redirect to another origin, which includes a redirect from `http` to `https` on the same host. The key is now dropped there too.
  </Tab>
</Tabs>

#### If a proxy or gateway reads `X-Api-Key`

<Tabs exclude="shell:cURL">
  <Tab title="CLI">
    If `--base-url` or `ANTHROPIC_BASE_URL` points `ant` at a proxy or gateway that reads `X-Api-Key`, change it to read the key from `Authorization`. If you can’t change it, see [Custom headers](https://platform.claude.com/docs/en/cli-sdks-libraries/cli/using#custom-headers).
  </Tab>

  <Tab title="Python">
    Move the key back with an `auth` function on the HTTP client. It runs on every request the client sends, including retries:

    ```python
    import httpx2
    from anthropic import Anthropic, DefaultHttpxClient


    def send_x_api_key(request: httpx2.Request) -> httpx2.Request:
        if request.headers.get("Authorization") == f"Bearer {api_key}":
            del request.headers["Authorization"]
            request.headers["X-Api-Key"] = api_key
        return request


    client = Anthropic(api_key=api_key, http_client=DefaultHttpxClient(auth=send_x_api_key))
    ```

    `AsyncAnthropic` takes the same function, in `http_client=DefaultAsyncHttpxClient(auth=send_x_api_key)`.
  </Tab>

  <Tab title="TypeScript">
    Set the header yourself. `Authorization: null` stops the key from going out there as well:

    ```typescript
    const client = new Anthropic({
      apiKey,
      defaultHeaders: { "X-Api-Key": apiKey, Authorization: null }
    });
    ```

    If the proxy adds the credential and your client has none, v0 let you say so with either `"X-Api-Key": null` or `Authorization: null` in `defaultHeaders`. v1 accepts only `Authorization: null`.

    The environment work poller and worker are given their own key, so they leave `X-Api-Key` and `Authorization` default headers out of their own requests.
  </Tab>

  <Tab title="C#">
    Set the header yourself with `ExtraHeaders`. Setting `ApiKey` and `AuthToken` to `null` stops a credential found in `ANTHROPIC_API_KEY` or `ANTHROPIC_AUTH_TOKEN` from going out as well:

    ```csharp
    AnthropicClient client = new(
        new ClientOptions
        {
            ApiKey = null,
            AuthToken = null,
            ExtraHeaders = new Dictionary<string, string> { ["X-Api-Key"] = apiKey },
        }
    );
    ```
  </Tab>

  <Tab title="Go">
    Set the header yourself. `option.WithHeaderDel` stops a key found in `ANTHROPIC_API_KEY` from going out as well:

    ```go
    client := anthropic.NewClient(
    	option.WithHeader("X-Api-Key", apiKey),
    	option.WithHeaderDel("Authorization"),
    )
    ```

    `environments.WorkPoller` and `environments.EnvironmentWorker` are given their own key, so they leave a hand-set `X-Api-Key` out of their own requests.
  </Tab>

  <Tab title="Java">
    Set the header yourself instead of calling `apiKey`:

    ```java
    AnthropicClient client = AnthropicOkHttpClient.builder()
        .putHeader("X-Api-Key", apiKey)
        .build();
    ```
  </Tab>

  <Tab title="PHP">
    Move the key back with a middleware:

    ```php
    use Anthropic\Client;
    use Psr\Http\Message\RequestInterface;
    use Psr\Http\Message\ResponseInterface;

    $sendXApiKey = fn (RequestInterface $request, callable $next): ResponseInterface => $next(
        $request->withoutHeader('Authorization')->withHeader('X-Api-Key', $apiKey)
    );

    $client = new Client(apiKey: $apiKey, requestOptions: ['middleware' => [$sendXApiKey]]);
    ```

    Do not use the client’s `extraHeaders` for this. A request that has `extraHeaders` of its own replaces the client’s, and every endpoint under `$client->beta` that needs a beta header has them.
  </Tab>

  <Tab title="Ruby">
    Move the key back with a middleware:

    ```ruby
    send_x_api_key = lambda do |req, nxt|
      next nxt.call(req) unless req.headers["authorization"] == "Bearer #{api_key}"
      nxt.call(req.with(headers: {**req.headers.except("authorization"), "x-api-key" => api_key}))
    end

    client = Anthropic::Client.new(api_key: api_key, middleware: send_x_api_key)
    ```

    The first line leaves a request alone when it doesn’t carry the key, such as one that was redirected to another origin.

    `Anthropic::AWSClient` takes no `middleware:` argument. Pass the middleware with each request instead, as `request_options: {middleware: send_x_api_key}`.
  </Tab>
</Tabs>

#### If you set or removed `X-Api-Key` on a request

This affects the Python, TypeScript, Go, PHP, and Ruby SDKs.

If you removed `X-Api-Key` so that a request sent only an authentication token, delete that code instead of changing it, because removing `Authorization` would remove the token. [A client holds one credential](https://platform.claude.com/docs/en/api/migration-2026-10-21#sdk-one-credential), so make sure that it’s the token: with none passed in code and both `ANTHROPIC_API_KEY` and `ANTHROPIC_AUTH_TOKEN` set, the client uses the key.

<Tabs exclude="shell, csharp, java">
  <Tab title="Python">
    Code that passes `extra_headers={"X-Api-Key": omit}` to keep the key off a request no longer does that. Pass `extra_headers={"Authorization": omit}` instead.

    `extra_headers={"X-Api-Key": other_key}` no longer replaces the client’s key: both keys go out. To send another key with one request, pass `extra_headers={"Authorization": f"Bearer {other_key}"}`.
  </Tab>

  <Tab title="TypeScript">
    `headers: { "X-Api-Key": otherKey }` in a request’s options no longer replaces the client’s key: both keys go out. To send another key with one request, pass ``headers: { Authorization: `Bearer $\{otherKey}` }``.
  </Tab>

  <Tab title="Go">
    `option.WithHeaderDel("X-Api-Key")` no longer keeps the key off a request. Delete `Authorization` instead:

    ```go
    // Before
    client.Messages.New(ctx, params, option.WithHeaderDel("X-Api-Key"))

    // After
    client.Messages.New(ctx, params, option.WithHeaderDel("Authorization"))
    ```

    `option.WithHeader("X-Api-Key", otherKey)` no longer replaces the client’s key: both keys go out. To send another key with one request, pass `option.WithAPIKey(otherKey)`.
  </Tab>

  <Tab title="PHP">
    `'extraHeaders' => ['X-Api-Key' => null]` no longer keeps the key off a request. To send a request with no credential, set `Authorization` to `null` instead, or remove it in a middleware if you did this for the whole client.

    `'extraHeaders' => ['X-Api-Key' => $otherKey]` no longer replaces the client’s key: both keys go out. To send another key with one request, set `Authorization` to `"Bearer {$otherKey}"`.
  </Tab>

  <Tab title="Ruby">
    `extra_headers: {"x-api-key" => nil}` no longer keeps the key off a request. Set `"authorization"` to `nil` instead. To send another key with one request, set `"authorization"` to `"Bearer #{other_key}"`, not `"x-api-key"`.
  </Tab>
</Tabs>

### A client holds one credential

An API key and an authentication token now share a header, so an SDK client holds one credential. With none passed in code, it follows the [credential precedence](https://platform.claude.com/docs/en/manage-claude/wif-reference#credential-precedence) order.

<Tabs exclude="shell">
  <Tab title="Python">
    v1 sent both an API key and an authentication token when the client had both, each in its own header. The credential is one of `api_key`, `auth_token`, `credentials`, `config`, or `profile`.

    * **Pass at most one.** Two or more in the constructor, or in one `copy()` or `with_options()` call, raise `ValueError`. `None` doesn’t count. v1 raised `TypeError`, and only for two of `credentials`, `config`, and `profile`.
    * **The one you pass is the only one.** As in v1, the client does not look for another in the environment or on disk.
    * **With none passed, only the first of these that is set is used:** `ANTHROPIC_API_KEY`, `ANTHROPIC_AUTH_TOKEN`, the profile that `ANTHROPIC_PROFILE` names, the workload identity federation variables, the active profile on disk (the one the `active_config` file names, otherwise `default`). When both of the first two are set, the client logs a warning once. v1 used the active profile ahead of the federation variables when `ANTHROPIC_CONFIG_DIR` was set or an `active_config` file existed; set `ANTHROPIC_PROFILE` to keep using it.
    * **`copy()` and `with_options()` replace.** A credential you pass replaces the client’s own, whichever kind either one is. A base URL and headers that came from the old credential’s config or profile go with it, and the new credential’s are used. A base URL you passed stays.

    ```python
    client = Anthropic(api_key=key, auth_token=token)

    # Before: sent `X-Api-Key: <key>` and `Authorization: Bearer <token>`
    # After:  raises `ValueError`
    ```

    The platform clients keep their own rules. `AnthropicAWS` takes `auth_token` next to `api_key` without an error, and sends the key.

    The docstrings of `Anthropic.__init__` and `Anthropic.copy` in [`_client.py`](https://github.com/anthropics/anthropic-sdk-python/blob/main/src/anthropic/_client.py) have the details.

    If you relied on sending both, for example a token for a gateway and a key for the API behind it, pass the token as `auth_token` and set `X-Api-Key` in `default_headers`. Have the gateway remove its `Authorization` header before it forwards the request. The Claude API expects one credential for each request.
  </Tab>

  <Tab title="TypeScript">
    In v0 a client that had both an API key and an authentication token sent both, each in its own header. The credential is one of `apiKey`, `authToken`, `credentials`, `config`, or `profile`.

    * **Pass at most one.** Two or more in `new Anthropic()`, or in one `withOptions()` call, throw a `TypeError`. `null` and `undefined` don’t count.
    * **The one you pass is the only one.** The client does not look for another in the environment or on disk.
    * **With none passed, the first of these is used:** `ANTHROPIC_API_KEY`, `ANTHROPIC_AUTH_TOKEN`, the profile that `ANTHROPIC_PROFILE` names, the workload identity federation variables, the active profile on disk (the one the `active_config` file names, otherwise `default`). When both of the first two are set, the client logs a warning once. In v0 the active profile came before the federation variables. An `ANTHROPIC_PROFILE` that names a missing profile was skipped in v0, and now the first request throws an `AnthropicError`. `loadConfig()` with no argument follows the same order and throws the same error.
    * **`withOptions` replaces.** A credential you pass replaces the one of the client you copy, so `client.withOptions({ authToken })` no longer needs `apiKey: null` next to it.
    * **A platform client takes only its platform’s credentials.** The AWS, Bedrock, and Foundry clients and `AnthropicVertex` throw an `AnthropicError` for a credential option they don’t authenticate with, as `AnthropicGoogleCloud` already did. On the AWS and Bedrock clients `apiKey: null` now clears the key, so the client signs with AWS credentials. `AnthropicBedrock` keeps its key in `client.apiKey`, where v0 kept it in `client.authToken`.

    ```typescript
    // Before: sent the API key and ignored `credentials`
    const client = new Anthropic({ apiKey, credentials });

    // After: the previous line throws a TypeError
    const client = new Anthropic({ credentials });
    ```

    The doc comments on `ClientOptions` in [`client.ts`](https://github.com/anthropics/anthropic-sdk-typescript/blob/main/src/client.ts) say how each option behaves, and the doc comment on each of those platform clients’ constructors lists the options it rejects.

    If you relied on sending both, for example a token for a gateway and a key for the API behind it, set `X-Api-Key` in `defaultHeaders` and keep `authToken`. Have the gateway remove its `Authorization` header before it forwards the request. The Claude API expects one credential for each request.
  </Tab>

  <Tab title="C#">
    In v12 a client that had both an API key and an authentication token sent both, each in its own header. The credential is one of `ApiKey`, `AuthToken`, or `ClientOptions.Credentials`.

    * **Passing two is an error.** Setting a second one throws an `ArgumentException`. `null` doesn’t count, so to swap the credential in `ClientOptions` that you built yourself, set the old one to `null` first.
    * **Passing one uses it and ignores the environment.** No credential environment variable or profile on disk is read. In the same way, `AnthropicCredentials.Resolve(profile: "name")` now returns that profile’s credentials when `ANTHROPIC_API_KEY` or `ANTHROPIC_AUTH_TOKEN` is set.
    * **Passing none uses the first match in the environment:** `ANTHROPIC_API_KEY`, `ANTHROPIC_AUTH_TOKEN`, `ANTHROPIC_PROFILE`, the workload identity federation variables, then the active profile on disk. An empty `ANTHROPIC_API_KEY` or `ANTHROPIC_AUTH_TOKEN` counts as unset. When both of the first two are set, a warning goes to stderr once. The client looks when it is first used, so an `ANTHROPIC_PROFILE` that doesn’t exist now throws from the first request instead of the constructor.
    * **`WithOptions` replaces.** A credential you pass in the modifier replaces the client’s, whichever kind that was, so `AuthToken = token` no longer needs `ApiKey = null` next to it. With none passed, the copy keeps the client’s credential, `BaseUrl`, and `ExtraHeaders`, even when the modifier returns new `ClientOptions`.

    ```csharp
    // Before: sent both, each in its own header
    AnthropicClient client = new() { ApiKey = apiKey, AuthToken = token };

    // After: the previous line throws an ArgumentException
    AnthropicClient client = new() { AuthToken = token };
    ```

    The XML docs on those three properties of [`ClientOptions`](https://github.com/anthropics/anthropic-sdk-csharp/blob/main/src/Anthropic/Core/ClientOptions.cs) have the details.

    Cloud platform clients keep the credentials they were built with. The Bedrock, Bedrock Mantle, Foundry, Google Cloud, and AWS clients and `AnthropicVertexClient` determine how to authenticate when you build them, and most of them use the `Authorization` header for it. The releases of these packages that depend on v13 ignore an `ApiKey` or `AuthToken` that you set through `WithOptions`. To use another key with `AnthropicAwsClient`, build a new client with `ApiKey` in `AwsClientOptions`.

    If you relied on sending both, for example a token for a gateway and a key for the API behind it, set `X-Api-Key` with `ExtraHeaders` and keep `AuthToken`. Have the gateway remove its `Authorization` header before it forwards the request. The Claude API expects one credential for each request.
  </Tab>

  <Tab title="Go">
    In v1 a client that had both an API key and an authentication token sent both, each in its own header. The credential comes from `option.WithAPIKey`, `option.WithAuthToken`, `option.WithConfig`, `option.WithProfile`, or `option.WithFederationTokenProvider`.

    * **Two of them passed to `anthropic.NewClient` are an error.** `NewClient` returns no error, so every request the client makes fails with it. `NewClient` already applies `anthropic.DefaultClientOptions()`, so don’t pass its result as well: the credential it finds in the environment then counts as one you passed.
    * **One of them is used as it is.** No credential is read from the environment or from a profile on disk. In v1 `ANTHROPIC_API_KEY` and `ANTHROPIC_AUTH_TOKEN` won over the last three.
    * **With none of them, the first of these that is set is used,** in the same order as v1: `ANTHROPIC_API_KEY`, `ANTHROPIC_AUTH_TOKEN`, `ANTHROPIC_PROFILE`, the workload identity federation variables, the active profile on disk. When both of the first two are set, the SDK logs a warning once.
    * **One of them on a request replaces the client’s credential for that request,** so `option.WithAuthToken` no longer needs `option.WithHeaderDel("X-Api-Key")` next to it.

    ```go
    // Before: the API key was sent and a warning was logged
    client := anthropic.NewClient(
    	option.WithAPIKey(apiKey),
    	option.WithProfile("work"),
    )

    // After: every request the previous client makes fails, so pass the one you want
    client := anthropic.NewClient(option.WithAPIKey(apiKey))
    ```

    The warning that v1 logged is gone, so `option.WithConfigQuiet`, which suppressed it, now does what `option.WithConfig` does and is deprecated.

    The doc comments on `anthropic.NewClient` and `anthropic.DefaultClientOptions` in [`client.go`](https://github.com/anthropics/anthropic-sdk-go/blob/main/client.go) have the details.

    If you relied on sending both, for example a token for a gateway and a key for the API behind it, set `X-Api-Key` with `option.WithHeader` and keep `option.WithAuthToken`. Have the gateway remove its `Authorization` header before it forwards the request. The Claude API expects one credential for each request.

    `ANTHROPIC_CUSTOM_HEADERS` and `ANTHROPIC_WEBHOOK_SIGNING_KEY` now apply to every client that `anthropic.NewClient` builds. In v1 they were read only when neither the environment nor a profile on disk held a credential.
  </Tab>

  <Tab title="Java">
    In v2 a client that had both an API key and an authentication token sent both, each in its own header. The credential is one of `apiKey`, `authToken`, or `configurationProvider` on the `AnthropicOkHttpClient`, `AnthropicOkHttpClientAsync`, and `AnthropicBackend` builders.

    * **Set at most one.** With two on one builder, `build()` throws an `IllegalStateException` that names them. `null` or an empty `Optional` does not count.
    * **The one you set is the only one.** `fromEnv()`, called before or after, takes no credential from the environment or from a profile on disk. In v2, a key or token that `fromEnv()` found could be sent as well, or instead.
    * **With none set, `fromEnv()` uses the first of these that it finds:** `ANTHROPIC_API_KEY`, `ANTHROPIC_AUTH_TOKEN`, `ANTHROPIC_PROFILE`, the workload identity federation variables, the active profile on disk. When both of the first two are set, a warning goes to `System.err` once. The `anthropic.apiKey` and `anthropic.authToken` system properties count as the environment. An empty key or token, in a variable or a system property, counts as unset. In v2, `fromEnv()` used the empty value as the key or token.

    ```java
    // Before: both were sent. In v3, build() throws an IllegalStateException
    AnthropicClient client = AnthropicOkHttpClient.builder()
        .apiKey(apiKey)
        .authToken(authToken)
        .build();

    // After
    AnthropicClient client = AnthropicOkHttpClient.builder()
        .apiKey(apiKey)
        .build();
    ```

    The documentation of `fromEnv()` on those builders has the details.

    If you relied on sending both, for example a token for a gateway and a key for the API behind it, set both headers yourself:

    ```java
    AnthropicClient client = AnthropicOkHttpClient.builder()
        .putHeader("Authorization", "Bearer " + gatewayToken)
        .putHeader("X-Api-Key", apiKey)
        .build();
    ```

    Have the gateway remove its `Authorization` header before it forwards the request. The Claude API expects one credential for each request.
  </Tab>

  <Tab title="PHP">
    Earlier versions sent both an API key and an authentication token when the client had both, each in its own header. `Anthropic\Client` takes one credential, from `apiKey`, `authToken`, or `credentials`:

    * Passing more than one of them throws `\InvalidArgumentException`. Only `null` counts as not passed. An empty string counts as passed, so `new Client(apiKey: '')` sends no credential.
    * Passing one uses it, and no credential is read from the environment or from a profile on disk. With `ANTHROPIC_API_KEY` set, `new Client(authToken: $token)` sends the token. Earlier versions sent the environment’s key with it.
    * Passing none uses the first of these that is set: `ANTHROPIC_API_KEY`, `ANTHROPIC_AUTH_TOKEN`, the profile named by `ANTHROPIC_PROFILE`, the workload identity federation variables, the active profile on disk (the one the `active_config` file names, otherwise `default`). Earlier versions used the active profile before the federation variables, and used no profile when there was no `active_config` file. They also skipped an `ANTHROPIC_PROFILE` that named a missing or invalid profile. For that, `new Client()` now throws `Anthropic\Core\Exceptions\AnthropicException`. With both `ANTHROPIC_API_KEY` and `ANTHROPIC_AUTH_TOKEN` set, the client sends the key and its `authToken` property is empty. The first client built that way also writes a warning with `error_log()`, once for each process, which on a web server means once for each request: `Anthropic: ANTHROPIC_API_KEY and ANTHROPIC_AUTH_TOKEN are both set. Using ANTHROPIC_API_KEY.` To stop it, unset the variable you don’t use.

    ```php
    // Before: sent the key as X-Api-Key and the token as Authorization.
    // After: throws "Pass at most one of `apiKey`, `authToken`, or `credentials`. Received `apiKey`, `authToken`."
    $client = new Client(apiKey: $key, authToken: $token);
    ```

    If you relied on sending both, for example a token for a gateway and a key for the API behind it, pass the token as `authToken` and add `X-Api-Key` in a middleware like the one under [If a proxy or gateway reads `X-Api-Key`](https://platform.claude.com/docs/en/api/migration-2026-10-21#sdk-proxy-x-api-key), without the `withoutHeader` call. Have the gateway remove its `Authorization` header before it forwards the request. The Claude API expects one credential for each request.
  </Tab>

  <Tab title="Ruby">
    The credential arguments of `Anthropic::Client.new` are `api_key:`, `auth_token:`, `credentials:`, and `config:`. A `nil` argument counts as not passed. The platform clients keep their own rules.

    * **Two or more passed:** `Anthropic::Client.new` raises `ArgumentError`. Earlier versions raised only for `credentials:` with `config:`, and otherwise sent the key if there was one, or the token if not.
    * **One passed:** The client uses it, and does not fall back to a credential from the environment or from a profile on disk.
    * **None passed:** The client uses the first of these it finds: `ANTHROPIC_API_KEY`, `ANTHROPIC_AUTH_TOKEN`, `ANTHROPIC_PROFILE`, the workload identity federation variables, the active profile on disk. The order has not changed, but with both `ANTHROPIC_API_KEY` and `ANTHROPIC_AUTH_TOKEN` set, `client.auth_token` is now `nil`. An empty `ANTHROPIC_API_KEY` or `ANTHROPIC_AUTH_TOKEN` now counts as unset, where earlier versions let an empty `ANTHROPIC_API_KEY` hide the token and everything after it.

    When no credential is passed and both `ANTHROPIC_API_KEY` and `ANTHROPIC_AUTH_TOKEN` are set, the SDK also warns once for each process, on standard error through `Kernel#warn`: `Anthropic: ANTHROPIC_API_KEY and ANTHROPIC_AUTH_TOKEN are both set. Using ANTHROPIC_API_KEY.` Unset the variable you don’t use to silence it.

    ```ruby
    # Before: sent the key and ignored the token.
    # After: ArgumentError, "Pass at most one of `api_key:`, `auth_token:`, `credentials:`, or `config:`. Received `api_key:`, `auth_token:`."
    Anthropic::Client.new(api_key: api_key, auth_token: auth_token)

    # Pass the one you want sent.
    Anthropic::Client.new(api_key: api_key)
    ```
  </Tab>
</Tabs>

### Changes in one SDK or the CLI

These changes each affect one SDK or the CLI.

<Tabs exclude="shell:cURL, python, typescript">
  <Tab title="CLI">
    **`--api-key` and `--auth-token` are removed.** `ant` no longer takes an API key or authentication token as a flag value, because a value on the command line is visible in shell history and process listings. Both flags have printed a deprecation warning since v1.27.0. A command that still passes one stops with `flag provided but not defined`.

    | Removed | Use instead |
    | ----- | ----- |
    | `--api-key <key>` | `ANTHROPIC_API_KEY`, `--api-key-stdin`, or `ant auth login` |
    | `--auth-token <token>` | `ANTHROPIC_AUTH_TOKEN` or `--auth-token-stdin` |

    ```bash
    # Before
    ant --api-key "$KEY" models list

    # After, from the environment
    export ANTHROPIC_API_KEY="$KEY"
    ant models list

    # After, from a secret manager
    op read op://vault/anthropic/api-key | ant --api-key-stdin models list
    ```

    `--api-key-stdin` and `--auth-token-stdin` read all of standard input, so a command that uses one takes its request body from flags.

    `ant auth status`, the first-run prompt of `ant apply`, and the note about multiple authentication sources now call these credentials `ANTHROPIC_API_KEY` and `ANTHROPIC_AUTH_TOKEN`, where they printed `--api-key / ANTHROPIC_API_KEY` and `--auth-token / ANTHROPIC_AUTH_TOKEN`.
  </Tab>

  <Tab title="C#">
    **A union’s `Type` is an enum.** In v12, the `Type` property of a union class, such as `ContentBlock.Type` or `RawMessageStreamEvent.Type`, was a `JsonElement`. In v13 it is an `ApiEnum<string, T>`, where `T` is a new enum with one member for each variant, such as `ContentBlockType`. A few unions are told apart by `Name` or `Command` instead, such as `BetaMemoryTool20250818Command.Command`, and those properties change in the same way. The `Type` of a variant class, such as `TextBlock.Type`, is still a `JsonElement`.

    ```csharp
    // Before
    if (block.Type.GetString() == "tool_use") { }

    // After
    if (block.Type.Value() == ContentBlockType.ToolUse) { }
    ```

    `block.Type.Raw()` returns the string, including one that this version of the SDK has no enum member for.

    **`IChatClient` ignores sampling options.** The `IChatClient` adapters (`AsIChatClient()`) now ignore `ChatOptions.Temperature`, `ChatOptions.TopK`, and `ChatOptions.TopP`. See [Sampling parameters are removed](https://platform.claude.com/docs/en/api/migration-2026-10-21#sampling-parameters).
  </Tab>

  <Tab title="Go">
    **Go 1.25 or later is required.**

    **`vertex.DefaultVersion` and `bedrock.DefaultVersion` are removed.**
  </Tab>

  <Tab title="Java">
    **Getters that now return an `Optional`.** `apiKey()` and `authToken()` on `AnthropicBackend` now return an `Optional<String>`, as `apiKey()` on `AwsBackend` and `BedrockMantleBackend` already did. In v2 each returned a `String`, which was `null` when `AnthropicBackend` had no credential of that kind.

    ```java
    // Before
    String apiKey = backend.apiKey();
    if (apiKey != null) {}

    // After
    Optional<String> apiKey = backend.apiKey();
    if (apiKey.isPresent()) {}
    ```

    These getters now return an `Optional` too. In v2 each returned the value itself, which was `null` when there was none:

    * `apiKey()` and `awsCredentialsProvider()` on `BedrockBackend`
    * `filename()` and `mimeType()` on `McpResourceFile`
    * `detail()` on `CredentialSource`
    * `body()` on `HttpRequest`
    * `resource()` on `FoundryBackend`, which was `getResource()`
    * `responseValidation()`, `timeout()`, `followRedirects()`, `fallbackState()`, and `openTelemetry()` on `RequestOptions`, which were `getResponseValidation()`, `getTimeout()`, `getFollowRedirects()`, `getFallbackState()`, and `getOpenTelemetry()`

    ```java
    // Before
    String filename = file.filename();
    if (filename != null) {}
    String resource = backend.getResource();

    // After
    Optional<String> filename = file.filename();
    if (filename.isPresent()) {}
    Optional<String> resource = backend.resource();
    ```

    `getBaseUrl()` on `FoundryBackend` is removed. Call `baseUrl()`, which returns the URL that requests go to. That is the base URL you set, or the one built from the resource, and it ends in `/anthropic`.

    `getBaseUrl()` on `AnthropicBackend` is removed too. Call `baseUrl()`, which returns the same value.

    **`HttpRequest` requires a base URL.** If you build an `HttpRequest` yourself, such as in a test of an interceptor, set its base URL. Without one, `build()` now throws an `IllegalStateException`. In v2 it returned a request whose `baseUrl()` was `null`. The requests that the SDK builds already had one.

    ```java
    // Before
    HttpRequest request = HttpRequest.builder()
        .method(HttpMethod.GET)
        .build();

    // After
    HttpRequest request = HttpRequest.builder()
        .method(HttpMethod.GET)
        .baseUrl("https://api.anthropic.com")
        .build();
    ```

    `baseUrl()` still returns a `String`, which is now never `null`. On the builder, `baseUrl(Optional<String>)` is removed and `baseUrl(String)` no longer accepts `null`.

    **Interceptors see `anthropic-version`.** The client now adds the default `anthropic-version` header before interceptors run. In v2, the backend added it after them. If your interceptor sets its own version, call `replaceHeaders`, because `putHeader` now adds a second value:

    ```java
    // Before
    request.toBuilder()
        .putHeader("anthropic-version", version)
        .build();

    // After
    request.toBuilder()
        .replaceHeaders("anthropic-version", version)
        .build();
    ```
  </Tab>

  <Tab title="PHP">
    **Enum cases you pass are read back as their values.** `with()` and setters such as `withAllowedCallers()` still take an enum case or its value. Earlier versions kept a case as you passed it. v1 keeps the case’s value, which is what the property types already declare. Objects that the SDK builds from a response don’t change, and the JSON that the SDK sends is the same. If you read a property back and compare it with a case, the comparison is now false and nothing throws, so compare it with the case’s value:

    ```php
    $tool = CodeExecutionTool20250825::with(allowedCallers: [AllowedCaller::DIRECT]);

    // Before
    in_array(AllowedCaller::DIRECT, $tool->allowedCallers, true);

    // After
    in_array(AllowedCaller::DIRECT->value, $tool->allowedCallers, true);
    ```
  </Tab>

  <Tab title="Ruby">
    **`Anthropic::VertexClient::DEFAULT_VERSION` and `Anthropic::BedrockClient::DEFAULT_VERSION` are removed.**
  </Tab>
</Tabs>

### The license is Apache 2.0

Starting with the versions under [Switch to 2026-10-21](https://platform.claude.com/docs/en/api/migration-2026-10-21#upgrade), the SDK and the CLI are licensed under the Apache License, Version 2.0. Earlier versions remain under the MIT License. No code changes are needed. If you track the licenses of your dependencies, update their entries.

* **TypeScript:** The platform packages (`@anthropic-ai/bedrock-sdk`, `@anthropic-ai/vertex-sdk`, `@anthropic-ai/foundry-sdk`, `@anthropic-ai/aws-sdk`, and `@anthropic-ai/google-cloud-sdk`) change license in their own 1.0.0 releases.
* **C#:** The other packages (`Anthropic.Bedrock`, `Anthropic.Vertex`, `Anthropic.Foundry`, `Anthropic.Aws`, `Anthropic.GoogleCloud`, and `Anthropic.Mcp`) change license in their own 1.0.0 releases.
* **Java:** The change covers every `com.anthropic` artifact.