---
title: Rate limits
url: https://platform.claude.com/docs/en/api/rate-limits
description: To mitigate misuse and manage capacity on the API, limits are in place on how much an organization can use the Claude API.
---

<Note>
  **[Claude Platform on AWS](https://platform.claude.com/docs/en/build-with-claude/claude-platform-on-aws):** The rate limits on this page apply to Claude Platform on AWS, but billing and limit management differ. For details, see [Rate limits and quotas on Claude Platform on AWS](https://platform.claude.com/docs/en/build-with-claude/claude-platform-on-aws#rate-limits-and-quotas). [Fast mode](https://platform.claude.com/docs/en/build-with-claude/fast-mode) is not available on Claude Platform on AWS.
</Note>

There are two types of limits:

1. **Spend limits** set a maximum monthly cost an organization can incur for API usage.
2. **Rate limits** set the maximum number of API requests an organization can make over a defined period of time.

The API enforces service-configured limits at the organization level, but you can also set user-configurable limits for your organization’s workspaces.

## About rate limits

* Limits are designed to prevent API abuse, while minimizing impact on common customer usage patterns.
* Limits are defined by **usage tier**. Organizations are placed on a tier automatically based on usage history and account standing and can move to a higher tier over time as they use the API.
* New organizations and organizations with limited usage history may start in the Evaluation tier, with limits below the standard limits shown on this page while account history is established. These starting limits are part of how Anthropic prevents fraud and abuse, and they increase automatically as your organization builds usage history.
* Limits are set at the organization level. You can see your organization’s tier and current limits on the [Rate limits](https://platform.claude.com/spending/rate-limits) page (`platform.claude.com/spending/rate-limits`) in the [Claude Console](https://platform.claude.com/). On Claude Models on Google Cloud (Anthropic managed) and Claude Platform on AWS, that page shows **Custom tier** for every organization, whatever its usage tier.
* You might hit rate limits over shorter time intervals. For instance, a rate of 60 requests per minute (RPM) might be enforced as 1 request per second. Short bursts of requests can exceed the limit and trigger rate limit errors.
* The following limits are the standard limits for each tier. If you need higher limits, see [Requesting higher limits](https://platform.claude.com/docs/en/api/rate-limits#requesting-higher-limits).
* The API uses the [token bucket algorithm](https://en.wikipedia.org/wiki/Token_bucket) to do rate limiting. This means that your capacity is continuously replenished up to your maximum limit, rather than being reset at fixed intervals.
* All limits described here represent maximum allowed usage, not guaranteed minimums. These limits are intended to reduce unintentional overspend and ensure fair distribution of resources among users.

## Spend limits

Each of the Start, Build, and Scale tiers carries a monthly spend cap. The cap is the maximum your organization can spend on the API each calendar month. You can view your organization’s monthly spend cap and set your own limit under [Spend limits in the Claude Console](https://platform.claude.com/spending/spend-limits) (`platform.claude.com/spending/spend-limits`).

| Usage tier | Monthly spend cap |
| ----- | ----- |
| Start | $500 USD |
| Build | $1,000 USD |
| Scale | $200,000 USD |

Organizations on the Custom tier have no monthly spend cap; limits are arranged with their account team.

The caps in the table also apply on the following platforms, even though the Claude Console shows **Custom tier** for every organization there. For what works differently, such as how spend is counted and how to raise the cap, see the section for your platform:

* [Spend limits on Claude Platform on AWS](https://platform.claude.com/docs/en/build-with-claude/claude-platform-on-aws#spend-limits)
* [Spend limits on Claude Models on Google Cloud (Anthropic managed)](https://platform.claude.com/docs/en/build-with-claude/claude-models-on-google-cloud/anthropic-managed#spend-limits)

### Reaching your spend cap

Once you reach your tier’s spend cap, API usage pauses until 00:00 UTC on the first day of the next month, unless you request a higher limit sooner. While usage is paused, API requests return HTTP 429:

```json wrap
{
  "type": "error",
  "error": {
    "type": "rate_limit_error",
    "message": "You have reached your API usage limits: your organization has crossed its monthly API usage threshold, set based on your organization's API tier. You will regain access on 2026-09-01 at 00:00 UTC.",
    "details": { "error_code": "enforced_spend_limit_reached" }
  },
  "request_id": "req_018EeWyXxfu5pfWkrYcMdjWG"
}
```

* The error type is `rate_limit_error`, the same as for a rate limit, but the response has no `retry-after` header. Retrying, including the SDK’s automatic retries, fails until access resumes.
* On the Messages API, `error.details.error_code` is `enforced_spend_limit_reached`. Use it to tell this response apart from a rate limit.
* Moving to a higher tier restores access; see [Requesting higher limits](https://platform.claude.com/docs/en/api/rate-limits#requesting-higher-limits).

### Setting your own spend limit

You can also set your own spend limit below your tier’s cap to control costs:

<Steps>
  <Step title="Navigate to your spend limits">
    Go to [Spend limits in the Claude Console](https://platform.claude.com/spending/spend-limits) (`platform.claude.com/spending/spend-limits`).
  </Step>

  <Step title="Open the spend limit editor">
    Next to your organization’s **Monthly spend limit**, click **Adjust limit** or **Set limit**.
  </Step>

  <Step title="Adjust your spend limit">
    Enter a new value. Your spend limit cannot exceed your current tier’s cap.
  </Step>
</Steps>

When usage reaches a spend limit you set, requests return HTTP 400 with error type `invalid_request_error`. The message starts with `You have reached your specified API usage limits`, or `You have reached your specified workspace API usage limits` for a workspace limit, and states when access resumes. Raise or remove the limit to restore access sooner.

Limits on the [Claude Code workspace](https://platform.claude.com/docs/en/manage-claude/workspaces#claude-code-workspace) are checked separately: Claude Code requests over that workspace’s limit can instead receive a 429 that carries a `retry-after` header.

## Rate limits

The rate limits for the Messages API are measured in requests per minute (RPM), input tokens per minute (ITPM), and output tokens per minute (OTPM) for each model class. If you exceed any of the rate limits, you get a [429 error](https://platform.claude.com/docs/en/api/errors) describing which rate limit was exceeded. When the response has a `retry-after` header, wait that many seconds before retrying.

<Note>
  A sharp increase in usage can also cause 429 errors. See [Ramp limits](https://platform.claude.com/docs/en/api/rate-limits#ramp-limits).
</Note>

OTPM limits apply in real time and count only the tokens that the model generates. Setting a higher `max_tokens` (java, php: `maxTokens`; csharp, go: `MaxTokens`) value has no rate limit downside.

### Cache-aware ITPM

**The API’s default ITPM rate limits count only uncached input tokens.** This makes the rate limits effectively higher than they might initially appear.

ITPM rate limits are estimated at the beginning of each request, and the estimate is adjusted during the request to reflect the actual number of input tokens used.

Here’s what counts toward ITPM:

* `input_tokens` (tokens after the last cache breakpoint) ✓ **Count toward ITPM**
* `cache_creation_input_tokens` (tokens being written to cache) ✓ **Count toward ITPM**
* `cache_read_input_tokens` (tokens read from cache) ✗ **Do NOT count toward ITPM**

<Note>
  The `input_tokens` field only represents tokens that appear **after your last cache breakpoint**, not all input tokens in your request. To calculate total input tokens:

  ```text wrap
  total_input_tokens = cache_read_input_tokens + cache_creation_input_tokens + input_tokens
  ```

  This means when you have cached content, `input_tokens` is typically much smaller than your total input. For example, with a 200k-token cached document and a 50-token user question, you’d see `input_tokens: 50` even though the total input is 200,050 tokens.

  For rate limit purposes, only `input_tokens` + `cache_creation_input_tokens` count toward your ITPM limit, making [prompt caching](https://platform.claude.com/docs/en/build-with-claude/prompt-caching) an effective way to increase your throughput.
</Note>

**Example:** With a 2,000,000 ITPM limit and an 80 percent cache hit rate, you could effectively process 10,000,000 total input tokens per minute (2M uncached + 8M cached), because cached tokens don’t count toward your rate limit. Those cached tokens are billed at the [cache read rate](https://platform.claude.com/docs/en/build-with-claude/prompt-caching#pricing), a fraction of the base input price.

To get the highest throughput within your rate limits, cache repeated content such as system instructions and prompts, large context documents, tool definitions, and conversation history; see [Prompt caching](https://platform.claude.com/docs/en/build-with-claude/prompt-caching) for guidance. With effective caching, you can substantially increase your actual throughput without raising your rate limits. Monitor your cache hit rate on the [Usage](https://platform.claude.com/spending/api-usage) page in the Claude Console to tune your caching strategy.

### Limits by model and tier

Each row in the following tables has its own RPM, ITPM, and OTPM limits. Models in the same row share those limits, including any [limit increase](https://platform.claude.com/docs/en/api/rate-limits#requesting-higher-limits) or [workspace rate limit](https://platform.claude.com/docs/en/api/rate-limits#setting-lower-limits-for-workspaces). Each model has its own [ramp limit](https://platform.claude.com/docs/en/api/rate-limits#ramp-limits), so move heavy traffic between models gradually.

<Tabs>
  <Tab title="Start tier">
    | Model | Maximum requests per minute (RPM) | Maximum input tokens per minute (ITPM) | Maximum output tokens per minute (OTPM) |
    | ----- | ----- | ----- | ----- |
    | Claude Fable 5.2 | 4,000 | 500,000 | 100,000 |
    | Claude Fable 5.1 and Claude Fable 5<sup>1</sup> | 4,000 | 500,000 | 100,000 |
    | Claude Opus 5.6 and Claude Opus 5.5 | 4,000 | 2,000,000 | 400,000 |
    | Claude Opus 5 | 1,000 | 2,000,000 | 400,000 |
    | Claude Opus 4.x<sup>2</sup> | 1,000 | 2,000,000 | 400,000 |
    | Claude Sonnet 5.6 and Claude Sonnet 5.5 | 4,000 | 2,000,000 | 400,000 |
    | Claude Sonnet 5 | 1,000 | 2,000,000 | 400,000 |
    | Claude Sonnet 4.6 | 1,000 | 2,000,000 | 400,000 |
    | Claude Haiku 5.5 | 4,000 | 2,000,000 | 400,000 |
    | Claude Haiku 4.5 | 1,000 | 2,000,000 | 400,000 |
  </Tab>

  <Tab title="Build tier">
    | Model | Maximum requests per minute (RPM) | Maximum input tokens per minute (ITPM) | Maximum output tokens per minute (OTPM) |
    | ----- | ----- | ----- | ----- |
    | Claude Fable 5.2 | 10,000 | 1,500,000 | 300,000 |
    | Claude Fable 5.1 and Claude Fable 5<sup>1</sup> | 10,000 | 1,500,000 | 300,000 |
    | Claude Opus 5.6 and Claude Opus 5.5 | 10,000 | 5,000,000 | 1,000,000 |
    | Claude Opus 5 | 5,000 | 5,000,000 | 1,000,000 |
    | Claude Opus 4.x<sup>2</sup> | 5,000 | 5,000,000 | 1,000,000 |
    | Claude Sonnet 5.6 and Claude Sonnet 5.5 | 10,000 | 5,000,000 | 1,000,000 |
    | Claude Sonnet 5 | 5,000 | 5,000,000 | 1,000,000 |
    | Claude Sonnet 4.6 | 5,000 | 5,000,000 | 1,000,000 |
    | Claude Haiku 5.5 | 10,000 | 5,000,000 | 1,000,000 |
    | Claude Haiku 4.5 | 5,000 | 5,000,000 | 1,000,000 |
  </Tab>

  <Tab title="Scale tier">
    | Model | Maximum requests per minute (RPM) | Maximum input tokens per minute (ITPM) | Maximum output tokens per minute (OTPM) |
    | ----- | ----- | ----- | ----- |
    | Claude Fable 5.2 | 13,000 | 4,000,000 | 800,000 |
    | Claude Fable 5.1 and Claude Fable 5<sup>1</sup> | 13,000 | 4,000,000 | 800,000 |
    | Claude Opus 5.6 and Claude Opus 5.5 | 13,000 | 10,000,000 | 2,000,000 |
    | Claude Opus 5 | 10,000 | 10,000,000 | 2,000,000 |
    | Claude Opus 4.x<sup>2</sup> | 10,000 | 10,000,000 | 2,000,000 |
    | Claude Sonnet 5.6 and Claude Sonnet 5.5 | 13,000 | 10,000,000 | 2,000,000 |
    | Claude Sonnet 5 | 10,000 | 10,000,000 | 2,000,000 |
    | Claude Sonnet 4.6 | 10,000 | 10,000,000 | 2,000,000 |
    | Claude Haiku 5.5 | 13,000 | 10,000,000 | 2,000,000 |
    | Claude Haiku 4.5 | 10,000 | 10,000,000 | 2,000,000 |
  </Tab>

  <Tab title="Custom tier">
    If you need limits higher than the Scale tier, contact sales through the [Rate limits](https://platform.claude.com/spending/rate-limits) page in the Claude Console. On Claude Models on Google Cloud (Anthropic managed) and Claude Platform on AWS, use **Request higher limits** on that page if you see it.
  </Tab>
</Tabs>

*<sup>1 The Claude Fable rows don’t cover Claude Mythos 5.2, Claude Mythos 5.1, or Claude Mythos 5, which share their own set of limits.</sup>*

*<sup>2 Claude Opus 4.x covers Claude Opus 4.8, Claude Opus 4.7, Claude Opus 4.6, and Claude Opus 4.5 ([deprecated on the Claude API](https://platform.claude.com/docs/en/about-claude/model-deprecations)).</sup>*

Rate limits are shared across all `inference_geo` (java, php: `inferenceGeo`; csharp, go: `InferenceGeo`) values. Requests with `inference_geo: "us"` and `inference_geo: "global"` draw from the same rate limit pool.

To see your current limits, go to the [Rate limits](https://platform.claude.com/spending/rate-limits) page in the Claude Console. To read your limits or set workspace limits in code, use the [Rate Limits API](https://platform.claude.com/docs/en/manage-claude/rate-limits-api).

### Ramp limits

A ramp limit caps how fast your organization’s token usage on a model can grow. After a sharp increase in usage, requests can return a 429 error even while you’re under your ITPM and OTPM rate limits. A burst of requests within a few seconds can also count as a sharp increase.

Your ramp limit is your organization’s highest per-minute usage of the model in the recent past, plus a step. Each minute you can go up to a step above that peak, so the limit rises as your successful usage grows. It stops rising at your rate limit. After a period of lower usage, the ramp limit comes back down. The limit never drops below a starting amount, even if you haven’t used the model recently.

* Ramp limits can apply to any model.
* Input tokens and output tokens are counted separately.
* [Fast mode](https://platform.claude.com/docs/en/build-with-claude/fast-mode) usage has its own ramp limits, separate from the ramp limits for standard-speed usage of the same model.
* As with [cache-aware ITPM](https://platform.claude.com/docs/en/api/rate-limits#cache-aware-itpm), tokens read from the cache don’t count toward a ramp limit. Uncached input tokens and tokens written to the cache do.
* The step and the starting amount vary by model and can change. The error message usually states your current ramp limit, the step, and your rate limit.
* The error type is `rate_limit_error`, the same as for a rate limit. On the Messages API, `error.details.error_code` is `ramp_limit_exceeded`. Use it to tell this response apart from a rate limit.
* The [Message Batches API](https://platform.claude.com/docs/en/api/rate-limits#message-batches-api) isn’t subject to ramp limits.

If you get a 429 from a ramp limit:

* Wait at least the number of seconds in the `retry-after` header before retrying.
* Hold your traffic at a level where requests succeed, then increase it by at most one step per minute.
* Start scheduled or bulk jobs at a low rate and spread requests evenly, rather than sending everything at once.

### Message Batches API

The Message Batches API has its own set of rate limits, which are shared across all models. These include a requests per minute (RPM) limit to all API endpoints and a limit on the number of batch requests that can be in the processing queue at the same time. A “batch request” here refers to part of a Message Batch. You can create a Message Batch containing thousands of batch requests, each of which counts toward this limit. A batch request stays in the processing queue until the model has successfully processed it.

<Tabs>
  <Tab title="Start tier">
    | Maximum requests per minute (RPM) | Maximum batch requests in processing queue | Maximum batch requests per batch |
    | ----- | ----- | ----- |
    | 1,000 | 200,000 | 100,000 |
  </Tab>

  <Tab title="Build tier">
    | Maximum requests per minute (RPM) | Maximum batch requests in processing queue | Maximum batch requests per batch |
    | ----- | ----- | ----- |
    | 2,000 | 300,000 | 100,000 |
  </Tab>

  <Tab title="Scale tier">
    | Maximum requests per minute (RPM) | Maximum batch requests in processing queue | Maximum batch requests per batch |
    | ----- | ----- | ----- |
    | 4,000 | 500,000 | 100,000 |
  </Tab>

  <Tab title="Custom tier">
    If you need limits higher than the Scale tier, contact sales through the [Rate limits](https://platform.claude.com/spending/rate-limits) page in the Claude Console. On Claude Models on Google Cloud (Anthropic managed) and Claude Platform on AWS, use **Request higher limits** on that page if you see it.
  </Tab>
</Tabs>

### Managed Agents

[Claude Managed Agents](https://platform.claude.com/docs/en/managed-agents/overview) endpoints are rate-limited for each organization. These limits are separate from the Messages API rate limits described earlier on this page.

| Operation | Limit |
| ----- | ----- |
| Create endpoints (for example, agents, sessions, and environments) | 300 requests per minute |
| Read endpoints (for example, retrieve, list, and stream) | 1,200 requests per minute |

### Files API

[Files API](https://platform.claude.com/docs/en/build-with-claude/files) requests have their own per-organization limit, shared across upload, list, retrieve, download, and delete operations and separate from the Messages API limits described earlier on this page. See [Files API rate limits](https://platform.claude.com/docs/en/build-with-claude/files#rate-limits) for the current value.

### Fast mode rate limits

[Fast mode](https://platform.claude.com/docs/en/build-with-claude/fast-mode) requests (`speed: "fast"`) have their own rate limits, separate from standard rate limits. These limits apply to every [model with fast mode](https://platform.claude.com/docs/en/build-with-claude/fast-mode#feature-availability). Fast mode is in research preview for Claude Opus 5. When you exceed a fast mode rate limit, the API returns a 429 error with a `retry-after` header.

Some models have a default fast mode rate limit, so you don’t need to request fast mode access for them. For those models and the usage tiers that qualify, see [Rate limits for fast mode](https://platform.claude.com/docs/en/build-with-claude/fast-mode#rate-limits).

Claude Opus 5.6 and Claude Opus 5.5 share one fast mode rate limit on [platforms where both have fast mode](https://platform.claude.com/docs/en/build-with-claude/fast-mode#feature-availability).

To see your limits, go to the [Rate limits](https://platform.claude.com/spending/rate-limits) page in the Claude Console. To track your usage against them, read the [`anthropic-fast-*` response headers](https://platform.claude.com/docs/en/build-with-claude/fast-mode#rate-limits).

### Monitoring your rate limits in the Console

You can monitor your rate limit usage on the [Usage](https://platform.claude.com/spending/api-usage) page of the [Claude Console](https://platform.claude.com/).

In addition to providing token and request charts, the **Usage** page provides two separate rate limit charts. Use these charts to see what headroom you have to grow, identify when you might be hitting peak use, understand what rate limits to request, and learn how to improve your caching rates. The charts visualize a number of metrics for a given rate limit (for example, for each model):

* The **Rate Limit - Input Tokens** chart includes:

  * Hourly maximum uncached input tokens per minute
  * Your current input tokens per minute rate limit
  * The cache rate for your input tokens (that is, the percentage of input tokens read from the cache)

* The **Rate Limit - Output Tokens** chart includes:

  * Hourly maximum output tokens per minute
  * Your current output tokens per minute rate limit

## Requesting higher limits

To request higher rate limits or a higher monthly spend cap, use **Request tier increase** on the [Rate limits](https://platform.claude.com/spending/rate-limits) page in the Claude Console. Anthropic support can also raise limits; for urgent needs, contact [Anthropic support](https://support.claude.com).

<Note>
  **[Claude Platform on AWS](https://platform.claude.com/docs/en/build-with-claude/claude-platform-on-aws):** On the **Rate limits** page, the button for rate limits and the spend cap is **Request higher limits**. To use it, you need the [Admin role](https://platform.claude.com/docs/en/build-with-claude/claude-platform-on-aws#signing-in) in the Claude Console and the `ListAccountRateLimitIncreaseRequests` and `CreateAccountRateLimitIncreaseRequest` IAM actions. For what to include, who can’t use the button, and other ways to ask, see [Rate limits and quotas on Claude Platform on AWS](https://platform.claude.com/docs/en/build-with-claude/claude-platform-on-aws#rate-limits-and-quotas).
</Note>

To request higher limits on Claude Models on Google Cloud (Anthropic managed), see [Rate limits on Claude Models on Google Cloud (Anthropic managed)](https://platform.claude.com/docs/en/build-with-claude/claude-models-on-google-cloud/anthropic-managed#rate-limits).

## Setting lower limits for workspaces

To protect workspaces in your organization from overuse, you can set spend and rate limits for each [workspace](https://platform.claude.com/docs/en/manage-claude/workspaces).

Say your organization’s limit for a model is 2,000,000 input tokens per minute, and you limit one workspace to 1,500,000. That leaves 500,000 of your organization’s limit for the other workspaces, plus whatever that workspace doesn’t use:

| Limited workspace uses | Left for other workspaces |
| ----- | ----- |
| 1,500,000 (its limit) | 500,000 |
| 1,000,000 | 1,000,000 |
| 0 | 2,000,000 |

Workspace limits can’t raise your organization’s limits. For the rules and steps, see [Setting workspace limits](https://platform.claude.com/docs/en/manage-claude/workspaces#setting-workspace-limits). Spend limits are not available for the default workspace on Claude Models on Google Cloud (Anthropic managed) or Claude Platform on AWS. Per-workspace rate limit configuration is not available on Claude Platform on AWS.

To read your current organization and workspace rate limits or set workspace rate limits programmatically, use the [Rate Limits API](https://platform.claude.com/docs/en/manage-claude/rate-limits-api).

## Response headers

The API response includes headers that show you the rate limit enforced, current usage, and when the limit resets.

The following headers are returned:

| Header | Description |
| ----- | ----- |
| `retry-after` | The number of seconds to wait until you can retry the request. Earlier retries might fail. Not every 429 carries it; the spend-cap 429 never does (see [Reaching your spend cap](https://platform.claude.com/docs/en/api/rate-limits#reaching-your-spend-cap)). |
| `anthropic-ratelimit-requests-limit` | The maximum number of requests allowed within any rate limit period. |
| `anthropic-ratelimit-requests-remaining` | The number of requests remaining before being rate limited. |
| `anthropic-ratelimit-requests-reset` | The time when the request rate limit is fully replenished, provided in RFC 3339 format. |
| `anthropic-ratelimit-tokens-limit` | The maximum number of tokens allowed within any rate limit period. |
| `anthropic-ratelimit-tokens-remaining` | The number of tokens remaining (rounded to the nearest thousand) before being rate limited. |
| `anthropic-ratelimit-tokens-reset` | The time when the token rate limit is fully replenished, provided in RFC 3339 format. |
| `anthropic-ratelimit-input-tokens-limit` | The maximum number of input tokens allowed within any rate limit period. |
| `anthropic-ratelimit-input-tokens-remaining` | The number of input tokens remaining (rounded to the nearest thousand) before being rate limited. |
| `anthropic-ratelimit-input-tokens-reset` | The time when the input token rate limit is fully replenished, provided in RFC 3339 format. |
| `anthropic-ratelimit-output-tokens-limit` | The maximum number of output tokens allowed within any rate limit period. |
| `anthropic-ratelimit-output-tokens-remaining` | The number of output tokens remaining (rounded to the nearest thousand) before being rate limited. |
| `anthropic-ratelimit-output-tokens-reset` | The time when the output token rate limit is fully replenished, provided in RFC 3339 format. |
| `anthropic-priority-input-tokens-limit` | The maximum number of Priority Tier input tokens allowed within any rate limit period. (Priority Tier only) |
| `anthropic-priority-input-tokens-remaining` | The number of Priority Tier input tokens remaining (rounded to the nearest thousand) before being rate limited. (Priority Tier only) |
| `anthropic-priority-input-tokens-reset` | The time when the Priority Tier input token rate limit is fully replenished, provided in RFC 3339 format. (Priority Tier only) |
| `anthropic-priority-output-tokens-limit` | The maximum number of Priority Tier output tokens allowed within any rate limit period. (Priority Tier only) |
| `anthropic-priority-output-tokens-remaining` | The number of Priority Tier output tokens remaining (rounded to the nearest thousand) before being rate limited. (Priority Tier only) |
| `anthropic-priority-output-tokens-reset` | The time when the Priority Tier output token rate limit is fully replenished, provided in RFC 3339 format. (Priority Tier only) |

The `anthropic-ratelimit-tokens-*` headers display the values for the most restrictive limit currently in effect. For instance, if you have exceeded the workspace per-minute token limit, the headers contain the workspace per-minute token rate limit values. If workspace limits do not apply, the headers return the total tokens remaining, where total is the sum of input and output tokens. To see which workspace a request counted against, read the `anthropic-workspace-id` [response header](https://platform.claude.com/docs/en/api/overview#response-headers), which carries the ID of the workspace that your API key or access token resolved to.