---
title: Service tiers
url: https://platform.claude.com/docs/en/api/service-tiers
description: Different tiers of service allow you to balance availability, performance, and predictable costs based on your application's needs.
featureMetadata:
  status: stable
  supportedModels:
    - claude-fable-5
    - claude-haiku-4-5-20251001
    - claude-opus-4-8
    - claude-opus-4-7
    - claude-opus-4-6
    - claude-sonnet-4-6
    - claude-opus-4-5-20251101
  supportedPlatforms:
    Claude API: stable
---

<Warning>
  Service tiers are legacy.
</Warning>

<Warning>
  Priority Tier capacity commitments are no longer available for purchase. Organizations with an existing commitment can continue to use Priority Tier through their contract end date, and this page remains available as a reference for them. If you need guaranteed capacity, [contact sales](https://claude.com/contact-sales).
</Warning>

Anthropic offers three service tiers:

* **Priority Tier:** Available only to organizations with an existing capacity commitment
* **Standard:** Default tier for both piloting and scaling everyday use cases
* **Batch:** Best for asynchronous workflows that can wait or benefit from being outside your normal capacity

## Standard tier

The standard tier is the default service tier for all API requests. The API prioritizes these requests alongside all other requests with best-effort availability.

## Priority Tier

The API prioritizes requests in this tier over all other requests. This prioritization helps minimize [“server overloaded” errors](https://platform.claude.com/docs/en/api/errors#http-errors), even during peak times.

For more information, see [Existing Priority Tier commitments](https://platform.claude.com/docs/en/api/service-tiers#existing-priority-tier-commitments).

## How requests get assigned tiers

When handling a request, Anthropic decides to assign a request to Priority Tier in the following scenarios:

* Your organization has sufficient Priority Tier capacity **input** tokens per minute
* Your organization has sufficient Priority Tier capacity **output** tokens per minute

Anthropic counts usage against Priority Tier capacity as follows:

**Input tokens**

* Cache reads as 0.1 tokens per token read from the cache
* Cache writes as 1.25 tokens per token written to the cache with a 5-minute TTL
* Cache writes as 2.00 tokens per token written to the cache with a 1-hour TTL
* For [US-only inference](https://platform.claude.com/docs/en/manage-claude/data-residency) (`inference_geo: "us"`) requests on Claude 4.6 and later models, input tokens are 1.1 tokens per token
* All other input tokens are 1 token per token

**Output tokens**

* For [US-only inference](https://platform.claude.com/docs/en/manage-claude/data-residency) (`inference_geo: "us"`) requests on Claude 4.6 and later models, output tokens are 1.1 tokens per token
* All other output tokens are 1 token per token

Otherwise, requests proceed at standard tier.

<Note>
  These burndown rates reflect the relative pricing of each token type. For example, US-only inference is priced at 1.1x on Claude 4.6 and later models, so each token consumed with `inference_geo: "us"` draws down 1.1 tokens from your Priority Tier capacity.
</Note>

<Note>
  Requests assigned Priority Tier pull from both the Priority Tier capacity and the regular rate limits. If servicing the request would exceed the rate limits, the request is declined.
</Note>

## Using service tiers

You can control which service tiers can be used for a request by setting the `service_tier` parameter:

<CodeGroup>
  ```bash cURL
  curl https://api.anthropic.com/v1/messages \
    -H "x-api-key: $ANTHROPIC_API_KEY" \
    -H "anthropic-version: 2026-10-21" \
    -H "content-type: application/json" \
    -d '{
      "model": "claude-opus-4-8",
      "max_tokens": 1024,
      "messages": [{"role": "user", "content": "Hello, Claude!"}],
      "service_tier": "auto"
    }'
  ```

  ```bash CLI
  ant messages create <<'YAML'
  model: claude-opus-4-8
  max_tokens: 1024
  messages:
    - role: user
      content: Hello, Claude!
  service_tier: auto  # Automatically use Priority Tier when available, fall back to standard
  YAML
  ```

  ```python Python
  client = anthropic.Anthropic()

  message = client.messages.create(
      model="claude-opus-4-8",
      max_tokens=1024,
      messages=[{"role": "user", "content": "Hello, Claude!"}],
      service_tier="auto",  # Automatically use Priority Tier when available, fall back to standard
  )
  print(message.usage.service_tier)
  ```

  ```typescript TypeScript
  const client = new Anthropic();

  const message = await client.messages.create({
    model: "claude-opus-4-8",
    max_tokens: 1024,
    messages: [{ role: "user", content: "Hello, Claude!" }],
    service_tier: "auto" // Automatically use Priority Tier when available, fall back to standard
  });
  console.log(message.usage.service_tier);
  ```

  ```csharp C#
  AnthropicClient client = new();

  var message = await client.Messages.Create(new MessageCreateParams
  {
      Model = Model.ClaudeOpus4_8,
      MaxTokens = 1024,
      Messages = [new UserMessageParam { Content = "Hello, Claude!" }],
      ServiceTier = ServiceTier.Auto, // Automatically use Priority Tier when available, fall back to standard
  });
  Console.WriteLine(message.Usage.ServiceTier);
  ```

  ```go Go
  client := anthropic.NewClient()

  message, err := client.Messages.New(context.TODO(), anthropic.MessageNewParams{
  	Model:     anthropic.ModelClaudeOpus4_8,
  	MaxTokens: 1024,
  	Messages: []anthropic.MessageParam{
  		anthropic.NewUserMessage(anthropic.NewTextBlock("Hello, Claude!")),
  	},
  	// Automatically use Priority Tier when available, fall back to standard
  	ServiceTier: anthropic.MessageNewParamsServiceTierAuto,
  })
  if err != nil {
  	log.Fatal(err)
  }
  fmt.Println(message.Usage.ServiceTier)
  ```

  ```java Java
  AnthropicClient client = AnthropicOkHttpClient.fromEnv();

  MessageCreateParams params = MessageCreateParams.builder()
      .model(Model.CLAUDE_OPUS_4_8)
      .maxTokens(1024L)
      .addUserMessage("Hello, Claude!")
      // Automatically use Priority Tier when available, fall back to standard
      .serviceTier(MessageCreateParams.ServiceTier.AUTO)
      .build();

  Message message = client.messages().create(params);
  IO.println(message.usage().serviceTier().orElseThrow());
  ```

  ```php PHP
  $client = new Client();

  $message = $client->messages->create(
      model: Model::CLAUDE_OPUS_4_8,
      maxTokens: 1024,
      messages: [['role' => 'user', 'content' => 'Hello, Claude!']],
      serviceTier: 'auto', // Automatically use Priority Tier when available, fall back to standard
  );
  echo $message->usage->serviceTier;
  ```

  ```ruby Ruby
  client = Anthropic::Client.new

  message = client.messages.create(
    model: Anthropic::Model::CLAUDE_OPUS_4_8,
    max_tokens: 1024,
    messages: [{ role: "user", content: "Hello, Claude!" }],
    service_tier: :auto # Automatically use Priority Tier when available, fall back to standard
  )
  puts(message.usage.service_tier)
  ```

  ```rust Rust
  let client = Client::from_env()?;

  let question = MessageParam::user("Hello, Claude!");
  let params = MessageCreateParams::builder()
      .model(Model::ClaudeOpus4_8)
      .max_tokens(1024)
      .messages([question])
      // Automatically use Priority Tier when available, fall back to standard
      .service_tier(MessageCreateServiceTier::Auto)
      .build();
  let message = client.messages().create(params).await?;
  if let Some(service_tier) = message.usage.service_tier {
      println!("{service_tier}");
  }
  ```
</CodeGroup>

The `service_tier` parameter accepts the following values:

* `"auto"` (default) - Uses the Priority Tier capacity if available, falling back to your other capacity if not
* `"standard_only"` - Uses only standard tier capacity, useful if you don’t want to use your Priority Tier capacity

The response `usage` object also includes the service tier assigned to the request:

```json
{
  "usage": {
    "input_tokens": 410,
    "cache_creation_input_tokens": 0,
    "cache_read_input_tokens": 0,
    "output_tokens": 585,
    "service_tier": "priority"
  }
}
```

This allows you to determine which service tier was assigned to the request.

When requesting `service_tier="auto"` with a model with a Priority Tier commitment, these response headers provide insights:

```text wrap
anthropic-priority-input-tokens-limit: 10000
anthropic-priority-input-tokens-remaining: 9618
anthropic-priority-input-tokens-reset: 2025-01-12T23:11:59Z
anthropic-priority-output-tokens-limit: 10000
anthropic-priority-output-tokens-remaining: 6000
anthropic-priority-output-tokens-reset: 2025-01-12T23:12:21Z
```

You can use the presence of these headers to detect if your request was eligible for Priority Tier, even if it was over the limit.

## Existing Priority Tier commitments

A Priority Tier commitment consists of:

* A number of input tokens per minute
* A number of output tokens per minute
* A commitment duration (1, 3, 6, or 12 months)
* A specific model version

Priority Tier targets 99.5 percent uptime with prioritized computational resources. Requests beyond your committed capacity automatically fall back to standard tier.

### Supported models

For the models that support Priority Tier, see [Availability](https://platform.claude.com/docs/en/api/service-tiers#feature-availability).

## Availability

Service tiers are available on select models.

### API support

* **[Messages API](https://platform.claude.com/docs/en/build-with-claude/working-with-messages)**: Needs a Priority Tier commitment, which is no longer sold. With one, requests use Priority Tier by default; set `service_tier` to `"standard_only"` to use only standard capacity.
* **[Managed Agents](https://platform.claude.com/docs/en/managed-agents/overview)**: Not available.

#### Claude API

| API | Status | Models |
| ----- | ----- | ----- |
| [Messages API](https://platform.claude.com/docs/en/build-with-claude/working-with-messages) | Available | [Claude Fable 5](https://platform.claude.com/docs/en/models/fable-5/overview), [Claude Opus 4.8](https://platform.claude.com/docs/en/models/opus-4-8/overview), [Claude Opus 4.7](https://platform.claude.com/docs/en/models/opus-4-7/overview), [Claude Opus 4.6](https://platform.claude.com/docs/en/models/opus-4-6/overview), [Claude Opus 4.5](https://platform.claude.com/docs/en/models/opus-4-5/overview), [Claude Sonnet 4.6](https://platform.claude.com/docs/en/models/sonnet-4-6/overview), [Claude Haiku 4.5](https://platform.claude.com/docs/en/models/haiku-4-5/overview) |