---
title: Beta
url: https://platform.claude.com/docs/en/api/beta
---

# Beta

## Domain types

### Anthropic Beta

- `AnthropicBeta = string or "computer-use-2024-10-22" or "computer-use-2025-01-24" or "output-128k-2025-02-19" or 54 more`

  Beta names you can send in the `anthropic-beta` header.

  See [Beta headers](https://platform.claude.com/docs/en/api/beta-headers?sdk=http) for how to send them and where to find the name a feature needs.

  - `string`

  - `"computer-use-2024-10-22"`

  - `"computer-use-2025-01-24"`

  - `"output-128k-2025-02-19"`

  - `"mcp-client-2025-04-04"`

  - `"mcp-client-2025-11-20"`

  - `"dev-full-thinking-2025-05-14"`

  - `"interleaved-thinking-2025-05-14"`

  - `"code-execution-2025-05-22"`

  - `"context-1m-2025-08-07"`

  - `"context-management-2025-06-27"`

  - `"model-context-window-exceeded-2025-08-26"`

  - `"fast-mode-2026-02-01"`

  - `"output-300k-2026-03-24"`

  - `"user-profiles-2026-03-24"`

  - `"user-profiles-2026-08-18"`

  - `"user-profiles-2026-09-04"`

  - `"advisor-tool-2026-03-01"`

  - `"managed-agents-2026-04-01"`

  - `"dreaming-2026-04-21"`

  - `"thinking-token-count-2026-05-13"`

  - `"server-side-fallback-2026-06-01"`

  - `"server-side-fallback-2026-07-01"`

  - `"fallback-credit-2026-06-01"`

  - `"fallback-credit-2026-07-01"`

  - `"agent-memory-2026-07-22"`

  - `"mid-conversation-tool-changes-2026-07-01"`

  - `"compact-2026-01-12"`

  - `"computer-use-2025-11-24"`

  - `"mcp-tunnels-2026-06-22"`

  - `"structured-outputs-2025-11-13"`

  - `"task-budgets-2026-03-13"`

  - `"thinking-display-updates-2026-08-18"`

  - `"mid-conversation-output-config-2026-07-01"`

  - `"thinking-binding-controls-2026-08-01"`

  - `"mid-conversation-system-clear-at-2026-08-21"`

  - `"compact-2026-09-04"`

  - `"inline-tools-2026-09-15"`

  - `"mcp-client-2026-09-15"`

  - `"ce-plugins-2026-09-01"`

  - `"spend-limit-reads-2026-09-26"`

  - `"telemetry-destinations-2026-08-11"`

  - `"webhooks-2026-10-07"`

  - `"admin-user-sign-out-2026-10-08"`

  - `"message-threads-2026-08-12"`

  - `"analytics-usage-cost-2026-08-24"`

  - `"experimental-claude-tag-2026-10-21"`

  - `"admin-ip-allowlist-2026-10-22"`

  - `"ce-claude-code-managed-settings-2026-10-06"`

  - `"ce-connectors-2026-09-16"`

  - `"ce-project-tags-2026-10-09"`

  - `"efs-2026-10-01"`

  - `"google-managed-data-controls-2026-09-01"`

  - `"mcp-client-2026-11-21"`

  - `"platform-efs-attestation-2026-11-05"`

  - `"resumption-2026-10-08"`

  - `"thinking-display-titles-2026-12-01"`

  - `"user-profiles-billing-2026-10-01"`

### Beta API Error Object

- `BetaAPIErrorObject object`

  - `type: "api_error"`

    The broad category of the error.

    default: api_error

  - `message: string`

    A human-readable explanation of the error. Its wording can change, so don't match on it.

    default: Internal server error

### Beta Authentication Error Object

- `BetaAuthenticationErrorObject object`

  - `type: "authentication_error"`

    The broad category of the error.

    default: authentication_error

  - `message: string`

    A human-readable explanation of the error. Its wording can change, so don't match on it.

    default: Authentication error

### Beta Billing Error Object

- `BetaBillingErrorObject object`

  - `type: "billing_error"`

    The broad category of the error.

    default: billing_error

  - `message: string`

    A human-readable explanation of the error. Its wording can change, so don't match on it.

    default: Billing error

### Beta CMEK Not Ruled Out Error Details

- `BetaCMEKNotRuledOutErrorDetails object`

  - `error_code: "cmek_not_ruled_out"`

### Beta CMEK Operation Unsupported Error Details

- `BetaCMEKOperationUnsupportedErrorDetails object`

  - `error_code: "cmek_operation_unsupported"`

### Beta Credential Already Exists Error Details

- `BetaCredentialAlreadyExistsErrorDetails object`

  - `credential_id: string`

    That credential's identifier, starting with `apc_`.

  - `error_code: "credential_already_exists"`

### Beta Credential Auth Required Error Details

- `BetaCredentialAuthRequiredErrorDetails object`

  - `error_code: "credential_auth_required"`

### Beta Credential Host In Use Error Details

- `BetaCredentialHostInUseErrorDetails object`

  - `credential_id: string`

    That credential's identifier, starting with `apc_`.

  - `error_code: "credential_host_in_use"`

### Beta Credential Host Not Allowed Error Details

- `BetaCredentialHostNotAllowedErrorDetails object`

  - `error_code: "credential_host_not_allowed"`

### Beta Credential Host Restricted Error Details

- `BetaCredentialHostRestrictedErrorDetails object`

  - `error_code: "credential_host_restricted"`

### Beta Credential Limit Exceeded Error Details

- `BetaCredentialLimitExceededErrorDetails object`

  - `error_code: "credential_limit_exceeded"`

### Beta Credential Read Only Error Details

- `BetaCredentialReadOnlyErrorDetails object`

  - `error_code: "credential_read_only"`

### Beta Currency

- `BetaCurrency = "USD"`

### Beta Error Object

- `BetaErrorObject = BetaInvalidRequestErrorObject or BetaAuthenticationErrorObject or BetaBillingErrorObject or 6 more`

  - `BetaInvalidRequestErrorObject object`

    - `type: "invalid_request_error"`

      The broad category of the error.

      default: invalid_request_error

    - `message: string`

      A human-readable explanation of the error. Its wording can change, so don't match on it.

      default: Invalid request

  - `BetaAuthenticationErrorObject object`

    - `type: "authentication_error"`

      The broad category of the error.

      default: authentication_error

    - `message: string`

      A human-readable explanation of the error. Its wording can change, so don't match on it.

      default: Authentication error

  - `BetaBillingErrorObject object`

    - `type: "billing_error"`

      The broad category of the error.

      default: billing_error

    - `message: string`

      A human-readable explanation of the error. Its wording can change, so don't match on it.

      default: Billing error

  - `BetaPermissionErrorObject object`

    - `type: "permission_error"`

      The broad category of the error.

      default: permission_error

    - `message: string`

      A human-readable explanation of the error. Its wording can change, so don't match on it.

      default: Permission denied

  - `BetaNotFoundErrorObject object`

    - `type: "not_found_error"`

      The broad category of the error.

      default: not_found_error

    - `message: string`

      A human-readable explanation of the error. Its wording can change, so don't match on it.

      default: Not found

  - `BetaRateLimitErrorObject object`

    - `type: "rate_limit_error"`

      The broad category of the error.

      default: rate_limit_error

    - `message: string`

      A human-readable explanation of the error. Its wording can change, so don't match on it.

      default: Rate limited

  - `BetaGatewayTimeoutErrorObject object`

    - `type: "timeout_error"`

      The broad category of the error.

      default: timeout_error

    - `message: string`

      A human-readable explanation of the error. Its wording can change, so don't match on it.

      default: Request timeout

  - `BetaAPIErrorObject object`

    - `type: "api_error"`

      The broad category of the error.

      default: api_error

    - `message: string`

      A human-readable explanation of the error. Its wording can change, so don't match on it.

      default: Internal server error

  - `BetaOverloadedErrorObject object`

    - `type: "overloaded_error"`

      The broad category of the error.

      default: overloaded_error

    - `message: string`

      A human-readable explanation of the error. Its wording can change, so don't match on it.

      default: Overloaded

### Beta Error Response

- `BetaErrorResponse object`

  - `type: "error"`

    default: error

  - `error: BetaErrorObject`

    - `BetaInvalidRequestErrorObject object`

      - `type: "invalid_request_error"`

        The broad category of the error.

        default: invalid_request_error

      - `message: string`

        A human-readable explanation of the error. Its wording can change, so don't match on it.

        default: Invalid request

    - `BetaAuthenticationErrorObject object`

      - `type: "authentication_error"`

        The broad category of the error.

        default: authentication_error

      - `message: string`

        A human-readable explanation of the error. Its wording can change, so don't match on it.

        default: Authentication error

    - `BetaBillingErrorObject object`

      - `type: "billing_error"`

        The broad category of the error.

        default: billing_error

      - `message: string`

        A human-readable explanation of the error. Its wording can change, so don't match on it.

        default: Billing error

    - `BetaPermissionErrorObject object`

      - `type: "permission_error"`

        The broad category of the error.

        default: permission_error

      - `message: string`

        A human-readable explanation of the error. Its wording can change, so don't match on it.

        default: Permission denied

    - `BetaNotFoundErrorObject object`

      - `type: "not_found_error"`

        The broad category of the error.

        default: not_found_error

      - `message: string`

        A human-readable explanation of the error. Its wording can change, so don't match on it.

        default: Not found

    - `BetaRateLimitErrorObject object`

      - `type: "rate_limit_error"`

        The broad category of the error.

        default: rate_limit_error

      - `message: string`

        A human-readable explanation of the error. Its wording can change, so don't match on it.

        default: Rate limited

    - `BetaGatewayTimeoutErrorObject object`

      - `type: "timeout_error"`

        The broad category of the error.

        default: timeout_error

      - `message: string`

        A human-readable explanation of the error. Its wording can change, so don't match on it.

        default: Request timeout

    - `BetaAPIErrorObject object`

      - `type: "api_error"`

        The broad category of the error.

        default: api_error

      - `message: string`

        A human-readable explanation of the error. Its wording can change, so don't match on it.

        default: Internal server error

    - `BetaOverloadedErrorObject object`

      - `type: "overloaded_error"`

        The broad category of the error.

        default: overloaded_error

      - `message: string`

        A human-readable explanation of the error. Its wording can change, so don't match on it.

        default: Overloaded

  - `request_id: string or null`

### Beta External Key Not Found Error Details

- `BetaExternalKeyNotFoundErrorDetails object`

  - `error_code: "external_key_not_found"`

### Beta External Key Provider Mismatch Error Details

- `BetaExternalKeyProviderMismatchErrorDetails object`

  - `error_code: "external_key_provider_mismatch"`

### Beta Gateway Timeout Error Object

- `BetaGatewayTimeoutErrorObject object`

  - `type: "timeout_error"`

    The broad category of the error.

    default: timeout_error

  - `message: string`

    A human-readable explanation of the error. Its wording can change, so don't match on it.

    default: Request timeout

### Beta GCP Project Controlled By Another Organization Error Details

- `BetaGCPProjectControlledByAnotherOrganizationErrorDetails object`

  - `error_code: "gcp_project_controlled_by_another_organization"`

### Beta GCP Project Not Verified Error Details

- `BetaGCPProjectNotVerifiedErrorDetails object`

  - `error_code: "gcp_project_not_verified"`

### Beta Invalid Request Error Object

- `BetaInvalidRequestErrorObject object`

  - `type: "invalid_request_error"`

    The broad category of the error.

    default: invalid_request_error

  - `message: string`

    A human-readable explanation of the error. Its wording can change, so don't match on it.

    default: Invalid request

### Beta IP Not In Allowed Range Error Details

- `BetaIPNotInAllowedRangeErrorDetails object`

  - `error_code: "ip_not_in_allowed_range"`

### Beta MCP Server Name Invalid Error Details

- `BetaMCPServerNameInvalidErrorDetails object`

  - `error_code: "mcp_server_name_invalid"`

### Beta Monetary Amount

- `BetaMonetaryAmount object`

  A monetary amount in a specific currency.

  - `amount: string`

    Amount in minor units of the currency, as an integer decimal string with no leading zeros: "2500" is $25.00 and "50" is fifty cents. A string rather than a number so no float rounding is ever applied.

    maxLength: 19, pattern: ^(0|[1-9]\d*)$

  - `currency: BetaCurrency`

    Uppercase ISO-4217 currency code. `USD` is the only currency currently supported; the accepted set is closed and grows only when a new currency is priced.

### Beta Not Found Error Object

- `BetaNotFoundErrorObject object`

  - `type: "not_found_error"`

    The broad category of the error.

    default: not_found_error

  - `message: string`

    A human-readable explanation of the error. Its wording can change, so don't match on it.

    default: Not found

### Beta Organization MCP Servers Disabled Error Details

- `BetaOrganizationMCPServersDisabledErrorDetails object`

  - `error_code: "organization_mcp_servers_disabled"`

### Beta Organization Not Enrolled In Beta Error Details

- `BetaOrganizationNotEnrolledInBetaErrorDetails object`

  - `error_code: "organization_not_enrolled_in_beta"`

### Beta Overloaded Error Object

- `BetaOverloadedErrorObject object`

  - `type: "overloaded_error"`

    The broad category of the error.

    default: overloaded_error

  - `message: string`

    A human-readable explanation of the error. Its wording can change, so don't match on it.

    default: Overloaded

### Beta Permission Error Object

- `BetaPermissionErrorObject object`

  - `type: "permission_error"`

    The broad category of the error.

    default: permission_error

  - `message: string`

    A human-readable explanation of the error. Its wording can change, so don't match on it.

    default: Permission denied

### Beta Rate Limit Error Object

- `BetaRateLimitErrorObject object`

  - `type: "rate_limit_error"`

    The broad category of the error.

    default: rate_limit_error

  - `message: string`

    A human-readable explanation of the error. Its wording can change, so don't match on it.

    default: Rate limited

### Beta Region Not Supported Error Details

- `BetaRegionNotSupportedErrorDetails object`

  - `error_code: "region_not_supported"`

### Beta Remote Sessions Not Enabled Error Details

- `BetaRemoteSessionsNotEnabledErrorDetails object`

  - `error_code: "remote_sessions_not_enabled"`

### Beta Request Body Timeout Error Details

- `BetaRequestBodyTimeoutErrorDetails object`

  - `error_code: "request_body_timeout"`

### Beta Storage In Use Error Details

- `BetaStorageInUseErrorDetails object`

  - `error_code: "storage_in_use"`

## Errors

### cmek_not_ruled_out

HTTP status 400

- `error_code: "cmek_not_ruled_out"`

  The request is not supported for an organization that may use customer-managed encryption keys.

  - `details: BetaCMEKNotRuledOutErrorDetails`

    - `error_code: "cmek_not_ruled_out"`

### cmek_operation_unsupported

HTTP status 400

- `error_code: "cmek_operation_unsupported"`

  The request is not supported for an organization that uses customer-managed encryption keys.

  - `details: BetaCMEKOperationUnsupportedErrorDetails`

    - `error_code: "cmek_operation_unsupported"`

### credential_auth_required

HTTP status 400

- `error_code: "credential_auth_required"`

  The update lets the credential match a request that it did not match before, or changes a setting in `auth`, and leaves the secret out.

  - `details: BetaCredentialAuthRequiredErrorDetails`

    - `error_code: "credential_auth_required"`

### credential_host_not_allowed

HTTP status 400

- `error_code: "credential_host_not_allowed"`

  The request includes a host that no credential may reach.

  - `details: BetaCredentialHostNotAllowedErrorDetails`

    - `error_code: "credential_host_not_allowed"`

### credential_host_restricted

HTTP status 400

- `error_code: "credential_host_restricted"`

  The organization has a network rule that blocks requests to a host in the request or requires approval for them.

  - `details: BetaCredentialHostRestrictedErrorDetails`

    - `error_code: "credential_host_restricted"`

### credential_limit_exceeded

HTTP status 400

- `error_code: "credential_limit_exceeded"`

  The Bundle holds as many credentials as it can. Only a create returns this.

  - `details: BetaCredentialLimitExceededErrorDetails`

    - `error_code: "credential_limit_exceeded"`

### credential_read_only

HTTP status 400

- `error_code: "credential_read_only"`

  The credential is read-only: it is changed in claude.ai.

  - `details: BetaCredentialReadOnlyErrorDetails`

    - `error_code: "credential_read_only"`

### external_key_not_found

HTTP status 400

- `error_code: "external_key_not_found"`

  The organization has no active External Key with this ID. The message names the field.

  - `details: BetaExternalKeyNotFoundErrorDetails`

    - `error_code: "external_key_not_found"`

### external_key_provider_mismatch

HTTP status 400

- `error_code: "external_key_provider_mismatch"`

  The External Key is held by a key management service that this endpoint does not take. The message names the field and the service it takes.

  - `details: BetaExternalKeyProviderMismatchErrorDetails`

    - `error_code: "external_key_provider_mismatch"`

### gcp_project_not_verified

HTTP status 400

- `error_code: "gcp_project_not_verified"`

  The organization has not proved that it owns the Google Cloud project that holds the key or bucket. The message names the field.

  - `details: BetaGCPProjectNotVerifiedErrorDetails`

    - `error_code: "gcp_project_not_verified"`

### mcp_server_name_invalid

HTTP status 400

- `error_code: "mcp_server_name_invalid"`

  The model does not accept the name of an MCP server that the request names, in `mcp_servers` or in an `mcp_tool_use` block. Rename the server everywhere the request names it, then retry.

  - `details: BetaMCPServerNameInvalidErrorDetails`

    - `error_code: "mcp_server_name_invalid"`

### organization_not_enrolled_in_beta

HTTP status 400

- `error_code: "organization_not_enrolled_in_beta"`

  The beta that the endpoint requires is not enabled for the organization. The message names the beta value.

  - `details: BetaOrganizationNotEnrolledInBetaErrorDetails`

    - `error_code: "organization_not_enrolled_in_beta"`

### region_not_supported

HTTP status 400

- `error_code: "region_not_supported"`

  The request names a region code that the control does not take from this organization. The message names the field.

  - `details: BetaRegionNotSupportedErrorDetails`

    - `error_code: "region_not_supported"`

### request_body_timeout

HTTP status 400

- `error_code: "request_body_timeout"`

  The request body did not finish arriving in time, so nothing was done. Send a smaller body, or send it over a faster connection.

  - `details: BetaRequestBodyTimeoutErrorDetails`

    - `error_code: "request_body_timeout"`

### ip_not_in_allowed_range

HTTP status 403

- `error_code: "ip_not_in_allowed_range"`

  The organization's IP allowlist is enforced, and the request came from an address outside it or from an unknown address.

  - `details: BetaIPNotInAllowedRangeErrorDetails`

    - `error_code: "ip_not_in_allowed_range"`

### organization_mcp_servers_disabled

HTTP status 403

- `error_code: "organization_mcp_servers_disabled"`

  An admin of the organization has turned off MCP servers in the Console, so the request cannot use `mcp_servers`.

  - `details: BetaOrganizationMCPServersDisabledErrorDetails`

    - `error_code: "organization_mcp_servers_disabled"`

### remote_sessions_not_enabled

HTTP status 403

- `error_code: "remote_sessions_not_enabled"`

  Remote sessions are not enabled for the organization.

  - `details: BetaRemoteSessionsNotEnabledErrorDetails`

    - `error_code: "remote_sessions_not_enabled"`

### credential_already_exists

HTTP status 409

- `error_code: "credential_already_exists"`

  Another credential of the Bundle has the same `allowed_hosts` and `path_prefixes`.

  - `details: BetaCredentialAlreadyExistsErrorDetails`

    - `credential_id: string`

      That credential's identifier, starting with `apc_`.

    - `error_code: "credential_already_exists"`

### credential_host_in_use

HTTP status 409

- `error_code: "credential_host_in_use"`

  `allowed_hosts` covers a host that a read-only credential of the Bundle also covers.

  - `details: BetaCredentialHostInUseErrorDetails`

    - `credential_id: string`

      That credential's identifier, starting with `apc_`.

    - `error_code: "credential_host_in_use"`

### gcp_project_controlled_by_another_organization

HTTP status 409

- `error_code: "gcp_project_controlled_by_another_organization"`

  Another organization has data controls turned on for this Google Cloud project, or turned them off recently. The message says how long to wait.

  - `details: BetaGCPProjectControlledByAnotherOrganizationErrorDetails`

    - `error_code: "gcp_project_controlled_by_another_organization"`

### storage_in_use

HTTP status 409

- `error_code: "storage_in_use"`

  The bucket is already in use, or was in use recently. Name a different bucket.

  - `details: BetaStorageInUseErrorDetails`

    - `error_code: "storage_in_use"`

## Beta › Models

### List Models

**GET** `/v1/models`

List available models.

The Models API response can be used to determine which models are available for use in the API. More recently released models are listed first.

#### Query parameters

- `after_id: optional string`

  ID of the object to use as a cursor for pagination. When provided, returns the page of results immediately after this object.

- `before_id: optional string`

  ID of the object to use as a cursor for pagination. When provided, returns the page of results immediately before this object.

- `"lifecycle[]": optional array of "active" or "deprecated" or "retired"`

  Filter the list to models in any of the given lifecycle stages (`active`, `deprecated`, or `retired`). Up to 3 values. When omitted, the list contains the `active` and `deprecated` models; `retired` models appear only when `retired` is requested explicitly.

  maxItems: 3

  - `"active"`

  - `"deprecated"`

  - `"retired"`

- `limit: optional number`

  Number of items to return per page.

  Defaults to `20`. Ranges from `1` to `1000`.

  default: 20, minimum: 1, maximum: 1000

#### Headers

- `"anthropic-version": optional string`

  The version of the Claude API you want to use.

  Read more about versioning and our version history [here](https://platform.claude.com/docs/en/api/versioning?sdk=http).

- `"anthropic-beta": optional array of AnthropicBeta`

  Optional header to specify the beta version(s) you want to use.

  - `string`

  - `"computer-use-2024-10-22"`

  - `"computer-use-2025-01-24"`

  - `"output-128k-2025-02-19"`

  - `"mcp-client-2025-04-04"`

  - `"mcp-client-2025-11-20"`

  - `"dev-full-thinking-2025-05-14"`

  - `"interleaved-thinking-2025-05-14"`

  - `"code-execution-2025-05-22"`

  - `"context-1m-2025-08-07"`

  - `"context-management-2025-06-27"`

  - `"model-context-window-exceeded-2025-08-26"`

  - `"fast-mode-2026-02-01"`

  - `"output-300k-2026-03-24"`

  - `"user-profiles-2026-03-24"`

  - `"user-profiles-2026-08-18"`

  - `"user-profiles-2026-09-04"`

  - `"advisor-tool-2026-03-01"`

  - `"managed-agents-2026-04-01"`

  - `"dreaming-2026-04-21"`

  - `"thinking-token-count-2026-05-13"`

  - `"server-side-fallback-2026-06-01"`

  - `"server-side-fallback-2026-07-01"`

  - `"fallback-credit-2026-06-01"`

  - `"fallback-credit-2026-07-01"`

  - `"agent-memory-2026-07-22"`

  - `"mid-conversation-tool-changes-2026-07-01"`

  - `"compact-2026-01-12"`

  - `"computer-use-2025-11-24"`

  - `"mcp-tunnels-2026-06-22"`

  - `"structured-outputs-2025-11-13"`

  - `"task-budgets-2026-03-13"`

  - `"thinking-display-updates-2026-08-18"`

  - `"mid-conversation-output-config-2026-07-01"`

  - `"thinking-binding-controls-2026-08-01"`

  - `"mid-conversation-system-clear-at-2026-08-21"`

  - `"compact-2026-09-04"`

  - `"inline-tools-2026-09-15"`

  - `"mcp-client-2026-09-15"`

  - `"ce-plugins-2026-09-01"`

  - `"spend-limit-reads-2026-09-26"`

  - `"telemetry-destinations-2026-08-11"`

  - `"webhooks-2026-10-07"`

  - `"admin-user-sign-out-2026-10-08"`

  - `"message-threads-2026-08-12"`

  - `"analytics-usage-cost-2026-08-24"`

  - `"experimental-claude-tag-2026-10-21"`

  - `"admin-ip-allowlist-2026-10-22"`

  - `"ce-claude-code-managed-settings-2026-10-06"`

  - `"ce-connectors-2026-09-16"`

  - `"ce-project-tags-2026-10-09"`

  - `"efs-2026-10-01"`

  - `"google-managed-data-controls-2026-09-01"`

  - `"mcp-client-2026-11-21"`

  - `"platform-efs-attestation-2026-11-05"`

  - `"resumption-2026-10-08"`

  - `"thinking-display-titles-2026-12-01"`

  - `"user-profiles-billing-2026-10-01"`

- `"anthropic-workspace-id": optional string`

  Optional header to select the Workspace for this request. The value is a Workspace ID (for example, `wrkspc_011CZkZaBF1tNoB5wlCeusgy`).

  Only needed for credentials that can act on more than one Workspace. A credential that belongs to a specific Workspace may omit it; if sent, it must match that Workspace.

#### Returns

- `data: array of BetaModelInfo`

  - `type: "model"`

    Object type.

    For Models, this is always `"model"`.

    default: model

  - `id: string`

    Unique model identifier.

  - `allowed_fallback_models: array of string or null`

    Model IDs this model accepts as `fallbacks[i].model` on the Messages API. An empty list means the `fallbacks` parameter is not supported for this model as primary.

  - `capabilities: BetaModelCapabilities or null`

    Object mapping capability names to their support details. Keys are always present for all known capabilities.

    - `async_tools: BetaCapabilitySupport`

      Whether the model accepts async tools: the `wait_20261101` tool, a `tool_result` whose `status` is `running`, and later results for the same tool call. When `supported` is false, a request that uses any of them gets a 400 from this model.

      - `supported: boolean`

        Whether this capability is supported by the model.

    - `batch: BetaCapabilitySupport`

      Whether the model supports the Batch API.

    - `citations: BetaCapabilitySupport`

      Whether the model supports citation generation.

    - `code_execution: BetaCapabilitySupport`

      Whether code that the model runs in the code execution tool can call the request's other tools, as in programmatic tool calling and dynamic filtering for web search and web fetch. Support for the code execution tool itself is in `server_tools.code_execution`.

    - `compaction: BetaCompactionCapability or null`

      Server-side compaction support (the top-level `compaction` parameter) and the accepted `compaction.type` values.

      - `summarize: BetaCapabilitySupport`

        Whether the summarize compaction type is supported.

      - `supported: boolean`

        Whether this capability is supported by the model.

    - `context_management: BetaContextManagementCapability`

      Context management support and available strategies.

      - `clear_thinking_20251015: BetaCapabilitySupport or null`

        Whether the clear_thinking_20251015 strategy is supported.

      - `clear_tool_uses_20250919: BetaCapabilitySupport or null`

        Whether the clear_tool_uses_20250919 strategy is supported.

      - `compact_20260112: BetaCapabilitySupport or null`

        Whether the compact_20260112 strategy is supported.

      - `supported: boolean`

        Whether this capability is supported by the model.

    - `effort: BetaEffortCapability`

      Effort (reasoning_effort) support and available levels.

      - `high: BetaCapabilitySupport`

        Whether the model supports high effort level.

      - `low: BetaCapabilitySupport`

        Whether the model supports low effort level.

      - `max: BetaCapabilitySupport`

        Whether the model supports max effort level.

      - `medium: BetaCapabilitySupport`

        Whether the model supports medium effort level.

      - `supported: boolean`

        Whether this capability is supported by the model.

      - `xhigh: BetaCapabilitySupport or null`

        Whether the model supports xhigh effort level.

    - `image_input: BetaCapabilitySupport`

      Whether the model accepts image content blocks.

    - `pdf_input: BetaCapabilitySupport`

      Whether the model accepts PDF content blocks.

    - `server_tools: BetaServerToolsCapability`

      Whether this model supports the web search and code execution server tools. `supported` is true when the model supports at least one of the tools. A supported tool can still be rejected for your organization, for example when an admin has turned web search off.

      - `code_execution: BetaCapabilitySupport`

        Whether the model supports the code execution tool: true when the model supports at least one version of the tool, not necessarily every version.

      - `supported: boolean`

        Whether this capability is supported by the model.

      - `web_search: BetaCapabilitySupport`

        Whether the model supports the web search tool: true when the model supports at least one version of the tool, not necessarily every version.

    - `structured_outputs: BetaCapabilitySupport`

      Whether the model supports structured output / JSON mode / strict tool schemas.

    - `thinking: BetaThinkingCapability`

      Thinking capability and supported type configurations.

      - `supported: boolean`

        Whether this capability is supported by the model.

      - `types: BetaThinkingTypes`

        Supported thinking type configurations.

        - `adaptive: BetaCapabilitySupport`

          Whether the model accepts thinking with type 'adaptive' (the model decides whether and how much to think).

        - `between_tools: BetaCapabilitySupport`

          Whether the model accepts thinking with type 'between_tools' (thinking turned off, and any short progress updates the model writes between tool calls come back as thinking blocks). False exactly when a request that sends it gets a 400 from this model. A request that sends 'between_tools' can still be rejected for another reason, such as an effort level the model does not allow with thinking off.

        - `disabled: BetaCapabilitySupport`

          Whether the model accepts thinking with type 'disabled' (thinking turned off). False exactly when a request that sends it gets a 400 from this model. True on a model that does not support thinking. A request that sends 'disabled' can still be rejected for another reason, such as an effort level the model does not allow with thinking off.

        - `enabled: BetaCapabilitySupport`

          Whether the model accepts thinking with type 'enabled' (extended thinking with a caller-set `budget_tokens`).

  - `created_at: string`

    RFC 3339 datetime string representing the time at which the model was released. May be set to an epoch value if the release date is unknown.

    format: date-time

  - `deprecated_at: string or null`

    RFC 3339 datetime string representing the time of the model's most recent deprecation. Populated for `deprecated` and `retired` models; `null` while the model is `active`.

    format: date-time

  - `display_name: string`

    A human-readable name for the model.

  - `lifecycle: "active" or "deprecated" or "retired"`

    The model's current lifecycle stage.

    - `active`: The model is available for use, open to new adopters, and not scheduled for retirement.
    - `deprecated`: The model remains callable for organizations with existing access, but is headed for retirement and closed to new adopters.
    - `retired`: The model is no longer available for use; inference requests naming it fail. It remains in the catalogue as the historical record of its retirement.

    default: active

    - `"active"`

    - `"deprecated"`

    - `"retired"`

  - `line: BetaModelLine or null`

    The model line this model belongs to, such as `opus` for both Claude Opus 4.5 and Claude Opus 4.6. More lines may be added. `null` when the model belongs to no line; do not infer a line from the `id`.

    - `"haiku"`

    - `"sonnet"`

    - `"opus"`

    - `"fable"`

    - `"mythos"`

  - `max_input_tokens: number or null`

    Maximum input context window size in tokens for this model.

  - `max_tokens: number or null`

    Maximum value for the `max_tokens` parameter when using this model.

  - `retires_at: string or null`

    RFC 3339 datetime string representing the model's currently scheduled retirement date. The schedule can be revised until retirement occurs; `null` while the model is `active` or while no retirement is scheduled. A past date on a `deprecated` model means retirement is overdue, not that it has occurred: `lifecycle` is the retirement signal.

    format: date-time

- `first_id: string or null`

  First ID in the `data` list. Can be used as the `before_id` for the previous page.

- `has_more: boolean`

  Indicates if there are more results in the requested page direction.

- `last_id: string or null`

  Last ID in the `data` list. Can be used as the `after_id` for the next page.

#### Errors

Any method can also return the general [HTTP errors](https://platform.claude.com/docs/en/api/errors?sdk=http).

Each code below is the value of `error.details.error_code` in the response body.

- `claude_code_key_creator_not_member` (HTTP status 400)

  The API key belongs to the Claude Code workspace, and the user who created it is no longer a member of the organization or of that workspace.

- `organization_on_hold` (HTTP status 400)

  Anthropic has disabled the organization for trust and safety reasons. An organization disabled for any other reason, such as billing, does not get this code. `appeal_url`, when present, is where the organization can appeal.

#### Example

```bash
curl https://api.anthropic.com/v1/models \
    -H 'anthropic-version: 2026-10-21' \
    -H "Authorization: Bearer $ANTHROPIC_API_KEY"
```

##### Response (200)

```json
{
  "data": [
    {
      "id": "claude-opus-5-5",
      "allowed_fallback_models": [
        "string"
      ],
      "capabilities": {
        "async_tools": {
          "supported": true
        },
        "batch": {
          "supported": true
        },
        "citations": {
          "supported": true
        },
        "code_execution": {
          "supported": true
        },
        "compaction": {
          "summarize": {
            "supported": true
          },
          "supported": true
        },
        "context_management": {
          "clear_thinking_20251015": {
            "supported": true
          },
          "clear_tool_uses_20250919": {
            "supported": true
          },
          "compact_20260112": {
            "supported": true
          },
          "supported": true
        },
        "effort": {
          "high": {
            "supported": true
          },
          "low": {
            "supported": true
          },
          "max": {
            "supported": true
          },
          "medium": {
            "supported": true
          },
          "supported": true,
          "xhigh": {
            "supported": true
          }
        },
        "image_input": {
          "supported": true
        },
        "pdf_input": {
          "supported": true
        },
        "server_tools": {
          "code_execution": {
            "supported": true
          },
          "supported": true,
          "web_search": {
            "supported": true
          }
        },
        "structured_outputs": {
          "supported": true
        },
        "thinking": {
          "supported": true,
          "types": {
            "adaptive": {
              "supported": true
            },
            "between_tools": {
              "supported": true
            },
            "disabled": {
              "supported": true
            },
            "enabled": {
              "supported": true
            }
          }
        }
      },
      "created_at": "2026-09-21T00:00:00Z",
      "deprecated_at": "2019-12-27T18:11:19.117Z",
      "display_name": "Claude Opus 5.5",
      "lifecycle": "active",
      "line": "opus",
      "max_input_tokens": 0,
      "max_tokens": 0,
      "retires_at": "2019-12-27T18:11:19.117Z",
      "type": "model"
    }
  ],
  "first_id": "first_id",
  "has_more": true,
  "last_id": "last_id"
}
```

#### Example (Claude Platform on AWS)

```bash
curl https://aws-external-anthropic.$AWS_REGION.api.aws/v1/models \
    -H 'anthropic-version: 2026-10-21' \
    --aws-sigv4 "aws:amz:$AWS_REGION:aws-external-anthropic" \
    --user "$AWS_ACCESS_KEY_ID:$AWS_SECRET_ACCESS_KEY" \
    -H "x-amz-security-token: $AWS_SESSION_TOKEN" \
    -H "anthropic-workspace-id: $ANTHROPIC_AWS_WORKSPACE_ID"
```

#### Example (Google Cloud, Anthropic managed)

```bash
curl https://claude.googleapis.com/v1/projects/$ANTHROPIC_GOOGLE_CLOUD_PROJECT/locations/global/workspaces/$ANTHROPIC_GOOGLE_CLOUD_WORKSPACE_ID/invoke/v1/models \
    -H 'anthropic-version: 2026-10-21' \
    -H "Authorization: Bearer $(gcloud auth application-default print-access-token)"
```

### Get a Model

**GET** `/v1/models/{model_id}`

Get a specific model.

The Models API response can be used to determine information about a specific model or resolve a model alias to a model ID.

#### Path parameters

- `model_id: string`

  Model identifier or alias.

#### Headers

- `"anthropic-version": optional string`

  The version of the Claude API you want to use.

  Read more about versioning and our version history [here](https://platform.claude.com/docs/en/api/versioning?sdk=http).

- `"anthropic-beta": optional array of AnthropicBeta`

  Optional header to specify the beta version(s) you want to use.

  - `string`

  - `"computer-use-2024-10-22"`

  - `"computer-use-2025-01-24"`

  - `"output-128k-2025-02-19"`

  - `"mcp-client-2025-04-04"`

  - `"mcp-client-2025-11-20"`

  - `"dev-full-thinking-2025-05-14"`

  - `"interleaved-thinking-2025-05-14"`

  - `"code-execution-2025-05-22"`

  - `"context-1m-2025-08-07"`

  - `"context-management-2025-06-27"`

  - `"model-context-window-exceeded-2025-08-26"`

  - `"fast-mode-2026-02-01"`

  - `"output-300k-2026-03-24"`

  - `"user-profiles-2026-03-24"`

  - `"user-profiles-2026-08-18"`

  - `"user-profiles-2026-09-04"`

  - `"advisor-tool-2026-03-01"`

  - `"managed-agents-2026-04-01"`

  - `"dreaming-2026-04-21"`

  - `"thinking-token-count-2026-05-13"`

  - `"server-side-fallback-2026-06-01"`

  - `"server-side-fallback-2026-07-01"`

  - `"fallback-credit-2026-06-01"`

  - `"fallback-credit-2026-07-01"`

  - `"agent-memory-2026-07-22"`

  - `"mid-conversation-tool-changes-2026-07-01"`

  - `"compact-2026-01-12"`

  - `"computer-use-2025-11-24"`

  - `"mcp-tunnels-2026-06-22"`

  - `"structured-outputs-2025-11-13"`

  - `"task-budgets-2026-03-13"`

  - `"thinking-display-updates-2026-08-18"`

  - `"mid-conversation-output-config-2026-07-01"`

  - `"thinking-binding-controls-2026-08-01"`

  - `"mid-conversation-system-clear-at-2026-08-21"`

  - `"compact-2026-09-04"`

  - `"inline-tools-2026-09-15"`

  - `"mcp-client-2026-09-15"`

  - `"ce-plugins-2026-09-01"`

  - `"spend-limit-reads-2026-09-26"`

  - `"telemetry-destinations-2026-08-11"`

  - `"webhooks-2026-10-07"`

  - `"admin-user-sign-out-2026-10-08"`

  - `"message-threads-2026-08-12"`

  - `"analytics-usage-cost-2026-08-24"`

  - `"experimental-claude-tag-2026-10-21"`

  - `"admin-ip-allowlist-2026-10-22"`

  - `"ce-claude-code-managed-settings-2026-10-06"`

  - `"ce-connectors-2026-09-16"`

  - `"ce-project-tags-2026-10-09"`

  - `"efs-2026-10-01"`

  - `"google-managed-data-controls-2026-09-01"`

  - `"mcp-client-2026-11-21"`

  - `"platform-efs-attestation-2026-11-05"`

  - `"resumption-2026-10-08"`

  - `"thinking-display-titles-2026-12-01"`

  - `"user-profiles-billing-2026-10-01"`

- `"anthropic-workspace-id": optional string`

  Optional header to select the Workspace for this request. The value is a Workspace ID (for example, `wrkspc_011CZkZaBF1tNoB5wlCeusgy`).

  Only needed for credentials that can act on more than one Workspace. A credential that belongs to a specific Workspace may omit it; if sent, it must match that Workspace.

#### Returns

- `BetaModelInfo object`

  - `type: "model"`

    Object type.

    For Models, this is always `"model"`.

    default: model

  - `id: string`

    Unique model identifier.

  - `allowed_fallback_models: array of string or null`

    Model IDs this model accepts as `fallbacks[i].model` on the Messages API. An empty list means the `fallbacks` parameter is not supported for this model as primary.

  - `capabilities: BetaModelCapabilities or null`

    Object mapping capability names to their support details. Keys are always present for all known capabilities.

    - `async_tools: BetaCapabilitySupport`

      Whether the model accepts async tools: the `wait_20261101` tool, a `tool_result` whose `status` is `running`, and later results for the same tool call. When `supported` is false, a request that uses any of them gets a 400 from this model.

      - `supported: boolean`

        Whether this capability is supported by the model.

    - `batch: BetaCapabilitySupport`

      Whether the model supports the Batch API.

    - `citations: BetaCapabilitySupport`

      Whether the model supports citation generation.

    - `code_execution: BetaCapabilitySupport`

      Whether code that the model runs in the code execution tool can call the request's other tools, as in programmatic tool calling and dynamic filtering for web search and web fetch. Support for the code execution tool itself is in `server_tools.code_execution`.

    - `compaction: BetaCompactionCapability or null`

      Server-side compaction support (the top-level `compaction` parameter) and the accepted `compaction.type` values.

      - `summarize: BetaCapabilitySupport`

        Whether the summarize compaction type is supported.

      - `supported: boolean`

        Whether this capability is supported by the model.

    - `context_management: BetaContextManagementCapability`

      Context management support and available strategies.

      - `clear_thinking_20251015: BetaCapabilitySupport or null`

        Whether the clear_thinking_20251015 strategy is supported.

      - `clear_tool_uses_20250919: BetaCapabilitySupport or null`

        Whether the clear_tool_uses_20250919 strategy is supported.

      - `compact_20260112: BetaCapabilitySupport or null`

        Whether the compact_20260112 strategy is supported.

      - `supported: boolean`

        Whether this capability is supported by the model.

    - `effort: BetaEffortCapability`

      Effort (reasoning_effort) support and available levels.

      - `high: BetaCapabilitySupport`

        Whether the model supports high effort level.

      - `low: BetaCapabilitySupport`

        Whether the model supports low effort level.

      - `max: BetaCapabilitySupport`

        Whether the model supports max effort level.

      - `medium: BetaCapabilitySupport`

        Whether the model supports medium effort level.

      - `supported: boolean`

        Whether this capability is supported by the model.

      - `xhigh: BetaCapabilitySupport or null`

        Whether the model supports xhigh effort level.

    - `image_input: BetaCapabilitySupport`

      Whether the model accepts image content blocks.

    - `pdf_input: BetaCapabilitySupport`

      Whether the model accepts PDF content blocks.

    - `server_tools: BetaServerToolsCapability`

      Whether this model supports the web search and code execution server tools. `supported` is true when the model supports at least one of the tools. A supported tool can still be rejected for your organization, for example when an admin has turned web search off.

      - `code_execution: BetaCapabilitySupport`

        Whether the model supports the code execution tool: true when the model supports at least one version of the tool, not necessarily every version.

      - `supported: boolean`

        Whether this capability is supported by the model.

      - `web_search: BetaCapabilitySupport`

        Whether the model supports the web search tool: true when the model supports at least one version of the tool, not necessarily every version.

    - `structured_outputs: BetaCapabilitySupport`

      Whether the model supports structured output / JSON mode / strict tool schemas.

    - `thinking: BetaThinkingCapability`

      Thinking capability and supported type configurations.

      - `supported: boolean`

        Whether this capability is supported by the model.

      - `types: BetaThinkingTypes`

        Supported thinking type configurations.

        - `adaptive: BetaCapabilitySupport`

          Whether the model accepts thinking with type 'adaptive' (the model decides whether and how much to think).

        - `between_tools: BetaCapabilitySupport`

          Whether the model accepts thinking with type 'between_tools' (thinking turned off, and any short progress updates the model writes between tool calls come back as thinking blocks). False exactly when a request that sends it gets a 400 from this model. A request that sends 'between_tools' can still be rejected for another reason, such as an effort level the model does not allow with thinking off.

        - `disabled: BetaCapabilitySupport`

          Whether the model accepts thinking with type 'disabled' (thinking turned off). False exactly when a request that sends it gets a 400 from this model. True on a model that does not support thinking. A request that sends 'disabled' can still be rejected for another reason, such as an effort level the model does not allow with thinking off.

        - `enabled: BetaCapabilitySupport`

          Whether the model accepts thinking with type 'enabled' (extended thinking with a caller-set `budget_tokens`).

  - `created_at: string`

    RFC 3339 datetime string representing the time at which the model was released. May be set to an epoch value if the release date is unknown.

    format: date-time

  - `deprecated_at: string or null`

    RFC 3339 datetime string representing the time of the model's most recent deprecation. Populated for `deprecated` and `retired` models; `null` while the model is `active`.

    format: date-time

  - `display_name: string`

    A human-readable name for the model.

  - `lifecycle: "active" or "deprecated" or "retired"`

    The model's current lifecycle stage.

    - `active`: The model is available for use, open to new adopters, and not scheduled for retirement.
    - `deprecated`: The model remains callable for organizations with existing access, but is headed for retirement and closed to new adopters.
    - `retired`: The model is no longer available for use; inference requests naming it fail. It remains in the catalogue as the historical record of its retirement.

    default: active

    - `"active"`

    - `"deprecated"`

    - `"retired"`

  - `line: BetaModelLine or null`

    The model line this model belongs to, such as `opus` for both Claude Opus 4.5 and Claude Opus 4.6. More lines may be added. `null` when the model belongs to no line; do not infer a line from the `id`.

    - `"haiku"`

    - `"sonnet"`

    - `"opus"`

    - `"fable"`

    - `"mythos"`

  - `max_input_tokens: number or null`

    Maximum input context window size in tokens for this model.

  - `max_tokens: number or null`

    Maximum value for the `max_tokens` parameter when using this model.

  - `retires_at: string or null`

    RFC 3339 datetime string representing the model's currently scheduled retirement date. The schedule can be revised until retirement occurs; `null` while the model is `active` or while no retirement is scheduled. A past date on a `deprecated` model means retirement is overdue, not that it has occurred: `lifecycle` is the retirement signal.

    format: date-time

#### Errors

Any method can also return the general [HTTP errors](https://platform.claude.com/docs/en/api/errors?sdk=http).

Each code below is the value of `error.details.error_code` in the response body.

- `claude_code_key_creator_not_member` (HTTP status 400)

  The API key belongs to the Claude Code workspace, and the user who created it is no longer a member of the organization or of that workspace.

- `organization_on_hold` (HTTP status 400)

  Anthropic has disabled the organization for trust and safety reasons. An organization disabled for any other reason, such as billing, does not get this code. `appeal_url`, when present, is where the organization can appeal.

#### Example

```bash
curl https://api.anthropic.com/v1/models/$MODEL_ID \
    -H 'anthropic-version: 2026-10-21' \
    -H "Authorization: Bearer $ANTHROPIC_API_KEY"
```

##### Response (200)

```json
{
  "id": "claude-opus-5-5",
  "allowed_fallback_models": [
    "string"
  ],
  "capabilities": {
    "async_tools": {
      "supported": true
    },
    "batch": {
      "supported": true
    },
    "citations": {
      "supported": true
    },
    "code_execution": {
      "supported": true
    },
    "compaction": {
      "summarize": {
        "supported": true
      },
      "supported": true
    },
    "context_management": {
      "clear_thinking_20251015": {
        "supported": true
      },
      "clear_tool_uses_20250919": {
        "supported": true
      },
      "compact_20260112": {
        "supported": true
      },
      "supported": true
    },
    "effort": {
      "high": {
        "supported": true
      },
      "low": {
        "supported": true
      },
      "max": {
        "supported": true
      },
      "medium": {
        "supported": true
      },
      "supported": true,
      "xhigh": {
        "supported": true
      }
    },
    "image_input": {
      "supported": true
    },
    "pdf_input": {
      "supported": true
    },
    "server_tools": {
      "code_execution": {
        "supported": true
      },
      "supported": true,
      "web_search": {
        "supported": true
      }
    },
    "structured_outputs": {
      "supported": true
    },
    "thinking": {
      "supported": true,
      "types": {
        "adaptive": {
          "supported": true
        },
        "between_tools": {
          "supported": true
        },
        "disabled": {
          "supported": true
        },
        "enabled": {
          "supported": true
        }
      }
    }
  },
  "created_at": "2026-09-21T00:00:00Z",
  "deprecated_at": "2019-12-27T18:11:19.117Z",
  "display_name": "Claude Opus 5.5",
  "lifecycle": "active",
  "line": "opus",
  "max_input_tokens": 0,
  "max_tokens": 0,
  "retires_at": "2019-12-27T18:11:19.117Z",
  "type": "model"
}
```

#### Example (Claude Platform on AWS)

```bash
curl https://aws-external-anthropic.$AWS_REGION.api.aws/v1/models/$MODEL_ID \
    -H 'anthropic-version: 2026-10-21' \
    --aws-sigv4 "aws:amz:$AWS_REGION:aws-external-anthropic" \
    --user "$AWS_ACCESS_KEY_ID:$AWS_SECRET_ACCESS_KEY" \
    -H "x-amz-security-token: $AWS_SESSION_TOKEN" \
    -H "anthropic-workspace-id: $ANTHROPIC_AWS_WORKSPACE_ID"
```

#### Example (Google Cloud, Anthropic managed)

```bash
curl https://claude.googleapis.com/v1/projects/$ANTHROPIC_GOOGLE_CLOUD_PROJECT/locations/global/workspaces/$ANTHROPIC_GOOGLE_CLOUD_WORKSPACE_ID/invoke/v1/models/$MODEL_ID \
    -H 'anthropic-version: 2026-10-21' \
    -H "Authorization: Bearer $(gcloud auth application-default print-access-token)"
```

## Beta › Messages

### Create a Message

**POST** `/v1/messages`

Send a structured list of input messages with text and/or image content, and the model will generate the next message in the conversation.

The Messages API can be used for either single queries or stateless multi-turn conversations.

Learn more about the Messages API in our [user guide](https://platform.claude.com/docs/en/get-started?sdk=http)

#### Headers

- `"anthropic-version": optional string`

  The version of the Claude API you want to use.

  Read more about versioning and our version history [here](https://platform.claude.com/docs/en/api/versioning?sdk=http).

- `"anthropic-beta": optional array of AnthropicBeta`

  Optional header to specify the beta version(s) you want to use.

  - `string`

  - `"computer-use-2024-10-22"`

  - `"computer-use-2025-01-24"`

  - `"output-128k-2025-02-19"`

  - `"mcp-client-2025-04-04"`

  - `"mcp-client-2025-11-20"`

  - `"dev-full-thinking-2025-05-14"`

  - `"interleaved-thinking-2025-05-14"`

  - `"code-execution-2025-05-22"`

  - `"context-1m-2025-08-07"`

  - `"context-management-2025-06-27"`

  - `"model-context-window-exceeded-2025-08-26"`

  - `"fast-mode-2026-02-01"`

  - `"output-300k-2026-03-24"`

  - `"user-profiles-2026-03-24"`

  - `"user-profiles-2026-08-18"`

  - `"user-profiles-2026-09-04"`

  - `"advisor-tool-2026-03-01"`

  - `"managed-agents-2026-04-01"`

  - `"dreaming-2026-04-21"`

  - `"thinking-token-count-2026-05-13"`

  - `"server-side-fallback-2026-06-01"`

  - `"server-side-fallback-2026-07-01"`

  - `"fallback-credit-2026-06-01"`

  - `"fallback-credit-2026-07-01"`

  - `"agent-memory-2026-07-22"`

  - `"mid-conversation-tool-changes-2026-07-01"`

  - `"compact-2026-01-12"`

  - `"computer-use-2025-11-24"`

  - `"mcp-tunnels-2026-06-22"`

  - `"structured-outputs-2025-11-13"`

  - `"task-budgets-2026-03-13"`

  - `"thinking-display-updates-2026-08-18"`

  - `"mid-conversation-output-config-2026-07-01"`

  - `"thinking-binding-controls-2026-08-01"`

  - `"mid-conversation-system-clear-at-2026-08-21"`

  - `"compact-2026-09-04"`

  - `"inline-tools-2026-09-15"`

  - `"mcp-client-2026-09-15"`

  - `"ce-plugins-2026-09-01"`

  - `"spend-limit-reads-2026-09-26"`

  - `"telemetry-destinations-2026-08-11"`

  - `"webhooks-2026-10-07"`

  - `"admin-user-sign-out-2026-10-08"`

  - `"message-threads-2026-08-12"`

  - `"analytics-usage-cost-2026-08-24"`

  - `"experimental-claude-tag-2026-10-21"`

  - `"admin-ip-allowlist-2026-10-22"`

  - `"ce-claude-code-managed-settings-2026-10-06"`

  - `"ce-connectors-2026-09-16"`

  - `"ce-project-tags-2026-10-09"`

  - `"efs-2026-10-01"`

  - `"google-managed-data-controls-2026-09-01"`

  - `"mcp-client-2026-11-21"`

  - `"platform-efs-attestation-2026-11-05"`

  - `"resumption-2026-10-08"`

  - `"thinking-display-titles-2026-12-01"`

  - `"user-profiles-billing-2026-10-01"`

- `"anthropic-user-profile-id": optional string`

  The user profile ID to attribute this request to. Use when acting on behalf of a party other than your organization.

- `"anthropic-workspace-id": optional string`

  Optional header to select the Workspace for this request. The value is a Workspace ID (for example, `wrkspc_011CZkZaBF1tNoB5wlCeusgy`).

  Only needed for credentials that can act on more than one Workspace. A credential that belongs to a specific Workspace may omit it; if sent, it must match that Workspace.

#### Body parameters

- `max_tokens: number`

  The maximum number of tokens to generate before stopping.

  Note that our models may stop _before_ reaching this maximum. The limit applies to each call to the requested model. A request that uses server tools can call the model more than once, so `usage.output_tokens` can exceed `max_tokens`.

  Set to `0` to populate the [prompt cache](https://platform.claude.com/docs/en/build-with-claude/prompt-caching?sdk=http#pre-warming-the-cache) without generating a response.

  Different models have different maximum values for this parameter.  See [models](https://platform.claude.com/docs/en/about-claude/models/overview?sdk=http) for details.

  minimum: 0

- `messages: array of BetaMessageParam`

  Input messages.

  Our models are trained to operate on alternating `user` and `assistant` conversational turns. When creating a new `Message`, you specify the prior conversational turns with the `messages` parameter, and the model then generates the next `Message` in the conversation. Consecutive `user` or `assistant` turns in your request will be combined into a single turn.

  Each input message must be an object with a `role` and `content`. You can specify a single `user`-role message, or you can include multiple `user` and `assistant` messages.

  If the final message uses the `assistant` role, the response content will continue immediately from the content in that message. This can be used to constrain part of the model's response. This is called prefill. On models that don't support prefill, creating a message that ends with a partial `assistant` response returns a 400 error. See [Prefill not supported](https://platform.claude.com/docs/en/api/errors?sdk=http#prefill-not-supported).

  Example with a single `user` message:

  ```json
  [{"role": "user", "content": "Hello, Claude"}]
  ```

  Example with multiple conversational turns:

  ```json
  [
    {"role": "user", "content": "Hello there."},
    {"role": "assistant", "content": "Hi, I'm Claude. How can I help you?"},
    {"role": "user", "content": "Can you explain LLMs in plain English?"},
  ]
  ```

  Example with a partially-filled response from Claude, for models that support prefill:

  ```json
  [
    {"role": "user", "content": "What's the Greek name for Sun? (A) Sol (B) Helios (C) Sun"},
    {"role": "assistant", "content": "The best answer is ("},
  ]
  ```

  Each input message `content` may be either a single `string` or an array of content blocks, where each block has a specific `type`. Using a `string` for `content` is shorthand for an array of one content block of type `"text"`. The following input messages are equivalent:

  ```json
  {"role": "user", "content": "Hello, Claude"}
  ```

  ```json
  {"role": "user", "content": [{"type": "text", "text": "Hello, Claude"}]}
  ```

  See [input examples](https://platform.claude.com/docs/en/build-with-claude/working-with-messages?sdk=http).

  Note that if you want to include a [system prompt](https://platform.claude.com/docs/en/build-with-claude/prompt-engineering/claude-prompting-best-practices?sdk=http#give-claude-a-role), you can use the top-level `system` parameter.

  There is a limit of 100,000 messages in a single request.

  - `BetaUserMessageParam object`

    - `content: BetaMessageContentParam`

      - `string`

      - `array of BetaContentBlockParam`

        - `BetaTextBlockParam object`

          - `type: "text"`

          - `text: string`

            minLength: 1

          - `cache_control: optional BetaCacheControlEphemeral or null`

            Create a cache control breakpoint at this content block.

            - `type: "ephemeral"`

            - `ttl: optional "5m" or "1h"`

              The time-to-live for the cache control breakpoint.

              This may be one the following values:

              - `5m`: 5 minutes
              - `1h`: 1 hour

              Defaults to `5m`. See [prompt caching pricing](https://platform.claude.com/docs/en/build-with-claude/prompt-caching?sdk=http) for details.

              - `"5m"`

              - `"1h"`

          - `citations: optional array of BetaTextCitationParam or null`

            - `BetaCitationCharLocationParam object`

              - `type: "char_location"`

              - `cited_text: string`

              - `document_index: number`

                minimum: 0

              - `document_title: string or null`

                minLength: 1, maxLength: 500

              - `end_char_index: number`

              - `start_char_index: number`

                minimum: 0

            - `BetaCitationPageLocationParam object`

              - `type: "page_location"`

              - `cited_text: string`

              - `document_index: number`

                minimum: 0

              - `document_title: string or null`

                minLength: 1, maxLength: 500

              - `end_page_number: number`

              - `start_page_number: number`

                minimum: 1

            - `BetaCitationContentBlockLocationParam object`

              - `type: "content_block_location"`

              - `cited_text: string`

                The full text of the cited block range, concatenated.

                Always equals the contents of `content[start_block_index:end_block_index]` joined together. The text block is the minimal citable unit; this field is never a substring of a single block. Not counted toward output tokens, and not counted toward input tokens when sent back in subsequent turns.

              - `document_index: number`

                minimum: 0

              - `document_title: string or null`

                minLength: 1, maxLength: 500

              - `end_block_index: number`

                Exclusive 0-based end index of the cited block range in the source's `content` array.

                Always greater than `start_block_index`; a single-block citation has `end_block_index = start_block_index + 1`.

              - `start_block_index: number`

                0-based index of the first cited block in the source's `content` array.

                minimum: 0

            - `BetaCitationWebSearchResultLocationParam object`

              - `type: "web_search_result_location"`

              - `cited_text: string`

              - `encrypted_index: string`

              - `title: string or null`

                minLength: 1, maxLength: 512

              - `url: string`

                minLength: 1

            - `BetaCitationSearchResultLocationParam object`

              - `type: "search_result_location"`

              - `cited_text: string`

                The full text of the cited block range, concatenated.

                Always equals the contents of `content[start_block_index:end_block_index]` joined together. The text block is the minimal citable unit; this field is never a substring of a single block. Not counted toward output tokens, and not counted toward input tokens when sent back in subsequent turns.

              - `end_block_index: number`

                Exclusive 0-based end index of the cited block range in the source's `content` array.

                Always greater than `start_block_index`; a single-block citation has `end_block_index = start_block_index + 1`.

              - `search_result_index: number`

                0-based index of the cited search result among all `search_result` content blocks in the request, in the order they appear across messages and tool results.

                Counted separately from `document_index`; server-side web search results are not included in this count.

                minimum: 0

              - `source: string`

              - `start_block_index: number`

                0-based index of the first cited block in the source's `content` array.

                minimum: 0

              - `title: string or null`

        - `BetaImageBlockParam object`

          - `type: "image"`

          - `source: BetaBase64ImageSource or BetaURLImageSource or BetaFileImageSource`

            - `BetaBase64ImageSource object`

              - `type: "base64"`

              - `data: string`

                format: byte

              - `media_type: "image/jpeg" or "image/png" or "image/gif" or "image/webp"`

                - `"image/jpeg"`

                - `"image/png"`

                - `"image/gif"`

                - `"image/webp"`

            - `BetaURLImageSource object`

              - `type: "url"`

              - `url: string`

            - `BetaFileImageSource object`

              - `type: "file"`

              - `file_id: string`

          - `cache_control: optional BetaCacheControlEphemeral or null`

            Create a cache control breakpoint at this content block.

          - `transformations: optional BetaImageTransformationsParam or null`

            Configures the transformations the server applies to this image before the model observes it. Each key names a condition the server transforms images for; its value selects the transformation applied. Omitted keys keep their default behavior, and an empty object is equivalent to omitting the field.

            - `oversized_image: optional "downsize" or "error"`

              What the server does when this image exceeds the model's maximum image size. `"downsize"` (the default) scales the image down to fit, which changes the dimensions the model observes without telling you. `"error"` instead rejects the request with a 400 error naming the image's dimensions and the largest dimensions that fit, so you can scale the image deliberately — your image is never silently scaled down.

              - `"downsize"`

              - `"error"`

        - `BetaRequestDocumentBlock object`

          - `type: "document"`

          - `source: BetaBase64PDFSource or BetaPlainTextSource or BetaContentBlockSource or 2 more`

            - `BetaBase64PDFSource object`

              - `type: "base64"`

              - `data: string`

                format: byte

              - `media_type: "application/pdf"`

            - `BetaPlainTextSource object`

              - `type: "text"`

              - `data: string`

              - `media_type: "text/plain"`

            - `BetaContentBlockSource object`

              - `type: "content"`

              - `content: string or array of BetaContentBlockSourceContent`

                - `string`

                - `BetaContentBlockSourceContent = array of BetaContentBlockSourceContent`

                  - `BetaTextBlockParam object`

                  - `BetaImageBlockParam object`

            - `BetaURLPDFSource object`

              - `type: "url"`

              - `url: string`

            - `BetaFileDocumentSource object`

              - `type: "file"`

              - `file_id: string`

          - `cache_control: optional BetaCacheControlEphemeral or null`

            Create a cache control breakpoint at this content block.

          - `citations: optional BetaCitationsConfigParam or null`

            - `enabled: optional boolean`

          - `context: optional string or null`

            minLength: 1

          - `title: optional string or null`

            minLength: 1, maxLength: 500

        - `BetaSearchResultBlockParam object`

          - `type: "search_result"`

          - `content: array of BetaTextBlockParam`

            - `type: "text"`

            - `text: string`

              minLength: 1

            - `cache_control: optional BetaCacheControlEphemeral or null`

              Create a cache control breakpoint at this content block.

            - `citations: optional array of BetaTextCitationParam or null`

          - `source: string`

          - `title: string`

          - `cache_control: optional BetaCacheControlEphemeral or null`

            Create a cache control breakpoint at this content block.

          - `citations: optional BetaCitationsConfigParam`

        - `BetaThinkingBlockParam object`

          - `type: "thinking"`

          - `signature: string`

            The `signature` value of this thinking block, exactly as returned by the API in a previous response. Used to verify that the block was generated by Claude.

            Thinking blocks must be passed back unmodified and in their original order; a modified block results in a 400 `invalid_request_error`.

          - `thinking: string`

            The `thinking` text of this block as returned by the API.

        - `BetaRedactedThinkingBlockParam object`

          - `type: "redacted_thinking"`

          - `data: string`

            The `data` value of this redacted thinking block, exactly as returned by the API in a previous response. Opaque and encrypted; pass it back unchanged.

        - `BetaToolUseBlockParam object`

          - `type: "tool_use"`

          - `id: string`

            pattern: ^[a-zA-Z0-9_-]+$

          - `input: map[unknown]`

          - `name: string`

            minLength: 1, maxLength: 200

          - `cache_control: optional BetaCacheControlEphemeral or null`

            Create a cache control breakpoint at this content block.

          - `caller: optional BetaDirectCaller or BetaServerToolCaller or BetaServerToolCaller20260120`

            - `BetaDirectCaller object`

              Tool invocation directly from the model.

              - `type: "direct"`

            - `BetaServerToolCaller object`

              Tool invocation generated by a server-side tool.

              - `type: "code_execution_20250825"`

              - `tool_id: string`

                pattern: ^srvtoolu_[a-zA-Z0-9_]+$

            - `BetaServerToolCaller20260120 object`

              - `type: "code_execution_20260120"`

              - `tool_id: string`

                pattern: ^srvtoolu_[a-zA-Z0-9_]+$

          - `toolset_name: optional string or null`

            For a toolset member tool_use, the toolset family this member belongs to.

            minLength: 1, maxLength: 64, pattern: ^[a-zA-Z0-9_-]+$

        - `BetaToolResultBlockParam object`

          - `type: "tool_result"`

          - `tool_use_id: string`

            pattern: ^[a-zA-Z0-9_-]+$

          - `cache_control: optional BetaCacheControlEphemeral or null`

            Create a cache control breakpoint at this content block.

          - `content: optional string or array of BetaTextBlockParam or BetaImageBlockParam or BetaSearchResultBlockParam or 3 more`

            - `string`

            - `array of BetaTextBlockParam or BetaImageBlockParam or BetaSearchResultBlockParam or 3 more`

              - `BetaTextBlockParam object`

              - `BetaImageBlockParam object`

              - `BetaSearchResultBlockParam object`

              - `BetaRequestDocumentBlock object`

              - `BetaToolReferenceBlockParam object`

                Tool reference block that can be included in tool_result content.

                - `type: "tool_reference"`

                - `tool_name: string`

                  minLength: 1, maxLength: 256, pattern: ^[a-zA-Z0-9_-]{1,256}$

                - `cache_control: optional BetaCacheControlEphemeral or null`

                  Create a cache control breakpoint at this content block.

              - `BetaBrowserStateBlockParam object`

                The caller's browser state after a browser toolset member call —
                the full inventory of open tabs, which tab is active, and any side
                effects (tabs opened, download state changes) the call produced.

                At most one per `tool_result`, only on a non-error result answering a
                browser toolset member `tool_use`. The server renders the
                model-visible text from it; the model never sees the raw fields.

                - `type: "browser_state"`

                - `tabs: array of BetaBrowserStateTabEntry`

                  All tabs open in the browser after this call — the full inventory, not a delta. May be empty. Whenever non-empty, exactly one entry carries `active: true`.

                  maxItems: 100

                  - `tab_id: string`

                    The caller-assigned identifier for this tab, unique within the inventory.

                    minLength: 1, maxLength: 4096, pattern: ^[^\x00-\x1f\x7f-\x9f\u2028\u2029]*$

                  - `title: string`

                    The title of the page the tab is showing. May be empty.

                    maxLength: 4096, pattern: ^[^\x00-\x1f\x7f-\x9f\u2028\u2029]*$

                  - `url: string`

                    The URL of the page the tab is showing. May be empty.

                    maxLength: 4096, pattern: ^[^\x00-\x1f\x7f-\x9f\u2028\u2029]*$

                  - `active: optional boolean`

                    Whether this tab is the active tab after this call. Whenever `tabs` is non-empty, exactly one entry is marked `active: true`.

                - `cache_control: optional BetaCacheControlEphemeral or null`

                  Create a cache control breakpoint at this content block.

                - `state_changes: optional array of BetaBrowserStateChange or null`

                  Tabs opened and download state changes during this call. "Nothing to report" is expressed by omitting the field, never by an empty list.

                  minItems: 1, maxItems: 200

                  - `BetaBrowserStateChangeTabOpened object`

                    A tab this call's execution opened that remains open at its end —
                    the creation delta of the `tabs` inventory, not an event log.

                    Carries only the `tab_id`; the tab's `title` and `url` live on its
                    `tabs` entry, which must include the same `tab_id`. A tab opened
                    during a failed call gets no deferred `tab_opened`; it simply appears
                    in the next result's `tabs` inventory.

                    - `type: "tab_opened"`

                    - `tab_id: string`

                      The `tab_id` of the opened tab, present in `tabs`.

                      minLength: 1, maxLength: 4096, pattern: ^[^\x00-\x1f\x7f-\x9f\u2028\u2029]*$

                  - `BetaBrowserStateChangeDownloadStarted object`

                    A file download that started during this call.

                    - `type: "download_started"`

                    - `download_id: string`

                      The caller-assigned identifier for this download, stable across the state changes reporting it.

                      minLength: 1, maxLength: 4096, pattern: ^[^\x00-\x1f\x7f-\x9f\u2028\u2029]*$

                    - `url: string`

                      The final post-redirect URL the download was served from.

                      maxLength: 4096, pattern: ^[^\x00-\x1f\x7f-\x9f\u2028\u2029]*$

                  - `BetaBrowserStateChangeDownloadCompleted object`

                    A file download that finished during this call, reported with the
                    same `download_id` as its `download_started` — or without a prior
                    `download_started`, when the download finished during the call that
                    started it (at most one state change per `download_id` per result).

                    - `type: "download_completed"`

                    - `download_id: string`

                      The caller-assigned identifier for this download, stable across the state changes reporting it.

                      minLength: 1, maxLength: 4096, pattern: ^[^\x00-\x1f\x7f-\x9f\u2028\u2029]*$

                    - `url: string`

                      The final post-redirect URL the download was served from.

                      maxLength: 4096, pattern: ^[^\x00-\x1f\x7f-\x9f\u2028\u2029]*$

                    - `path: optional string or null`

                      Where the executor saved the file, on the executor's filesystem. Only included when another tool in the same environment can read the file at that path.

                      maxLength: 4096, pattern: ^[^\x00-\x1f\x7f-\x9f\u2028\u2029]*$

                    - `size_bytes: optional number or null`

                      The completed download's size.

                      minimum: 0

                  - `BetaBrowserStateChangeDownloadFailed object`

                    A file download that failed — or was cancelled — during this call.

                    - `type: "download_failed"`

                    - `download_id: string`

                      The caller-assigned identifier for this download, stable across the state changes reporting it.

                      minLength: 1, maxLength: 4096, pattern: ^[^\x00-\x1f\x7f-\x9f\u2028\u2029]*$

                    - `url: string`

                      The final post-redirect URL the download was served from.

                      maxLength: 4096, pattern: ^[^\x00-\x1f\x7f-\x9f\u2028\u2029]*$

                    - `error: optional string or null`

                      The failure or cancellation detail, when known.

                      maxLength: 4096, pattern: ^[^\x00-\x1f\x7f-\x9f\u2028\u2029]*$

          - `is_error: optional boolean`

          - `status: optional "running" or "completed" or "failed"`

            The state of the tool call after this result. `running` keeps the call open, so that later `user` messages can send more results for it. `running` works only for a call to a custom tool that the request defines, and only when the model made that call directly, not from code execution. The request must then declare the `wait_20261101` tool. `completed` and `failed` end the call, and `failed` means the same as `is_error: true`. `status` and `is_error` cannot be sent together. Without `status`, the call ends as `failed` if `is_error` is true, and as `completed` otherwise.

            - `"running"`

            - `"completed"`

            - `"failed"`

          - `toolset_name: optional string or null`

            For a toolset member tool_result, the toolset family of the paired tool_use.

            minLength: 1, maxLength: 64, pattern: ^[a-zA-Z0-9_-]+$

        - `BetaServerToolUseBlockParam object`

          - `type: "server_tool_use"`

          - `id: string`

            pattern: ^srvtoolu_[a-zA-Z0-9_]+$

          - `input: map[unknown]`

          - `name: "advisor" or "web_search" or "web_fetch" or 5 more`

            - `"advisor"`

            - `"web_search"`

            - `"web_fetch"`

            - `"code_execution"`

            - `"bash_code_execution"`

            - `"text_editor_code_execution"`

            - `"tool_search_tool_regex"`

            - `"tool_search_tool_bm25"`

          - `cache_control: optional BetaCacheControlEphemeral or null`

            Create a cache control breakpoint at this content block.

          - `caller: optional BetaDirectCaller or BetaServerToolCaller or BetaServerToolCaller20260120`

            - `BetaDirectCaller object`

              Tool invocation directly from the model.

            - `BetaServerToolCaller object`

              Tool invocation generated by a server-side tool.

            - `BetaServerToolCaller20260120 object`

        - `BetaWebSearchToolResultBlockParam object`

          - `type: "web_search_tool_result"`

          - `content: BetaWebSearchToolResultBlockParamContent`

            - `ResultBlock = array of BetaWebSearchResultBlockParam`

              - `type: "web_search_result"`

              - `encrypted_content: string`

              - `title: string`

              - `url: string`

              - `page_age: optional string or null`

            - `BetaWebSearchToolRequestErrorObject object`

              - `type: "web_search_tool_result_error"`

              - `error_code: BetaWebSearchToolResultErrorCode`

                - `"invalid_tool_input"`

                - `"unavailable"`

                - `"max_uses_exceeded"`

                - `"too_many_requests"`

                - `"query_too_long"`

                - `"request_too_large"`

          - `tool_use_id: string`

            pattern: ^srvtoolu_[a-zA-Z0-9_]+$

          - `cache_control: optional BetaCacheControlEphemeral or null`

            Create a cache control breakpoint at this content block.

          - `caller: optional BetaDirectCaller or BetaServerToolCaller or BetaServerToolCaller20260120`

            - `BetaDirectCaller object`

              Tool invocation directly from the model.

            - `BetaServerToolCaller object`

              Tool invocation generated by a server-side tool.

            - `BetaServerToolCaller20260120 object`

        - `BetaWebFetchToolResultBlockParam object`

          - `type: "web_fetch_tool_result"`

          - `content: BetaWebFetchToolResultErrorBlockParam or BetaWebFetchBlockParam`

            - `BetaWebFetchToolResultErrorBlockParam object`

              - `type: "web_fetch_tool_result_error"`

              - `error_code: BetaWebFetchToolResultErrorCode`

                - `"invalid_tool_input"`

                - `"url_too_long"`

                - `"url_not_allowed"`

                - `"url_not_in_prior_context"`

                - `"url_not_accessible"`

                - `"unsupported_content_type"`

                - `"too_many_requests"`

                - `"max_uses_exceeded"`

                - `"unavailable"`

                - `"content_too_large"`

            - `BetaWebFetchBlockParam object`

              - `type: "web_fetch_result"`

              - `content: BetaRequestDocumentBlock`

              - `url: string`

                Fetched content URL

              - `retrieved_at: optional string or null`

                ISO 8601 timestamp when the content was retrieved

          - `tool_use_id: string`

            pattern: ^srvtoolu_[a-zA-Z0-9_]+$

          - `cache_control: optional BetaCacheControlEphemeral or null`

            Create a cache control breakpoint at this content block.

          - `caller: optional BetaDirectCaller or BetaServerToolCaller or BetaServerToolCaller20260120`

            - `BetaDirectCaller object`

              Tool invocation directly from the model.

            - `BetaServerToolCaller object`

              Tool invocation generated by a server-side tool.

            - `BetaServerToolCaller20260120 object`

        - `BetaAdvisorToolResultBlockParam object`

          - `type: "advisor_tool_result"`

          - `content: BetaAdvisorToolResultErrorParam or BetaAdvisorResultBlockParam or BetaAdvisorRedactedResultBlockParam`

            - `BetaAdvisorToolResultErrorParam object`

              - `type: "advisor_tool_result_error"`

              - `error_code: "max_uses_exceeded" or "prompt_too_long" or "too_many_requests" or 4 more`

                - `"max_uses_exceeded"`

                - `"prompt_too_long"`

                - `"too_many_requests"`

                - `"overloaded"`

                - `"unavailable"`

                - `"execution_time_exceeded"`

                - `"model_not_found"`

            - `BetaAdvisorResultBlockParam object`

              - `type: "advisor_result"`

              - `text: string`

              - `stop_reason: optional string or null`

            - `BetaAdvisorRedactedResultBlockParam object`

              - `type: "advisor_redacted_result"`

              - `encrypted_content: string`

                Opaque blob produced by a prior response; must be round-tripped verbatim.

              - `stop_reason: optional string or null`

          - `tool_use_id: string`

            pattern: ^srvtoolu_[a-zA-Z0-9_]+$

          - `cache_control: optional BetaCacheControlEphemeral or null`

            Create a cache control breakpoint at this content block.

        - `BetaCodeExecutionToolResultBlockParam object`

          - `type: "code_execution_tool_result"`

          - `content: BetaCodeExecutionToolResultBlockParamContent`

            - `BetaCodeExecutionToolResultErrorParam object`

              - `type: "code_execution_tool_result_error"`

              - `error_code: BetaCodeExecutionToolResultErrorCode`

                - `"invalid_tool_input"`

                - `"unavailable"`

                - `"too_many_requests"`

                - `"execution_time_exceeded"`

            - `BetaCodeExecutionResultBlockParam object`

              - `type: "code_execution_result"`

              - `content: array of BetaCodeExecutionOutputBlockParam`

                - `type: "code_execution_output"`

                - `file_id: string`

              - `return_code: number`

              - `stderr: string`

              - `stdout: string`

            - `BetaEncryptedCodeExecutionResultBlockParam object`

              The output and exit code of Python code that Claude ran with the code execution tool, with standard output in encrypted form, sent back in a later request.

              - `type: "encrypted_code_execution_result"`

              - `content: array of BetaCodeExecutionOutputBlockParam`

                - `type: "code_execution_output"`

                - `file_id: string`

              - `encrypted_stdout: string`

              - `return_code: number`

              - `stderr: string`

          - `tool_use_id: string`

            pattern: ^srvtoolu_[a-zA-Z0-9_]+$

          - `cache_control: optional BetaCacheControlEphemeral or null`

            Create a cache control breakpoint at this content block.

        - `BetaBashCodeExecutionToolResultBlockParam object`

          - `type: "bash_code_execution_tool_result"`

          - `content: BetaBashCodeExecutionToolResultErrorParam or BetaBashCodeExecutionResultBlockParam`

            - `BetaBashCodeExecutionToolResultErrorParam object`

              - `type: "bash_code_execution_tool_result_error"`

              - `error_code: "invalid_tool_input" or "unavailable" or "too_many_requests" or 2 more`

                - `"invalid_tool_input"`

                - `"unavailable"`

                - `"too_many_requests"`

                - `"execution_time_exceeded"`

                - `"output_file_too_large"`

            - `BetaBashCodeExecutionResultBlockParam object`

              - `type: "bash_code_execution_result"`

              - `content: array of BetaBashCodeExecutionOutputBlockParam`

                - `type: "bash_code_execution_output"`

                - `file_id: string`

              - `return_code: number`

              - `stderr: string`

              - `stdout: string`

          - `tool_use_id: string`

            pattern: ^srvtoolu_[a-zA-Z0-9_]+$

          - `cache_control: optional BetaCacheControlEphemeral or null`

            Create a cache control breakpoint at this content block.

        - `BetaTextEditorCodeExecutionToolResultBlockParam object`

          - `type: "text_editor_code_execution_tool_result"`

          - `content: BetaTextEditorCodeExecutionToolResultErrorParam or BetaTextEditorCodeExecutionViewResultBlockParam or BetaTextEditorCodeExecutionCreateResultBlockParam or BetaTextEditorCodeExecutionStrReplaceResultBlockParam`

            - `BetaTextEditorCodeExecutionToolResultErrorParam object`

              - `type: "text_editor_code_execution_tool_result_error"`

              - `error_code: "invalid_tool_input" or "unavailable" or "too_many_requests" or 2 more`

                - `"invalid_tool_input"`

                - `"unavailable"`

                - `"too_many_requests"`

                - `"execution_time_exceeded"`

                - `"file_not_found"`

              - `error_message: optional string or null`

            - `BetaTextEditorCodeExecutionViewResultBlockParam object`

              - `type: "text_editor_code_execution_view_result"`

              - `content: string`

              - `file_type: "text" or "image" or "pdf"`

                - `"text"`

                - `"image"`

                - `"pdf"`

              - `num_lines: optional number or null`

              - `start_line: optional number or null`

              - `total_lines: optional number or null`

            - `BetaTextEditorCodeExecutionCreateResultBlockParam object`

              - `type: "text_editor_code_execution_create_result"`

              - `is_file_update: boolean`

            - `BetaTextEditorCodeExecutionStrReplaceResultBlockParam object`

              - `type: "text_editor_code_execution_str_replace_result"`

              - `lines: optional array of string or null`

              - `new_lines: optional number or null`

              - `new_start: optional number or null`

              - `old_lines: optional number or null`

              - `old_start: optional number or null`

          - `tool_use_id: string`

            pattern: ^srvtoolu_[a-zA-Z0-9_]+$

          - `cache_control: optional BetaCacheControlEphemeral or null`

            Create a cache control breakpoint at this content block.

        - `BetaToolSearchToolResultBlockParam object`

          - `type: "tool_search_tool_result"`

          - `content: BetaToolSearchToolResultErrorParam or BetaToolSearchToolSearchResultBlockParam`

            - `BetaToolSearchToolResultErrorParam object`

              - `type: "tool_search_tool_result_error"`

              - `error_code: "invalid_tool_input" or "unavailable" or "too_many_requests" or "execution_time_exceeded"`

                - `"invalid_tool_input"`

                - `"unavailable"`

                - `"too_many_requests"`

                - `"execution_time_exceeded"`

              - `error_message: optional string or null`

            - `BetaToolSearchToolSearchResultBlockParam object`

              - `type: "tool_search_tool_search_result"`

              - `tool_references: array of BetaToolReferenceBlockParam`

                - `type: "tool_reference"`

                - `tool_name: string`

                  minLength: 1, maxLength: 256, pattern: ^[a-zA-Z0-9_-]{1,256}$

                - `cache_control: optional BetaCacheControlEphemeral or null`

                  Create a cache control breakpoint at this content block.

          - `tool_use_id: string`

            pattern: ^srvtoolu_[a-zA-Z0-9_]+$

          - `cache_control: optional BetaCacheControlEphemeral or null`

            Create a cache control breakpoint at this content block.

        - `BetaMCPToolUseBlockParam object`

          - `type: "mcp_tool_use"`

          - `id: string`

            pattern: ^[a-zA-Z0-9_-]+$

          - `input: map[unknown]`

          - `name: string`

          - `server_name: string`

            The name of the MCP server

          - `cache_control: optional BetaCacheControlEphemeral or null`

            Create a cache control breakpoint at this content block.

        - `BetaRequestMCPToolResultBlockParam object`

          - `type: "mcp_tool_result"`

          - `tool_use_id: string`

            pattern: ^[a-zA-Z0-9_-]+$

          - `cache_control: optional BetaCacheControlEphemeral or null`

            Create a cache control breakpoint at this content block.

          - `content: optional string or array of BetaMCPToolResultContentParam`

            - `string`

            - `BetaMCPToolResultBlockParamContent = array of BetaMCPToolResultContentParam`

              - `BetaTextBlockParam object`

              - `BetaMCPToolResultImageBlockParam object`

                An image from an MCP tool's result, sent back from an earlier response.

                - `type: "image"`

                - `source: BetaBase64ImageSource`

                  The image's media type and base64 data.

                  - `BetaBase64ImageSource object`

                - `transformations: optional BetaImageTransformationsParam or null`

                  Configures the transformations the server applies to this image before the model observes it.

          - `is_error: optional boolean`

        - `BetaContainerUploadBlockParam object`

          A content block that represents a file to be uploaded to the container
          Files uploaded via this block will be available in the container's input directory.

          - `type: "container_upload"`

          - `file_id: string`

          - `cache_control: optional BetaCacheControlEphemeral or null`

            Create a cache control breakpoint at this content block.

        - `BetaCompactionBlockParam object`

          A compaction block containing summary of previous context.

          Users should round-trip these blocks from responses to subsequent requests
          to maintain context across compaction boundaries.

          When content is None, the block represents a failed compaction. The server
          treats these as no-ops. Empty string content is not allowed.

          - `type: "compaction"`

          - `cache_control: optional BetaCacheControlEphemeral or null`

            Create a cache control breakpoint at this content block.

          - `content: optional string or null`

            Summary of previously compacted content, or null if compaction failed

          - `encrypted_content: optional string or null`

            Opaque metadata from prior compaction, to be round-tripped verbatim

          - `signature: optional string or null`

            The block's signature as returned, to be sent back verbatim

          - `tool_changes: optional array of BetaRequestToolAdditionBlock or BetaRequestToolRemovalBlock or null`

            The tool changes of the compacted range, as the server returned them on this block: the `tool_addition` and `tool_removal` entries that take the request's `tools` to the tool set in effect at the end of the range. Send them back unchanged with the block.

            - `BetaRequestToolAdditionBlock object`

              Mid-conversation directive to make a tool available.

              `tool` is a reference to a tool (or MCP toolset) declared in the
              request's `tools`. Under the `inline-tools-2026-09-15` beta it may
              instead be a reference to a tool defined earlier in `messages`, or a
              `tool_definition` object that carries an inline tool definition in
              `definition` (the same object a `tools` entry holds). An `mcp_toolset`
              definition also requires `mcp-client-2026-09-15` or a later MCP beta. The tool is
              offered to the model from this point in the conversation onward.

              - `type: "tool_addition"`

              - `tool: BetaToolChangeToolReference or BetaToolChangeMCPToolReference or BetaToolChangeMCPToolsetReference or BetaToolChangeToolDefinitionParam`

                - `BetaToolChangeToolReference object`

                  Reference to a single tool, by the name the model uses to call it: a
                  tool declared in `tools` or defined by an earlier `tool_addition`
                  block. Does not accept the composed `{server}_{name}` form the server
                  assigns to MCP-resolved tools; use `mcp_tool_reference` or
                  `mcp_toolset_reference` for those.

                  - `type: "tool_reference"`

                  - `name: string`

                    pattern: ^[a-zA-Z0-9_-]{1,128}$

                - `BetaToolChangeMCPToolReference object`

                  Reference to a single MCP tool by its server and remote name; the
                  same `server_name`/`name` pair `mcp_tool_use` carries.

                  - `type: "mcp_tool_reference"`

                  - `name: string`

                  - `server_name: string`

                - `BetaToolChangeMCPToolsetReference object`

                  Reference to every tool in the named MCP server's toolset.

                  - `type: "mcp_toolset_reference"`

                  - `server_name: string`

                - `BetaToolChangeToolDefinitionParam object`

                  A tool defined by value: `definition` is a `tools` entry (any kind
                  `tools` accepts, an MCP toolset included). An `mcp_toolset` given here
                  also requires `mcp-client-2026-09-15` or a later MCP beta.

                  - `type: "tool_definition"`

                  - `definition: BetaToolUnion`

                    - `BetaTool object`

                      - `type: optional "custom" or null`

                      - `input_schema: object`

                        [JSON schema](https://json-schema.org/draft/2020-12) for this tool's input.

                        This defines the shape of the `input` that your tool accepts and that the model will produce.

                        - `type: "object"`

                        - `properties: optional map[unknown] or null`

                        - `required: optional array of string or null`

                      - `name: string`

                        Name of the tool.

                        This is how the tool will be called by the model and in `tool_use` blocks.

                        minLength: 1, maxLength: 128, pattern: ^[a-zA-Z0-9_-]{1,128}$

                      - `allowed_callers: optional array of "direct" or "code_execution_20250825" or "code_execution_20260120" or "code_execution_20260521"`

                        - `"direct"`

                        - `"code_execution_20250825"`

                        - `"code_execution_20260120"`

                        - `"code_execution_20260521"`

                      - `cache_control: optional BetaCacheControlEphemeral or null`

                        Create a cache control breakpoint at this content block.

                      - `defer_loading: optional boolean`

                        If true, tool will not be included in initial system prompt. Only loaded when returned via tool_reference from tool search.

                      - `description: optional string`

                        Description of what this tool does.

                        Tool descriptions should be as detailed as possible. The more information that the model has about what the tool is and how to use it, the better it will perform. You can use natural language descriptions to reinforce important aspects of the tool input JSON schema.

                      - `eager_input_streaming: optional boolean or null`

                        Enable eager input streaming for this tool. When true, tool input parameters will be streamed incrementally as they are generated, and types will be inferred on-the-fly rather than buffering the full JSON output. When false, streaming is disabled for this tool even if the fine-grained-tool-streaming beta is active. When null (default), uses the default behavior based on beta headers.

                      - `input_examples: optional array of map[unknown]`

                      - `strict: optional boolean`

                        When true, guarantees schema validation on tool names and inputs

                    - `BetaToolBash20241022 object`

                      - `type: "bash_20241022"`

                      - `name: "bash"`

                        Name of the tool.

                        This is how the tool will be called by the model and in `tool_use` blocks.

                      - `allowed_callers: optional array of "direct" or "code_execution_20250825" or "code_execution_20260120" or "code_execution_20260521"`

                        - `"direct"`

                        - `"code_execution_20250825"`

                        - `"code_execution_20260120"`

                        - `"code_execution_20260521"`

                      - `cache_control: optional BetaCacheControlEphemeral or null`

                        Create a cache control breakpoint at this content block.

                      - `defer_loading: optional boolean`

                        If true, tool will not be included in initial system prompt. Only loaded when returned via tool_reference from tool search.

                      - `input_examples: optional array of map[unknown]`

                      - `strict: optional boolean`

                        When true, guarantees schema validation on tool names and inputs

                    - `BetaToolBash20250124 object`

                      - `type: "bash_20250124"`

                      - `name: "bash"`

                        Name of the tool.

                        This is how the tool will be called by the model and in `tool_use` blocks.

                      - `allowed_callers: optional array of "direct" or "code_execution_20250825" or "code_execution_20260120" or "code_execution_20260521"`

                        - `"direct"`

                        - `"code_execution_20250825"`

                        - `"code_execution_20260120"`

                        - `"code_execution_20260521"`

                      - `cache_control: optional BetaCacheControlEphemeral or null`

                        Create a cache control breakpoint at this content block.

                      - `defer_loading: optional boolean`

                        If true, tool will not be included in initial system prompt. Only loaded when returned via tool_reference from tool search.

                      - `input_examples: optional array of map[unknown]`

                      - `strict: optional boolean`

                        When true, guarantees schema validation on tool names and inputs

                    - `BetaCodeExecutionTool20250522 object`

                      - `type: "code_execution_20250522"`

                      - `name: "code_execution"`

                        Name of the tool.

                        This is how the tool will be called by the model and in `tool_use` blocks.

                      - `allowed_callers: optional array of "direct" or "code_execution_20250825" or "code_execution_20260120" or "code_execution_20260521"`

                        - `"direct"`

                        - `"code_execution_20250825"`

                        - `"code_execution_20260120"`

                        - `"code_execution_20260521"`

                      - `cache_control: optional BetaCacheControlEphemeral or null`

                        Create a cache control breakpoint at this content block.

                      - `defer_loading: optional boolean`

                        If true, tool will not be included in initial system prompt. Only loaded when returned via tool_reference from tool search.

                      - `strict: optional boolean`

                        When true, guarantees schema validation on tool names and inputs

                    - `BetaCodeExecutionTool20250825 object`

                      - `type: "code_execution_20250825"`

                      - `name: "code_execution"`

                        Name of the tool.

                        This is how the tool will be called by the model and in `tool_use` blocks.

                      - `allowed_callers: optional array of "direct" or "code_execution_20250825" or "code_execution_20260120" or "code_execution_20260521"`

                        - `"direct"`

                        - `"code_execution_20250825"`

                        - `"code_execution_20260120"`

                        - `"code_execution_20260521"`

                      - `cache_control: optional BetaCacheControlEphemeral or null`

                        Create a cache control breakpoint at this content block.

                      - `defer_loading: optional boolean`

                        If true, tool will not be included in initial system prompt. Only loaded when returned via tool_reference from tool search.

                      - `strict: optional boolean`

                        When true, guarantees schema validation on tool names and inputs

                    - `BetaCodeExecutionTool20260120 object`

                      A `tools` entry for the code execution tool, version `code_execution_20260120`. It adds REPL state persistence to version `code_execution_20250825`.

                      REPL state persistence applies with programmatic tool calling. With it, the Python interpreter state, such as variable bindings, persists across requests that reuse the container.

                      See the [code execution tool guide](https://platform.claude.com/docs/en/agents-and-tools/tool-use/code-execution-tool?sdk=http#tool-versions) to learn what each tool version adds.

                      - `type: "code_execution_20260120"`

                      - `name: "code_execution"`

                        Name of the tool.

                        This is how the tool will be called by the model and in `tool_use` blocks.

                      - `allowed_callers: optional array of "direct" or "code_execution_20250825" or "code_execution_20260120" or "code_execution_20260521"`

                        - `"direct"`

                        - `"code_execution_20250825"`

                        - `"code_execution_20260120"`

                        - `"code_execution_20260521"`

                      - `cache_control: optional BetaCacheControlEphemeral or null`

                        Create a cache control breakpoint at this content block.

                      - `defer_loading: optional boolean`

                        If true, tool will not be included in initial system prompt. Only loaded when returned via tool_reference from tool search.

                      - `strict: optional boolean`

                        When true, guarantees schema validation on tool names and inputs

                    - `BetaCodeExecutionTool20260521 object`

                      Code execution tool with REPL state persistence.

                      - `type: "code_execution_20260521"`

                      - `name: "code_execution"`

                        Name of the tool.

                        This is how the tool will be called by the model and in `tool_use` blocks.

                      - `allowed_callers: optional array of "direct" or "code_execution_20250825" or "code_execution_20260120" or "code_execution_20260521"`

                        - `"direct"`

                        - `"code_execution_20250825"`

                        - `"code_execution_20260120"`

                        - `"code_execution_20260521"`

                      - `cache_control: optional BetaCacheControlEphemeral or null`

                        Create a cache control breakpoint at this content block.

                      - `defer_loading: optional boolean`

                        If true, tool will not be included in initial system prompt. Only loaded when returned via tool_reference from tool search.

                      - `strict: optional boolean`

                        When true, guarantees schema validation on tool names and inputs

                    - `BetaBrowserToolset20260801 object`

                      The browser toolset: a single `tools[]` entry (carrying no
                      `name`) that declares the browser tool family. The model is served
                      the family's tool with any members disabled via `configs` removed
                      from its schema.

                      - `type: "browser_toolset_20260801"`

                      - `cache_control: optional BetaCacheControlEphemeral or null`

                        Create a cache control breakpoint at this content block.

                      - `configs: optional BetaBrowserToolsetConfigs or null`

                        Sparse per-member overrides, keyed by member name. Absent, null, and {} are equivalent; a member's defaults apply wherever its key is absent.

                        - `type: optional BetaBrowserTypeConfig or null`

                          `type`'s config overrides.

                          - `defer_loading: optional boolean or null`

                            Defer loading for this member. Must resolve to the same value on every enabled member of the toolset.

                          - `enabled: optional boolean or null`

                            Whether this member is offered to the model. Default is per member, per the toolset's documentation. A member whose enabled resolves false is withheld from the served schema.

                        - `close_tab: optional BetaBrowserCloseTabConfig or null`

                          `close_tab`'s config overrides.

                          - `defer_loading: optional boolean or null`

                            Defer loading for this member. Must resolve to the same value on every enabled member of the toolset.

                          - `enabled: optional boolean or null`

                            Whether this member is offered to the model. Default is per member, per the toolset's documentation. A member whose enabled resolves false is withheld from the served schema.

                        - `double_click: optional BetaBrowserDoubleClickConfig or null`

                          `double_click`'s config overrides.

                          - `defer_loading: optional boolean or null`

                            Defer loading for this member. Must resolve to the same value on every enabled member of the toolset.

                          - `enabled: optional boolean or null`

                            Whether this member is offered to the model. Default is per member, per the toolset's documentation. A member whose enabled resolves false is withheld from the served schema.

                        - `file_upload: optional BetaBrowserFileUploadConfig or null`

                          `file_upload`'s config overrides.

                          - `defer_loading: optional boolean or null`

                            Defer loading for this member. Must resolve to the same value on every enabled member of the toolset.

                          - `enabled: optional boolean or null`

                            Whether this member is offered to the model. Default is per member, per the toolset's documentation. A member whose enabled resolves false is withheld from the served schema.

                        - `find: optional BetaBrowserFindConfig or null`

                          `find`'s config overrides.

                          - `defer_loading: optional boolean or null`

                            Defer loading for this member. Must resolve to the same value on every enabled member of the toolset.

                          - `enabled: optional boolean or null`

                            Whether this member is offered to the model. Default is per member, per the toolset's documentation. A member whose enabled resolves false is withheld from the served schema.

                        - `form_input: optional BetaBrowserFormInputConfig or null`

                          `form_input`'s config overrides.

                          - `defer_loading: optional boolean or null`

                            Defer loading for this member. Must resolve to the same value on every enabled member of the toolset.

                          - `enabled: optional boolean or null`

                            Whether this member is offered to the model. Default is per member, per the toolset's documentation. A member whose enabled resolves false is withheld from the served schema.

                        - `get_page_text: optional BetaBrowserGetPageTextConfig or null`

                          `get_page_text`'s config overrides.

                          - `defer_loading: optional boolean or null`

                            Defer loading for this member. Must resolve to the same value on every enabled member of the toolset.

                          - `enabled: optional boolean or null`

                            Whether this member is offered to the model. Default is per member, per the toolset's documentation. A member whose enabled resolves false is withheld from the served schema.

                        - `hold_key: optional BetaBrowserHoldKeyConfig or null`

                          `hold_key`'s config overrides.

                          - `defer_loading: optional boolean or null`

                            Defer loading for this member. Must resolve to the same value on every enabled member of the toolset.

                          - `enabled: optional boolean or null`

                            Whether this member is offered to the model. Default is per member, per the toolset's documentation. A member whose enabled resolves false is withheld from the served schema.

                        - `hover: optional BetaBrowserHoverConfig or null`

                          `hover`'s config overrides.

                          - `defer_loading: optional boolean or null`

                            Defer loading for this member. Must resolve to the same value on every enabled member of the toolset.

                          - `enabled: optional boolean or null`

                            Whether this member is offered to the model. Default is per member, per the toolset's documentation. A member whose enabled resolves false is withheld from the served schema.

                        - `javascript_exec: optional BetaBrowserJavaScriptExecConfig or null`

                          `javascript_exec`'s config overrides.

                          - `defer_loading: optional boolean or null`

                            Defer loading for this member. Must resolve to the same value on every enabled member of the toolset.

                          - `enabled: optional boolean or null`

                            Whether this member is offered to the model. Default is per member, per the toolset's documentation. A member whose enabled resolves false is withheld from the served schema.

                        - `key: optional BetaBrowserKeyConfig or null`

                          `key`'s config overrides.

                          - `defer_loading: optional boolean or null`

                            Defer loading for this member. Must resolve to the same value on every enabled member of the toolset.

                          - `enabled: optional boolean or null`

                            Whether this member is offered to the model. Default is per member, per the toolset's documentation. A member whose enabled resolves false is withheld from the served schema.

                        - `left_click: optional BetaBrowserLeftClickConfig or null`

                          `left_click`'s config overrides.

                          - `defer_loading: optional boolean or null`

                            Defer loading for this member. Must resolve to the same value on every enabled member of the toolset.

                          - `enabled: optional boolean or null`

                            Whether this member is offered to the model. Default is per member, per the toolset's documentation. A member whose enabled resolves false is withheld from the served schema.

                        - `left_click_drag: optional BetaBrowserLeftClickDragConfig or null`

                          `left_click_drag`'s config overrides.

                          - `defer_loading: optional boolean or null`

                            Defer loading for this member. Must resolve to the same value on every enabled member of the toolset.

                          - `enabled: optional boolean or null`

                            Whether this member is offered to the model. Default is per member, per the toolset's documentation. A member whose enabled resolves false is withheld from the served schema.

                        - `left_mouse_down: optional BetaBrowserLeftMouseDownConfig or null`

                          `left_mouse_down`'s config overrides.

                          - `defer_loading: optional boolean or null`

                            Defer loading for this member. Must resolve to the same value on every enabled member of the toolset.

                          - `enabled: optional boolean or null`

                            Whether this member is offered to the model. Default is per member, per the toolset's documentation. A member whose enabled resolves false is withheld from the served schema.

                        - `left_mouse_up: optional BetaBrowserLeftMouseUpConfig or null`

                          `left_mouse_up`'s config overrides.

                          - `defer_loading: optional boolean or null`

                            Defer loading for this member. Must resolve to the same value on every enabled member of the toolset.

                          - `enabled: optional boolean or null`

                            Whether this member is offered to the model. Default is per member, per the toolset's documentation. A member whose enabled resolves false is withheld from the served schema.

                        - `list_tabs: optional BetaBrowserListTabsConfig or null`

                          `list_tabs`'s config overrides.

                          - `defer_loading: optional boolean or null`

                            Defer loading for this member. Must resolve to the same value on every enabled member of the toolset.

                          - `enabled: optional boolean or null`

                            Whether this member is offered to the model. Default is per member, per the toolset's documentation. A member whose enabled resolves false is withheld from the served schema.

                        - `middle_click: optional BetaBrowserMiddleClickConfig or null`

                          `middle_click`'s config overrides.

                          - `defer_loading: optional boolean or null`

                            Defer loading for this member. Must resolve to the same value on every enabled member of the toolset.

                          - `enabled: optional boolean or null`

                            Whether this member is offered to the model. Default is per member, per the toolset's documentation. A member whose enabled resolves false is withheld from the served schema.

                        - `mouse_move: optional BetaBrowserMouseMoveConfig or null`

                          `mouse_move`'s config overrides.

                          - `defer_loading: optional boolean or null`

                            Defer loading for this member. Must resolve to the same value on every enabled member of the toolset.

                          - `enabled: optional boolean or null`

                            Whether this member is offered to the model. Default is per member, per the toolset's documentation. A member whose enabled resolves false is withheld from the served schema.

                        - `navigate: optional BetaBrowserNavigateConfig or null`

                          `navigate`'s config overrides.

                          - `defer_loading: optional boolean or null`

                            Defer loading for this member. Must resolve to the same value on every enabled member of the toolset.

                          - `enabled: optional boolean or null`

                            Whether this member is offered to the model. Default is per member, per the toolset's documentation. A member whose enabled resolves false is withheld from the served schema.

                        - `new_tab: optional BetaBrowserNewTabConfig or null`

                          `new_tab`'s config overrides.

                          - `defer_loading: optional boolean or null`

                            Defer loading for this member. Must resolve to the same value on every enabled member of the toolset.

                          - `enabled: optional boolean or null`

                            Whether this member is offered to the model. Default is per member, per the toolset's documentation. A member whose enabled resolves false is withheld from the served schema.

                        - `read_console: optional BetaBrowserReadConsoleConfig or null`

                          `read_console`'s config overrides.

                          - `defer_loading: optional boolean or null`

                            Defer loading for this member. Must resolve to the same value on every enabled member of the toolset.

                          - `enabled: optional boolean or null`

                            Whether this member is offered to the model. Default is per member, per the toolset's documentation. A member whose enabled resolves false is withheld from the served schema.

                        - `read_network: optional BetaBrowserReadNetworkConfig or null`

                          `read_network`'s config overrides.

                          - `defer_loading: optional boolean or null`

                            Defer loading for this member. Must resolve to the same value on every enabled member of the toolset.

                          - `enabled: optional boolean or null`

                            Whether this member is offered to the model. Default is per member, per the toolset's documentation. A member whose enabled resolves false is withheld from the served schema.

                        - `read_page: optional BetaBrowserReadPageConfig or null`

                          `read_page`'s config overrides.

                          - `defer_loading: optional boolean or null`

                            Defer loading for this member. Must resolve to the same value on every enabled member of the toolset.

                          - `enabled: optional boolean or null`

                            Whether this member is offered to the model. Default is per member, per the toolset's documentation. A member whose enabled resolves false is withheld from the served schema.

                        - `right_click: optional BetaBrowserRightClickConfig or null`

                          `right_click`'s config overrides.

                          - `defer_loading: optional boolean or null`

                            Defer loading for this member. Must resolve to the same value on every enabled member of the toolset.

                          - `enabled: optional boolean or null`

                            Whether this member is offered to the model. Default is per member, per the toolset's documentation. A member whose enabled resolves false is withheld from the served schema.

                        - `screenshot: optional BetaBrowserScreenshotConfig or null`

                          `screenshot`'s config overrides.

                          - `defer_loading: optional boolean or null`

                            Defer loading for this member. Must resolve to the same value on every enabled member of the toolset.

                          - `enabled: optional boolean or null`

                            Whether this member is offered to the model. Default is per member, per the toolset's documentation. A member whose enabled resolves false is withheld from the served schema.

                        - `scroll: optional BetaBrowserScrollConfig or null`

                          `scroll`'s config overrides.

                          - `defer_loading: optional boolean or null`

                            Defer loading for this member. Must resolve to the same value on every enabled member of the toolset.

                          - `enabled: optional boolean or null`

                            Whether this member is offered to the model. Default is per member, per the toolset's documentation. A member whose enabled resolves false is withheld from the served schema.

                        - `scroll_to: optional BetaBrowserScrollToConfig or null`

                          `scroll_to`'s config overrides.

                          - `defer_loading: optional boolean or null`

                            Defer loading for this member. Must resolve to the same value on every enabled member of the toolset.

                          - `enabled: optional boolean or null`

                            Whether this member is offered to the model. Default is per member, per the toolset's documentation. A member whose enabled resolves false is withheld from the served schema.

                        - `switch_tab: optional BetaBrowserSwitchTabConfig or null`

                          `switch_tab`'s config overrides.

                          - `defer_loading: optional boolean or null`

                            Defer loading for this member. Must resolve to the same value on every enabled member of the toolset.

                          - `enabled: optional boolean or null`

                            Whether this member is offered to the model. Default is per member, per the toolset's documentation. A member whose enabled resolves false is withheld from the served schema.

                        - `triple_click: optional BetaBrowserTripleClickConfig or null`

                          `triple_click`'s config overrides.

                          - `defer_loading: optional boolean or null`

                            Defer loading for this member. Must resolve to the same value on every enabled member of the toolset.

                          - `enabled: optional boolean or null`

                            Whether this member is offered to the model. Default is per member, per the toolset's documentation. A member whose enabled resolves false is withheld from the served schema.

                        - `wait: optional BetaBrowserWaitConfig or null`

                          `wait`'s config overrides.

                          - `defer_loading: optional boolean or null`

                            Defer loading for this member. Must resolve to the same value on every enabled member of the toolset.

                          - `enabled: optional boolean or null`

                            Whether this member is offered to the model. Default is per member, per the toolset's documentation. A member whose enabled resolves false is withheld from the served schema.

                        - `zoom: optional BetaBrowserZoomConfig or null`

                          `zoom`'s config overrides.

                          - `defer_loading: optional boolean or null`

                            Defer loading for this member. Must resolve to the same value on every enabled member of the toolset.

                          - `enabled: optional boolean or null`

                            Whether this member is offered to the model. Default is per member, per the toolset's documentation. A member whose enabled resolves false is withheld from the served schema.

                    - `BetaToolComputerUse20241022 object`

                      - `type: "computer_20241022"`

                      - `display_height_px: number`

                        The height of the display in pixels.

                        minimum: 1

                      - `display_width_px: number`

                        The width of the display in pixels.

                        minimum: 1

                      - `name: "computer"`

                        Name of the tool.

                        This is how the tool will be called by the model and in `tool_use` blocks.

                      - `allowed_callers: optional array of "direct" or "code_execution_20250825" or "code_execution_20260120" or "code_execution_20260521"`

                        - `"direct"`

                        - `"code_execution_20250825"`

                        - `"code_execution_20260120"`

                        - `"code_execution_20260521"`

                      - `cache_control: optional BetaCacheControlEphemeral or null`

                        Create a cache control breakpoint at this content block.

                      - `defer_loading: optional boolean`

                        If true, tool will not be included in initial system prompt. Only loaded when returned via tool_reference from tool search.

                      - `display_number: optional number or null`

                        The X11 display number (e.g. 0, 1) for the display.

                        minimum: 0

                      - `input_examples: optional array of map[unknown]`

                      - `strict: optional boolean`

                        When true, guarantees schema validation on tool names and inputs

                    - `BetaMemoryTool20250818 object`

                      - `type: "memory_20250818"`

                      - `name: "memory"`

                        Name of the tool.

                        This is how the tool will be called by the model and in `tool_use` blocks.

                      - `allowed_callers: optional array of "direct" or "code_execution_20250825" or "code_execution_20260120" or "code_execution_20260521"`

                        - `"direct"`

                        - `"code_execution_20250825"`

                        - `"code_execution_20260120"`

                        - `"code_execution_20260521"`

                      - `cache_control: optional BetaCacheControlEphemeral or null`

                        Create a cache control breakpoint at this content block.

                      - `defer_loading: optional boolean`

                        If true, tool will not be included in initial system prompt. Only loaded when returned via tool_reference from tool search.

                      - `input_examples: optional array of map[unknown]`

                      - `strict: optional boolean`

                        When true, guarantees schema validation on tool names and inputs

                    - `BetaToolComputerUse20250124 object`

                      - `type: "computer_20250124"`

                      - `display_height_px: number`

                        The height of the display in pixels.

                        minimum: 1

                      - `display_width_px: number`

                        The width of the display in pixels.

                        minimum: 1

                      - `name: "computer"`

                        Name of the tool.

                        This is how the tool will be called by the model and in `tool_use` blocks.

                      - `allowed_callers: optional array of "direct" or "code_execution_20250825" or "code_execution_20260120" or "code_execution_20260521"`

                        - `"direct"`

                        - `"code_execution_20250825"`

                        - `"code_execution_20260120"`

                        - `"code_execution_20260521"`

                      - `cache_control: optional BetaCacheControlEphemeral or null`

                        Create a cache control breakpoint at this content block.

                      - `defer_loading: optional boolean`

                        If true, tool will not be included in initial system prompt. Only loaded when returned via tool_reference from tool search.

                      - `display_number: optional number or null`

                        The X11 display number (e.g. 0, 1) for the display.

                        minimum: 0

                      - `input_examples: optional array of map[unknown]`

                      - `strict: optional boolean`

                        When true, guarantees schema validation on tool names and inputs

                    - `BetaToolTextEditor20241022 object`

                      - `type: "text_editor_20241022"`

                      - `name: "str_replace_editor"`

                        Name of the tool.

                        This is how the tool will be called by the model and in `tool_use` blocks.

                      - `allowed_callers: optional array of "direct" or "code_execution_20250825" or "code_execution_20260120" or "code_execution_20260521"`

                        - `"direct"`

                        - `"code_execution_20250825"`

                        - `"code_execution_20260120"`

                        - `"code_execution_20260521"`

                      - `cache_control: optional BetaCacheControlEphemeral or null`

                        Create a cache control breakpoint at this content block.

                      - `defer_loading: optional boolean`

                        If true, tool will not be included in initial system prompt. Only loaded when returned via tool_reference from tool search.

                      - `input_examples: optional array of map[unknown]`

                      - `strict: optional boolean`

                        When true, guarantees schema validation on tool names and inputs

                    - `BetaToolComputerUse20251124 object`

                      - `type: "computer_20251124"`

                      - `display_height_px: number`

                        The height of the display in pixels.

                        minimum: 1

                      - `display_width_px: number`

                        The width of the display in pixels.

                        minimum: 1

                      - `name: "computer"`

                        Name of the tool.

                        This is how the tool will be called by the model and in `tool_use` blocks.

                      - `allowed_callers: optional array of "direct" or "code_execution_20250825" or "code_execution_20260120" or "code_execution_20260521"`

                        - `"direct"`

                        - `"code_execution_20250825"`

                        - `"code_execution_20260120"`

                        - `"code_execution_20260521"`

                      - `cache_control: optional BetaCacheControlEphemeral or null`

                        Create a cache control breakpoint at this content block.

                      - `defer_loading: optional boolean`

                        If true, tool will not be included in initial system prompt. Only loaded when returned via tool_reference from tool search.

                      - `display_number: optional number or null`

                        The X11 display number (e.g. 0, 1) for the display.

                        minimum: 0

                      - `enable_zoom: optional boolean`

                        Whether to enable an action to take a zoomed-in screenshot of the screen.

                      - `input_examples: optional array of map[unknown]`

                      - `strict: optional boolean`

                        When true, guarantees schema validation on tool names and inputs

                    - `BetaComputerToolset20260801 object`

                      The computer toolset: a single `tools[]` entry (carrying no
                      `name`) that declares the computer tool family. The model is
                      served the family's tool with any members disabled via `configs`
                      removed from its schema. Every member is enabled by default, zoom
                      included. The single-tool options `display_number` and
                      `enable_zoom` are not fields of a toolset entry — it carries only
                      `type`, `configs`, and `cache_control`; zoom is controlled
                      via `configs.zoom.enabled`.

                      - `type: "computer_toolset_20260801"`

                      - `cache_control: optional BetaCacheControlEphemeral or null`

                        Create a cache control breakpoint at this content block.

                      - `configs: optional BetaComputerToolsetConfigs or null`

                        Sparse per-member overrides, keyed by member name. Absent, null, and {} are equivalent; a member's defaults apply wherever its key is absent.

                        - `type: optional BetaComputerTypeConfig or null`

                          `type`'s config overrides.

                          - `defer_loading: optional boolean or null`

                            Defer loading for this member. Must resolve to the same value on every enabled member of the toolset.

                          - `enabled: optional boolean or null`

                            Whether this member is offered to the model. Default is per member, per the toolset's documentation. A member whose enabled resolves false is withheld from the served schema.

                        - `cursor_position: optional BetaComputerCursorPositionConfig or null`

                          `cursor_position`'s config overrides.

                          - `defer_loading: optional boolean or null`

                            Defer loading for this member. Must resolve to the same value on every enabled member of the toolset.

                          - `enabled: optional boolean or null`

                            Whether this member is offered to the model. Default is per member, per the toolset's documentation. A member whose enabled resolves false is withheld from the served schema.

                        - `double_click: optional BetaComputerDoubleClickConfig or null`

                          `double_click`'s config overrides.

                          - `defer_loading: optional boolean or null`

                            Defer loading for this member. Must resolve to the same value on every enabled member of the toolset.

                          - `enabled: optional boolean or null`

                            Whether this member is offered to the model. Default is per member, per the toolset's documentation. A member whose enabled resolves false is withheld from the served schema.

                        - `hold_key: optional BetaComputerHoldKeyConfig or null`

                          `hold_key`'s config overrides.

                          - `defer_loading: optional boolean or null`

                            Defer loading for this member. Must resolve to the same value on every enabled member of the toolset.

                          - `enabled: optional boolean or null`

                            Whether this member is offered to the model. Default is per member, per the toolset's documentation. A member whose enabled resolves false is withheld from the served schema.

                        - `key: optional BetaComputerKeyConfig or null`

                          `key`'s config overrides.

                          - `defer_loading: optional boolean or null`

                            Defer loading for this member. Must resolve to the same value on every enabled member of the toolset.

                          - `enabled: optional boolean or null`

                            Whether this member is offered to the model. Default is per member, per the toolset's documentation. A member whose enabled resolves false is withheld from the served schema.

                        - `left_click: optional BetaComputerLeftClickConfig or null`

                          `left_click`'s config overrides.

                          - `defer_loading: optional boolean or null`

                            Defer loading for this member. Must resolve to the same value on every enabled member of the toolset.

                          - `enabled: optional boolean or null`

                            Whether this member is offered to the model. Default is per member, per the toolset's documentation. A member whose enabled resolves false is withheld from the served schema.

                        - `left_click_drag: optional BetaComputerLeftClickDragConfig or null`

                          `left_click_drag`'s config overrides.

                          - `defer_loading: optional boolean or null`

                            Defer loading for this member. Must resolve to the same value on every enabled member of the toolset.

                          - `enabled: optional boolean or null`

                            Whether this member is offered to the model. Default is per member, per the toolset's documentation. A member whose enabled resolves false is withheld from the served schema.

                        - `left_mouse_down: optional BetaComputerLeftMouseDownConfig or null`

                          `left_mouse_down`'s config overrides.

                          - `defer_loading: optional boolean or null`

                            Defer loading for this member. Must resolve to the same value on every enabled member of the toolset.

                          - `enabled: optional boolean or null`

                            Whether this member is offered to the model. Default is per member, per the toolset's documentation. A member whose enabled resolves false is withheld from the served schema.

                        - `left_mouse_up: optional BetaComputerLeftMouseUpConfig or null`

                          `left_mouse_up`'s config overrides.

                          - `defer_loading: optional boolean or null`

                            Defer loading for this member. Must resolve to the same value on every enabled member of the toolset.

                          - `enabled: optional boolean or null`

                            Whether this member is offered to the model. Default is per member, per the toolset's documentation. A member whose enabled resolves false is withheld from the served schema.

                        - `middle_click: optional BetaComputerMiddleClickConfig or null`

                          `middle_click`'s config overrides.

                          - `defer_loading: optional boolean or null`

                            Defer loading for this member. Must resolve to the same value on every enabled member of the toolset.

                          - `enabled: optional boolean or null`

                            Whether this member is offered to the model. Default is per member, per the toolset's documentation. A member whose enabled resolves false is withheld from the served schema.

                        - `mouse_move: optional BetaComputerMouseMoveConfig or null`

                          `mouse_move`'s config overrides.

                          - `defer_loading: optional boolean or null`

                            Defer loading for this member. Must resolve to the same value on every enabled member of the toolset.

                          - `enabled: optional boolean or null`

                            Whether this member is offered to the model. Default is per member, per the toolset's documentation. A member whose enabled resolves false is withheld from the served schema.

                        - `right_click: optional BetaComputerRightClickConfig or null`

                          `right_click`'s config overrides.

                          - `defer_loading: optional boolean or null`

                            Defer loading for this member. Must resolve to the same value on every enabled member of the toolset.

                          - `enabled: optional boolean or null`

                            Whether this member is offered to the model. Default is per member, per the toolset's documentation. A member whose enabled resolves false is withheld from the served schema.

                        - `screenshot: optional BetaComputerScreenshotConfig or null`

                          `screenshot`'s config overrides.

                          - `defer_loading: optional boolean or null`

                            Defer loading for this member. Must resolve to the same value on every enabled member of the toolset.

                          - `enabled: optional boolean or null`

                            Whether this member is offered to the model. Default is per member, per the toolset's documentation. A member whose enabled resolves false is withheld from the served schema.

                        - `scroll: optional BetaComputerScrollConfig or null`

                          `scroll`'s config overrides.

                          - `defer_loading: optional boolean or null`

                            Defer loading for this member. Must resolve to the same value on every enabled member of the toolset.

                          - `enabled: optional boolean or null`

                            Whether this member is offered to the model. Default is per member, per the toolset's documentation. A member whose enabled resolves false is withheld from the served schema.

                        - `triple_click: optional BetaComputerTripleClickConfig or null`

                          `triple_click`'s config overrides.

                          - `defer_loading: optional boolean or null`

                            Defer loading for this member. Must resolve to the same value on every enabled member of the toolset.

                          - `enabled: optional boolean or null`

                            Whether this member is offered to the model. Default is per member, per the toolset's documentation. A member whose enabled resolves false is withheld from the served schema.

                        - `wait: optional BetaComputerWaitConfig or null`

                          `wait`'s config overrides.

                          - `defer_loading: optional boolean or null`

                            Defer loading for this member. Must resolve to the same value on every enabled member of the toolset.

                          - `enabled: optional boolean or null`

                            Whether this member is offered to the model. Default is per member, per the toolset's documentation. A member whose enabled resolves false is withheld from the served schema.

                        - `zoom: optional BetaComputerZoomConfig or null`

                          `zoom`'s config overrides.

                          - `defer_loading: optional boolean or null`

                            Defer loading for this member. Must resolve to the same value on every enabled member of the toolset.

                          - `enabled: optional boolean or null`

                            Whether this member is offered to the model. Default is per member, per the toolset's documentation. A member whose enabled resolves false is withheld from the served schema.

                    - `BetaToolTextEditor20250124 object`

                      - `type: "text_editor_20250124"`

                      - `name: "str_replace_editor"`

                        Name of the tool.

                        This is how the tool will be called by the model and in `tool_use` blocks.

                      - `allowed_callers: optional array of "direct" or "code_execution_20250825" or "code_execution_20260120" or "code_execution_20260521"`

                        - `"direct"`

                        - `"code_execution_20250825"`

                        - `"code_execution_20260120"`

                        - `"code_execution_20260521"`

                      - `cache_control: optional BetaCacheControlEphemeral or null`

                        Create a cache control breakpoint at this content block.

                      - `defer_loading: optional boolean`

                        If true, tool will not be included in initial system prompt. Only loaded when returned via tool_reference from tool search.

                      - `input_examples: optional array of map[unknown]`

                      - `strict: optional boolean`

                        When true, guarantees schema validation on tool names and inputs

                    - `BetaToolTextEditor20250429 object`

                      - `type: "text_editor_20250429"`

                      - `name: "str_replace_based_edit_tool"`

                        Name of the tool.

                        This is how the tool will be called by the model and in `tool_use` blocks.

                      - `allowed_callers: optional array of "direct" or "code_execution_20250825" or "code_execution_20260120" or "code_execution_20260521"`

                        - `"direct"`

                        - `"code_execution_20250825"`

                        - `"code_execution_20260120"`

                        - `"code_execution_20260521"`

                      - `cache_control: optional BetaCacheControlEphemeral or null`

                        Create a cache control breakpoint at this content block.

                      - `defer_loading: optional boolean`

                        If true, tool will not be included in initial system prompt. Only loaded when returned via tool_reference from tool search.

                      - `input_examples: optional array of map[unknown]`

                      - `strict: optional boolean`

                        When true, guarantees schema validation on tool names and inputs

                    - `BetaToolTextEditor20250728 object`

                      - `type: "text_editor_20250728"`

                      - `name: "str_replace_based_edit_tool"`

                        Name of the tool.

                        This is how the tool will be called by the model and in `tool_use` blocks.

                      - `allowed_callers: optional array of "direct" or "code_execution_20250825" or "code_execution_20260120" or "code_execution_20260521"`

                        - `"direct"`

                        - `"code_execution_20250825"`

                        - `"code_execution_20260120"`

                        - `"code_execution_20260521"`

                      - `cache_control: optional BetaCacheControlEphemeral or null`

                        Create a cache control breakpoint at this content block.

                      - `defer_loading: optional boolean`

                        If true, tool will not be included in initial system prompt. Only loaded when returned via tool_reference from tool search.

                      - `input_examples: optional array of map[unknown]`

                      - `max_characters: optional number or null`

                        Maximum number of characters to display when viewing a file. If not specified, defaults to displaying the full file.

                        minimum: 1

                      - `strict: optional boolean`

                        When true, guarantees schema validation on tool names and inputs

                    - `BetaWebSearchTool20250305 object`

                      - `type: "web_search_20250305"`

                      - `name: "web_search"`

                        Name of the tool.

                        This is how the tool will be called by the model and in `tool_use` blocks.

                      - `allowed_callers: optional array of "direct" or "code_execution_20250825" or "code_execution_20260120" or "code_execution_20260521"`

                        - `"direct"`

                        - `"code_execution_20250825"`

                        - `"code_execution_20260120"`

                        - `"code_execution_20260521"`

                      - `allowed_domains: optional array of string or null`

                        If provided, only these domains will be included in results. Cannot be used alongside `blocked_domains`.

                      - `blocked_domains: optional array of string or null`

                        If provided, these domains will never appear in results. Cannot be used alongside `allowed_domains`.

                      - `cache_control: optional BetaCacheControlEphemeral or null`

                        Create a cache control breakpoint at this content block.

                      - `defer_loading: optional boolean`

                        If true, tool will not be included in initial system prompt. Only loaded when returned via tool_reference from tool search.

                      - `max_uses: optional number or null`

                        Maximum number of times the tool can be used in the API request.

                        minimum: 1

                      - `strict: optional boolean`

                        When true, guarantees schema validation on tool names and inputs

                      - `user_location: optional BetaUserLocation or null`

                        Parameters for the user's location. Used to provide more relevant search results.

                        - `type: "approximate"`

                        - `city: optional string or null`

                          The city of the user.

                          minLength: 1, maxLength: 255

                        - `country: optional string or null`

                          The two letter [ISO country code](https://en.wikipedia.org/wiki/ISO_3166-1_alpha-2) of the user.

                          minLength: 2, maxLength: 2

                        - `region: optional string or null`

                          The region of the user.

                          minLength: 1, maxLength: 255

                        - `timezone: optional string or null`

                          The [IANA timezone](https://nodatime.org/TimeZones) of the user.

                          minLength: 1, maxLength: 255

                    - `BetaWebFetchTool20250910 object`

                      - `type: "web_fetch_20250910"`

                      - `name: "web_fetch"`

                        Name of the tool.

                        This is how the tool will be called by the model and in `tool_use` blocks.

                      - `allowed_callers: optional array of "direct" or "code_execution_20250825" or "code_execution_20260120" or "code_execution_20260521"`

                        - `"direct"`

                        - `"code_execution_20250825"`

                        - `"code_execution_20260120"`

                        - `"code_execution_20260521"`

                      - `allowed_domains: optional array of string or null`

                        List of domains to allow fetching from

                      - `blocked_domains: optional array of string or null`

                        List of domains to block fetching from

                      - `cache_control: optional BetaCacheControlEphemeral or null`

                        Create a cache control breakpoint at this content block.

                      - `citations: optional BetaCitationsConfigParam or null`

                        Citations configuration for fetched documents. Citations are disabled by default.

                      - `defer_loading: optional boolean`

                        If true, tool will not be included in initial system prompt. Only loaded when returned via tool_reference from tool search.

                      - `max_content_tokens: optional number or null`

                        Maximum number of tokens used by including web page text content in the context. The limit is approximate and does not apply to binary content such as PDFs.

                        minimum: 1

                      - `max_uses: optional number or null`

                        Maximum number of times the tool can be used in the API request.

                        minimum: 1

                      - `strict: optional boolean`

                        When true, guarantees schema validation on tool names and inputs

                      - `url_sources: optional BetaWebFetchURLSources or null`

                        Which sources contribute to the set of URLs the tool may fetch. Omitted means every source.

                        - `client_tool_results: optional BetaWebFetchURLSourceAll or BetaWebFetchURLSourceNone or BetaWebFetchURLSourceOnly or BetaWebFetchURLSourceExcept`

                          Which client tools' results contribute fetchable URLs: "all", "none", or an only or except list of client tool names from tools[].

                          - `BetaWebFetchURLSourceAll object`

                            The `url_sources` variant under which a source contributes in
                            full: every result of the tool filter's source, or all user input.

                            - `type: "all"`

                          - `BetaWebFetchURLSourceNone object`

                            The `url_sources` variant under which a source contributes nothing:
                            no result of the tool filter's source, or no user input.

                            - `type: "none"`

                          - `BetaWebFetchURLSourceOnly object`

                            The tool filter variant under which only the named tools' results
                            contribute.

                            - `type: "only"`

                            - `tools: array of BetaWebFetchURLSourceToolReference`

                              - `type: "tool_reference"`

                              - `name: string`

                          - `BetaWebFetchURLSourceExcept object`

                            The tool filter variant under which every result but the named
                            tools' contributes.

                            - `type: "except"`

                            - `tools: array of BetaWebFetchURLSourceToolReference`

                              - `type: "tool_reference"`

                              - `name: string`

                        - `server_tool_results: optional BetaWebFetchURLSourceAll or BetaWebFetchURLSourceNone or BetaWebFetchURLSourceOnly or BetaWebFetchURLSourceExcept`

                          Which server tools' results contribute fetchable URLs: "all", "none", or an only or except list of server tool names from tools[]; only web_search and web_fetch results ever contribute.

                          - `BetaWebFetchURLSourceAll object`

                            The `url_sources` variant under which a source contributes in
                            full: every result of the tool filter's source, or all user input.

                          - `BetaWebFetchURLSourceNone object`

                            The `url_sources` variant under which a source contributes nothing:
                            no result of the tool filter's source, or no user input.

                          - `BetaWebFetchURLSourceOnly object`

                            The tool filter variant under which only the named tools' results
                            contribute.

                          - `BetaWebFetchURLSourceExcept object`

                            The tool filter variant under which every result but the named
                            tools' contributes.

                        - `user_input: optional BetaWebFetchURLSourceAll or BetaWebFetchURLSourceNone`

                          Whether URLs in user messages are fetchable: "all" or "none".

                          - `BetaWebFetchURLSourceAll object`

                            The `url_sources` variant under which a source contributes in
                            full: every result of the tool filter's source, or all user input.

                          - `BetaWebFetchURLSourceNone object`

                            The `url_sources` variant under which a source contributes nothing:
                            no result of the tool filter's source, or no user input.

                    - `BetaWebSearchTool20260209 object`

                      - `type: "web_search_20260209"`

                      - `name: "web_search"`

                        Name of the tool.

                        This is how the tool will be called by the model and in `tool_use` blocks.

                      - `allowed_callers: optional array of "direct" or "code_execution_20250825" or "code_execution_20260120" or "code_execution_20260521"`

                        - `"direct"`

                        - `"code_execution_20250825"`

                        - `"code_execution_20260120"`

                        - `"code_execution_20260521"`

                      - `allowed_domains: optional array of string or null`

                        If provided, only these domains will be included in results. Cannot be used alongside `blocked_domains`.

                      - `blocked_domains: optional array of string or null`

                        If provided, these domains will never appear in results. Cannot be used alongside `allowed_domains`.

                      - `cache_control: optional BetaCacheControlEphemeral or null`

                        Create a cache control breakpoint at this content block.

                      - `defer_loading: optional boolean`

                        If true, tool will not be included in initial system prompt. Only loaded when returned via tool_reference from tool search.

                      - `max_uses: optional number or null`

                        Maximum number of times the tool can be used in the API request.

                        minimum: 1

                      - `strict: optional boolean`

                        When true, guarantees schema validation on tool names and inputs

                      - `user_location: optional BetaUserLocation or null`

                        Parameters for the user's location. Used to provide more relevant search results.

                    - `BetaWebFetchTool20260209 object`

                      - `type: "web_fetch_20260209"`

                      - `name: "web_fetch"`

                        Name of the tool.

                        This is how the tool will be called by the model and in `tool_use` blocks.

                      - `allowed_callers: optional array of "direct" or "code_execution_20250825" or "code_execution_20260120" or "code_execution_20260521"`

                        - `"direct"`

                        - `"code_execution_20250825"`

                        - `"code_execution_20260120"`

                        - `"code_execution_20260521"`

                      - `allowed_domains: optional array of string or null`

                        List of domains to allow fetching from

                      - `blocked_domains: optional array of string or null`

                        List of domains to block fetching from

                      - `cache_control: optional BetaCacheControlEphemeral or null`

                        Create a cache control breakpoint at this content block.

                      - `citations: optional BetaCitationsConfigParam or null`

                        Citations configuration for fetched documents. Citations are disabled by default.

                      - `defer_loading: optional boolean`

                        If true, tool will not be included in initial system prompt. Only loaded when returned via tool_reference from tool search.

                      - `max_content_tokens: optional number or null`

                        Maximum number of tokens used by including web page text content in the context. The limit is approximate and does not apply to binary content such as PDFs.

                        minimum: 1

                      - `max_uses: optional number or null`

                        Maximum number of times the tool can be used in the API request.

                        minimum: 1

                      - `strict: optional boolean`

                        When true, guarantees schema validation on tool names and inputs

                      - `url_sources: optional BetaWebFetchURLSources or null`

                        Which sources contribute to the set of URLs the tool may fetch. Omitted means every source.

                    - `BetaWebFetchTool20260309 object`

                      Web fetch tool with use_cache parameter for bypassing cached content.

                      - `type: "web_fetch_20260309"`

                      - `name: "web_fetch"`

                        Name of the tool.

                        This is how the tool will be called by the model and in `tool_use` blocks.

                      - `allowed_callers: optional array of "direct" or "code_execution_20250825" or "code_execution_20260120" or "code_execution_20260521"`

                        - `"direct"`

                        - `"code_execution_20250825"`

                        - `"code_execution_20260120"`

                        - `"code_execution_20260521"`

                      - `allowed_domains: optional array of string or null`

                        List of domains to allow fetching from

                      - `blocked_domains: optional array of string or null`

                        List of domains to block fetching from

                      - `cache_control: optional BetaCacheControlEphemeral or null`

                        Create a cache control breakpoint at this content block.

                      - `citations: optional BetaCitationsConfigParam or null`

                        Citations configuration for fetched documents. Citations are disabled by default.

                      - `defer_loading: optional boolean`

                        If true, tool will not be included in initial system prompt. Only loaded when returned via tool_reference from tool search.

                      - `max_content_tokens: optional number or null`

                        Maximum number of tokens used by including web page text content in the context. The limit is approximate and does not apply to binary content such as PDFs.

                        minimum: 1

                      - `max_uses: optional number or null`

                        Maximum number of times the tool can be used in the API request.

                        minimum: 1

                      - `strict: optional boolean`

                        When true, guarantees schema validation on tool names and inputs

                      - `url_sources: optional BetaWebFetchURLSources or null`

                        Which sources contribute to the set of URLs the tool may fetch. Omitted means every source.

                      - `use_cache: optional boolean`

                        Whether to use cached content. Set to false to bypass the cache and fetch fresh content. Only set to false when the user explicitly requests fresh content or when fetching rapidly-changing sources.

                    - `BetaWebSearchTool20260318 object`

                      - `type: "web_search_20260318"`

                      - `name: "web_search"`

                        Name of the tool.

                        This is how the tool will be called by the model and in `tool_use` blocks.

                      - `allowed_callers: optional array of "direct" or "code_execution_20250825" or "code_execution_20260120" or "code_execution_20260521"`

                        - `"direct"`

                        - `"code_execution_20250825"`

                        - `"code_execution_20260120"`

                        - `"code_execution_20260521"`

                      - `allowed_domains: optional array of string or null`

                        If provided, only these domains will be included in results. Cannot be used alongside `blocked_domains`.

                      - `blocked_domains: optional array of string or null`

                        If provided, these domains will never appear in results. Cannot be used alongside `allowed_domains`.

                      - `cache_control: optional BetaCacheControlEphemeral or null`

                        Create a cache control breakpoint at this content block.

                      - `defer_loading: optional boolean`

                        If true, tool will not be included in initial system prompt. Only loaded when returned via tool_reference from tool search.

                      - `max_uses: optional number or null`

                        Maximum number of times the tool can be used in the API request.

                        minimum: 1

                      - `response_inclusion: optional "full" or "excluded"`

                        How this tool's result blocks appear in the API response when the result was consumed by a completed code_execution call in the same turn. 'full' returns the complete content (default). 'excluded' drops the nested server_tool_use and result block pair entirely. Results from direct calls, or from code_execution calls that paused before completing, are always returned in full so they can be sent back on the next turn.

                        - `"full"`

                        - `"excluded"`

                      - `strict: optional boolean`

                        When true, guarantees schema validation on tool names and inputs

                      - `user_location: optional BetaUserLocation or null`

                        Parameters for the user's location. Used to provide more relevant search results.

                    - `BetaWebFetchTool20260318 object`

                      - `type: "web_fetch_20260318"`

                      - `name: "web_fetch"`

                        Name of the tool.

                        This is how the tool will be called by the model and in `tool_use` blocks.

                      - `allowed_callers: optional array of "direct" or "code_execution_20250825" or "code_execution_20260120" or "code_execution_20260521"`

                        - `"direct"`

                        - `"code_execution_20250825"`

                        - `"code_execution_20260120"`

                        - `"code_execution_20260521"`

                      - `allowed_domains: optional array of string or null`

                        List of domains to allow fetching from

                      - `blocked_domains: optional array of string or null`

                        List of domains to block fetching from

                      - `cache_control: optional BetaCacheControlEphemeral or null`

                        Create a cache control breakpoint at this content block.

                      - `citations: optional BetaCitationsConfigParam or null`

                        Citations configuration for fetched documents. Citations are disabled by default.

                      - `defer_loading: optional boolean`

                        If true, tool will not be included in initial system prompt. Only loaded when returned via tool_reference from tool search.

                      - `max_content_tokens: optional number or null`

                        Maximum number of tokens used by including web page text content in the context. The limit is approximate and does not apply to binary content such as PDFs.

                        minimum: 1

                      - `max_uses: optional number or null`

                        Maximum number of times the tool can be used in the API request.

                        minimum: 1

                      - `response_inclusion: optional "full" or "excluded"`

                        How this tool's result blocks appear in the API response when the result was consumed by a completed code_execution call in the same turn. 'full' returns the complete content (default). 'excluded' drops the nested server_tool_use and result block pair entirely. Results from direct calls, or from code_execution calls that paused before completing, are always returned in full so they can be sent back on the next turn.

                        - `"full"`

                        - `"excluded"`

                      - `strict: optional boolean`

                        When true, guarantees schema validation on tool names and inputs

                      - `url_sources: optional BetaWebFetchURLSources or null`

                        Which sources contribute to the set of URLs the tool may fetch. Omitted means every source.

                      - `use_cache: optional boolean`

                        Whether to use cached content. Set to false to bypass the cache and fetch fresh content. Only set to false when the user explicitly requests fresh content or when fetching rapidly-changing sources.

                    - `BetaAdvisorTool20260301 object`

                      - `type: "advisor_20260301"`

                      - `model: Model`

                        The model that will complete your prompt.

                        See [models](https://docs.anthropic.com/en/docs/models-overview) for additional details and options.

                        - `"claude-opus-5-6"`

                          Powerful intelligence for coding, knowledge work, and long-running agents

                        - `"claude-sonnet-5-6"`

                          Efficient model for coding and agents

                        - `"claude-fable-5-2"`

                          Built for the most ambitious work in coding, enterprise workflows, and the sciences

                        - `"claude-mythos-5-2"`

                          Built for the most demanding cybersecurity and life sciences research, available through verification programs

                        - `"claude-haiku-5-5"`

                          Fastest model for high-volume, real-time tasks

                        - `"claude-sonnet-5-5"`

                          Efficient model for coding and agents

                        - `"claude-fable-5-1"`

                          Frontier intelligence for ambitious tasks across coding, scientific discovery, and enterprise workflows

                        - `"claude-opus-5-5"`

                          Powerful intelligence for coding, knowledge work, and long-running agents

                        - `"claude-mythos-5-1"`

                          Our most capable model for cybersecurity and biology research, available through trusted access programs

                        - `"claude-sonnet-5"`

                          Efficient model for coding and agents

                        - `"claude-fable-5"`

                          Next generation of intelligence for the hardest knowledge work and coding problems

                        - `"claude-mythos-5"`

                          Most capable model for cybersecurity and biology research

                        - `"claude-opus-5"`

                          Powerful intelligence for long-running agents and coding

                        - `"claude-opus-4-8"`

                          Powerful intelligence for long-running agents and coding

                        - `"claude-opus-4-7"`

                          Powerful intelligence for long-running agents and coding

                        - `"claude-opus-4-6"`

                          Powerful intelligence for long-running agents and coding

                        - `"claude-sonnet-4-6"`

                          Best combination of speed and intelligence

                        - `"claude-haiku-4-5"`

                        - `"claude-haiku-4-5-20251001"`

                        - `"claude-opus-4-5"`

                          **Deprecated**: Will reach end-of-life on January 22, 2027. Please migrate to claude-opus-5-5. Visit https://docs.anthropic.com/en/docs/resources/model-deprecations for more information.

                          Powerful intelligence for long-running agents and coding

                        - `"claude-opus-4-5-20251101"`

                          **Deprecated**: Will reach end-of-life on January 22, 2027. Please migrate to claude-opus-5-5. Visit https://docs.anthropic.com/en/docs/resources/model-deprecations for more information.

                          Powerful intelligence for long-running agents and coding

                        - `string`

                      - `name: "advisor"`

                        Name of the tool.

                        This is how the tool will be called by the model and in `tool_use` blocks.

                      - `allowed_callers: optional array of "direct" or "code_execution_20250825" or "code_execution_20260120" or "code_execution_20260521"`

                        - `"direct"`

                        - `"code_execution_20250825"`

                        - `"code_execution_20260120"`

                        - `"code_execution_20260521"`

                      - `cache_control: optional BetaCacheControlEphemeral or null`

                        Create a cache control breakpoint at this content block.

                      - `caching: optional BetaCacheControlEphemeral or null`

                        Caching for the advisor's own prompt. When set, each advisor call writes a cache entry at the given TTL so subsequent calls in the same conversation read the stable prefix. When omitted, the advisor prompt is not cached.

                      - `defer_loading: optional boolean`

                        If true, tool will not be included in initial system prompt. Only loaded when returned via tool_reference from tool search.

                      - `max_tokens: optional number or null`

                        Bounds the advisor's total output (thinking + text) per call. When the advisor hits this cap, the returned advisor_result or advisor_redacted_result block carries stop_reason='max_tokens', and a truncation note is appended to the advice text the worker model sees (inside the encrypted blob in redacted mode). When set, the API also passes the advisor its remaining-token budget, so the advisor shapes its output toward the cap. When omitted, the advisor model's default output cap applies and the API doesn't pass a budget.

                        minimum: 1024

                      - `max_uses: optional number or null`

                        Maximum number of times the tool can be used in the API request.

                        minimum: 1

                      - `strict: optional boolean`

                        When true, guarantees schema validation on tool names and inputs

                    - `BetaToolSearchToolBM25_20251119 object`

                      - `type: "tool_search_tool_bm25_20251119" or "tool_search_tool_bm25"`

                        - `"tool_search_tool_bm25_20251119"`

                        - `"tool_search_tool_bm25"`

                      - `name: "tool_search_tool_bm25"`

                        Name of the tool.

                        This is how the tool will be called by the model and in `tool_use` blocks.

                      - `allowed_callers: optional array of "direct" or "code_execution_20250825" or "code_execution_20260120" or "code_execution_20260521"`

                        - `"direct"`

                        - `"code_execution_20250825"`

                        - `"code_execution_20260120"`

                        - `"code_execution_20260521"`

                      - `cache_control: optional BetaCacheControlEphemeral or null`

                        Create a cache control breakpoint at this content block.

                      - `defer_loading: optional boolean`

                        If true, tool will not be included in initial system prompt. Only loaded when returned via tool_reference from tool search.

                      - `strict: optional boolean`

                        When true, guarantees schema validation on tool names and inputs

                    - `BetaToolSearchToolRegex20251119 object`

                      - `type: "tool_search_tool_regex_20251119" or "tool_search_tool_regex"`

                        - `"tool_search_tool_regex_20251119"`

                        - `"tool_search_tool_regex"`

                      - `name: "tool_search_tool_regex"`

                        Name of the tool.

                        This is how the tool will be called by the model and in `tool_use` blocks.

                      - `allowed_callers: optional array of "direct" or "code_execution_20250825" or "code_execution_20260120" or "code_execution_20260521"`

                        - `"direct"`

                        - `"code_execution_20250825"`

                        - `"code_execution_20260120"`

                        - `"code_execution_20260521"`

                      - `cache_control: optional BetaCacheControlEphemeral or null`

                        Create a cache control breakpoint at this content block.

                      - `defer_loading: optional boolean`

                        If true, tool will not be included in initial system prompt. Only loaded when returned via tool_reference from tool search.

                      - `strict: optional boolean`

                        When true, guarantees schema validation on tool names and inputs

                    - `BetaMCPToolset object`

                      Configuration for a group of tools from an MCP server.

                      Allows configuring enabled status and defer_loading for all tools
                      from an MCP server, with optional per-tool overrides.

                      - `type: "mcp_toolset"`

                      - `mcp_server_name: string`

                        Name of the MCP server to configure tools for

                        minLength: 1, maxLength: 255

                      - `cache_control: optional BetaCacheControlEphemeral or null`

                        Create a cache control breakpoint at this content block.

                      - `configs: optional map[BetaMCPToolConfig] or null`

                        Configuration overrides for specific tools, keyed by tool name

                        - `defer_loading: optional boolean`

                        - `enabled: optional boolean`

                      - `default_config: optional BetaMCPToolDefaultConfig`

                        Default configuration applied to all tools from this server

                        - `defer_loading: optional boolean`

                        - `enabled: optional boolean`

                      - `tools: optional array of BetaMCPToolParam or null`

                        The server's tool listing, pinned: when present, the server is not asked for its tools before sampling and exactly these entries, with `default_config` and `configs` applied, are the toolset's tools. Copy it from the `mcp_tool_listing` block of an earlier response.

                        - `input_schema: map[unknown]`

                          The tool's input schema as the MCP server lists it, verbatim.

                        - `name: string`

                          The tool's name as the MCP server lists it (not prefixed with the server name).

                          minLength: 1

                        - `description: optional string or null`

                          The tool's description as the MCP server lists it.

                    - `BetaWaitTool20261101 object`

                      The tool that the model calls when it has nothing to do until a running
                      tool call has a result.

                      Declare it from the first request of a conversation, so that `tools` does not
                      change midway. A request must declare it once `messages` holds a `tool_result`
                      whose `status` is `running`, or a later result for the same call.

                      The API does not wait. After a `wait` call, send your next request when a
                      result is ready, or when any `timeout_seconds` in the `wait` call's input or
                      your `max_wait_seconds` has passed. In that request, answer the `wait` call
                      with a `tool_result` of its own, and send each ready result as a `tool_result`
                      with the `tool_use_id` of the call that it belongs to.

                      - `type: "wait_20261101"`

                      - `name: "wait"`

                        Name of the tool.

                        This is how the tool will be called by the model and in `tool_use` blocks.

                      - `cache_control: optional BetaCacheControlEphemeral or null`

                        Create a cache control breakpoint at this content block.

                      - `max_wait_seconds: optional number`

                        The longest that one wait may last, in seconds. The model is told this limit. The API does not enforce it, so your code must end the wait.

                        minimum: 1, maximum: 86400

              - `cache_control: optional BetaCacheControlEphemeral or null`

                Create a cache control breakpoint at this content block.

            - `BetaRequestToolRemovalBlock object`

              Mid-conversation directive to withdraw a tool.

              `tool` references a tool (or MCP toolset) by name: one declared in the
              request's `tools` or defined earlier in `messages`. It is no longer
              offered to the model from this point in the conversation onward.

              - `type: "tool_removal"`

              - `tool: BetaToolChangeToolReference or BetaToolChangeMCPToolReference or BetaToolChangeMCPToolsetReference`

                - `BetaToolChangeToolReference object`

                  Reference to a single tool, by the name the model uses to call it: a
                  tool declared in `tools` or defined by an earlier `tool_addition`
                  block. Does not accept the composed `{server}_{name}` form the server
                  assigns to MCP-resolved tools; use `mcp_tool_reference` or
                  `mcp_toolset_reference` for those.

                - `BetaToolChangeMCPToolReference object`

                  Reference to a single MCP tool by its server and remote name; the
                  same `server_name`/`name` pair `mcp_tool_use` carries.

                - `BetaToolChangeMCPToolsetReference object`

                  Reference to every tool in the named MCP server's toolset.

              - `cache_control: optional BetaCacheControlEphemeral or null`

                Create a cache control breakpoint at this content block.

        - `BetaRequestToolAdditionBlock object`

          Mid-conversation directive to make a tool available.

          `tool` is a reference to a tool (or MCP toolset) declared in the
          request's `tools`. Under the `inline-tools-2026-09-15` beta it may
          instead be a reference to a tool defined earlier in `messages`, or a
          `tool_definition` object that carries an inline tool definition in
          `definition` (the same object a `tools` entry holds). An `mcp_toolset`
          definition also requires `mcp-client-2026-09-15` or a later MCP beta. The tool is
          offered to the model from this point in the conversation onward.

        - `BetaRequestToolRemovalBlock object`

          Mid-conversation directive to withdraw a tool.

          `tool` references a tool (or MCP toolset) by name: one declared in the
          request's `tools` or defined earlier in `messages`. It is no longer
          offered to the model from this point in the conversation onward.

        - `BetaMCPToolListingBlockParam object`

          The tool listing an MCP server returned while an earlier response was
          produced, as that response carried it. Send the assistant message back
          unchanged, this block included, and the server uses this listing for the
          matching `mcp_toolset` instead of asking the MCP server again.

          - `type: "mcp_tool_listing"`

          - `mcp_server_name: string`

            The name of the MCP server this listing came from, as `mcp_servers` declares it.

            minLength: 1, maxLength: 255

          - `tools: array of BetaMCPToolParam`

            The server's tools, exactly as the response listed them.

            - `input_schema: map[unknown]`

              The tool's input schema as the MCP server lists it, verbatim.

            - `name: string`

              The tool's name as the MCP server lists it (not prefixed with the server name).

              minLength: 1

            - `description: optional string or null`

              The tool's description as the MCP server lists it.

        - `BetaFallbackBlockParam object`

          A `fallback` block echoed back from a prior response.

          Accepted in `messages[].content` and not rendered into the prompt; not
          validated against the request's `fallbacks` chain or top-level `model`.

          When you send the assistant turn back, keep this block in its
          original position. The block marks the boundary between content produced
          before and after a fallback hop, and the server relies on that boundary
          to validate the turn: when thinking runs flank the boundary, omitting
          the block merges them into one span the server cannot validate (the
          request is rejected), and moving it into the middle of a single run is
          likewise rejected; between non-thinking blocks the block's placement has
          no effect on thinking validation.

          Some blocks from before the turn's final `fallback` block must be left
          out when you send the turn back, and no `tool_result` is sent for a
          `tool_use` block you left out.

          See the [refusals and fallback guide](https://platform.claude.com/docs/en/build-with-claude/refusals-and-fallback?sdk=http#continuing-the-conversation) to learn which blocks to keep.

          - `type: "fallback"`

          - `from: BetaFallbackInfoParam`

            Identifies one hop of a fallback transition.

            - `model: Model`

              The model that will complete your prompt.

              See [models](https://docs.anthropic.com/en/docs/models-overview) for additional details and options.

          - `to: BetaFallbackInfoParam`

            Identifies one hop of a fallback transition.

          - `trigger: optional unknown`

            The response block's `trigger`, echoed verbatim. Accepted and ignored by the server; any object or `null` is allowed.

    - `role: "user"`

  - `BetaAssistantMessageParam object`

    - `content: BetaMessageContentParam`

    - `role: "assistant"`

  - `BetaSystemMessageParam object`

    - `role: "system"`

    - `clear_at: optional "next_user_message" or "never" or null`

      How long this system message's text stays in front of the model. `"never"` (the default) renders it on every request that includes it. `"next_user_message"` renders it only for the user turn it follows: once a later `role: "user"` message exists in `messages` the message stays in the array (send it unchanged) but is no longer shown to the model. Only permitted on `role: "system"` messages.

      - `"next_user_message"`

      - `"never"`

    - `content: optional string or array of BetaTextBlockParam or BetaRequestToolAdditionBlock or BetaRequestToolRemovalBlock`

      - `string`

      - `Blocks = array of BetaTextBlockParam or BetaRequestToolAdditionBlock or BetaRequestToolRemovalBlock`

        - `BetaTextBlockParam object`

        - `BetaRequestToolAdditionBlock object`

          Mid-conversation directive to make a tool available.

          `tool` is a reference to a tool (or MCP toolset) declared in the
          request's `tools`. Under the `inline-tools-2026-09-15` beta it may
          instead be a reference to a tool defined earlier in `messages`, or a
          `tool_definition` object that carries an inline tool definition in
          `definition` (the same object a `tools` entry holds). An `mcp_toolset`
          definition also requires `mcp-client-2026-09-15` or a later MCP beta. The tool is
          offered to the model from this point in the conversation onward.

        - `BetaRequestToolRemovalBlock object`

          Mid-conversation directive to withdraw a tool.

          `tool` references a tool (or MCP toolset) by name: one declared in the
          request's `tools` or defined earlier in `messages`. It is no longer
          offered to the model from this point in the conversation onward.

    - `output_config: optional BetaSystemMessageOutputConfig or null`

      Per-message output configuration on a role:"system" input message.

      Fields here apply per-turn; `format` remains top-level only. An
      empty `{}` is accepted on a message that carries content; a message
      with neither content nor output_config fields is rejected.

      - `effort: optional "low" or "medium" or "high" or 2 more or null`

        How much effort the model should put into its response. Higher effort levels may result in more thorough analysis but take longer.

        Valid values are `low`, `medium`, `high`, `xhigh`, or `max`.

        - `"low"`

        - `"medium"`

        - `"high"`

        - `"xhigh"`

        - `"max"`

- `model: Model`

  The model that will complete your prompt.

  See [models](https://docs.anthropic.com/en/docs/models-overview) for additional details and options.

- `billing_policy: optional BetaBillingPolicy or null`

  Declares which organization is billed for this request. `{"type": "billing_policy", "bill_to": "user_profile"}` bills the customer behind the user profile named in the `anthropic-user-profile-id` header, instead of your organization. If that customer has not linked an Anthropic organization to the profile, or has not allowed your organization to bill it, the request is rejected rather than billed to you. Omit the field, or send `"bill_to": "self"` (the default), to be billed as usual.

  Message Batches does not currently support billing the customer behind a user profile. In a batch, omit the field or send `"bill_to": "self"`. A request in a batch that sets `"bill_to": "user_profile"` gets an `errored` result with an `invalid_request_error`, nobody is billed for it, and the batch's other requests run as usual.

  - `type: "billing_policy"`

  - `bill_to: optional BetaBillTo`

    Who is billed. `self`, the default, bills your organization, as if `billing_policy` were omitted. `user_profile` bills the customer behind the user profile the request names; if that customer has not linked an Anthropic organization to the profile, or has not allowed your organization to bill it, the request is rejected rather than billed to you.

    - `"self"`

    - `"user_profile"`

- `cache_control: optional BetaCacheControlEphemeral or null`

  Top-level cache control automatically applies a cache_control marker to the last cacheable block in the request.

- `compaction: optional BetaCompactionConfig or null`

  Compaction configuration.

  When set on `POST /v1/messages`, the request is a compaction request: the conversation in `messages` is summarized and the response holds only the resulting `compaction` block (`stop_reason` `"compaction"`), which later requests send first in `messages` in place of the messages it summarizes. `POST /v1/messages/count_tokens` accepts this parameter and ignores it: the count it returns is for the conversation in `messages` as sent. Cannot be combined with `context_management`.

  - `type: "summarize"`

  - `instructions: optional string or null`

    Replaces the server's default summarization prompt for this request. An empty or whitespace-only value counts as absent.

    maxLength: 16384

- `container: optional BetaContainerParams or string or null`

  Container identifier for reuse across requests.

  - `BetaContainerParams object`

    Container parameters with skills to be loaded.

    - `id: optional string or null`

      Container id

    - `skills: optional array of BetaSkillParams or null`

      List of skills to load in the container

      maxItems: 20

      - `type: "anthropic" or "custom"`

        Type of skill - either 'anthropic' (built-in) or 'custom' (user-defined)

        - `"anthropic"`

        - `"custom"`

      - `skill_id: string`

        Skill ID

        minLength: 1, maxLength: 64

      - `version: optional string`

        Skill version or 'latest' for most recent version

        minLength: 1, maxLength: 64

  - `string`

- `context_management: optional BetaContextManagementConfig or null`

  Context management configuration.

  This allows you to control how Claude manages context across multiple requests, such as whether to clear function results or not.

  - `edits: optional array of BetaClearToolUses20250919Edit or BetaClearThinking20251015Edit or BetaCompact20260112Edit`

    List of context management edits to apply

    - `BetaClearToolUses20250919Edit object`

      - `type: "clear_tool_uses_20250919"`

      - `clear_at_least: optional BetaInputTokensClearAtLeast or null`

        Minimum number of tokens that must be cleared when triggered. Context will only be modified if at least this many tokens can be removed.

        - `type: "input_tokens"`

        - `value: number`

          minimum: 0

      - `clear_tool_inputs: optional boolean or array of string or null`

        Whether to clear all tool inputs (bool) or specific tool inputs to clear (list)

        - `boolean`

        - `array of string`

      - `exclude_tools: optional array of string or null`

        Tool names whose uses are preserved from clearing

      - `keep: optional BetaToolUsesKeep`

        Number of tool uses to retain in the conversation

        - `type: "tool_uses"`

        - `value: number`

          minimum: 0

      - `trigger: optional BetaInputTokensTrigger or BetaToolUsesTrigger`

        Condition that triggers the context management strategy

        - `BetaInputTokensTrigger object`

          - `type: "input_tokens"`

          - `value: number`

            minimum: 1

        - `BetaToolUsesTrigger object`

          - `type: "tool_uses"`

          - `value: number`

            minimum: 1

    - `BetaClearThinking20251015Edit object`

      - `type: "clear_thinking_20251015"`

      - `keep: optional BetaThinkingTurns or BetaAllThinkingTurns or "all"`

        Number of most recent assistant turns to keep thinking blocks for. Older turns will have their thinking blocks removed.

        - `BetaThinkingTurns object`

          - `type: "thinking_turns"`

          - `value: number`

            minimum: 1

        - `BetaAllThinkingTurns object`

          - `type: "all"`

        - `"all"`

    - `BetaCompact20260112Edit object`

      Automatically compact older context when reaching the configured trigger threshold.

      - `type: "compact_20260112"`

      - `instructions: optional string or null`

        Additional instructions for summarization.

      - `pause_after_compaction: optional boolean`

        Whether to pause after compaction and return the compaction block to the user.

      - `trigger: optional BetaInputTokensTrigger or null`

        When to trigger compaction. Defaults to 150000 input tokens.

- `diagnostics: optional BetaDiagnosticsParam or null`

  Request-level diagnostics. Supply `previous_message_id` to have the response include `diagnostics.cache_miss_reason` explaining any prompt-cache divergence from that prior request.

  - `previous_message_id: optional string or null`

    The `id` (`msg_...`) from this client's previous /v1/messages response. The server compares that request's prompt fingerprint against this one and returns `diagnostics.cache_miss_reason` when the prompt-cache prefix could not be reused. Pass `null` on the first turn to opt in without a prior message to compare.

    maxLength: 256

- `fallback_credit_token: optional string or BetaFallbackCreditTokenParam or null`

  The `fallback_credit_token` from a prior refusal's `stop_details`.

  When a preceding request was refused and returned a `fallback_credit_token`,
  pass that code here on the retry to have the retry's cache-creation tokens
  for the prefix that was warm on the refused model billed at the cache-read
  rate. Must be redeemed by the same organization and workspace, with the same
  request body (optionally extended by one appended `assistant` message whose
  content is the partial text — with any trailing whitespace stripped from
  the final text block — and paired server-tool blocks streamed before the
  refusal; the appended-assistant form is not available for requests with
  `output_format` set or forced `tool_choice`), on an eligible fallback
  model, on the same platform,
  and within 5 minutes of the refusal; a mismatch is a 400. A token minted
  mid-server-tool-loop whose partial content was continuable may only be
  redeemed with the appended-assistant form — if an exact-body retry is
  rejected with a 400 saying the token must be redeemed by continuing the
  partial response, retry with the appended-assistant form instead.

  When the appended-assistant form is used on a model that otherwise disallows
  assistant-turn prefill, this token also authorizes that one prefill.

  - `string`

  - `BetaFallbackCreditTokenParam object`

    Object form of `fallback_credit_token`: the token plus a redemption
    mode.

    Requires `anthropic-beta: fallback-credit-2026-07-01`; without that
    header the field accepts the bare string only. The bare string and the
    mode-less object are equivalent (both select `strict`), so wrapping
    an existing token changes nothing by itself.

    - `token: string`

      The opaque `fallback_credit_token` from a prior refusal's `stop_details` — the same string the bare-string form carries.

      minLength: 1, maxLength: 2048

    - `mode: optional "strict" or "best_effort"`

      How a failing token affects the retry. `strict` (the default, and the bare-string behavior): a failing redemption is a 400 and the retry is not served. `best_effort`: the retry is served either way — a token-layer failure no longer rejects the request; the retry proceeds at normal price and the outcome is reported on the response's `usage.fallback_credit`. Two failures stay hard in both modes: a malformed token, and combining `fallback_credit_token` with `fallbacks`.

      - `"strict"`

      - `"best_effort"`

- `fallbacks: optional BetaFallbacksParam or null`

  Opt-in server-side retry on one or more substitute models when the requested model declines for policy reasons. Tried in order: if the first entry also declines, the second is tried, and so on. Some models don't support fallbacks; on those models, a list of fallback models returns a 400 error. See [Server-side fallback](https://platform.claude.com/docs/en/build-with-claude/refusals-and-fallback?sdk=http#server-side-fallback). The string "default" requests the requested model's server-defined default fallback configuration. On a model that doesn't support fallbacks, the request runs on the requested model alone, so a declined request stays declined.

  - `array of BetaFallbackParam`

    - `model: Model`

      The model that will complete your prompt.

      See [models](https://docs.anthropic.com/en/docs/models-overview) for additional details and options.

    - `max_tokens: optional number or null`

      The `max_tokens` for the fallback attempt that uses this `fallbacks` entry's `model`, in place of the request's `max_tokens`. If you leave it out or set it to `null`, the attempt uses the request's `max_tokens`.

      See the [refusals and fallback guide](https://platform.claude.com/docs/en/build-with-claude/refusals-and-fallback?sdk=http#naming-your-own-fallback-models) to learn more about fallback entries.

    - `output_config: optional BetaOutputConfig or null`

      Output parameters for the fallback attempt that uses this `fallbacks` entry's `model`, combined with the request's `output_config` one field at a time.

      - `format`: If you leave it out, the attempt uses the request's `format`. If you set it to `null`, the attempt runs without a format.
      - `effort`: If you leave it out, the attempt uses the request's `effort` when `model` supports that level with the attempt's `thinking`. If the request doesn't set `effort`, if `model` doesn't support the level, or if you set `effort` to `null`, the attempt runs at the default effort of `model`.
      - `task_budget`: If you leave it out, the attempt uses the request's `task_budget` when `model` accepts a task budget of that size. If the request doesn't set `task_budget`, if `model` doesn't accept it, or if you set `task_budget` to `null`, the attempt runs without a task budget.

      Set `output_config` to `null` to run the attempt without a format or a task budget, at the default effort of `model`.

      These rules apply with the `server-side-fallback-2026-07-01` beta header.

      - `effort: optional "low" or "medium" or "high" or 2 more or null`

        How much effort the model should put into its response. Higher effort levels may result in more thorough analysis but take longer.

        Valid values are `low`, `medium`, `high`, `xhigh`, or `max`.

        - `"low"`

        - `"medium"`

        - `"high"`

        - `"xhigh"`

        - `"max"`

      - `format: optional BetaJSONOutputFormat or null`

        A schema to specify Claude's output format in responses. See [structured outputs](https://platform.claude.com/docs/en/build-with-claude/structured-outputs?sdk=http)

        - `type: "json_schema"`

        - `schema: map[unknown]`

          The JSON schema of the format

      - `task_budget: optional BetaTokenTaskBudget or null`

        Configuration for token budget tracking across contexts.

        - `type: "tokens"`

          The budget type. Currently only 'tokens' is supported.

        - `total: number`

          Total token budget across all contexts in the session.

          minimum: 1024

        - `remaining: optional number or null`

          Remaining tokens in the budget. Use this to track usage across contexts when implementing compaction client-side. Defaults to total if not provided.

          minimum: 0

    - `speed: optional "standard" or "fast" or null`

      The inference speed mode for the fallback attempt that uses this `fallbacks` entry's `model`. If you leave it out, the attempt runs at `fast` speed only when the request sets `speed` to `fast` and your organization can use fast mode on `model`.

      Otherwise, or when you set this field to `null`, the attempt runs at `standard` speed.

      These rules apply with the `server-side-fallback-2026-07-01` beta header.

      - `"standard"`

      - `"fast"`

    - `thinking: optional BetaThinkingConfigEnabled or BetaThinkingConfigDisabled or BetaThinkingConfigBetweenTools or BetaThinkingConfigAdaptive or null`

      The thinking configuration for the fallback attempt that uses this `fallbacks` entry's `model`. If you leave it out, the attempt uses the request's `thinking` when `model` supports that thinking `type`.

      If you leave it out and the request's thinking `type` is `between_tools` but `model` doesn't support `between_tools`, the attempt uses `disabled` if `model` supports it. Otherwise, if `model` doesn't support the request's thinking `type`, if the request doesn't set `thinking`, or if you set this field to `null`, the attempt uses the thinking `type` that `model` uses when a request leaves out `thinking`. The request's `thinking.display` still applies where `model` allows it.

      These rules apply with the `server-side-fallback-2026-07-01` beta header.

      - `BetaThinkingConfigEnabled object`

        - `type: "enabled"`

        - `budget_tokens: number`

          Determines how many tokens Claude can use for its internal reasoning process. Larger budgets can enable more thorough analysis for complex problems, improving response quality.

          Must be ≥1024 and less than `max_tokens`.

          See [extended thinking](https://platform.claude.com/docs/en/build-with-claude/extended-thinking?sdk=http) for details.

          minimum: 1024

        - `block_binding: optional BetaThinkingBlockBinding or null`

          Controls for block binding: what happens when a thinking block this request sends back fails the conversation check. `null`, absent or an empty object means every default.

          - `prefix_mismatch_behavior: optional BetaThinkingPrefixMismatchBehavior or null`

            "error" (default) | "drop_block". What happens when a thinking block in `messages` fails the conversation check (it was created in a different conversation, or the messages before it have changed since). "error" fails the request with a 400 error. "drop_block" removes the failing blocks and the request proceeds; each removal is reported in `input_transformations`.

            - `"error"`

            - `"drop_block"`

        - `display: optional "summarized" or "omitted" or "updates" or "titles" or null`

          Controls how thinking content appears in the response. When set to `summarized`, thinking is returned normally. When set to `omitted`, thinking content is redacted but a signature is returned for multi-turn continuity. The default depends on the model; see [Controlling thinking display](https://platform.claude.com/docs/en/build-with-claude/thinking?sdk=http#controlling-thinking-display).

          - `"summarized"`

          - `"omitted"`

          - `"updates"`

          - `"titles"`

      - `BetaThinkingConfigDisabled object`

        - `type: "disabled"`

      - `BetaThinkingConfigBetweenTools object`

        - `type: "between_tools"`

      - `BetaThinkingConfigAdaptive object`

        - `type: "adaptive"`

        - `block_binding: optional BetaThinkingBlockBinding or null`

          Controls for block binding: what happens when a thinking block this request sends back fails the conversation check. `null`, absent or an empty object means every default.

        - `display: optional "summarized" or "omitted" or "updates" or "titles" or null`

          Controls how thinking content appears in the response. When set to `summarized`, thinking is returned normally. When set to `omitted`, thinking content is redacted but a signature is returned for multi-turn continuity. The default depends on the model; see [Controlling thinking display](https://platform.claude.com/docs/en/build-with-claude/thinking?sdk=http#controlling-thinking-display).

          - `"summarized"`

          - `"omitted"`

          - `"updates"`

          - `"titles"`

  - `"default"`

- `inference_geo: optional string or null`

  Specifies the geographic region for inference processing. If not specified, the workspace's `default_inference_geo` is used.

- `mcp_servers: optional array of BetaRequestMCPServerURLDefinition`

  MCP servers to be utilized in this request

  maxItems: 20

  - `type: "url"`

  - `name: string`

  - `url: string`

  - `authorization_token: optional string or null`

  - `tool_configuration: optional BetaRequestMCPServerToolConfiguration or null`

    - `allowed_tools: optional array of string or null`

    - `enabled: optional boolean or null`

- `metadata: optional BetaMetadata`

  An object describing metadata about the request.

  - `user_id: optional string or null`

    An external identifier for the user who is associated with the request.

    This should be a uuid, hash value, or other opaque identifier. Anthropic may use this id to help detect abuse. Do not include any identifying information such as name, email address, or phone number.

    maxLength: 512

- `output_config: optional BetaOutputConfig`

  Configuration options for the model's output, such as the output format.

- `resumption: optional BetaResumptionParam or null`

  With `{"type": "enabled"}`, a response that stops at `max_tokens`, the server timeout, `pause_turn` or a refusal leaves any incomplete block out of `content`, and `stop_details.resumption` says whether a token continues the turn. After a refusal, the token is for another model. `{"type": "disabled"}`, the default, returns no token.

  - `BetaResumptionEnabled object`

    Pause the turn at a limit.

    - `type: "enabled"`

    - `token: optional string or null`

      The token in `stop_details.resumption` of the response that this request continues.

  - `BetaResumptionDisabled object`

    End the response at a limit.

    - `type: "disabled"`

- `server_timeout_minutes: optional number or null`

  How many minutes the server works on the request: an integer from 15 to 60. The default is 60. The value is an upper bound and is not precise. A request that is still running at the timeout ends in a `timeout_error`. With `resumption` enabled, it ends with `stop_reason: "server_timeout"` instead, unless it has no new output or the server cannot stop it cleanly. A client that enables `resumption` can set its own timeout to the same value.

  minimum: 15, maximum: 60

- `service_tier: optional "auto" or "standard_only"`

  Determines whether to use priority capacity (if available) or standard capacity for this request.

  Anthropic offers different levels of service for your API requests. See [service-tiers](https://platform.claude.com/docs/en/api/service-tiers?sdk=http) for details.

  - `"auto"`

  - `"standard_only"`

- `speed: optional "standard" or "fast" or null`

  The inference speed mode for this request. `"fast"` enables high output-tokens-per-second inference.

  Some models require the `fast-mode-2026-02-01` beta header when `speed` is `"fast"`. See [fast mode](https://platform.claude.com/docs/en/build-with-claude/fast-mode?sdk=http) for which models.

  - `"standard"`

  - `"fast"`

- `stop_sequences: optional array of string`

  Custom text sequences that will cause the model to stop generating.

  Our models will normally stop when they have naturally completed their turn, which will result in a response `stop_reason` of `"end_turn"`.

  If you want the model to stop generating when it encounters custom strings of text, you can use the `stop_sequences` parameter. If the model encounters one of the custom sequences, the response `stop_reason` value will be `"stop_sequence"` and the response `stop_sequence` value will contain the matched stop sequence.

- `stream: optional boolean`

  Whether to incrementally stream the response using server-sent events. When `true`, SDKs return a raw event stream.

  In the TypeScript, Python and Ruby SDKs, the recommended way to stream is `messages.stream()`. It sets `stream` for you and accumulates the events into the final message. See [Streaming with SDKs](https://platform.claude.com/docs/en/build-with-claude/streaming?sdk=http#streaming-with-sdks) for an example in each language.

- `system: optional string or array of BetaTextBlockParam`

  System prompt.

  A system prompt is a way of providing context and instructions to Claude, such as specifying a particular goal or role. See our [guide to system prompts](https://platform.claude.com/docs/en/build-with-claude/prompt-engineering/claude-prompting-best-practices?sdk=http#give-claude-a-role).

  - `string`

  - `array of BetaTextBlockParam`

    - `type: "text"`

    - `text: string`

      minLength: 1

    - `cache_control: optional BetaCacheControlEphemeral or null`

      Create a cache control breakpoint at this content block.

    - `citations: optional array of BetaTextCitationParam or null`

- `thinking: optional BetaThinkingConfigParam`

  Configuration for Claude's thinking.

  With `{"type": "adaptive"}`, Claude decides when and how much to think. With `{"type": "enabled"}` (manual extended thinking), you set a `budget_tokens` of at least 1,024. Thinking tokens count toward your `max_tokens` limit.

  Which `type` values are accepted, and what happens when you omit `thinking`, depend on the model. See [thinking](https://platform.claude.com/docs/en/build-with-claude/thinking?sdk=http#configuring-thinking) for each model's behavior.

  - `BetaThinkingConfigEnabled object`

  - `BetaThinkingConfigDisabled object`

  - `BetaThinkingConfigBetweenTools object`

  - `BetaThinkingConfigAdaptive object`

- `thread: optional BetaMessageThreadParam or null`

  Server-held conversation state (a Thread). `{"type": "create"}` asks the server to hold this conversation's state under the response's `id`; `{"type": "continue", "previous_message_id": ...}` resumes from a previous response so only the new turn's messages are sent. The response shape is unchanged.

  - `BetaThreadCreateParams object`

    Start holding conversation state under this response's `id`.

    - `type: "create"`

  - `BetaThreadContinueParams object`

    Resume from the response named by `previous_message_id`.

    - `type: "continue"`

    - `previous_message_id: string`

      The `id` of the previous response in this Thread.

- `tool_choice: optional BetaToolChoice`

  How the model should use the provided tools. The model can use a specific tool, any available tool, decide by itself, or not use tools at all.

  - `BetaToolChoiceAuto object`

    The model will automatically decide whether to use tools.

    - `type: "auto"`

    - `disable_parallel_tool_use: optional boolean`

      Whether to disable parallel tool use.

      Defaults to `false`. If set to `true`, the model will output at most one tool use.

  - `BetaToolChoiceAny object`

    The model will use any available tools.

    - `type: "any"`

    - `disable_parallel_tool_use: optional boolean`

      Whether to disable parallel tool use.

      Defaults to `false`. If set to `true`, the model will output exactly one tool use.

  - `BetaToolChoiceTool object`

    The model will use the specified tool with `tool_choice.name`.

    - `type: "tool"`

    - `name: string`

      The name of the tool to use.

    - `disable_parallel_tool_use: optional boolean`

      Whether to disable parallel tool use.

      Defaults to `false`. If set to `true`, the model will output exactly one tool use.

  - `BetaToolChoiceNone object`

    The model will not be allowed to use tools.

    - `type: "none"`

- `tools: optional array of BetaToolUnion`

  Definitions of tools that the model may use.

  If you include `tools` in your API request, the model may return `tool_use` content blocks that represent the model's use of those tools. You can then run those tools using the tool input generated by the model and then optionally return results back to the model using `tool_result` content blocks.

  There are two types of tools: **client tools** and **server tools**. The behavior described below applies to client tools. For [server tools](https://platform.claude.com/docs/en/agents-and-tools/tool-use/server-tools?sdk=http), see their individual documentation as each has its own behavior (e.g., the [web search tool](https://platform.claude.com/docs/en/agents-and-tools/tool-use/web-search-tool?sdk=http)).

  Each tool definition includes:

  * `name`: Name of the tool.
  * `description`: Optional, but strongly-recommended description of the tool.
  * `input_schema`: [JSON schema](https://json-schema.org/draft/2020-12) for the tool `input` shape that the model will produce in `tool_use` output content blocks.

  For example, if you defined `tools` as:

  ```json
  [
    {
      "name": "get_stock_price",
      "description": "Get the current stock price for a given ticker symbol.",
      "input_schema": {
        "type": "object",
        "properties": {
          "ticker": {
            "type": "string",
            "description": "The stock ticker symbol, e.g. AAPL for Apple Inc."
          }
        },
        "required": ["ticker"]
      }
    }
  ]
  ```

  And then asked the model "What's the S&P 500 at today?", the model might produce `tool_use` content blocks in the response like this:

  ```json
  [
    {
      "type": "tool_use",
      "id": "toolu_01D7FLrfh4GYq7yT1ULFeyMV",
      "name": "get_stock_price",
      "input": { "ticker": "^GSPC" }
    }
  ]
  ```

  You might then run your `get_stock_price` tool with `{"ticker": "^GSPC"}` as an input, and return the following back to the model in a subsequent `user` message:

  ```json
  [
    {
      "type": "tool_result",
      "tool_use_id": "toolu_01D7FLrfh4GYq7yT1ULFeyMV",
      "content": "259.75 USD"
    }
  ]
  ```

  Tools can be used for workflows that include running client-side tools and functions, or more generally whenever you want the model to produce a particular JSON structure of output.

  See our [guide](https://platform.claude.com/docs/en/agents-and-tools/tool-use/overview?sdk=http) for more details.

  - `BetaTool object`

  - `BetaToolBash20241022 object`

  - `BetaToolBash20250124 object`

  - `BetaCodeExecutionTool20250522 object`

  - `BetaCodeExecutionTool20250825 object`

  - `BetaCodeExecutionTool20260120 object`

    A `tools` entry for the code execution tool, version `code_execution_20260120`. It adds REPL state persistence to version `code_execution_20250825`.

    REPL state persistence applies with programmatic tool calling. With it, the Python interpreter state, such as variable bindings, persists across requests that reuse the container.

    See the [code execution tool guide](https://platform.claude.com/docs/en/agents-and-tools/tool-use/code-execution-tool?sdk=http#tool-versions) to learn what each tool version adds.

  - `BetaCodeExecutionTool20260521 object`

    Code execution tool with REPL state persistence.

  - `BetaBrowserToolset20260801 object`

    The browser toolset: a single `tools[]` entry (carrying no
    `name`) that declares the browser tool family. The model is served
    the family's tool with any members disabled via `configs` removed
    from its schema.

  - `BetaToolComputerUse20241022 object`

  - `BetaMemoryTool20250818 object`

  - `BetaToolComputerUse20250124 object`

  - `BetaToolTextEditor20241022 object`

  - `BetaToolComputerUse20251124 object`

  - `BetaComputerToolset20260801 object`

    The computer toolset: a single `tools[]` entry (carrying no
    `name`) that declares the computer tool family. The model is
    served the family's tool with any members disabled via `configs`
    removed from its schema. Every member is enabled by default, zoom
    included. The single-tool options `display_number` and
    `enable_zoom` are not fields of a toolset entry — it carries only
    `type`, `configs`, and `cache_control`; zoom is controlled
    via `configs.zoom.enabled`.

  - `BetaToolTextEditor20250124 object`

  - `BetaToolTextEditor20250429 object`

  - `BetaToolTextEditor20250728 object`

  - `BetaWebSearchTool20250305 object`

  - `BetaWebFetchTool20250910 object`

  - `BetaWebSearchTool20260209 object`

  - `BetaWebFetchTool20260209 object`

  - `BetaWebFetchTool20260309 object`

    Web fetch tool with use_cache parameter for bypassing cached content.

  - `BetaWebSearchTool20260318 object`

  - `BetaWebFetchTool20260318 object`

  - `BetaAdvisorTool20260301 object`

  - `BetaToolSearchToolBM25_20251119 object`

  - `BetaToolSearchToolRegex20251119 object`

  - `BetaMCPToolset object`

    Configuration for a group of tools from an MCP server.

    Allows configuring enabled status and defer_loading for all tools
    from an MCP server, with optional per-tool overrides.

  - `BetaWaitTool20261101 object`

    The tool that the model calls when it has nothing to do until a running
    tool call has a result.

    Declare it from the first request of a conversation, so that `tools` does not
    change midway. A request must declare it once `messages` holds a `tool_result`
    whose `status` is `running`, or a later result for the same call.

    The API does not wait. After a `wait` call, send your next request when a
    result is ready, or when any `timeout_seconds` in the `wait` call's input or
    your `max_wait_seconds` has passed. In that request, answer the `wait` call
    with a `tool_result` of its own, and send each ready result as a `tool_result`
    with the `tool_use_id` of the call that it belongs to.

- `output_format: optional BetaJSONOutputFormat or null`

  **Deprecated**: Use `output_config.format` instead. This parameter will be removed in a future release.

  A schema to specify Claude's output format in responses. `output_config.format` replaces this parameter. See [structured outputs](https://platform.claude.com/docs/en/build-with-claude/structured-outputs?sdk=http)

#### Returns

- `BetaMessage object`

  - `type: "message"`

    Object type.

    For Messages, this is always `"message"`.

    default: message

  - `id: string`

    Unique object identifier.

    The format and length of IDs may change over time.

  - `container: BetaContainer or null`

    Information about the container used in this request.

    This will be non-null if a container tool (e.g. code execution) was used.

    - `id: string`

      Identifier for the container used in this request

    - `expires_at: string`

      The time at which the container will expire.

      format: date-time

    - `skills: array of BetaContainerSkill or null`

      Skills loaded in the container

      - `type: "anthropic" or "custom"`

        Type of skill - either 'anthropic' (built-in) or 'custom' (user-defined)

        - `"anthropic"`

        - `"custom"`

      - `skill_id: string`

        Skill ID

        minLength: 1, maxLength: 64

      - `version: string`

        The resolved version: a skill version ID for custom skills.

        minLength: 1, maxLength: 64

  - `content: array of BetaContentBlock`

    Content generated by the model.

    This is an array of content blocks, each of which has a `type` that determines its shape.

    Example:

    ```json
    [{"type": "text", "text": "Hi, I'm Claude."}]
    ```

    If the request input `messages` ended with an `assistant` turn, then the response `content` will continue directly from that last turn. You can use this to constrain the model's output.

    For example, if the input `messages` were:

    ```json
    [
      {"role": "user", "content": "What's the Greek name for Sun? (A) Sol (B) Helios (C) Sun"},
      {"role": "assistant", "content": "The best answer is ("}
    ]
    ```

    Then the response `content` might be:

    ```json
    [{"type": "text", "text": "B)"}]
    ```

    - `BetaTextBlock object`

      - `type: "text"`

        default: text

      - `citations: array of BetaTextCitation or null`

        Citations supporting the text block.

        The type of citation returned will depend on the type of document being cited. Citing a PDF results in `page_location`, plain text results in `char_location`, and content document results in `content_block_location`.

        - `BetaCitationCharLocation object`

          - `type: "char_location"`

            default: char_location

          - `cited_text: string`

          - `document_index: number`

            minimum: 0

          - `document_title: string or null`

          - `end_char_index: number`

          - `file_id: string or null`

          - `start_char_index: number`

            minimum: 0

        - `BetaCitationPageLocation object`

          - `type: "page_location"`

            default: page_location

          - `cited_text: string`

          - `document_index: number`

            minimum: 0

          - `document_title: string or null`

          - `end_page_number: number`

          - `file_id: string or null`

          - `start_page_number: number`

            minimum: 1

        - `BetaCitationContentBlockLocation object`

          - `type: "content_block_location"`

            default: content_block_location

          - `cited_text: string`

            The full text of the cited block range, concatenated.

            Always equals the contents of `content[start_block_index:end_block_index]` joined together. The text block is the minimal citable unit; this field is never a substring of a single block. Not counted toward output tokens, and not counted toward input tokens when sent back in subsequent turns.

          - `document_index: number`

            minimum: 0

          - `document_title: string or null`

          - `end_block_index: number`

            Exclusive 0-based end index of the cited block range in the source's `content` array.

            Always greater than `start_block_index`; a single-block citation has `end_block_index = start_block_index + 1`.

          - `file_id: string or null`

          - `start_block_index: number`

            0-based index of the first cited block in the source's `content` array.

            minimum: 0

        - `BetaCitationsWebSearchResultLocation object`

          - `type: "web_search_result_location"`

            default: web_search_result_location

          - `cited_text: string`

          - `encrypted_index: string`

          - `title: string or null`

            maxLength: 512

          - `url: string`

        - `BetaCitationSearchResultLocation object`

          - `type: "search_result_location"`

            default: search_result_location

          - `cited_text: string`

            The full text of the cited block range, concatenated.

            Always equals the contents of `content[start_block_index:end_block_index]` joined together. The text block is the minimal citable unit; this field is never a substring of a single block. Not counted toward output tokens, and not counted toward input tokens when sent back in subsequent turns.

          - `end_block_index: number`

            Exclusive 0-based end index of the cited block range in the source's `content` array.

            Always greater than `start_block_index`; a single-block citation has `end_block_index = start_block_index + 1`.

          - `search_result_index: number`

            0-based index of the cited search result among all `search_result` content blocks in the request, in the order they appear across messages and tool results.

            Counted separately from `document_index`; server-side web search results are not included in this count.

            minimum: 0

          - `source: string`

          - `start_block_index: number`

            0-based index of the first cited block in the source's `content` array.

            minimum: 0

          - `title: string or null`

      - `text: string`

    - `BetaThinkingBlock object`

      - `type: "thinking"`

        default: thinking

      - `signature: string`

        A value used to verify that this thinking block was generated by Claude when it is passed back to the API.

        This is an opaque field and should not be interpreted or parsed. When passing thinking blocks back to the API (required when using tools with extended thinking), pass them back exactly as received, with this field intact.

        See [extended thinking](https://platform.claude.com/docs/en/build-with-claude/extended-thinking?sdk=http) for details.

      - `thinking: string`

        The text of Claude's thinking process for this block.

    - `BetaRedactedThinkingBlock object`

      - `type: "redacted_thinking"`

        default: redacted_thinking

      - `data: string`

        The contents of this redacted thinking block, returned when portions of the model's thinking were safety-redacted. This field is opaque and encrypted, with no readable content.

        Pass `redacted_thinking` blocks back to the API unchanged when continuing a multi-turn conversation.

        See [extended thinking](https://platform.claude.com/docs/en/build-with-claude/extended-thinking?sdk=http#redacted-thinking-blocks) for details.

    - `BetaToolUseBlock object`

      - `type: "tool_use"`

        default: tool_use

      - `id: string`

        pattern: ^[a-zA-Z0-9_-]+$

      - `input: map[unknown]`

      - `name: string`

        minLength: 1

      - `caller: optional BetaDirectCaller or BetaServerToolCaller or BetaServerToolCaller20260120`

        - `BetaDirectCaller object`

          Tool invocation directly from the model.

          - `type: "direct"`

        - `BetaServerToolCaller object`

          Tool invocation generated by a server-side tool.

          - `type: "code_execution_20250825"`

          - `tool_id: string`

            pattern: ^srvtoolu_[a-zA-Z0-9_]+$

        - `BetaServerToolCaller20260120 object`

          - `type: "code_execution_20260120"`

          - `tool_id: string`

            pattern: ^srvtoolu_[a-zA-Z0-9_]+$

      - `toolset_name: optional string or null`

        For a toolset member tool_use, the toolset family.

        minLength: 1, maxLength: 64, pattern: ^[a-zA-Z0-9_-]+$

    - `BetaServerToolUseBlock object`

      - `type: "server_tool_use"`

        default: server_tool_use

      - `id: string`

        pattern: ^srvtoolu_[a-zA-Z0-9_]+$

      - `input: map[unknown]`

      - `name: "advisor" or "web_search" or "web_fetch" or 5 more`

        - `"advisor"`

        - `"web_search"`

        - `"web_fetch"`

        - `"code_execution"`

        - `"bash_code_execution"`

        - `"text_editor_code_execution"`

        - `"tool_search_tool_regex"`

        - `"tool_search_tool_bm25"`

      - `caller: optional BetaDirectCaller or BetaServerToolCaller or BetaServerToolCaller20260120`

        - `BetaDirectCaller object`

          Tool invocation directly from the model.

        - `BetaServerToolCaller object`

          Tool invocation generated by a server-side tool.

        - `BetaServerToolCaller20260120 object`

    - `BetaWebSearchToolResultBlock object`

      - `type: "web_search_tool_result"`

        default: web_search_tool_result

      - `content: BetaWebSearchToolResultBlockContent`

        - `BetaWebSearchToolResultErrorObject object`

          - `type: "web_search_tool_result_error"`

            default: web_search_tool_result_error

          - `error_code: BetaWebSearchToolResultErrorCode`

            - `"invalid_tool_input"`

            - `"unavailable"`

            - `"max_uses_exceeded"`

            - `"too_many_requests"`

            - `"query_too_long"`

            - `"request_too_large"`

        - `array of BetaWebSearchResultBlock`

          - `type: "web_search_result"`

            default: web_search_result

          - `encrypted_content: string`

          - `page_age: string or null`

          - `title: string`

          - `url: string`

      - `tool_use_id: string`

        pattern: ^srvtoolu_[a-zA-Z0-9_]+$

      - `caller: optional BetaDirectCaller or BetaServerToolCaller or BetaServerToolCaller20260120`

        - `BetaDirectCaller object`

          Tool invocation directly from the model.

        - `BetaServerToolCaller object`

          Tool invocation generated by a server-side tool.

        - `BetaServerToolCaller20260120 object`

    - `BetaWebFetchToolResultBlock object`

      - `type: "web_fetch_tool_result"`

        default: web_fetch_tool_result

      - `content: BetaWebFetchToolResultErrorBlock or BetaWebFetchBlock`

        - `BetaWebFetchToolResultErrorBlock object`

          - `type: "web_fetch_tool_result_error"`

            default: web_fetch_tool_result_error

          - `error_code: BetaWebFetchToolResultErrorCode`

            - `"invalid_tool_input"`

            - `"url_too_long"`

            - `"url_not_allowed"`

            - `"url_not_in_prior_context"`

            - `"url_not_accessible"`

            - `"unsupported_content_type"`

            - `"too_many_requests"`

            - `"max_uses_exceeded"`

            - `"unavailable"`

            - `"content_too_large"`

        - `BetaWebFetchBlock object`

          - `type: "web_fetch_result"`

            default: web_fetch_result

          - `content: BetaDocumentBlock`

            - `type: "document"`

              default: document

            - `citations: BetaCitationConfig or null`

              Citation configuration for the document

              - `enabled: boolean`

                default: false

            - `source: BetaBase64PDFSource or BetaPlainTextSource`

              - `BetaBase64PDFSource object`

                - `type: "base64"`

                - `data: string`

                  format: byte

                - `media_type: "application/pdf"`

              - `BetaPlainTextSource object`

                - `type: "text"`

                - `data: string`

                - `media_type: "text/plain"`

            - `title: string or null`

              The title of the document

          - `retrieved_at: string or null`

            ISO 8601 timestamp when the content was retrieved

          - `url: string`

            Fetched content URL

      - `tool_use_id: string`

        pattern: ^srvtoolu_[a-zA-Z0-9_]+$

      - `caller: optional BetaDirectCaller or BetaServerToolCaller or BetaServerToolCaller20260120`

        - `BetaDirectCaller object`

          Tool invocation directly from the model.

        - `BetaServerToolCaller object`

          Tool invocation generated by a server-side tool.

        - `BetaServerToolCaller20260120 object`

    - `BetaAdvisorToolResultBlock object`

      - `type: "advisor_tool_result"`

        default: advisor_tool_result

      - `content: BetaAdvisorToolResultErrorObject or BetaAdvisorResultBlock or BetaAdvisorRedactedResultBlock`

        - `BetaAdvisorToolResultErrorObject object`

          - `type: "advisor_tool_result_error"`

            default: advisor_tool_result_error

          - `error_code: "max_uses_exceeded" or "prompt_too_long" or "too_many_requests" or 4 more`

            - `"max_uses_exceeded"`

            - `"prompt_too_long"`

            - `"too_many_requests"`

            - `"overloaded"`

            - `"unavailable"`

            - `"execution_time_exceeded"`

            - `"model_not_found"`

        - `BetaAdvisorResultBlock object`

          - `type: "advisor_result"`

            default: advisor_result

          - `stop_reason: string or null`

            The advisor sub-inference's stop reason (same values as the top-level message `stop_reason`). `max_tokens` indicates the advisor's output was truncated at the tool's `max_tokens` value or the advisor model's policy cap.

          - `text: string`

        - `BetaAdvisorRedactedResultBlock object`

          - `type: "advisor_redacted_result"`

            default: advisor_redacted_result

          - `encrypted_content: string`

            Opaque blob containing the advisor's output. Round-trip verbatim; do not inspect or modify.

          - `stop_reason: string or null`

            The advisor sub-inference's stop reason (same values as the top-level message `stop_reason`).

      - `tool_use_id: string`

        pattern: ^srvtoolu_[a-zA-Z0-9_]+$

    - `BetaCodeExecutionToolResultBlock object`

      - `type: "code_execution_tool_result"`

        default: code_execution_tool_result

      - `content: BetaCodeExecutionToolResultBlockContent`

        - `BetaCodeExecutionToolResultErrorObject object`

          - `type: "code_execution_tool_result_error"`

            default: code_execution_tool_result_error

          - `error_code: BetaCodeExecutionToolResultErrorCode`

            - `"invalid_tool_input"`

            - `"unavailable"`

            - `"too_many_requests"`

            - `"execution_time_exceeded"`

        - `BetaCodeExecutionResultBlock object`

          - `type: "code_execution_result"`

            default: code_execution_result

          - `content: array of BetaCodeExecutionOutputBlock`

            - `type: "code_execution_output"`

              default: code_execution_output

            - `file_id: string`

          - `return_code: number`

          - `stderr: string`

          - `stdout: string`

        - `BetaEncryptedCodeExecutionResultBlock object`

          The output and exit code of Python code that Claude ran with the code execution tool, with standard output in encrypted form.

          The API returns this block in place of `code_execution_result` when the code called the web search tool.

          See the [programmatic tool calling guide](https://platform.claude.com/docs/en/agents-and-tools/tool-use/programmatic-tool-calling?sdk=http) to learn more about programmatic tool calling.

          - `type: "encrypted_code_execution_result"`

            default: encrypted_code_execution_result

          - `content: array of BetaCodeExecutionOutputBlock`

            - `type: "code_execution_output"`

              default: code_execution_output

            - `file_id: string`

          - `encrypted_stdout: string`

          - `return_code: number`

          - `stderr: string`

      - `tool_use_id: string`

        pattern: ^srvtoolu_[a-zA-Z0-9_]+$

    - `BetaBashCodeExecutionToolResultBlock object`

      - `type: "bash_code_execution_tool_result"`

        default: bash_code_execution_tool_result

      - `content: BetaBashCodeExecutionToolResultErrorObject or BetaBashCodeExecutionResultBlock`

        - `BetaBashCodeExecutionToolResultErrorObject object`

          - `type: "bash_code_execution_tool_result_error"`

            default: bash_code_execution_tool_result_error

          - `error_code: "invalid_tool_input" or "unavailable" or "too_many_requests" or 2 more`

            - `"invalid_tool_input"`

            - `"unavailable"`

            - `"too_many_requests"`

            - `"execution_time_exceeded"`

            - `"output_file_too_large"`

        - `BetaBashCodeExecutionResultBlock object`

          - `type: "bash_code_execution_result"`

            default: bash_code_execution_result

          - `content: array of BetaBashCodeExecutionOutputBlock`

            - `type: "bash_code_execution_output"`

              default: bash_code_execution_output

            - `file_id: string`

          - `return_code: number`

          - `stderr: string`

          - `stdout: string`

      - `tool_use_id: string`

        pattern: ^srvtoolu_[a-zA-Z0-9_]+$

    - `BetaTextEditorCodeExecutionToolResultBlock object`

      - `type: "text_editor_code_execution_tool_result"`

        default: text_editor_code_execution_tool_result

      - `content: BetaTextEditorCodeExecutionToolResultErrorObject or BetaTextEditorCodeExecutionViewResultBlock or BetaTextEditorCodeExecutionCreateResultBlock or BetaTextEditorCodeExecutionStrReplaceResultBlock`

        - `BetaTextEditorCodeExecutionToolResultErrorObject object`

          - `type: "text_editor_code_execution_tool_result_error"`

            default: text_editor_code_execution_tool_result_error

          - `error_code: "invalid_tool_input" or "unavailable" or "too_many_requests" or 2 more`

            - `"invalid_tool_input"`

            - `"unavailable"`

            - `"too_many_requests"`

            - `"execution_time_exceeded"`

            - `"file_not_found"`

          - `error_message: string or null`

        - `BetaTextEditorCodeExecutionViewResultBlock object`

          - `type: "text_editor_code_execution_view_result"`

            default: text_editor_code_execution_view_result

          - `content: string`

          - `file_type: "text" or "image" or "pdf"`

            - `"text"`

            - `"image"`

            - `"pdf"`

          - `num_lines: number or null`

          - `start_line: number or null`

          - `total_lines: number or null`

        - `BetaTextEditorCodeExecutionCreateResultBlock object`

          - `type: "text_editor_code_execution_create_result"`

            default: text_editor_code_execution_create_result

          - `is_file_update: boolean`

        - `BetaTextEditorCodeExecutionStrReplaceResultBlock object`

          - `type: "text_editor_code_execution_str_replace_result"`

            default: text_editor_code_execution_str_replace_result

          - `lines: array of string or null`

          - `new_lines: number or null`

          - `new_start: number or null`

          - `old_lines: number or null`

          - `old_start: number or null`

      - `tool_use_id: string`

        pattern: ^srvtoolu_[a-zA-Z0-9_]+$

    - `BetaToolSearchToolResultBlock object`

      - `type: "tool_search_tool_result"`

        default: tool_search_tool_result

      - `content: BetaToolSearchToolResultErrorObject or BetaToolSearchToolSearchResultBlock`

        - `BetaToolSearchToolResultErrorObject object`

          - `type: "tool_search_tool_result_error"`

            default: tool_search_tool_result_error

          - `error_code: "invalid_tool_input" or "unavailable" or "too_many_requests" or "execution_time_exceeded"`

            - `"invalid_tool_input"`

            - `"unavailable"`

            - `"too_many_requests"`

            - `"execution_time_exceeded"`

          - `error_message: string or null`

        - `BetaToolSearchToolSearchResultBlock object`

          - `type: "tool_search_tool_search_result"`

            default: tool_search_tool_search_result

          - `tool_references: array of BetaToolReferenceBlock`

            - `type: "tool_reference"`

              default: tool_reference

            - `tool_name: string`

              minLength: 1, maxLength: 256, pattern: ^[a-zA-Z0-9_-]{1,256}$

      - `tool_use_id: string`

        pattern: ^srvtoolu_[a-zA-Z0-9_]+$

    - `BetaMCPToolUseBlock object`

      - `type: "mcp_tool_use"`

        default: mcp_tool_use

      - `id: string`

        pattern: ^[a-zA-Z0-9_-]+$

      - `input: map[unknown]`

      - `name: string`

        The name of the MCP tool

      - `server_name: string`

        The name of the MCP server

    - `BetaMCPToolResultBlock object`

      - `type: "mcp_tool_result"`

        default: mcp_tool_result

      - `content: string or array of BetaMCPToolResultContent`

        - `string`

        - `BetaMCPToolResultBlockContent = array of BetaMCPToolResultContent`

          - `BetaTextBlock object`

          - `BetaMCPToolResultImageBlock object`

            An image that an MCP tool returned. A `text` block takes the place of an image that is left out.

            - `type: "image"`

              default: image

            - `source: BetaBase64ImageSource`

              The image's media type and base64 data.

              - `BetaBase64ImageSource object`

                - `type: "base64"`

                - `data: string`

                  format: byte

                - `media_type: "image/jpeg" or "image/png" or "image/gif" or "image/webp"`

                  - `"image/jpeg"`

                  - `"image/png"`

                  - `"image/gif"`

                  - `"image/webp"`

      - `is_error: boolean`

        default: false

      - `tool_use_id: string`

        pattern: ^[a-zA-Z0-9_-]+$

    - `BetaContainerUploadBlock object`

      Response model for a file uploaded to the container.

      - `type: "container_upload"`

        default: container_upload

      - `file_id: string`

    - `BetaCompactionBlock object`

      A summary that stands in for the messages it summarizes.

      A block that carries a `signature` (the compact-2026-09-04 beta) never has
      null content. A block without a `signature` has null content when no
      summary was produced. A block with null content can be sent back as
      returned, and the server ignores it.

      - `type: "compaction"`

        default: compaction

      - `content: string or null`

        The summary text, or null when no summary was produced. Never null on a block that carries a `signature`.

      - `encrypted_content: string or null`

        Opaque metadata from prior compaction, to be round-tripped verbatim

      - `signature: optional string or null`

        Signature over the summary, to be sent back with the block verbatim

      - `tool_changes: optional array of BetaResponseToolAdditionBlock or BetaResponseToolRemovalBlock or null`

        Under compact-2026-09-04, the `tool_addition` and `tool_removal` blocks that take the request's `tools` to the tool set in effect when the summarized messages end. Absent, never `[]`, when those messages held no tool block or the server did not record the changes. The request's `tools` then apply after the summary, and a caller that still needs the changes sends them itself in a `role: "system"` message after the block. Send the block back unchanged. `null` and `[]` sent back mean absent.

        - `BetaResponseToolAdditionBlock object`

          An entry of a `compaction` block's `tool_changes`: a tool the
          compacted range made available, as a reference to a `tools` entry or
          MCP toolset, or as the tool definition in effect at the end of the
          range, by value. Send it back unchanged.

          - `type: "tool_addition"`

            default: tool_addition

          - `tool: BetaResponseToolChangeToolReference or BetaResponseToolChangeMCPToolReference or BetaResponseToolChangeMCPToolsetReference or BetaToolChangeToolDefinition`

            The tool made available: a reference to a `tools` entry or MCP toolset, or a `tool_definition` carrying the definition by value.

            - `BetaResponseToolChangeToolReference object`

              Reference to a single tool, by the name the model uses to call it, as
              a `compaction` block's `tool_changes` entry reports it: a tool
              declared in `tools` or defined by an earlier `tool_addition` block.
              Send it back unchanged with the block.

              - `type: "tool_reference"`

                default: tool_reference

              - `name: string`

            - `BetaResponseToolChangeMCPToolReference object`

              Reference to a single MCP tool, by its server and its name on that
              server, as a `compaction` block's `tool_changes` entry reports it.
              Send it back unchanged with the block.

              - `type: "mcp_tool_reference"`

                default: mcp_tool_reference

              - `name: string`

              - `server_name: string`

            - `BetaResponseToolChangeMCPToolsetReference object`

              Reference to every tool in the named MCP server's toolset, as a
              `compaction` block's `tool_changes` entry reports it. Send it back
              unchanged with the block.

              - `type: "mcp_toolset_reference"`

                default: mcp_toolset_reference

              - `server_name: string`

            - `BetaToolChangeToolDefinition object`

              A tool defined by value, as a `compaction` block's `tool_changes` entry
              reports it: `definition` is the tool's definition as it was sent, in the
              form of a `tools` entry, without `cache_control`. Send it back unchanged
              with the block.

              - `type: "tool_definition"`

                default: tool_definition

              - `definition: BetaResponseToolUnion`

                - `BetaResponseTool object`

                  A custom tool definition, as sent.

                  - `type: optional "custom" or null`

                  - `input_schema: BetaResponseToolInputSchema`

                    [JSON schema](https://json-schema.org/draft/2020-12) for this tool's input.

                    This defines the shape of the `input` that your tool accepts and that the model will produce.

                    - `type: "object"`

                    - `properties: optional map[unknown] or null`

                    - `required: optional array of string or null`

                  - `name: string`

                    Name of the tool.

                    This is how the tool will be called by the model and in `tool_use` blocks.

                    minLength: 1, maxLength: 128, pattern: ^[a-zA-Z0-9_-]{1,128}$

                  - `allowed_callers: optional array of "direct" or "code_execution_20250825" or "code_execution_20260120" or "code_execution_20260521"`

                    - `"direct"`

                    - `"code_execution_20250825"`

                    - `"code_execution_20260120"`

                    - `"code_execution_20260521"`

                  - `defer_loading: optional boolean`

                    If true, tool will not be included in initial system prompt. Only loaded when returned via tool_reference from tool search.

                  - `description: optional string`

                    Description of what this tool does.

                    Tool descriptions should be as detailed as possible. The more information that the model has about what the tool is and how to use it, the better it will perform. You can use natural language descriptions to reinforce important aspects of the tool input JSON schema.

                  - `eager_input_streaming: optional boolean or null`

                    Enable eager input streaming for this tool. When true, tool input parameters will be streamed incrementally as they are generated, and types will be inferred on-the-fly rather than buffering the full JSON output. When false, streaming is disabled for this tool even if the fine-grained-tool-streaming beta is active. When null (default), uses the default behavior based on beta headers.

                  - `input_examples: optional array of map[unknown]`

                  - `strict: optional boolean`

                    When true, guarantees schema validation on tool names and inputs

                - `BetaToolBash20241022 object`

                  - `type: "bash_20241022"`

                  - `name: "bash"`

                    Name of the tool.

                    This is how the tool will be called by the model and in `tool_use` blocks.

                  - `allowed_callers: optional array of "direct" or "code_execution_20250825" or "code_execution_20260120" or "code_execution_20260521"`

                    - `"direct"`

                    - `"code_execution_20250825"`

                    - `"code_execution_20260120"`

                    - `"code_execution_20260521"`

                  - `cache_control: optional BetaCacheControlEphemeral or null`

                    Create a cache control breakpoint at this content block.

                    - `type: "ephemeral"`

                    - `ttl: optional "5m" or "1h"`

                      The time-to-live for the cache control breakpoint.

                      This may be one the following values:

                      - `5m`: 5 minutes
                      - `1h`: 1 hour

                      Defaults to `5m`. See [prompt caching pricing](https://platform.claude.com/docs/en/build-with-claude/prompt-caching?sdk=http) for details.

                      - `"5m"`

                      - `"1h"`

                  - `defer_loading: optional boolean`

                    If true, tool will not be included in initial system prompt. Only loaded when returned via tool_reference from tool search.

                  - `input_examples: optional array of map[unknown]`

                  - `strict: optional boolean`

                    When true, guarantees schema validation on tool names and inputs

                - `BetaToolBash20250124 object`

                  - `type: "bash_20250124"`

                  - `name: "bash"`

                    Name of the tool.

                    This is how the tool will be called by the model and in `tool_use` blocks.

                  - `allowed_callers: optional array of "direct" or "code_execution_20250825" or "code_execution_20260120" or "code_execution_20260521"`

                    - `"direct"`

                    - `"code_execution_20250825"`

                    - `"code_execution_20260120"`

                    - `"code_execution_20260521"`

                  - `cache_control: optional BetaCacheControlEphemeral or null`

                    Create a cache control breakpoint at this content block.

                  - `defer_loading: optional boolean`

                    If true, tool will not be included in initial system prompt. Only loaded when returned via tool_reference from tool search.

                  - `input_examples: optional array of map[unknown]`

                  - `strict: optional boolean`

                    When true, guarantees schema validation on tool names and inputs

                - `BetaCodeExecutionTool20250522 object`

                  - `type: "code_execution_20250522"`

                  - `name: "code_execution"`

                    Name of the tool.

                    This is how the tool will be called by the model and in `tool_use` blocks.

                  - `allowed_callers: optional array of "direct" or "code_execution_20250825" or "code_execution_20260120" or "code_execution_20260521"`

                    - `"direct"`

                    - `"code_execution_20250825"`

                    - `"code_execution_20260120"`

                    - `"code_execution_20260521"`

                  - `cache_control: optional BetaCacheControlEphemeral or null`

                    Create a cache control breakpoint at this content block.

                  - `defer_loading: optional boolean`

                    If true, tool will not be included in initial system prompt. Only loaded when returned via tool_reference from tool search.

                  - `strict: optional boolean`

                    When true, guarantees schema validation on tool names and inputs

                - `BetaCodeExecutionTool20250825 object`

                  - `type: "code_execution_20250825"`

                  - `name: "code_execution"`

                    Name of the tool.

                    This is how the tool will be called by the model and in `tool_use` blocks.

                  - `allowed_callers: optional array of "direct" or "code_execution_20250825" or "code_execution_20260120" or "code_execution_20260521"`

                    - `"direct"`

                    - `"code_execution_20250825"`

                    - `"code_execution_20260120"`

                    - `"code_execution_20260521"`

                  - `cache_control: optional BetaCacheControlEphemeral or null`

                    Create a cache control breakpoint at this content block.

                  - `defer_loading: optional boolean`

                    If true, tool will not be included in initial system prompt. Only loaded when returned via tool_reference from tool search.

                  - `strict: optional boolean`

                    When true, guarantees schema validation on tool names and inputs

                - `BetaCodeExecutionTool20260120 object`

                  A `tools` entry for the code execution tool, version `code_execution_20260120`. It adds REPL state persistence to version `code_execution_20250825`.

                  REPL state persistence applies with programmatic tool calling. With it, the Python interpreter state, such as variable bindings, persists across requests that reuse the container.

                  See the [code execution tool guide](https://platform.claude.com/docs/en/agents-and-tools/tool-use/code-execution-tool?sdk=http#tool-versions) to learn what each tool version adds.

                  - `type: "code_execution_20260120"`

                  - `name: "code_execution"`

                    Name of the tool.

                    This is how the tool will be called by the model and in `tool_use` blocks.

                  - `allowed_callers: optional array of "direct" or "code_execution_20250825" or "code_execution_20260120" or "code_execution_20260521"`

                    - `"direct"`

                    - `"code_execution_20250825"`

                    - `"code_execution_20260120"`

                    - `"code_execution_20260521"`

                  - `cache_control: optional BetaCacheControlEphemeral or null`

                    Create a cache control breakpoint at this content block.

                  - `defer_loading: optional boolean`

                    If true, tool will not be included in initial system prompt. Only loaded when returned via tool_reference from tool search.

                  - `strict: optional boolean`

                    When true, guarantees schema validation on tool names and inputs

                - `BetaCodeExecutionTool20260521 object`

                  Code execution tool with REPL state persistence.

                  - `type: "code_execution_20260521"`

                  - `name: "code_execution"`

                    Name of the tool.

                    This is how the tool will be called by the model and in `tool_use` blocks.

                  - `allowed_callers: optional array of "direct" or "code_execution_20250825" or "code_execution_20260120" or "code_execution_20260521"`

                    - `"direct"`

                    - `"code_execution_20250825"`

                    - `"code_execution_20260120"`

                    - `"code_execution_20260521"`

                  - `cache_control: optional BetaCacheControlEphemeral or null`

                    Create a cache control breakpoint at this content block.

                  - `defer_loading: optional boolean`

                    If true, tool will not be included in initial system prompt. Only loaded when returned via tool_reference from tool search.

                  - `strict: optional boolean`

                    When true, guarantees schema validation on tool names and inputs

                - `BetaBrowserToolset20260801 object`

                  The browser toolset: a single `tools[]` entry (carrying no
                  `name`) that declares the browser tool family. The model is served
                  the family's tool with any members disabled via `configs` removed
                  from its schema.

                  - `type: "browser_toolset_20260801"`

                  - `cache_control: optional BetaCacheControlEphemeral or null`

                    Create a cache control breakpoint at this content block.

                  - `configs: optional BetaBrowserToolsetConfigs or null`

                    Sparse per-member overrides, keyed by member name. Absent, null, and {} are equivalent; a member's defaults apply wherever its key is absent.

                    - `type: optional BetaBrowserTypeConfig or null`

                      `type`'s config overrides.

                      - `defer_loading: optional boolean or null`

                        Defer loading for this member. Must resolve to the same value on every enabled member of the toolset.

                      - `enabled: optional boolean or null`

                        Whether this member is offered to the model. Default is per member, per the toolset's documentation. A member whose enabled resolves false is withheld from the served schema.

                    - `close_tab: optional BetaBrowserCloseTabConfig or null`

                      `close_tab`'s config overrides.

                      - `defer_loading: optional boolean or null`

                        Defer loading for this member. Must resolve to the same value on every enabled member of the toolset.

                      - `enabled: optional boolean or null`

                        Whether this member is offered to the model. Default is per member, per the toolset's documentation. A member whose enabled resolves false is withheld from the served schema.

                    - `double_click: optional BetaBrowserDoubleClickConfig or null`

                      `double_click`'s config overrides.

                      - `defer_loading: optional boolean or null`

                        Defer loading for this member. Must resolve to the same value on every enabled member of the toolset.

                      - `enabled: optional boolean or null`

                        Whether this member is offered to the model. Default is per member, per the toolset's documentation. A member whose enabled resolves false is withheld from the served schema.

                    - `file_upload: optional BetaBrowserFileUploadConfig or null`

                      `file_upload`'s config overrides.

                      - `defer_loading: optional boolean or null`

                        Defer loading for this member. Must resolve to the same value on every enabled member of the toolset.

                      - `enabled: optional boolean or null`

                        Whether this member is offered to the model. Default is per member, per the toolset's documentation. A member whose enabled resolves false is withheld from the served schema.

                    - `find: optional BetaBrowserFindConfig or null`

                      `find`'s config overrides.

                      - `defer_loading: optional boolean or null`

                        Defer loading for this member. Must resolve to the same value on every enabled member of the toolset.

                      - `enabled: optional boolean or null`

                        Whether this member is offered to the model. Default is per member, per the toolset's documentation. A member whose enabled resolves false is withheld from the served schema.

                    - `form_input: optional BetaBrowserFormInputConfig or null`

                      `form_input`'s config overrides.

                      - `defer_loading: optional boolean or null`

                        Defer loading for this member. Must resolve to the same value on every enabled member of the toolset.

                      - `enabled: optional boolean or null`

                        Whether this member is offered to the model. Default is per member, per the toolset's documentation. A member whose enabled resolves false is withheld from the served schema.

                    - `get_page_text: optional BetaBrowserGetPageTextConfig or null`

                      `get_page_text`'s config overrides.

                      - `defer_loading: optional boolean or null`

                        Defer loading for this member. Must resolve to the same value on every enabled member of the toolset.

                      - `enabled: optional boolean or null`

                        Whether this member is offered to the model. Default is per member, per the toolset's documentation. A member whose enabled resolves false is withheld from the served schema.

                    - `hold_key: optional BetaBrowserHoldKeyConfig or null`

                      `hold_key`'s config overrides.

                      - `defer_loading: optional boolean or null`

                        Defer loading for this member. Must resolve to the same value on every enabled member of the toolset.

                      - `enabled: optional boolean or null`

                        Whether this member is offered to the model. Default is per member, per the toolset's documentation. A member whose enabled resolves false is withheld from the served schema.

                    - `hover: optional BetaBrowserHoverConfig or null`

                      `hover`'s config overrides.

                      - `defer_loading: optional boolean or null`

                        Defer loading for this member. Must resolve to the same value on every enabled member of the toolset.

                      - `enabled: optional boolean or null`

                        Whether this member is offered to the model. Default is per member, per the toolset's documentation. A member whose enabled resolves false is withheld from the served schema.

                    - `javascript_exec: optional BetaBrowserJavaScriptExecConfig or null`

                      `javascript_exec`'s config overrides.

                      - `defer_loading: optional boolean or null`

                        Defer loading for this member. Must resolve to the same value on every enabled member of the toolset.

                      - `enabled: optional boolean or null`

                        Whether this member is offered to the model. Default is per member, per the toolset's documentation. A member whose enabled resolves false is withheld from the served schema.

                    - `key: optional BetaBrowserKeyConfig or null`

                      `key`'s config overrides.

                      - `defer_loading: optional boolean or null`

                        Defer loading for this member. Must resolve to the same value on every enabled member of the toolset.

                      - `enabled: optional boolean or null`

                        Whether this member is offered to the model. Default is per member, per the toolset's documentation. A member whose enabled resolves false is withheld from the served schema.

                    - `left_click: optional BetaBrowserLeftClickConfig or null`

                      `left_click`'s config overrides.

                      - `defer_loading: optional boolean or null`

                        Defer loading for this member. Must resolve to the same value on every enabled member of the toolset.

                      - `enabled: optional boolean or null`

                        Whether this member is offered to the model. Default is per member, per the toolset's documentation. A member whose enabled resolves false is withheld from the served schema.

                    - `left_click_drag: optional BetaBrowserLeftClickDragConfig or null`

                      `left_click_drag`'s config overrides.

                      - `defer_loading: optional boolean or null`

                        Defer loading for this member. Must resolve to the same value on every enabled member of the toolset.

                      - `enabled: optional boolean or null`

                        Whether this member is offered to the model. Default is per member, per the toolset's documentation. A member whose enabled resolves false is withheld from the served schema.

                    - `left_mouse_down: optional BetaBrowserLeftMouseDownConfig or null`

                      `left_mouse_down`'s config overrides.

                      - `defer_loading: optional boolean or null`

                        Defer loading for this member. Must resolve to the same value on every enabled member of the toolset.

                      - `enabled: optional boolean or null`

                        Whether this member is offered to the model. Default is per member, per the toolset's documentation. A member whose enabled resolves false is withheld from the served schema.

                    - `left_mouse_up: optional BetaBrowserLeftMouseUpConfig or null`

                      `left_mouse_up`'s config overrides.

                      - `defer_loading: optional boolean or null`

                        Defer loading for this member. Must resolve to the same value on every enabled member of the toolset.

                      - `enabled: optional boolean or null`

                        Whether this member is offered to the model. Default is per member, per the toolset's documentation. A member whose enabled resolves false is withheld from the served schema.

                    - `list_tabs: optional BetaBrowserListTabsConfig or null`

                      `list_tabs`'s config overrides.

                      - `defer_loading: optional boolean or null`

                        Defer loading for this member. Must resolve to the same value on every enabled member of the toolset.

                      - `enabled: optional boolean or null`

                        Whether this member is offered to the model. Default is per member, per the toolset's documentation. A member whose enabled resolves false is withheld from the served schema.

                    - `middle_click: optional BetaBrowserMiddleClickConfig or null`

                      `middle_click`'s config overrides.

                      - `defer_loading: optional boolean or null`

                        Defer loading for this member. Must resolve to the same value on every enabled member of the toolset.

                      - `enabled: optional boolean or null`

                        Whether this member is offered to the model. Default is per member, per the toolset's documentation. A member whose enabled resolves false is withheld from the served schema.

                    - `mouse_move: optional BetaBrowserMouseMoveConfig or null`

                      `mouse_move`'s config overrides.

                      - `defer_loading: optional boolean or null`

                        Defer loading for this member. Must resolve to the same value on every enabled member of the toolset.

                      - `enabled: optional boolean or null`

                        Whether this member is offered to the model. Default is per member, per the toolset's documentation. A member whose enabled resolves false is withheld from the served schema.

                    - `navigate: optional BetaBrowserNavigateConfig or null`

                      `navigate`'s config overrides.

                      - `defer_loading: optional boolean or null`

                        Defer loading for this member. Must resolve to the same value on every enabled member of the toolset.

                      - `enabled: optional boolean or null`

                        Whether this member is offered to the model. Default is per member, per the toolset's documentation. A member whose enabled resolves false is withheld from the served schema.

                    - `new_tab: optional BetaBrowserNewTabConfig or null`

                      `new_tab`'s config overrides.

                      - `defer_loading: optional boolean or null`

                        Defer loading for this member. Must resolve to the same value on every enabled member of the toolset.

                      - `enabled: optional boolean or null`

                        Whether this member is offered to the model. Default is per member, per the toolset's documentation. A member whose enabled resolves false is withheld from the served schema.

                    - `read_console: optional BetaBrowserReadConsoleConfig or null`

                      `read_console`'s config overrides.

                      - `defer_loading: optional boolean or null`

                        Defer loading for this member. Must resolve to the same value on every enabled member of the toolset.

                      - `enabled: optional boolean or null`

                        Whether this member is offered to the model. Default is per member, per the toolset's documentation. A member whose enabled resolves false is withheld from the served schema.

                    - `read_network: optional BetaBrowserReadNetworkConfig or null`

                      `read_network`'s config overrides.

                      - `defer_loading: optional boolean or null`

                        Defer loading for this member. Must resolve to the same value on every enabled member of the toolset.

                      - `enabled: optional boolean or null`

                        Whether this member is offered to the model. Default is per member, per the toolset's documentation. A member whose enabled resolves false is withheld from the served schema.

                    - `read_page: optional BetaBrowserReadPageConfig or null`

                      `read_page`'s config overrides.

                      - `defer_loading: optional boolean or null`

                        Defer loading for this member. Must resolve to the same value on every enabled member of the toolset.

                      - `enabled: optional boolean or null`

                        Whether this member is offered to the model. Default is per member, per the toolset's documentation. A member whose enabled resolves false is withheld from the served schema.

                    - `right_click: optional BetaBrowserRightClickConfig or null`

                      `right_click`'s config overrides.

                      - `defer_loading: optional boolean or null`

                        Defer loading for this member. Must resolve to the same value on every enabled member of the toolset.

                      - `enabled: optional boolean or null`

                        Whether this member is offered to the model. Default is per member, per the toolset's documentation. A member whose enabled resolves false is withheld from the served schema.

                    - `screenshot: optional BetaBrowserScreenshotConfig or null`

                      `screenshot`'s config overrides.

                      - `defer_loading: optional boolean or null`

                        Defer loading for this member. Must resolve to the same value on every enabled member of the toolset.

                      - `enabled: optional boolean or null`

                        Whether this member is offered to the model. Default is per member, per the toolset's documentation. A member whose enabled resolves false is withheld from the served schema.

                    - `scroll: optional BetaBrowserScrollConfig or null`

                      `scroll`'s config overrides.

                      - `defer_loading: optional boolean or null`

                        Defer loading for this member. Must resolve to the same value on every enabled member of the toolset.

                      - `enabled: optional boolean or null`

                        Whether this member is offered to the model. Default is per member, per the toolset's documentation. A member whose enabled resolves false is withheld from the served schema.

                    - `scroll_to: optional BetaBrowserScrollToConfig or null`

                      `scroll_to`'s config overrides.

                      - `defer_loading: optional boolean or null`

                        Defer loading for this member. Must resolve to the same value on every enabled member of the toolset.

                      - `enabled: optional boolean or null`

                        Whether this member is offered to the model. Default is per member, per the toolset's documentation. A member whose enabled resolves false is withheld from the served schema.

                    - `switch_tab: optional BetaBrowserSwitchTabConfig or null`

                      `switch_tab`'s config overrides.

                      - `defer_loading: optional boolean or null`

                        Defer loading for this member. Must resolve to the same value on every enabled member of the toolset.

                      - `enabled: optional boolean or null`

                        Whether this member is offered to the model. Default is per member, per the toolset's documentation. A member whose enabled resolves false is withheld from the served schema.

                    - `triple_click: optional BetaBrowserTripleClickConfig or null`

                      `triple_click`'s config overrides.

                      - `defer_loading: optional boolean or null`

                        Defer loading for this member. Must resolve to the same value on every enabled member of the toolset.

                      - `enabled: optional boolean or null`

                        Whether this member is offered to the model. Default is per member, per the toolset's documentation. A member whose enabled resolves false is withheld from the served schema.

                    - `wait: optional BetaBrowserWaitConfig or null`

                      `wait`'s config overrides.

                      - `defer_loading: optional boolean or null`

                        Defer loading for this member. Must resolve to the same value on every enabled member of the toolset.

                      - `enabled: optional boolean or null`

                        Whether this member is offered to the model. Default is per member, per the toolset's documentation. A member whose enabled resolves false is withheld from the served schema.

                    - `zoom: optional BetaBrowserZoomConfig or null`

                      `zoom`'s config overrides.

                      - `defer_loading: optional boolean or null`

                        Defer loading for this member. Must resolve to the same value on every enabled member of the toolset.

                      - `enabled: optional boolean or null`

                        Whether this member is offered to the model. Default is per member, per the toolset's documentation. A member whose enabled resolves false is withheld from the served schema.

                - `BetaToolComputerUse20241022 object`

                  - `type: "computer_20241022"`

                  - `display_height_px: number`

                    The height of the display in pixels.

                    minimum: 1

                  - `display_width_px: number`

                    The width of the display in pixels.

                    minimum: 1

                  - `name: "computer"`

                    Name of the tool.

                    This is how the tool will be called by the model and in `tool_use` blocks.

                  - `allowed_callers: optional array of "direct" or "code_execution_20250825" or "code_execution_20260120" or "code_execution_20260521"`

                    - `"direct"`

                    - `"code_execution_20250825"`

                    - `"code_execution_20260120"`

                    - `"code_execution_20260521"`

                  - `cache_control: optional BetaCacheControlEphemeral or null`

                    Create a cache control breakpoint at this content block.

                  - `defer_loading: optional boolean`

                    If true, tool will not be included in initial system prompt. Only loaded when returned via tool_reference from tool search.

                  - `display_number: optional number or null`

                    The X11 display number (e.g. 0, 1) for the display.

                    minimum: 0

                  - `input_examples: optional array of map[unknown]`

                  - `strict: optional boolean`

                    When true, guarantees schema validation on tool names and inputs

                - `BetaMemoryTool20250818 object`

                  - `type: "memory_20250818"`

                  - `name: "memory"`

                    Name of the tool.

                    This is how the tool will be called by the model and in `tool_use` blocks.

                  - `allowed_callers: optional array of "direct" or "code_execution_20250825" or "code_execution_20260120" or "code_execution_20260521"`

                    - `"direct"`

                    - `"code_execution_20250825"`

                    - `"code_execution_20260120"`

                    - `"code_execution_20260521"`

                  - `cache_control: optional BetaCacheControlEphemeral or null`

                    Create a cache control breakpoint at this content block.

                  - `defer_loading: optional boolean`

                    If true, tool will not be included in initial system prompt. Only loaded when returned via tool_reference from tool search.

                  - `input_examples: optional array of map[unknown]`

                  - `strict: optional boolean`

                    When true, guarantees schema validation on tool names and inputs

                - `BetaToolComputerUse20250124 object`

                  - `type: "computer_20250124"`

                  - `display_height_px: number`

                    The height of the display in pixels.

                    minimum: 1

                  - `display_width_px: number`

                    The width of the display in pixels.

                    minimum: 1

                  - `name: "computer"`

                    Name of the tool.

                    This is how the tool will be called by the model and in `tool_use` blocks.

                  - `allowed_callers: optional array of "direct" or "code_execution_20250825" or "code_execution_20260120" or "code_execution_20260521"`

                    - `"direct"`

                    - `"code_execution_20250825"`

                    - `"code_execution_20260120"`

                    - `"code_execution_20260521"`

                  - `cache_control: optional BetaCacheControlEphemeral or null`

                    Create a cache control breakpoint at this content block.

                  - `defer_loading: optional boolean`

                    If true, tool will not be included in initial system prompt. Only loaded when returned via tool_reference from tool search.

                  - `display_number: optional number or null`

                    The X11 display number (e.g. 0, 1) for the display.

                    minimum: 0

                  - `input_examples: optional array of map[unknown]`

                  - `strict: optional boolean`

                    When true, guarantees schema validation on tool names and inputs

                - `BetaToolTextEditor20241022 object`

                  - `type: "text_editor_20241022"`

                  - `name: "str_replace_editor"`

                    Name of the tool.

                    This is how the tool will be called by the model and in `tool_use` blocks.

                  - `allowed_callers: optional array of "direct" or "code_execution_20250825" or "code_execution_20260120" or "code_execution_20260521"`

                    - `"direct"`

                    - `"code_execution_20250825"`

                    - `"code_execution_20260120"`

                    - `"code_execution_20260521"`

                  - `cache_control: optional BetaCacheControlEphemeral or null`

                    Create a cache control breakpoint at this content block.

                  - `defer_loading: optional boolean`

                    If true, tool will not be included in initial system prompt. Only loaded when returned via tool_reference from tool search.

                  - `input_examples: optional array of map[unknown]`

                  - `strict: optional boolean`

                    When true, guarantees schema validation on tool names and inputs

                - `BetaToolComputerUse20251124 object`

                  - `type: "computer_20251124"`

                  - `display_height_px: number`

                    The height of the display in pixels.

                    minimum: 1

                  - `display_width_px: number`

                    The width of the display in pixels.

                    minimum: 1

                  - `name: "computer"`

                    Name of the tool.

                    This is how the tool will be called by the model and in `tool_use` blocks.

                  - `allowed_callers: optional array of "direct" or "code_execution_20250825" or "code_execution_20260120" or "code_execution_20260521"`

                    - `"direct"`

                    - `"code_execution_20250825"`

                    - `"code_execution_20260120"`

                    - `"code_execution_20260521"`

                  - `cache_control: optional BetaCacheControlEphemeral or null`

                    Create a cache control breakpoint at this content block.

                  - `defer_loading: optional boolean`

                    If true, tool will not be included in initial system prompt. Only loaded when returned via tool_reference from tool search.

                  - `display_number: optional number or null`

                    The X11 display number (e.g. 0, 1) for the display.

                    minimum: 0

                  - `enable_zoom: optional boolean`

                    Whether to enable an action to take a zoomed-in screenshot of the screen.

                  - `input_examples: optional array of map[unknown]`

                  - `strict: optional boolean`

                    When true, guarantees schema validation on tool names and inputs

                - `BetaComputerToolset20260801 object`

                  The computer toolset: a single `tools[]` entry (carrying no
                  `name`) that declares the computer tool family. The model is
                  served the family's tool with any members disabled via `configs`
                  removed from its schema. Every member is enabled by default, zoom
                  included. The single-tool options `display_number` and
                  `enable_zoom` are not fields of a toolset entry — it carries only
                  `type`, `configs`, and `cache_control`; zoom is controlled
                  via `configs.zoom.enabled`.

                  - `type: "computer_toolset_20260801"`

                  - `cache_control: optional BetaCacheControlEphemeral or null`

                    Create a cache control breakpoint at this content block.

                  - `configs: optional BetaComputerToolsetConfigs or null`

                    Sparse per-member overrides, keyed by member name. Absent, null, and {} are equivalent; a member's defaults apply wherever its key is absent.

                    - `type: optional BetaComputerTypeConfig or null`

                      `type`'s config overrides.

                      - `defer_loading: optional boolean or null`

                        Defer loading for this member. Must resolve to the same value on every enabled member of the toolset.

                      - `enabled: optional boolean or null`

                        Whether this member is offered to the model. Default is per member, per the toolset's documentation. A member whose enabled resolves false is withheld from the served schema.

                    - `cursor_position: optional BetaComputerCursorPositionConfig or null`

                      `cursor_position`'s config overrides.

                      - `defer_loading: optional boolean or null`

                        Defer loading for this member. Must resolve to the same value on every enabled member of the toolset.

                      - `enabled: optional boolean or null`

                        Whether this member is offered to the model. Default is per member, per the toolset's documentation. A member whose enabled resolves false is withheld from the served schema.

                    - `double_click: optional BetaComputerDoubleClickConfig or null`

                      `double_click`'s config overrides.

                      - `defer_loading: optional boolean or null`

                        Defer loading for this member. Must resolve to the same value on every enabled member of the toolset.

                      - `enabled: optional boolean or null`

                        Whether this member is offered to the model. Default is per member, per the toolset's documentation. A member whose enabled resolves false is withheld from the served schema.

                    - `hold_key: optional BetaComputerHoldKeyConfig or null`

                      `hold_key`'s config overrides.

                      - `defer_loading: optional boolean or null`

                        Defer loading for this member. Must resolve to the same value on every enabled member of the toolset.

                      - `enabled: optional boolean or null`

                        Whether this member is offered to the model. Default is per member, per the toolset's documentation. A member whose enabled resolves false is withheld from the served schema.

                    - `key: optional BetaComputerKeyConfig or null`

                      `key`'s config overrides.

                      - `defer_loading: optional boolean or null`

                        Defer loading for this member. Must resolve to the same value on every enabled member of the toolset.

                      - `enabled: optional boolean or null`

                        Whether this member is offered to the model. Default is per member, per the toolset's documentation. A member whose enabled resolves false is withheld from the served schema.

                    - `left_click: optional BetaComputerLeftClickConfig or null`

                      `left_click`'s config overrides.

                      - `defer_loading: optional boolean or null`

                        Defer loading for this member. Must resolve to the same value on every enabled member of the toolset.

                      - `enabled: optional boolean or null`

                        Whether this member is offered to the model. Default is per member, per the toolset's documentation. A member whose enabled resolves false is withheld from the served schema.

                    - `left_click_drag: optional BetaComputerLeftClickDragConfig or null`

                      `left_click_drag`'s config overrides.

                      - `defer_loading: optional boolean or null`

                        Defer loading for this member. Must resolve to the same value on every enabled member of the toolset.

                      - `enabled: optional boolean or null`

                        Whether this member is offered to the model. Default is per member, per the toolset's documentation. A member whose enabled resolves false is withheld from the served schema.

                    - `left_mouse_down: optional BetaComputerLeftMouseDownConfig or null`

                      `left_mouse_down`'s config overrides.

                      - `defer_loading: optional boolean or null`

                        Defer loading for this member. Must resolve to the same value on every enabled member of the toolset.

                      - `enabled: optional boolean or null`

                        Whether this member is offered to the model. Default is per member, per the toolset's documentation. A member whose enabled resolves false is withheld from the served schema.

                    - `left_mouse_up: optional BetaComputerLeftMouseUpConfig or null`

                      `left_mouse_up`'s config overrides.

                      - `defer_loading: optional boolean or null`

                        Defer loading for this member. Must resolve to the same value on every enabled member of the toolset.

                      - `enabled: optional boolean or null`

                        Whether this member is offered to the model. Default is per member, per the toolset's documentation. A member whose enabled resolves false is withheld from the served schema.

                    - `middle_click: optional BetaComputerMiddleClickConfig or null`

                      `middle_click`'s config overrides.

                      - `defer_loading: optional boolean or null`

                        Defer loading for this member. Must resolve to the same value on every enabled member of the toolset.

                      - `enabled: optional boolean or null`

                        Whether this member is offered to the model. Default is per member, per the toolset's documentation. A member whose enabled resolves false is withheld from the served schema.

                    - `mouse_move: optional BetaComputerMouseMoveConfig or null`

                      `mouse_move`'s config overrides.

                      - `defer_loading: optional boolean or null`

                        Defer loading for this member. Must resolve to the same value on every enabled member of the toolset.

                      - `enabled: optional boolean or null`

                        Whether this member is offered to the model. Default is per member, per the toolset's documentation. A member whose enabled resolves false is withheld from the served schema.

                    - `right_click: optional BetaComputerRightClickConfig or null`

                      `right_click`'s config overrides.

                      - `defer_loading: optional boolean or null`

                        Defer loading for this member. Must resolve to the same value on every enabled member of the toolset.

                      - `enabled: optional boolean or null`

                        Whether this member is offered to the model. Default is per member, per the toolset's documentation. A member whose enabled resolves false is withheld from the served schema.

                    - `screenshot: optional BetaComputerScreenshotConfig or null`

                      `screenshot`'s config overrides.

                      - `defer_loading: optional boolean or null`

                        Defer loading for this member. Must resolve to the same value on every enabled member of the toolset.

                      - `enabled: optional boolean or null`

                        Whether this member is offered to the model. Default is per member, per the toolset's documentation. A member whose enabled resolves false is withheld from the served schema.

                    - `scroll: optional BetaComputerScrollConfig or null`

                      `scroll`'s config overrides.

                      - `defer_loading: optional boolean or null`

                        Defer loading for this member. Must resolve to the same value on every enabled member of the toolset.

                      - `enabled: optional boolean or null`

                        Whether this member is offered to the model. Default is per member, per the toolset's documentation. A member whose enabled resolves false is withheld from the served schema.

                    - `triple_click: optional BetaComputerTripleClickConfig or null`

                      `triple_click`'s config overrides.

                      - `defer_loading: optional boolean or null`

                        Defer loading for this member. Must resolve to the same value on every enabled member of the toolset.

                      - `enabled: optional boolean or null`

                        Whether this member is offered to the model. Default is per member, per the toolset's documentation. A member whose enabled resolves false is withheld from the served schema.

                    - `wait: optional BetaComputerWaitConfig or null`

                      `wait`'s config overrides.

                      - `defer_loading: optional boolean or null`

                        Defer loading for this member. Must resolve to the same value on every enabled member of the toolset.

                      - `enabled: optional boolean or null`

                        Whether this member is offered to the model. Default is per member, per the toolset's documentation. A member whose enabled resolves false is withheld from the served schema.

                    - `zoom: optional BetaComputerZoomConfig or null`

                      `zoom`'s config overrides.

                      - `defer_loading: optional boolean or null`

                        Defer loading for this member. Must resolve to the same value on every enabled member of the toolset.

                      - `enabled: optional boolean or null`

                        Whether this member is offered to the model. Default is per member, per the toolset's documentation. A member whose enabled resolves false is withheld from the served schema.

                - `BetaToolTextEditor20250124 object`

                  - `type: "text_editor_20250124"`

                  - `name: "str_replace_editor"`

                    Name of the tool.

                    This is how the tool will be called by the model and in `tool_use` blocks.

                  - `allowed_callers: optional array of "direct" or "code_execution_20250825" or "code_execution_20260120" or "code_execution_20260521"`

                    - `"direct"`

                    - `"code_execution_20250825"`

                    - `"code_execution_20260120"`

                    - `"code_execution_20260521"`

                  - `cache_control: optional BetaCacheControlEphemeral or null`

                    Create a cache control breakpoint at this content block.

                  - `defer_loading: optional boolean`

                    If true, tool will not be included in initial system prompt. Only loaded when returned via tool_reference from tool search.

                  - `input_examples: optional array of map[unknown]`

                  - `strict: optional boolean`

                    When true, guarantees schema validation on tool names and inputs

                - `BetaToolTextEditor20250429 object`

                  - `type: "text_editor_20250429"`

                  - `name: "str_replace_based_edit_tool"`

                    Name of the tool.

                    This is how the tool will be called by the model and in `tool_use` blocks.

                  - `allowed_callers: optional array of "direct" or "code_execution_20250825" or "code_execution_20260120" or "code_execution_20260521"`

                    - `"direct"`

                    - `"code_execution_20250825"`

                    - `"code_execution_20260120"`

                    - `"code_execution_20260521"`

                  - `cache_control: optional BetaCacheControlEphemeral or null`

                    Create a cache control breakpoint at this content block.

                  - `defer_loading: optional boolean`

                    If true, tool will not be included in initial system prompt. Only loaded when returned via tool_reference from tool search.

                  - `input_examples: optional array of map[unknown]`

                  - `strict: optional boolean`

                    When true, guarantees schema validation on tool names and inputs

                - `BetaToolTextEditor20250728 object`

                  - `type: "text_editor_20250728"`

                  - `name: "str_replace_based_edit_tool"`

                    Name of the tool.

                    This is how the tool will be called by the model and in `tool_use` blocks.

                  - `allowed_callers: optional array of "direct" or "code_execution_20250825" or "code_execution_20260120" or "code_execution_20260521"`

                    - `"direct"`

                    - `"code_execution_20250825"`

                    - `"code_execution_20260120"`

                    - `"code_execution_20260521"`

                  - `cache_control: optional BetaCacheControlEphemeral or null`

                    Create a cache control breakpoint at this content block.

                  - `defer_loading: optional boolean`

                    If true, tool will not be included in initial system prompt. Only loaded when returned via tool_reference from tool search.

                  - `input_examples: optional array of map[unknown]`

                  - `max_characters: optional number or null`

                    Maximum number of characters to display when viewing a file. If not specified, defaults to displaying the full file.

                    minimum: 1

                  - `strict: optional boolean`

                    When true, guarantees schema validation on tool names and inputs

                - `BetaWebSearchTool20250305 object`

                  - `type: "web_search_20250305"`

                  - `name: "web_search"`

                    Name of the tool.

                    This is how the tool will be called by the model and in `tool_use` blocks.

                  - `allowed_callers: optional array of "direct" or "code_execution_20250825" or "code_execution_20260120" or "code_execution_20260521"`

                    - `"direct"`

                    - `"code_execution_20250825"`

                    - `"code_execution_20260120"`

                    - `"code_execution_20260521"`

                  - `allowed_domains: optional array of string or null`

                    If provided, only these domains will be included in results. Cannot be used alongside `blocked_domains`.

                  - `blocked_domains: optional array of string or null`

                    If provided, these domains will never appear in results. Cannot be used alongside `allowed_domains`.

                  - `cache_control: optional BetaCacheControlEphemeral or null`

                    Create a cache control breakpoint at this content block.

                  - `defer_loading: optional boolean`

                    If true, tool will not be included in initial system prompt. Only loaded when returned via tool_reference from tool search.

                  - `max_uses: optional number or null`

                    Maximum number of times the tool can be used in the API request.

                    minimum: 1

                  - `strict: optional boolean`

                    When true, guarantees schema validation on tool names and inputs

                  - `user_location: optional BetaUserLocation or null`

                    Parameters for the user's location. Used to provide more relevant search results.

                    - `type: "approximate"`

                    - `city: optional string or null`

                      The city of the user.

                      minLength: 1, maxLength: 255

                    - `country: optional string or null`

                      The two letter [ISO country code](https://en.wikipedia.org/wiki/ISO_3166-1_alpha-2) of the user.

                      minLength: 2, maxLength: 2

                    - `region: optional string or null`

                      The region of the user.

                      minLength: 1, maxLength: 255

                    - `timezone: optional string or null`

                      The [IANA timezone](https://nodatime.org/TimeZones) of the user.

                      minLength: 1, maxLength: 255

                - `BetaWebFetchTool20250910 object`

                  - `type: "web_fetch_20250910"`

                  - `name: "web_fetch"`

                    Name of the tool.

                    This is how the tool will be called by the model and in `tool_use` blocks.

                  - `allowed_callers: optional array of "direct" or "code_execution_20250825" or "code_execution_20260120" or "code_execution_20260521"`

                    - `"direct"`

                    - `"code_execution_20250825"`

                    - `"code_execution_20260120"`

                    - `"code_execution_20260521"`

                  - `allowed_domains: optional array of string or null`

                    List of domains to allow fetching from

                  - `blocked_domains: optional array of string or null`

                    List of domains to block fetching from

                  - `cache_control: optional BetaCacheControlEphemeral or null`

                    Create a cache control breakpoint at this content block.

                  - `citations: optional BetaCitationsConfigParam or null`

                    Citations configuration for fetched documents. Citations are disabled by default.

                    - `enabled: optional boolean`

                  - `defer_loading: optional boolean`

                    If true, tool will not be included in initial system prompt. Only loaded when returned via tool_reference from tool search.

                  - `max_content_tokens: optional number or null`

                    Maximum number of tokens used by including web page text content in the context. The limit is approximate and does not apply to binary content such as PDFs.

                    minimum: 1

                  - `max_uses: optional number or null`

                    Maximum number of times the tool can be used in the API request.

                    minimum: 1

                  - `strict: optional boolean`

                    When true, guarantees schema validation on tool names and inputs

                  - `url_sources: optional BetaWebFetchURLSources or null`

                    Which sources contribute to the set of URLs the tool may fetch. Omitted means every source.

                    - `client_tool_results: optional BetaWebFetchURLSourceAll or BetaWebFetchURLSourceNone or BetaWebFetchURLSourceOnly or BetaWebFetchURLSourceExcept`

                      Which client tools' results contribute fetchable URLs: "all", "none", or an only or except list of client tool names from tools[].

                      - `BetaWebFetchURLSourceAll object`

                        The `url_sources` variant under which a source contributes in
                        full: every result of the tool filter's source, or all user input.

                        - `type: "all"`

                      - `BetaWebFetchURLSourceNone object`

                        The `url_sources` variant under which a source contributes nothing:
                        no result of the tool filter's source, or no user input.

                        - `type: "none"`

                      - `BetaWebFetchURLSourceOnly object`

                        The tool filter variant under which only the named tools' results
                        contribute.

                        - `type: "only"`

                        - `tools: array of BetaWebFetchURLSourceToolReference`

                          - `type: "tool_reference"`

                          - `name: string`

                      - `BetaWebFetchURLSourceExcept object`

                        The tool filter variant under which every result but the named
                        tools' contributes.

                        - `type: "except"`

                        - `tools: array of BetaWebFetchURLSourceToolReference`

                          - `type: "tool_reference"`

                          - `name: string`

                    - `server_tool_results: optional BetaWebFetchURLSourceAll or BetaWebFetchURLSourceNone or BetaWebFetchURLSourceOnly or BetaWebFetchURLSourceExcept`

                      Which server tools' results contribute fetchable URLs: "all", "none", or an only or except list of server tool names from tools[]; only web_search and web_fetch results ever contribute.

                      - `BetaWebFetchURLSourceAll object`

                        The `url_sources` variant under which a source contributes in
                        full: every result of the tool filter's source, or all user input.

                      - `BetaWebFetchURLSourceNone object`

                        The `url_sources` variant under which a source contributes nothing:
                        no result of the tool filter's source, or no user input.

                      - `BetaWebFetchURLSourceOnly object`

                        The tool filter variant under which only the named tools' results
                        contribute.

                      - `BetaWebFetchURLSourceExcept object`

                        The tool filter variant under which every result but the named
                        tools' contributes.

                    - `user_input: optional BetaWebFetchURLSourceAll or BetaWebFetchURLSourceNone`

                      Whether URLs in user messages are fetchable: "all" or "none".

                      - `BetaWebFetchURLSourceAll object`

                        The `url_sources` variant under which a source contributes in
                        full: every result of the tool filter's source, or all user input.

                      - `BetaWebFetchURLSourceNone object`

                        The `url_sources` variant under which a source contributes nothing:
                        no result of the tool filter's source, or no user input.

                - `BetaWebSearchTool20260209 object`

                  - `type: "web_search_20260209"`

                  - `name: "web_search"`

                    Name of the tool.

                    This is how the tool will be called by the model and in `tool_use` blocks.

                  - `allowed_callers: optional array of "direct" or "code_execution_20250825" or "code_execution_20260120" or "code_execution_20260521"`

                    - `"direct"`

                    - `"code_execution_20250825"`

                    - `"code_execution_20260120"`

                    - `"code_execution_20260521"`

                  - `allowed_domains: optional array of string or null`

                    If provided, only these domains will be included in results. Cannot be used alongside `blocked_domains`.

                  - `blocked_domains: optional array of string or null`

                    If provided, these domains will never appear in results. Cannot be used alongside `allowed_domains`.

                  - `cache_control: optional BetaCacheControlEphemeral or null`

                    Create a cache control breakpoint at this content block.

                  - `defer_loading: optional boolean`

                    If true, tool will not be included in initial system prompt. Only loaded when returned via tool_reference from tool search.

                  - `max_uses: optional number or null`

                    Maximum number of times the tool can be used in the API request.

                    minimum: 1

                  - `strict: optional boolean`

                    When true, guarantees schema validation on tool names and inputs

                  - `user_location: optional BetaUserLocation or null`

                    Parameters for the user's location. Used to provide more relevant search results.

                - `BetaWebFetchTool20260209 object`

                  - `type: "web_fetch_20260209"`

                  - `name: "web_fetch"`

                    Name of the tool.

                    This is how the tool will be called by the model and in `tool_use` blocks.

                  - `allowed_callers: optional array of "direct" or "code_execution_20250825" or "code_execution_20260120" or "code_execution_20260521"`

                    - `"direct"`

                    - `"code_execution_20250825"`

                    - `"code_execution_20260120"`

                    - `"code_execution_20260521"`

                  - `allowed_domains: optional array of string or null`

                    List of domains to allow fetching from

                  - `blocked_domains: optional array of string or null`

                    List of domains to block fetching from

                  - `cache_control: optional BetaCacheControlEphemeral or null`

                    Create a cache control breakpoint at this content block.

                  - `citations: optional BetaCitationsConfigParam or null`

                    Citations configuration for fetched documents. Citations are disabled by default.

                  - `defer_loading: optional boolean`

                    If true, tool will not be included in initial system prompt. Only loaded when returned via tool_reference from tool search.

                  - `max_content_tokens: optional number or null`

                    Maximum number of tokens used by including web page text content in the context. The limit is approximate and does not apply to binary content such as PDFs.

                    minimum: 1

                  - `max_uses: optional number or null`

                    Maximum number of times the tool can be used in the API request.

                    minimum: 1

                  - `strict: optional boolean`

                    When true, guarantees schema validation on tool names and inputs

                  - `url_sources: optional BetaWebFetchURLSources or null`

                    Which sources contribute to the set of URLs the tool may fetch. Omitted means every source.

                - `BetaWebFetchTool20260309 object`

                  Web fetch tool with use_cache parameter for bypassing cached content.

                  - `type: "web_fetch_20260309"`

                  - `name: "web_fetch"`

                    Name of the tool.

                    This is how the tool will be called by the model and in `tool_use` blocks.

                  - `allowed_callers: optional array of "direct" or "code_execution_20250825" or "code_execution_20260120" or "code_execution_20260521"`

                    - `"direct"`

                    - `"code_execution_20250825"`

                    - `"code_execution_20260120"`

                    - `"code_execution_20260521"`

                  - `allowed_domains: optional array of string or null`

                    List of domains to allow fetching from

                  - `blocked_domains: optional array of string or null`

                    List of domains to block fetching from

                  - `cache_control: optional BetaCacheControlEphemeral or null`

                    Create a cache control breakpoint at this content block.

                  - `citations: optional BetaCitationsConfigParam or null`

                    Citations configuration for fetched documents. Citations are disabled by default.

                  - `defer_loading: optional boolean`

                    If true, tool will not be included in initial system prompt. Only loaded when returned via tool_reference from tool search.

                  - `max_content_tokens: optional number or null`

                    Maximum number of tokens used by including web page text content in the context. The limit is approximate and does not apply to binary content such as PDFs.

                    minimum: 1

                  - `max_uses: optional number or null`

                    Maximum number of times the tool can be used in the API request.

                    minimum: 1

                  - `strict: optional boolean`

                    When true, guarantees schema validation on tool names and inputs

                  - `url_sources: optional BetaWebFetchURLSources or null`

                    Which sources contribute to the set of URLs the tool may fetch. Omitted means every source.

                  - `use_cache: optional boolean`

                    Whether to use cached content. Set to false to bypass the cache and fetch fresh content. Only set to false when the user explicitly requests fresh content or when fetching rapidly-changing sources.

                - `BetaWebSearchTool20260318 object`

                  - `type: "web_search_20260318"`

                  - `name: "web_search"`

                    Name of the tool.

                    This is how the tool will be called by the model and in `tool_use` blocks.

                  - `allowed_callers: optional array of "direct" or "code_execution_20250825" or "code_execution_20260120" or "code_execution_20260521"`

                    - `"direct"`

                    - `"code_execution_20250825"`

                    - `"code_execution_20260120"`

                    - `"code_execution_20260521"`

                  - `allowed_domains: optional array of string or null`

                    If provided, only these domains will be included in results. Cannot be used alongside `blocked_domains`.

                  - `blocked_domains: optional array of string or null`

                    If provided, these domains will never appear in results. Cannot be used alongside `allowed_domains`.

                  - `cache_control: optional BetaCacheControlEphemeral or null`

                    Create a cache control breakpoint at this content block.

                  - `defer_loading: optional boolean`

                    If true, tool will not be included in initial system prompt. Only loaded when returned via tool_reference from tool search.

                  - `max_uses: optional number or null`

                    Maximum number of times the tool can be used in the API request.

                    minimum: 1

                  - `response_inclusion: optional "full" or "excluded"`

                    How this tool's result blocks appear in the API response when the result was consumed by a completed code_execution call in the same turn. 'full' returns the complete content (default). 'excluded' drops the nested server_tool_use and result block pair entirely. Results from direct calls, or from code_execution calls that paused before completing, are always returned in full so they can be sent back on the next turn.

                    - `"full"`

                    - `"excluded"`

                  - `strict: optional boolean`

                    When true, guarantees schema validation on tool names and inputs

                  - `user_location: optional BetaUserLocation or null`

                    Parameters for the user's location. Used to provide more relevant search results.

                - `BetaWebFetchTool20260318 object`

                  - `type: "web_fetch_20260318"`

                  - `name: "web_fetch"`

                    Name of the tool.

                    This is how the tool will be called by the model and in `tool_use` blocks.

                  - `allowed_callers: optional array of "direct" or "code_execution_20250825" or "code_execution_20260120" or "code_execution_20260521"`

                    - `"direct"`

                    - `"code_execution_20250825"`

                    - `"code_execution_20260120"`

                    - `"code_execution_20260521"`

                  - `allowed_domains: optional array of string or null`

                    List of domains to allow fetching from

                  - `blocked_domains: optional array of string or null`

                    List of domains to block fetching from

                  - `cache_control: optional BetaCacheControlEphemeral or null`

                    Create a cache control breakpoint at this content block.

                  - `citations: optional BetaCitationsConfigParam or null`

                    Citations configuration for fetched documents. Citations are disabled by default.

                  - `defer_loading: optional boolean`

                    If true, tool will not be included in initial system prompt. Only loaded when returned via tool_reference from tool search.

                  - `max_content_tokens: optional number or null`

                    Maximum number of tokens used by including web page text content in the context. The limit is approximate and does not apply to binary content such as PDFs.

                    minimum: 1

                  - `max_uses: optional number or null`

                    Maximum number of times the tool can be used in the API request.

                    minimum: 1

                  - `response_inclusion: optional "full" or "excluded"`

                    How this tool's result blocks appear in the API response when the result was consumed by a completed code_execution call in the same turn. 'full' returns the complete content (default). 'excluded' drops the nested server_tool_use and result block pair entirely. Results from direct calls, or from code_execution calls that paused before completing, are always returned in full so they can be sent back on the next turn.

                    - `"full"`

                    - `"excluded"`

                  - `strict: optional boolean`

                    When true, guarantees schema validation on tool names and inputs

                  - `url_sources: optional BetaWebFetchURLSources or null`

                    Which sources contribute to the set of URLs the tool may fetch. Omitted means every source.

                  - `use_cache: optional boolean`

                    Whether to use cached content. Set to false to bypass the cache and fetch fresh content. Only set to false when the user explicitly requests fresh content or when fetching rapidly-changing sources.

                - `BetaAdvisorTool20260301 object`

                  - `type: "advisor_20260301"`

                  - `model: Model`

                    The model that will complete your prompt.

                    See [models](https://docs.anthropic.com/en/docs/models-overview) for additional details and options.

                    - `"claude-opus-5-6"`

                      Powerful intelligence for coding, knowledge work, and long-running agents

                    - `"claude-sonnet-5-6"`

                      Efficient model for coding and agents

                    - `"claude-fable-5-2"`

                      Built for the most ambitious work in coding, enterprise workflows, and the sciences

                    - `"claude-mythos-5-2"`

                      Built for the most demanding cybersecurity and life sciences research, available through verification programs

                    - `"claude-haiku-5-5"`

                      Fastest model for high-volume, real-time tasks

                    - `"claude-sonnet-5-5"`

                      Efficient model for coding and agents

                    - `"claude-fable-5-1"`

                      Frontier intelligence for ambitious tasks across coding, scientific discovery, and enterprise workflows

                    - `"claude-opus-5-5"`

                      Powerful intelligence for coding, knowledge work, and long-running agents

                    - `"claude-mythos-5-1"`

                      Our most capable model for cybersecurity and biology research, available through trusted access programs

                    - `"claude-sonnet-5"`

                      Efficient model for coding and agents

                    - `"claude-fable-5"`

                      Next generation of intelligence for the hardest knowledge work and coding problems

                    - `"claude-mythos-5"`

                      Most capable model for cybersecurity and biology research

                    - `"claude-opus-5"`

                      Powerful intelligence for long-running agents and coding

                    - `"claude-opus-4-8"`

                      Powerful intelligence for long-running agents and coding

                    - `"claude-opus-4-7"`

                      Powerful intelligence for long-running agents and coding

                    - `"claude-opus-4-6"`

                      Powerful intelligence for long-running agents and coding

                    - `"claude-sonnet-4-6"`

                      Best combination of speed and intelligence

                    - `"claude-haiku-4-5"`

                    - `"claude-haiku-4-5-20251001"`

                    - `"claude-opus-4-5"`

                      **Deprecated**: Will reach end-of-life on January 22, 2027. Please migrate to claude-opus-5-5. Visit https://docs.anthropic.com/en/docs/resources/model-deprecations for more information.

                      Powerful intelligence for long-running agents and coding

                    - `"claude-opus-4-5-20251101"`

                      **Deprecated**: Will reach end-of-life on January 22, 2027. Please migrate to claude-opus-5-5. Visit https://docs.anthropic.com/en/docs/resources/model-deprecations for more information.

                      Powerful intelligence for long-running agents and coding

                    - `string`

                  - `name: "advisor"`

                    Name of the tool.

                    This is how the tool will be called by the model and in `tool_use` blocks.

                  - `allowed_callers: optional array of "direct" or "code_execution_20250825" or "code_execution_20260120" or "code_execution_20260521"`

                    - `"direct"`

                    - `"code_execution_20250825"`

                    - `"code_execution_20260120"`

                    - `"code_execution_20260521"`

                  - `cache_control: optional BetaCacheControlEphemeral or null`

                    Create a cache control breakpoint at this content block.

                  - `caching: optional BetaCacheControlEphemeral or null`

                    Caching for the advisor's own prompt. When set, each advisor call writes a cache entry at the given TTL so subsequent calls in the same conversation read the stable prefix. When omitted, the advisor prompt is not cached.

                  - `defer_loading: optional boolean`

                    If true, tool will not be included in initial system prompt. Only loaded when returned via tool_reference from tool search.

                  - `max_tokens: optional number or null`

                    Bounds the advisor's total output (thinking + text) per call. When the advisor hits this cap, the returned advisor_result or advisor_redacted_result block carries stop_reason='max_tokens', and a truncation note is appended to the advice text the worker model sees (inside the encrypted blob in redacted mode). When set, the API also passes the advisor its remaining-token budget, so the advisor shapes its output toward the cap. When omitted, the advisor model's default output cap applies and the API doesn't pass a budget.

                    minimum: 1024

                  - `max_uses: optional number or null`

                    Maximum number of times the tool can be used in the API request.

                    minimum: 1

                  - `strict: optional boolean`

                    When true, guarantees schema validation on tool names and inputs

                - `BetaToolSearchToolBM25_20251119 object`

                  - `type: "tool_search_tool_bm25_20251119" or "tool_search_tool_bm25"`

                    - `"tool_search_tool_bm25_20251119"`

                    - `"tool_search_tool_bm25"`

                  - `name: "tool_search_tool_bm25"`

                    Name of the tool.

                    This is how the tool will be called by the model and in `tool_use` blocks.

                  - `allowed_callers: optional array of "direct" or "code_execution_20250825" or "code_execution_20260120" or "code_execution_20260521"`

                    - `"direct"`

                    - `"code_execution_20250825"`

                    - `"code_execution_20260120"`

                    - `"code_execution_20260521"`

                  - `cache_control: optional BetaCacheControlEphemeral or null`

                    Create a cache control breakpoint at this content block.

                  - `defer_loading: optional boolean`

                    If true, tool will not be included in initial system prompt. Only loaded when returned via tool_reference from tool search.

                  - `strict: optional boolean`

                    When true, guarantees schema validation on tool names and inputs

                - `BetaToolSearchToolRegex20251119 object`

                  - `type: "tool_search_tool_regex_20251119" or "tool_search_tool_regex"`

                    - `"tool_search_tool_regex_20251119"`

                    - `"tool_search_tool_regex"`

                  - `name: "tool_search_tool_regex"`

                    Name of the tool.

                    This is how the tool will be called by the model and in `tool_use` blocks.

                  - `allowed_callers: optional array of "direct" or "code_execution_20250825" or "code_execution_20260120" or "code_execution_20260521"`

                    - `"direct"`

                    - `"code_execution_20250825"`

                    - `"code_execution_20260120"`

                    - `"code_execution_20260521"`

                  - `cache_control: optional BetaCacheControlEphemeral or null`

                    Create a cache control breakpoint at this content block.

                  - `defer_loading: optional boolean`

                    If true, tool will not be included in initial system prompt. Only loaded when returned via tool_reference from tool search.

                  - `strict: optional boolean`

                    When true, guarantees schema validation on tool names and inputs

                - `BetaMCPToolset object`

                  Configuration for a group of tools from an MCP server.

                  Allows configuring enabled status and defer_loading for all tools
                  from an MCP server, with optional per-tool overrides.

                  - `type: "mcp_toolset"`

                  - `mcp_server_name: string`

                    Name of the MCP server to configure tools for

                    minLength: 1, maxLength: 255

                  - `cache_control: optional BetaCacheControlEphemeral or null`

                    Create a cache control breakpoint at this content block.

                  - `configs: optional map[BetaMCPToolConfig] or null`

                    Configuration overrides for specific tools, keyed by tool name

                    - `defer_loading: optional boolean`

                    - `enabled: optional boolean`

                  - `default_config: optional BetaMCPToolDefaultConfig`

                    Default configuration applied to all tools from this server

                    - `defer_loading: optional boolean`

                    - `enabled: optional boolean`

                  - `tools: optional array of BetaMCPToolParam or null`

                    The server's tool listing, pinned: when present, the server is not asked for its tools before sampling and exactly these entries, with `default_config` and `configs` applied, are the toolset's tools. Copy it from the `mcp_tool_listing` block of an earlier response.

                    - `input_schema: map[unknown]`

                      The tool's input schema as the MCP server lists it, verbatim.

                    - `name: string`

                      The tool's name as the MCP server lists it (not prefixed with the server name).

                      minLength: 1

                    - `description: optional string or null`

                      The tool's description as the MCP server lists it.

                - `BetaWaitTool20261101 object`

                  The tool that the model calls when it has nothing to do until a running
                  tool call has a result.

                  Declare it from the first request of a conversation, so that `tools` does not
                  change midway. A request must declare it once `messages` holds a `tool_result`
                  whose `status` is `running`, or a later result for the same call.

                  The API does not wait. After a `wait` call, send your next request when a
                  result is ready, or when any `timeout_seconds` in the `wait` call's input or
                  your `max_wait_seconds` has passed. In that request, answer the `wait` call
                  with a `tool_result` of its own, and send each ready result as a `tool_result`
                  with the `tool_use_id` of the call that it belongs to.

                  - `type: "wait_20261101"`

                  - `name: "wait"`

                    Name of the tool.

                    This is how the tool will be called by the model and in `tool_use` blocks.

                  - `cache_control: optional BetaCacheControlEphemeral or null`

                    Create a cache control breakpoint at this content block.

                  - `max_wait_seconds: optional number`

                    The longest that one wait may last, in seconds. The model is told this limit. The API does not enforce it, so your code must end the wait.

                    minimum: 1, maximum: 86400

        - `BetaResponseToolRemovalBlock object`

          An entry of a `compaction` block's `tool_changes`: a tool of the
          request's `tools` (or an MCP tool or toolset) that the compacted range
          withdrew. Send it back unchanged.

          - `type: "tool_removal"`

            default: tool_removal

          - `tool: BetaResponseToolChangeToolReference or BetaResponseToolChangeMCPToolReference or BetaResponseToolChangeMCPToolsetReference`

            A reference to the withdrawn `tools` entry, MCP tool or MCP toolset.

            - `BetaResponseToolChangeToolReference object`

              Reference to a single tool, by the name the model uses to call it, as
              a `compaction` block's `tool_changes` entry reports it: a tool
              declared in `tools` or defined by an earlier `tool_addition` block.
              Send it back unchanged with the block.

            - `BetaResponseToolChangeMCPToolReference object`

              Reference to a single MCP tool, by its server and its name on that
              server, as a `compaction` block's `tool_changes` entry reports it.
              Send it back unchanged with the block.

            - `BetaResponseToolChangeMCPToolsetReference object`

              Reference to every tool in the named MCP server's toolset, as a
              `compaction` block's `tool_changes` entry reports it. Send it back
              unchanged with the block.

    - `BetaFallbackBlock object`

      Marks the point in `content` where one model's output gives way to the next.

      One block appears per hop where a preceding model actually ran this turn and
      declined. A turn where no preceding model ran and declined has no such
      boundary and carries no block — the signal for whether a fallback model
      served the response is the presence of a `fallback_message` entry in
      `usage.iterations`, not this block.

      The block is treated like a server-tool content block for streaming: it
      arrives via the standard `content_block_start` / `content_block_stop`
      pair and carries no deltas.

      - `type: "fallback"`

        default: fallback

      - `from: BetaFallbackInfo`

        The model whose output ends at this point — the model that declined at this hop. When the declining hop is the requested model, its `model` echoes the top-level `model` string the caller sent (alias or canonical); when the declining hop is a fallback model, its `model` is that model's canonical id.

        - `model: Model`

          The model that will complete your prompt.

          See [models](https://docs.anthropic.com/en/docs/models-overview) for additional details and options.

      - `to: BetaFallbackInfo`

        The fallback model producing the content that follows this block. Its `model` is always the canonical id.

      - `trigger: BetaFallbackRefusalTrigger`

        What caused the `from` model to hand over at this hop.

        - `type: "refusal"`

          default: refusal

        - `category: "cyber" or "bio" or "frontier_llm" or 3 more or null`

          The policy category that triggered the `from` model's refusal at this hop. `null` when the refusal doesn't map to a named category. Same vocabulary as `stop_details.category`.

          - `"cyber"`

            The request could enable cyber harm, such as malware or exploit development. Benign cybersecurity work can also trigger this category.

          - `"bio"`

            The request could enable biological harm, such as dangerous lab methods. Beneficial life sciences work can also trigger this category.

          - `"frontier_llm"`

            The request may involve work that could speed up frontier AI development. Adjacent AI research work can also trigger this category.

          - `"reasoning_extraction"`

            The request asks the model to reproduce its internal reasoning in the response text. To get reasoning in a structured form instead, use [adaptive thinking](https://platform.claude.com/docs/en/build-with-claude/adaptive-thinking?sdk=http).

          - `"general_harms"`

            The request could be related to an area that was determined as harmful. Benign work might sometimes trigger this category.

          - `"cryptanalysis"`

            The request could help with research aimed at breaking widely used cryptography deployed in real-world systems, including legacy or deprecated schemes, or at solving the math problems that this cryptography relies on. Benign math and cybersecurity work can also trigger this category.

    - `BetaMCPToolListingBlock object`

      The tool listing the server fetched from an MCP server while producing
      this response. Send the assistant message back unchanged, this block
      included, so later requests use this listing instead of asking the MCP
      server again.

      - `type: "mcp_tool_listing"`

        default: mcp_tool_listing

      - `mcp_server_name: string`

      - `tools: array of BetaMCPTool`

        - `input_schema: map[unknown]`

        - `name: string`

        - `description: optional string`

  - `context_management: BetaContextManagementResponse or null`

    Context management response.

    Information about context management strategies applied during the request.

    - `applied_edits: array of BetaClearToolUses20250919EditResponse or BetaClearThinking20251015EditResponse`

      List of context management edits that were applied.

      - `BetaClearToolUses20250919EditResponse object`

        - `type: "clear_tool_uses_20250919"`

          The type of context management edit applied.

          default: clear_tool_uses_20250919

        - `cleared_input_tokens: number`

          Number of input tokens cleared by this edit.

          minimum: 0

        - `cleared_tool_uses: number`

          Number of tool uses that were cleared.

          minimum: 0

      - `BetaClearThinking20251015EditResponse object`

        - `type: "clear_thinking_20251015"`

          The type of context management edit applied.

          default: clear_thinking_20251015

        - `cleared_input_tokens: number`

          Number of input tokens cleared by this edit.

          minimum: 0

        - `cleared_thinking_turns: number`

          Number of thinking turns that were cleared.

          minimum: 0

  - `diagnostics: BetaDiagnostics or null`

    Request-level diagnostics. `null` when the request did not supply `diagnostics`, or when it did and no prompt-cache divergence was detected.

    - `cache_miss_reason: BetaCacheMissReason or null`

      Explains why the prompt cache could not fully reuse the prefix from the request identified by `diagnostics.previous_message_id`. `null` means diagnosis is still pending — the response was serialized before the background comparison completed.

      - `BetaCacheMissModelChanged object`

        A `cache_miss_reason` for a request whose `model` or `speed` differs from the previous request's.

        See the [cache diagnostics guide](https://platform.claude.com/docs/en/build-with-claude/cache-diagnostics?sdk=http#cache-miss-reason-types) to learn what to change for each reason.

        - `type: "model_changed"`

          default: model_changed

        - `cache_missed_input_tokens: number`

          Approximate number of input tokens that would have been read from cache had the prefix matched the previous request.

      - `BetaCacheMissSystemChanged object`

        A `cache_miss_reason` for a request whose `system` differs from the previous request's.

        See the [cache diagnostics guide](https://platform.claude.com/docs/en/build-with-claude/cache-diagnostics?sdk=http#cache-miss-reason-types) to learn what to change for each reason.

        - `type: "system_changed"`

          default: system_changed

        - `cache_missed_input_tokens: number`

          Approximate number of input tokens that would have been read from cache had the prefix matched the previous request.

      - `BetaCacheMissToolsChanged object`

        A `cache_miss_reason` for a request whose `tools` differ from the previous request's, for example because tools were added, removed, or reordered.

        See the [cache diagnostics guide](https://platform.claude.com/docs/en/build-with-claude/cache-diagnostics?sdk=http#cache-miss-reason-types) to learn what to change for each reason.

        - `type: "tools_changed"`

          default: tools_changed

        - `cache_missed_input_tokens: number`

          Approximate number of input tokens that would have been read from cache had the prefix matched the previous request.

      - `BetaCacheMissMessagesChanged object`

        A `cache_miss_reason` for a request whose `messages` differ from the previous request's in an earlier entry, instead of only having entries appended. The `model`, `system`, and `tools` match.

        See the [cache diagnostics guide](https://platform.claude.com/docs/en/build-with-claude/cache-diagnostics?sdk=http#cache-miss-reason-types) to learn what to change for each reason.

        - `type: "messages_changed"`

          default: messages_changed

        - `cache_missed_input_tokens: number`

          Approximate number of input tokens that would have been read from cache had the prefix matched the previous request.

      - `BetaCacheMissPreviousMessageNotFound object`

        A `cache_miss_reason` for when the API doesn't have a stored record of the request that `diagnostics.previous_message_id` references.

        This doesn't mean that this request changed.

        See the [cache diagnostics guide](https://platform.claude.com/docs/en/build-with-claude/cache-diagnostics?sdk=http#cache-miss-reason-types) to learn what to change for each reason.

        - `type: "previous_message_not_found"`

          default: previous_message_not_found

      - `BetaCacheMissUnavailable object`

        A `cache_miss_reason` for when the API can't give a diagnosis. The request itself was processed normally.

        This includes a request whose `model`, `system`, and `tools` match the previous request's but whose other prompt-affecting parameters, such as `thinking` or `tool_choice`, differ.

        See the [cache diagnostics guide](https://platform.claude.com/docs/en/build-with-claude/cache-diagnostics?sdk=http#cache-miss-reason-types) to learn what to change for each reason.

        - `type: "unavailable"`

          default: unavailable

  - `model: Model`

    The model that will complete your prompt.

    See [models](https://docs.anthropic.com/en/docs/models-overview) for additional details and options.

  - `role: "assistant"`

    Conversational role of the generated message.

    This will always be `"assistant"`.

    default: assistant

  - `stop_details: BetaStopDetails or null`

    Structured information about why model output stopped.

    This is `null` when the `stop_reason` has no additional detail to report.

    - `BetaRefusalStopDetails object`

      Structured information about a refusal.

      - `type: "refusal"`

        default: refusal

      - `category: "cyber" or "bio" or "frontier_llm" or 3 more or null`

        The policy category that triggered the refusal.

        `null` when the refusal doesn't map to a named category.

        - `"cyber"`

          The request could enable cyber harm, such as malware or exploit development. Benign cybersecurity work can also trigger this category.

        - `"bio"`

          The request could enable biological harm, such as dangerous lab methods. Beneficial life sciences work can also trigger this category.

        - `"frontier_llm"`

          The request may involve work that could speed up frontier AI development. Adjacent AI research work can also trigger this category.

        - `"reasoning_extraction"`

          The request asks the model to reproduce its internal reasoning in the response text. To get reasoning in a structured form instead, use [adaptive thinking](https://platform.claude.com/docs/en/build-with-claude/adaptive-thinking?sdk=http).

        - `"general_harms"`

          The request could be related to an area that was determined as harmful. Benign work might sometimes trigger this category.

        - `"cryptanalysis"`

          The request could help with research aimed at breaking widely used cryptography deployed in real-world systems, including legacy or deprecated schemes, or at solving the math problems that this cryptography relies on. Benign math and cybersecurity work can also trigger this category.

      - `explanation: string or null`

        Human-readable explanation of the refusal.

        This text is not guaranteed to be stable. `null` when no explanation is available for the category.

      - `fallback_credit_token: string or null`

        Opaque code that refunds the cache-miss cost when retrying this refused
        request on the fallback model. Pass it as `fallback_credit_token` on the
        retry request. Expires 5 minutes after the refusal.

        The retry is sent either with the same request body (`system`, `messages`,
        `tools`, and other render-shaping fields), or with the same body plus one
        appended `assistant` message whose content is the partial text (with any
        trailing whitespace stripped from the final text block) and paired
        server-tool blocks from this refusal — which also authorizes that
        appended turn as an assistant-prefill continuation on models that otherwise
        disallow prefill. A token minted mid-server-tool-loop whose partial content
        was continuable may only be redeemed the second way — if a same-body retry
        is rejected with a 400 saying the token must be redeemed by continuing the
        partial response, retry the second way instead. Either way: same workspace,
        same platform; a mismatch is a 400. Resending a token for an already-warm
        prefix is permitted but yields no additional credit.

        `null` when the refused model isn't eligible for a fallback credit.

      - `fallback_has_prefill_claim: boolean or null`

        Whether the accompanying `fallback_credit_token` may be redeemed with the
        appended-assistant retry form. Only set when `fallback_credit_token` is
        present.

        `true`: retry by resending the same request body plus one appended
        `assistant` message whose content is this response's `content` with any
        trailing whitespace stripped from the final text block and unpaired
        `tool_use` blocks omitted (the same appended-turn shape described on
        `fallback_credit_token`), with the token attached. `false`: retry by
        resending the original request body unchanged, with the token attached —
        the appended-assistant form is not available for this refusal (no
        continuable partial content, or the request uses `output_format` or a
        `tool_choice` that forces tool use). One exception: when the request used
        `output_format` or a forced `tool_choice` and the refusal arrived after
        server tools (including MCP connector tools) had already executed, the
        token may not be redeemable by either retry form; if the exact-body retry
        is then rejected with a 400 saying the token must be redeemed by
        continuing the partial response, discard the token and retry without it.

        Advisory: if an appended-assistant retry is rejected with a 400 despite
        `true`, fall back to resending the original request body with the token.

      - `recommended_model: string or null`

        The server's suggested retry target for this refusal. Populated when a fallback attempt could not be made (the fallback model's rate limit was exhausted, or it was overloaded); names the fallback model the caller can retry directly. Null otherwise.

      - `resumption: BetaRefusalStopDetailsResumption or null`

        Whether another model can take over the turn with a token. `null` when the request does not enable `resumption`. When it is set, `fallback_credit_token` and `fallback_has_prefill_claim` are `null`.

        - `BetaResumptionAvailableOnOtherModel object`

          This refusal has a token for another model.

          - `type: "available_on_other_model"`

            default: available_on_other_model

          - `token: string`

            Opaque token that lets another model take over the turn. Send the request again with `model` set to a permitted fallback target of the model that refused, without `fallbacks`, and with `resumption` set to `{"type": "enabled", "token": "..."}`, using this value as the token. To continue the turn, end `messages` in all of the complete blocks of the turn. To start again, send none of them. The token expires 5 minutes after the refusal.

        - `BetaResumptionUnavailable object`

          This stop has no token.

          - `type: "unavailable"`

            default: unavailable

    - `BetaPauseStopDetails object`

      The server paused the turn. The caller continues it by sending the request again with the response's content at the end of `messages` in an `assistant` message. That request also sends the token, or disables `resumption`.

      - `type: "pause_turn"`

        default: pause_turn

      - `resumption: BetaStopDetailsResumption`

        Whether this stop has a token.

        - `BetaResumptionAvailable object`

          This stop has a token.

          - `type: "available"`

            default: available

          - `token: string`

            Opaque token that continues the turn. Send the request again with the response's content at the end of `messages` in an `assistant` message, and `resumption` set to `{"type": "enabled", "token": "..."}`, using this value as the token.

            Store the token and send it back unchanged, within 24 hours. It can be far larger than the rest of the response, and its size and encoding can change.

        - `BetaResumptionUnavailable object`

          This stop has no token.

    - `BetaMaxTokensStopDetails object`

      The response reached `max_tokens`.

      - `type: "max_tokens"`

        default: max_tokens

      - `resumption: BetaStopDetailsResumption`

        Whether this stop has a token.

    - `BetaServerTimeoutStopDetails object`

      The response reached the server timeout.

      - `type: "server_timeout"`

        default: server_timeout

      - `resumption: BetaStopDetailsResumption`

        Whether this stop has a token.

    - `BetaEndTurnStopDetails object`

      The model reached a natural stopping point.

      - `type: "end_turn"`

        default: end_turn

    - `BetaToolUseStopDetails object`

      The model called one or more tools.

      - `type: "tool_use"`

        default: tool_use

    - `BetaStopSequenceStopDetails object`

      The model wrote a stop sequence.

      - `type: "stop_sequence"`

        default: stop_sequence

    - `BetaCompactionStopDetails object`

      The server compacted the conversation.

      - `type: "compaction"`

        default: compaction

    - `BetaModelContextWindowExceededStopDetails object`

      The turn filled the model's context window.

      - `type: "model_context_window_exceeded"`

        default: model_context_window_exceeded

    - `BetaSchemaEnforcementFailedStopDetails object`

      The model's output didn't match your schema.

      - `type: "schema_enforcement_failed"`

        default: schema_enforcement_failed

  - `stop_reason: BetaStopReason or null`

    The reason the response stopped.

    Possible values:

    * `"end_turn"`: The model reached a natural stopping point.
    * `"max_tokens"`: The response reached your `max_tokens` limit or the model's maximum.
    * `"stop_sequence"`: The model generated one of your `stop_sequences`.
    * `"tool_use"`: The model called one or more tools.
    * `"pause_turn"`: The API paused a long-running turn. To continue, send the response back as-is in another request.
    * `"refusal"`: Streaming classifiers intervened to handle a possible policy violation.
    * `"model_context_window_exceeded"`: The model reached its context window limit.
    * `"schema_enforcement_failed"`: The model's output didn't match the schema of your output format or strict tool. Discard the response, and don't run its tool calls.

    This value is null only in the `message_start` event of a streaming response.

    - `"end_turn"`

    - `"max_tokens"`

    - `"stop_sequence"`

    - `"tool_use"`

    - `"pause_turn"`

    - `"server_timeout"`

    - `"compaction"`

    - `"refusal"`

    - `"model_context_window_exceeded"`

    - `"schema_enforcement_failed"`

  - `stop_sequence: string or null`

    Which custom stop sequence was generated, if any.

    This value will be a non-null string if one of your custom stop sequences was generated.

  - `usage: BetaUsage`

    Billing and rate-limit usage.

    Anthropic's API bills and rate-limits by token counts, as tokens represent the underlying cost to our systems.

    Under the hood, the API transforms requests into a format suitable for the model. The model's output then goes through a parsing stage before becoming an API response. As a result, the token counts in `usage` will not match one-to-one with the exact visible content of an API request or response.

    For example, `output_tokens` will be non-zero, even for an empty string response from Claude.

    Total input tokens in a request is the summation of `input_tokens`, `cache_creation_input_tokens`, and `cache_read_input_tokens`.

    - `cache_creation: BetaCacheCreation or null`

      Breakdown of cached tokens by TTL

      - `ephemeral_1h_input_tokens: number`

        The number of input tokens used to create the 1 hour cache entry.

        default: 0, minimum: 0

      - `ephemeral_5m_input_tokens: number`

        The number of input tokens used to create the 5 minute cache entry.

        default: 0, minimum: 0

    - `cache_creation_input_tokens: number or null`

      The number of input tokens used to create the cache entry.

      minimum: 0

    - `cache_read_input_tokens: number or null`

      The number of input tokens read from the cache.

      minimum: 0

    - `fallback_credit: BetaFallbackCreditUsage or null`

      Outcome of the `fallback_credit_token` presented on this request.

      Present on every response to a non-batch request that carried a
      `fallback_credit_token`, in either redemption mode; absent otherwise (batch
      items accept and ignore the token and carry no outcome object).

      - `status: BetaFallbackCreditRedeemed or BetaFallbackCreditNotApplied`

        Whether the fallback-credit reprice was applied to this response's billing.

        A union discriminated on `type`. `redeemed`: the retry is billed as if
        the conversation had been on the retry model all along — including when the
        resulting shift is zero because there was nothing to move. `not_applied`:
        no reprice was applied; the arm's `reason` says why.

        - `BetaFallbackCreditRedeemed object`

          The reprice was applied: the retry is billed as if the conversation
          had been on the retry model all along.

          - `type: "redeemed"`

            default: redeemed

        - `BetaFallbackCreditNotApplied object`

          No reprice was applied; `reason` says why.

          - `type: "not_applied"`

            default: not_applied

          - `reason: "body_mismatch" or "continuation_excluded" or "continuation_only" or 9 more`

            Why the reprice was not applied.

            A closed enum; additions to the redemption-check vocabulary arrive as
            deliberate schema updates.

            - `"body_mismatch"`

            - `"continuation_excluded"`

            - `"continuation_only"`

            - `"expired"`

            - `"invalid_target_model"`

            - `"not_enabled"`

            - `"reprice_unavailable"`

            - `"temporarily_unavailable"`

            - `"variant_fields_present"`

            - `"wrong_organization"`

            - `"wrong_platform"`

            - `"wrong_workspace"`

          - `remove_to_redeem: optional array of string or null`

            Request fields to remove before retrying, so the retry can redeem this
            token.

            Present exactly when `reason` is `variant_fields_present` — never null,
            never an empty array; absent otherwise. Fields are named only from your own request, and only after
            the sealed variant hash matched. A served best-effort retry has already
            been billed at normal price; nothing redeems retroactively, but a corrected
            re-send inside the token's five-minute window can still redeem.

    - `inference_geo: string or null`

      The geographic region where inference was performed for this request.

    - `input_tokens: number`

      The number of input tokens which were used.

      minimum: 0

    - `iterations: BetaIterationsUsage or null`

      Per-iteration token usage breakdown.

      Each entry represents one sampling iteration, with its own input/output token counts and cache statistics, discriminated by `type`. For `message` entries (model sampling iterations, such as the turns of a server-side tool use loop), this allows you to:

      - Calculate the context window size from the last `message` entry
      - Understand token accumulation across server-side tool use loops

      A `compaction` entry reports the token usage of the compaction operation itself — the server-side request that summarizes the context being closed — NOT the size of the context that was compacted away, and its token counts can be much smaller than that closed context (for example, a compaction that closes a ~200k-token context can report only a few thousand tokens). Do not derive the context window size from a `compaction` entry, even when it is the last entry. A `compaction` entry's tokens are not included in the top-level `usage` fields. When an input-token trigger is in effect (the default — 150,000 tokens unless configured otherwise), each `compaction` entry closes a context that had reached at least that threshold, though the context can exceed it by the final iteration's output and tool results.

      - `BetaMessageIterationUsage object`

        Token usage for a sampling iteration.

        - `type: "message"`

          Usage for a sampling iteration

          default: message

        - `cache_creation: BetaCacheCreation or null`

          Breakdown of cached tokens by TTL

        - `cache_creation_input_tokens: number`

          The number of input tokens used to create the cache entry.

          default: 0, minimum: 0

        - `cache_read_input_tokens: number`

          The number of input tokens read from the cache.

          default: 0, minimum: 0

        - `input_tokens: number`

          The number of input tokens which were used.

          minimum: 0

        - `model: Model or null`

          The model that will complete your prompt.

          See [models](https://docs.anthropic.com/en/docs/models-overview) for additional details and options.

        - `output_tokens: number`

          The number of output tokens which were used.

          minimum: 0

      - `BetaCompactionIterationUsage object`

        Token usage for a compaction iteration.

        - `type: "compaction"`

          Usage for a compaction iteration

          default: compaction

        - `cache_creation: BetaCacheCreation or null`

          Breakdown of cached tokens by TTL

        - `cache_creation_input_tokens: number`

          The number of input tokens used to create the cache entry.

          default: 0, minimum: 0

        - `cache_read_input_tokens: number`

          The number of input tokens read from the cache.

          default: 0, minimum: 0

        - `input_tokens: number`

          The number of input tokens which were used.

          minimum: 0

        - `output_tokens: number`

          The number of output tokens which were used.

          minimum: 0

      - `BetaAdvisorMessageIterationUsage object`

        Token usage for an advisor sub-inference iteration.

        - `type: "advisor_message"`

          Usage for an advisor sub-inference iteration

          default: advisor_message

        - `cache_creation: BetaCacheCreation or null`

          Breakdown of cached tokens by TTL

        - `cache_creation_input_tokens: number`

          The number of input tokens used to create the cache entry.

          default: 0, minimum: 0

        - `cache_read_input_tokens: number`

          The number of input tokens read from the cache.

          default: 0, minimum: 0

        - `input_tokens: number`

          The number of input tokens which were used.

          minimum: 0

        - `model: Model`

          The model that will complete your prompt.

          See [models](https://docs.anthropic.com/en/docs/models-overview) for additional details and options.

        - `output_tokens: number`

          The number of output tokens which were used.

          minimum: 0

      - `BetaFallbackMessageIterationUsage object`

        Token usage for the fallback-model attempt of a server-side fallback request.

        The terminal entry of a fallback-served turn: when a fallback hop's
        output is the returned message, the entry for the iteration that
        completed it carries this type in place of `message`. A declined hop
        and the serving hop's earlier tool-loop iterations produce `message`
        entries. Whether a fallback model served the response is signalled by
        the presence of this entry in `usage.iterations`.

        - `type: "fallback_message"`

          Usage for the fallback-model attempt that served the response

          default: fallback_message

        - `cache_creation: BetaCacheCreation or null`

          Breakdown of cached tokens by TTL

        - `cache_creation_input_tokens: number`

          The number of input tokens used to create the cache entry.

          default: 0, minimum: 0

        - `cache_read_input_tokens: number`

          The number of input tokens read from the cache.

          default: 0, minimum: 0

        - `input_tokens: number`

          The number of input tokens which were used.

          minimum: 0

        - `model: Model`

          The model that will complete your prompt.

          See [models](https://docs.anthropic.com/en/docs/models-overview) for additional details and options.

        - `output_tokens: number`

          The number of output tokens which were used.

          minimum: 0

    - `output_tokens: number`

      The number of output tokens which were used.

      minimum: 0

    - `output_tokens_details: BetaOutputTokensDetails or null`

      Breakdown of output tokens by category.

      `output_tokens` remains the inclusive, authoritative total used for billing.
      This object provides a read-only decomposition for observability — for example,
      how many of the billed output tokens were spent on internal reasoning that may
      have been summarized before being returned to you.

      - `thinking_tokens: number`

        Number of output tokens the model generated as internal reasoning, including
        the thinking-block delimiter tokens.

        Reflects the raw reasoning the model produced, not the (possibly shorter)
        summarized thinking text returned in the response body. It may differ from the model's exact
        generation count by a small number of tokens. Always ≤ `output_tokens`;
        `output_tokens - thinking_tokens` approximates the non-reasoning output.

        default: 0, minimum: 0

    - `server_tool_use: BetaServerToolUsage or null`

      The number of server tool requests.

      - `web_fetch_requests: number`

        The number of web fetch tool requests.

        default: 0, minimum: 0

      - `web_search_requests: number`

        The number of web search tool requests.

        default: 0, minimum: 0

    - `service_tier: "standard" or "priority" or "batch" or null`

      If the request used the priority, standard, or batch tier.

      - `"standard"`

      - `"priority"`

      - `"batch"`

    - `speed: "standard" or "fast" or null`

      The inference speed mode used for this request.

      - `"standard"`

      - `"fast"`

  - `incomplete_content: optional array of BetaIncompleteContentBlock`

    The block that was left out of `content` because the response stopped before the block finished. `[]` when no block was left out or the block is not shown, and in `message_start`: a streaming client builds the list from the block that closes with `incomplete: true`. Do not send an item back in a request.

    - `BetaIncompleteTextBlock object`

      - `type: "incomplete_text"`

        default: incomplete_text

      - `citations: array of BetaTextCitation or null`

        - `BetaCitationCharLocation object`

        - `BetaCitationPageLocation object`

        - `BetaCitationContentBlockLocation object`

        - `BetaCitationsWebSearchResultLocation object`

        - `BetaCitationSearchResultLocation object`

      - `text: string`

    - `BetaIncompleteThinkingBlock object`

      - `type: "incomplete_thinking"`

        default: incomplete_thinking

      - `thinking: string`

    - `BetaIncompleteToolUseBlock object`

      - `type: "incomplete_tool_use"`

        default: incomplete_tool_use

      - `name: string`

      - `partial_json: string`

        The input so far. It can be empty, and it can be invalid JSON.

      - `tool_use_id: string`

      - `toolset_name: string or null`

      - `caller: optional BetaToolUseCaller`

        Which party invoked the tool call: the model directly, or a server tool on its behalf.

        - `BetaDirectCaller object`

          Tool invocation directly from the model.

        - `BetaServerToolCaller object`

          Tool invocation generated by a server-side tool.

        - `BetaServerToolCaller20260120 object`

    - `BetaIncompleteServerToolUseBlock object`

      - `type: "incomplete_server_tool_use"`

        default: incomplete_server_tool_use

      - `name: string`

      - `partial_json: string`

        The input so far. It can be empty, and it can be invalid JSON.

      - `tool_use_id: string`

      - `caller: optional BetaToolUseCaller`

        Which party invoked the tool call: the model directly, or a server tool on its behalf.

    - `BetaIncompleteMCPToolUseBlock object`

      - `type: "incomplete_mcp_tool_use"`

        default: incomplete_mcp_tool_use

      - `name: string`

      - `partial_json: string`

        The input so far. It can be empty, and it can be invalid JSON.

      - `server_name: string`

      - `tool_use_id: string`

  - `input_transformations: optional array of BetaInputTransformation or null`

    Changes the API made to the request's input before showing it to the model,
    and blocks that failed a binding check but were left unchanged: one entry per
    block, in request order. Two entry types today. `thinking_dropped` — a
    `thinking`, `redacted_thinking` or `connector_text` block from the request's
    `messages` that was removed from the prompt instead of being shown to the
    model because it failed a binding check. `thinking_mismatch_allowed` — a
    `thinking` or `redacted_thinking` block that failed the conversation check
    (the conversation before it differs from the one it was created in, or it
    carries no record of one on a model that requires it) and was shown to the
    model all the same, because that check is not enforced for this request.
    More entry types may be added over time; ignore types you do not recognize.

    Requires `anthropic-beta: thinking-binding-controls-2026-08-01`. With this
    header, models that support extended thinking always return this array, even
    if it's empty (`[]`). Without the header, the API can still remove blocks but
    won't report them. Removed blocks don't count toward `usage.input_tokens`;
    blocks left in place do. When streaming, the array arrives in `message_start`.
    If a `message_delta` event sends the array again, use the last copy. After a
    mid-stream server-side model fallback, that copy lists the entries for the
    model that served the response.

    - `BetaThinkingDroppedInputTransformation object`

      - `type: "thinking_dropped"`

        Always `thinking_dropped` for this entry type.

        default: thinking_dropped

      - `path: string`

        Where the removed block was in your request, as `messages.{i}.content.{j}`:
        `i` indexes the `messages` array you sent and `j` that message's `content`
        array — the same form error messages use.

      - `reason: "model_binding_mismatch" or "prefix_binding_mismatch" or "organization_binding_mismatch" or "end_user_binding_mismatch"`

        Which binding check removed the block: `model_binding_mismatch` — it was
        created by a model whose reasoning the requested model may not read;
        `prefix_binding_mismatch` — the conversation before it differs from the
        conversation it was created in (the rest of that turn's consecutive thinking
        blocks are removed with it, each with this reason);
        `organization_binding_mismatch` — it was created under a different
        organization (an Anthropic organization, AWS account or Google Cloud project)
        and this organization is not one of its additional organizations;
        `end_user_binding_mismatch` — it was created for a different end user, or
        was removed by the consumer-organization binding. A block that would fail
        several checks reports one reason, in this order of precedence:
        `organization_binding_mismatch`, `end_user_binding_mismatch`,
        `model_binding_mismatch`, `prefix_binding_mismatch`.

        - `"model_binding_mismatch"`

        - `"prefix_binding_mismatch"`

        - `"organization_binding_mismatch"`

        - `"end_user_binding_mismatch"`

    - `BetaThinkingMismatchAllowedInputTransformation object`

      - `type: "thinking_mismatch_allowed"`

        Always `thinking_mismatch_allowed` for this entry type.

        default: thinking_mismatch_allowed

      - `path: string`

        Where the block is in your request, as `messages.{i}.content.{j}`:
        `i` indexes the `messages` array you sent and `j` that message's `content`
        array — the same form error messages use.

      - `reason: "model_binding_mismatch" or "prefix_binding_mismatch" or "organization_binding_mismatch" or "end_user_binding_mismatch"`

        Which binding check the block failed; the block was shown to the model all
        the same. Always `prefix_binding_mismatch` today — the conversation before
        the block differs from the conversation it was created in, or the block
        carries no record of one on a model that requires it. Were the check
        enforced for this request, the block would have been removed or the request
        rejected (`thinking.block_binding.prefix_mismatch_behavior`). A removal also
        takes the rest of that turn's consecutive thinking blocks, whereas here each
        block is checked on its own, so `thinking_mismatch_allowed` entries are a
        lower bound on what enforcement would remove.

        - `"model_binding_mismatch"`

        - `"prefix_binding_mismatch"`

        - `"organization_binding_mismatch"`

        - `"end_user_binding_mismatch"`

- `BetaRawMessageStreamEvent = BetaRawMessageStartEvent or BetaRawMessageDeltaEvent or BetaRawMessageStopEvent or 3 more`

  - `BetaRawMessageStartEvent object`

    - `type: "message_start"`

      default: message_start

    - `message: BetaMessage`

  - `BetaRawMessageDeltaEvent object`

    - `type: "message_delta"`

      default: message_delta

    - `context_management: BetaContextManagementResponse or null`

      Information about context management strategies applied during the request

    - `delta: object`

      - `container: BetaContainer or null`

        Information about the container used in this request.

        This will be non-null if a container tool (e.g. code execution) was used.

      - `stop_details: BetaStopDetails or null`

        Structured information about why model output stopped.

        This is `null` when the `stop_reason` has no additional detail to report.

      - `stop_reason: BetaStopReason or null`

      - `stop_sequence: string or null`

    - `usage: BetaMessageDeltaUsage`

      Billing and rate-limit usage.

      Anthropic's API bills and rate-limits by token counts, as tokens represent the underlying cost to our systems.

      Under the hood, the API transforms requests into a format suitable for the model. The model's output then goes through a parsing stage before becoming an API response. As a result, the token counts in `usage` will not match one-to-one with the exact visible content of an API request or response.

      For example, `output_tokens` will be non-zero, even for an empty string response from Claude.

      Total input tokens in a request is the summation of `input_tokens`, `cache_creation_input_tokens`, and `cache_read_input_tokens`.

      - `cache_creation_input_tokens: number or null`

        The cumulative number of input tokens used to create the cache entry.

        minimum: 0

      - `cache_read_input_tokens: number or null`

        The cumulative number of input tokens read from the cache.

        minimum: 0

      - `fallback_credit: BetaFallbackCreditUsage or null`

        Outcome of the `fallback_credit_token` presented on this request.

        Present on every response to a non-batch request that carried a
        `fallback_credit_token`, in either redemption mode; absent otherwise (batch
        items accept and ignore the token and carry no outcome object).

      - `input_tokens: number or null`

        The cumulative number of input tokens which were used.

        minimum: 0

      - `iterations: BetaIterationsUsage or null`

        Per-iteration token usage breakdown.

        Each entry represents one sampling iteration, with its own input/output token counts and cache statistics, discriminated by `type`. For `message` entries (model sampling iterations, such as the turns of a server-side tool use loop), this allows you to:

        - Calculate the context window size from the last `message` entry
        - Understand token accumulation across server-side tool use loops

        A `compaction` entry reports the token usage of the compaction operation itself — the server-side request that summarizes the context being closed — NOT the size of the context that was compacted away, and its token counts can be much smaller than that closed context (for example, a compaction that closes a ~200k-token context can report only a few thousand tokens). Do not derive the context window size from a `compaction` entry, even when it is the last entry. A `compaction` entry's tokens are not included in the top-level `usage` fields. When an input-token trigger is in effect (the default — 150,000 tokens unless configured otherwise), each `compaction` entry closes a context that had reached at least that threshold, though the context can exceed it by the final iteration's output and tool results.

      - `output_tokens: number`

        The cumulative number of output tokens which were used.

      - `output_tokens_details: BetaOutputTokensDetails or null`

        Breakdown of output tokens by category.

        `output_tokens` remains the inclusive, authoritative total used for billing.
        This object provides a read-only decomposition for observability — for example,
        how many of the billed output tokens were spent on internal reasoning that may
        have been summarized before being returned to you.

      - `server_tool_use: BetaServerToolUsage or null`

        The number of server tool requests.

    - `input_transformations: optional array of BetaInputTransformation or null`

      Changes the API made to the request's input before showing it to the model,
      and blocks that failed a binding check but were left unchanged: one entry per
      block, in request order. Two entry types today. `thinking_dropped` — a
      `thinking`, `redacted_thinking` or `connector_text` block from the request's
      `messages` that was removed from the prompt instead of being shown to the
      model because it failed a binding check. `thinking_mismatch_allowed` — a
      `thinking` or `redacted_thinking` block that failed the conversation check
      (the conversation before it differs from the one it was created in, or it
      carries no record of one on a model that requires it) and was shown to the
      model all the same, because that check is not enforced for this request.
      More entry types may be added over time; ignore types you do not recognize.

      Requires `anthropic-beta: thinking-binding-controls-2026-08-01`. With this
      header, models that support extended thinking always return this array, even
      if it's empty (`[]`). Without the header, the API can still remove blocks but
      won't report them. Removed blocks don't count toward `usage.input_tokens`;
      blocks left in place do. When streaming, the array arrives in `message_start`.
      If a `message_delta` event sends the array again, use the last copy. After a
      mid-stream server-side model fallback, that copy lists the entries for the
      model that served the response.

      - `BetaThinkingDroppedInputTransformation object`

      - `BetaThinkingMismatchAllowedInputTransformation object`

  - `BetaRawMessageStopEvent object`

    - `type: "message_stop"`

      default: message_stop

  - `BetaRawContentBlockStartEvent object`

    - `type: "content_block_start"`

      default: content_block_start

    - `content_block: BetaTextBlock or BetaThinkingBlock or BetaRedactedThinkingBlock or 15 more`

      - `BetaTextBlock object`

      - `BetaThinkingBlock object`

      - `BetaRedactedThinkingBlock object`

      - `BetaToolUseBlock object`

      - `BetaServerToolUseBlock object`

      - `BetaWebSearchToolResultBlock object`

      - `BetaWebFetchToolResultBlock object`

      - `BetaAdvisorToolResultBlock object`

      - `BetaCodeExecutionToolResultBlock object`

      - `BetaBashCodeExecutionToolResultBlock object`

      - `BetaTextEditorCodeExecutionToolResultBlock object`

      - `BetaToolSearchToolResultBlock object`

      - `BetaMCPToolUseBlock object`

      - `BetaMCPToolResultBlock object`

      - `BetaContainerUploadBlock object`

        Response model for a file uploaded to the container.

      - `BetaCompactionBlock object`

        A summary that stands in for the messages it summarizes.

        A block that carries a `signature` (the compact-2026-09-04 beta) never has
        null content. A block without a `signature` has null content when no
        summary was produced. A block with null content can be sent back as
        returned, and the server ignores it.

      - `BetaFallbackBlock object`

        Marks the point in `content` where one model's output gives way to the next.

        One block appears per hop where a preceding model actually ran this turn and
        declined. A turn where no preceding model ran and declined has no such
        boundary and carries no block — the signal for whether a fallback model
        served the response is the presence of a `fallback_message` entry in
        `usage.iterations`, not this block.

        The block is treated like a server-tool content block for streaming: it
        arrives via the standard `content_block_start` / `content_block_stop`
        pair and carries no deltas.

      - `BetaMCPToolListingBlock object`

        The tool listing the server fetched from an MCP server while producing
        this response. Send the assistant message back unchanged, this block
        included, so later requests use this listing instead of asking the MCP
        server again.

    - `index: number`

  - `BetaRawContentBlockDeltaEvent object`

    - `type: "content_block_delta"`

      default: content_block_delta

    - `delta: BetaRawContentBlockDelta`

      - `BetaTextDelta object`

        - `type: "text_delta"`

          default: text_delta

        - `text: string`

      - `BetaInputJSONDelta object`

        - `type: "input_json_delta"`

          default: input_json_delta

        - `partial_json: string`

      - `BetaCitationsDelta object`

        - `type: "citations_delta"`

          default: citations_delta

        - `citation: BetaCitationCharLocation or BetaCitationPageLocation or BetaCitationContentBlockLocation or 2 more`

          - `BetaCitationCharLocation object`

          - `BetaCitationPageLocation object`

          - `BetaCitationContentBlockLocation object`

          - `BetaCitationsWebSearchResultLocation object`

          - `BetaCitationSearchResultLocation object`

      - `BetaThinkingDelta object`

        - `type: "thinking_delta"`

          default: thinking_delta

        - `estimated_tokens: number or null`

          Estimated number of thinking tokens generated since the previous count in this response. Sum the values across the response's `thinking_delta` events for a progress indicator. Present whenever the `thinking-token-count-2026-05-13` beta is set; `null` unless thinking text is being withheld (for example, when `thinking.display` is `"omitted"`) and a count is due. Each count is a non-negative multiple of a fixed quantum and the cadence is rate-limited, so this is a deliberately lossy display hint, not a billable count; `usage.output_tokens` remains authoritative.

        - `thinking: string`

          The incremental `thinking` text for this content block. Concatenate the `thinking` values of successive `thinking_delta` events to assemble the block's full `thinking` value.

      - `BetaSignatureDelta object`

        - `type: "signature_delta"`

          default: signature_delta

        - `signature: string`

          The `signature` for this thinking block: an opaque value used to verify that the block was generated by Claude when it is passed back to the API. Delivered in a `signature_delta` event just before the block's `content_block_stop` event.

      - `BetaCompactionContentBlockDelta object`

        - `type: "compaction_delta"`

          default: compaction_delta

        - `content: string or null`

        - `encrypted_content: string or null`

          Opaque metadata from prior compaction, to be round-tripped verbatim

    - `index: number`

    - `replayed: optional boolean`

      `true` when the response that returned the token already showed this output.

  - `BetaRawContentBlockStopEvent object`

    - `type: "content_block_stop"`

      default: content_block_stop

    - `index: number`

    - `incomplete: optional boolean`

      `true` when the block is left out of `content`, because the response stopped or a fallback model took over before the block was complete. A `fallback` block that follows has the same `index`. Do not run an incomplete `tool_use` block, or parse the input of an incomplete `tool_use`, `server_tool_use` or `mcp_tool_use` block. `false` when the block is in `content`.

#### Errors

Any method can also return the general [HTTP errors](https://platform.claude.com/docs/en/api/errors?sdk=http).

Each code below is the value of `error.details.error_code` in the response body.

On a streaming call, the errors listed below apply when the API rejects the request before the stream starts. Once the stream has started, the response status is already 200, so a later error comes through the stream, with no status of its own. To identify it, use `error.details.error_code` if the error has one, and `error.type` if not.

- `access_transparency_not_approved` (HTTP status 400)

  Access Transparency applies to this request, and Anthropic has not approved Access Transparency for the request's user profile or, if there is none, for the organization. Use an approved user profile, use a workspace without Access Transparency if your organization has one, or contact Anthropic support.

- `available_tools_limit_exceeded` (HTTP status 400)

  The tools available after a message exceed a limit on their number or their size.

- `claude_code_key_creator_not_member` (HTTP status 400)

  The API key belongs to the Claude Code workspace, and the user who created it is no longer a member of the organization or of that workspace.

- `claude_code_version_too_old` (HTTP status 400)

  The request comes from a Claude Code version older than the minimum that the requested model or the organization requires. Update Claude Code, then retry.

- `cmek_key_disabled` (HTTP status 400)

  The workspace's customer-managed encryption key is disabled or revoked. Re-enable the key, then retry.

- `cmek_key_network_blocked` (HTTP status 400)

  The key management service's network access controls blocked the request to the workspace's customer-managed encryption key. The key itself may be healthy.

- `cmek_not_approved` (HTTP status 400)

  Anthropic has not approved customer-managed encryption keys for the organization, project or user profile this request applies to, or has paused or withdrawn its approval. If you did not expect this, contact Anthropic.

- `compaction_block_ambiguous` (HTTP status 400)

  `messages` holds more than one `compaction` block with content. Send only the block the conversation returned last.

- `compaction_block_misplaced` (HTTP status 400)

  The `compaction` block is not the first block of the conversation, or is in a `system` message.

- `compaction_content_mismatch` (HTTP status 400)

  The `compaction` block's `content` differs from the text its `signature` recorded.

- `compaction_incomplete_turn` (HTTP status 400)

  The compaction request ends on an `assistant` turn that is not finished.

- `compaction_nothing_to_summarize` (HTTP status 400)

  `messages` holds no `user` or `assistant` content to summarize or adopt.

- `compaction_signature_invalid` (HTTP status 400)

  The `compaction` block's `signature` does not verify.

- `compaction_too_many_tool_references` (HTTP status 400)

  The conversation references more distinct tools than a `compaction` block can record.

- `compaction_tool_changes_mismatch` (HTTP status 400)

  The `compaction` block's `tool_changes` differs from what was returned with the block.

- `document_text_limit_exceeded` (HTTP status 400)

  The request's PDFs hold too much text, or its cited documents and web search results could be split into too many sentences. Send less text.

- `domain_not_allowed` (HTTP status 400)

  The `allowed_domains` list for a web search or web fetch tool includes a domain that these tools aren't allowed to use for this request. Remove the entries listed in this error's `domains` field from `allowed_domains`, then retry.

- `human_review_exemption_not_approved` (HTTP status 400)

  Human review is off for this request, and Anthropic has not approved that for the user profile the request names or, if none is named or attached to the workspace, for the organization. Name an approved user profile, use a workspace with human review on, or contact Anthropic support.

- `image_dimensions_too_large` (HTTP status 400)

  The longest side of one or more images in the request exceeds the image size limit. Scale each image in `paths` so that neither side exceeds `max_side_length_pixels`, or remove it, then retry.

- `inference_geo_required` (HTTP status 400)

  The request sets no `inference_geo`, and its workspace has no default inference geo that the request can use. Set `inference_geo` on the request, or set the workspace's default.

- `mcp_server_name_invalid` (HTTP status 400)

  The model does not accept the name of an MCP server that the request names, in `mcp_servers` or in an `mcp_tool_use` block. Rename the server everywhere the request names it, then retry.

- `media_download_failed` (HTTP status 400)

  One or more images or documents in the request could not be downloaded from their URLs, and trying again is not expected to help. Fix the URL of each block in `paths`, send its content another way, or remove it, then retry.

- `media_processing_failed` (HTTP status 400)

  The content of one or more images or documents in the request is corrupt, is not the kind of file that the block takes, or cannot be rendered. Replace or remove each block in `paths`, then retry. Token counting stops at the first PDF that fails, and then lists only that block.

- `organization_on_hold` (HTTP status 400)

  Anthropic has disabled the organization for trust and safety reasons. An organization disabled for any other reason, such as billing, does not get this code. `appeal_url`, when present, is where the organization can appeal.

- `organization_url_fetch_disabled` (HTTP status 400)

  Anthropic has turned off URL image and document sources, the `web_fetch` tool and `mcp_servers` for the organization, so the request cannot use them.

- `request_body_encoding_invalid` (HTTP status 400)

  The request body is not valid for its `Content-Encoding`.

- `request_body_encoding_unsupported` (HTTP status 400)

  The request's `Content-Encoding` is not supported.

- `request_json_values_limit_exceeded` (HTTP status 400)

  The request body holds more JSON values than the limit. Each string, number, boolean, null, array and object counts, at any depth; object keys do not. Send a request with fewer values.

- `resumption_request_changed` (HTTP status 400)

  The request differs from the paused request in a field that it must keep, or the blocks you appended are not the complete blocks returned before the pause. The message names the first field that differs. Send the same value, or the complete blocks.

- `resumption_token_invalid` (HTTP status 400)

  `resumption.token` is malformed or was not issued by Anthropic. Send the token from the paused response, unchanged.

- `resumption_token_required` (HTTP status 400)

  With `resumption` enabled, only a token can continue this response. Send the token from the paused response. If it has no token, start a new turn or disable `resumption`.

- `resumption_token_unusable` (HTTP status 400)

  The request could not continue from `resumption.token`. To start a new turn, remove the token and the blocks you appended, or on a Thread, create a new Thread.

- `storage_not_approved` (HTTP status 400)

  Anthropic has not approved keeping data in a customer-owned storage bucket for the organization, project or user profile this request applies to, or has paused or withdrawn its approval. If you did not expect this, contact Anthropic.

- `thread_already_continued` (HTTP status 400)

  The response that `previous_message_id` names has already been continued, and each response can be continued only once. Continue from the Thread's most recent response `id`.

- `thread_continue_in_flight` (HTTP status 400)

  Another request is still continuing from the same `previous_message_id`. Wait for it to complete and continue from its response `id`, or replay the full conversation with `thread: {"type": "create"}`.

- `thread_fingerprint_mismatch` (HTTP status 400)

  A field that must stay the same across a Thread's turns differs from the value stored with the Thread; the message names each such field. Send the stored values, or replay the full conversation with `thread: {"type": "create"}` to change them.

- `thread_unsupported_request` (HTTP status 400)

  The request combines `thread` with a request field or an organization setting that Threads do not support; `unsupported`, when present, names it. Send the full conversation without `thread`, or change that field.

- `tool_name_conflict` (HTTP status 400)

  A tool made available in `messages` takes a name that an available tool of another kind, or of another MCP server, already holds.

- `tool_reference_unresolved` (HTTP status 400)

  A tool change or MCP tool listing references a tool or MCP server that is not defined at that position in the conversation.

- `user_profile_required` (HTTP status 400)

  The request sets `billing_policy.bill_to` to `"user_profile"` but names no user profile. Name the profile to bill in the `anthropic-user-profile-id` header.

- `linked_organization_billing_unavailable` (HTTP status 402)

  Anthropic cannot currently bill the organization linked to the request's user profile, for a reason that lies with that organization's own account. The response does not say what the reason is.

- `linked_organization_spend_limit_reached` (HTTP status 402)

  The organization linked to the request's user profile has reached a spend limit that it set, or lacks credit for the request. The response does not say which applies.

- `linked_billing_required` (HTTP status 403)

  The organization can only send requests that are billed to a customer through Linked billing. This request doesn't bill a user profile, or it bills one that's linked to the organization itself. Set `billing_policy.bill_to` to `"user_profile"` and name the customer's user profile in the `anthropic-user-profile-id` header.

- `organization_mcp_servers_disabled` (HTTP status 403)

  An admin of the organization has turned off MCP servers in the Console, so the request cannot use `mcp_servers`.

- `organization_media_urls_disabled` (HTTP status 403)

  An admin of the organization has turned off URL sources in the Console, so the request cannot give an image or document by URL.

- `permission_not_held` (HTTP status 403)

  The user or service account that the request acts for doesn't have a permission that the request needs. An organization admin can give them a role that includes it.

- `user_profile_billing_not_authorized` (HTTP status 403)

  The customer that the request's user profile represents has not authorized the caller to bill them, or the authorization that the request's credential uses has ended. The response does not say which applies.

- `user_profile_not_billable` (HTTP status 403)

  The request's user profile cannot be billed. The response gives no more specific error code and does not say what the reason is.

- `thread_not_found` (HTTP status 404)

  No usable Thread state was found for `previous_message_id`. Replay the full conversation with `thread: {"type": "create"}` to start a new Thread.

- `skill_read_blocked_undecryptable` (HTTP status 409)

  A custom skill the request names is stored under an encryption key state the workspace cannot currently decrypt.

- `request_body_too_large_after_decoding` (HTTP status 413)

  The compressed request body exceeds the request size limit once decoded.

- `contract_spend_limit_reached` (HTTP status 429)

  The organization has reached the spend limit of its contract.

- `enforced_spend_limit_reached` (HTTP status 429)

  The organization has crossed the monthly API usage threshold of its API tier.

- `ramp_limit_exceeded` (HTTP status 429)

  The request would exceed a ramp limit, which caps how fast usage can grow. Retry after the time in the `retry-after` header.

- `schema_compilation_rate_limit_exceeded` (HTTP status 429)

  The request's JSON schemas can't be compiled now, usually because the organization reached its schema compilation limit. Retry after the time in the `retry-after` header.

- `authorization_check_inconclusive` (HTTP status 503)

  A required authorization check could not be completed for this request, and retrying will not help. Contact Anthropic support.

- `authorization_check_unavailable` (HTTP status 503)

  One of the organization's approvals from Anthropic could not be read right now, so nothing was done. Retry, after the `Retry-After` delay if the response gives one.

- `cmek_key_unreachable` (HTTP status 503)

  The workspace's customer-managed encryption key could not be reached. Retry the request; if this continues, check that the key is available in your key management service, or contact Anthropic support.

- `storage_not_ready` (HTTP status 503)

  This workspace's storage isn't ready. Try again in a minute. If it still isn't ready after 10 minutes, check its status under Storage destinations in the Claude Console, then contact your Anthropic account team.

- `compaction_unavailable` (HTTP status 529)

  The compaction could not be completed for a transient server reason. Retry the request.

- `resumption_token_check_unavailable` (HTTP status 529)

  The server cannot check `resumption.token`, for a temporary reason. The token stays usable. Send the same request again.

#### Example

```bash
curl https://api.anthropic.com/v1/messages \
    -H 'Content-Type: application/json' \
    -H 'anthropic-version: 2026-10-21' \
    -H "Authorization: Bearer $ANTHROPIC_API_KEY" \
    --max-time 600 \
    -d '{
          "max_tokens": 1024,
          "messages": [
            {
              "content": "Hello, world",
              "role": "user"
            }
          ],
          "model": "claude-opus-5-5",
          "stream": false,
          "system": [
            {
              "text": "Today'\''s date is 2024-06-01.",
              "type": "text"
            }
          ],
          "thinking": {
            "type": "adaptive"
          },
          "tools": [
            {
              "input_schema": {
                "type": "object",
                "properties": {
                  "location": {
                    "description": "The city and state, e.g. San Francisco, CA",
                    "type": "string"
                  },
                  "unit": {
                    "description": "Unit for the output - one of (celsius, fahrenheit)",
                    "type": "string"
                  }
                },
                "required": [
                  "location"
                ]
              },
              "name": "name"
            }
          ]
        }'
```

##### Response (200)

```json
{
  "id": "msg_013Zva2CMHLNnXjNJJKqJ2EF",
  "container": {
    "id": "container_011CpZohnwH4vuy7gazohgSP",
    "expires_at": "2019-12-27T18:11:19.117Z",
    "skills": [
      {
        "skill_id": "pdf",
        "type": "anthropic",
        "version": "latest"
      }
    ]
  },
  "content": [
    {
      "citations": null,
      "text": "Hi! My name is Claude.",
      "type": "text"
    }
  ],
  "context_management": {
    "applied_edits": [
      {
        "cleared_input_tokens": 0,
        "cleared_tool_uses": 0,
        "type": "clear_tool_uses_20250919"
      }
    ]
  },
  "diagnostics": null,
  "model": "claude-opus-5-5",
  "role": "assistant",
  "stop_details": null,
  "stop_reason": "end_turn",
  "stop_sequence": null,
  "type": "message",
  "usage": {
    "cache_creation": {
      "ephemeral_1h_input_tokens": 0,
      "ephemeral_5m_input_tokens": 0
    },
    "cache_creation_input_tokens": 2051,
    "cache_read_input_tokens": 2051,
    "fallback_credit": {
      "status": {
        "type": "redeemed"
      }
    },
    "inference_geo": "global",
    "input_tokens": 2095,
    "iterations": [
      {
        "cache_creation": {
          "ephemeral_1h_input_tokens": 0,
          "ephemeral_5m_input_tokens": 0
        },
        "cache_creation_input_tokens": 0,
        "cache_read_input_tokens": 0,
        "input_tokens": 0,
        "model": "claude-opus-5-6",
        "output_tokens": 0,
        "type": "message"
      }
    ],
    "output_tokens": 503,
    "output_tokens_details": {
      "thinking_tokens": 0
    },
    "server_tool_use": {
      "web_fetch_requests": 2,
      "web_search_requests": 0
    },
    "service_tier": "standard",
    "speed": "standard"
  },
  "incomplete_content": [
    {
      "citations": [
        {
          "cited_text": "The grass is green. The sky is blue.",
          "document_index": 0,
          "document_title": "My Document",
          "end_char_index": 36,
          "file_id": "file_011CNha8iCJcU1wXNR6q4V8w",
          "start_char_index": 0,
          "type": "char_location"
        }
      ],
      "text": "text",
      "type": "incomplete_text"
    }
  ],
  "input_transformations": []
}
```

#### Example (Amazon Bedrock)

```bash
curl https://bedrock-mantle.$AWS_REGION.api.aws/anthropic/v1/messages \
    -H 'Content-Type: application/json' \
    -H 'anthropic-version: 2026-10-21' \
    --aws-sigv4 "aws:amz:$AWS_REGION:bedrock-mantle" \
    --user "$AWS_ACCESS_KEY_ID:$AWS_SECRET_ACCESS_KEY" \
    -H "x-amz-security-token: $AWS_SESSION_TOKEN" \
    --max-time 600 \
    -d '{
          "max_tokens": 1024,
          "messages": [
            {
              "content": "Hello, world",
              "role": "user"
            }
          ],
          "model": "anthropic.claude-opus-5-5",
          "stream": false,
          "system": [
            {
              "text": "Today'\''s date is 2024-06-01.",
              "type": "text"
            }
          ],
          "thinking": {
            "type": "adaptive"
          },
          "tools": [
            {
              "input_schema": {
                "type": "object",
                "properties": {
                  "location": {
                    "description": "The city and state, e.g. San Francisco, CA",
                    "type": "string"
                  },
                  "unit": {
                    "description": "Unit for the output - one of (celsius, fahrenheit)",
                    "type": "string"
                  }
                },
                "required": [
                  "location"
                ]
              },
              "name": "name"
            }
          ]
        }'
```

#### Example (Claude Platform on AWS)

```bash
curl https://aws-external-anthropic.$AWS_REGION.api.aws/v1/messages \
    -H 'Content-Type: application/json' \
    -H 'anthropic-version: 2026-10-21' \
    --aws-sigv4 "aws:amz:$AWS_REGION:aws-external-anthropic" \
    --user "$AWS_ACCESS_KEY_ID:$AWS_SECRET_ACCESS_KEY" \
    -H "x-amz-security-token: $AWS_SESSION_TOKEN" \
    -H "anthropic-workspace-id: $ANTHROPIC_AWS_WORKSPACE_ID" \
    --max-time 600 \
    -d '{
          "max_tokens": 1024,
          "messages": [
            {
              "content": "Hello, world",
              "role": "user"
            }
          ],
          "model": "claude-opus-5-5",
          "stream": false,
          "system": [
            {
              "text": "Today'\''s date is 2024-06-01.",
              "type": "text"
            }
          ],
          "thinking": {
            "type": "adaptive"
          },
          "tools": [
            {
              "input_schema": {
                "type": "object",
                "properties": {
                  "location": {
                    "description": "The city and state, e.g. San Francisco, CA",
                    "type": "string"
                  },
                  "unit": {
                    "description": "Unit for the output - one of (celsius, fahrenheit)",
                    "type": "string"
                  }
                },
                "required": [
                  "location"
                ]
              },
              "name": "name"
            }
          ]
        }'
```

#### Example (Google Cloud, Anthropic managed)

```bash
curl https://claude.googleapis.com/v1/projects/$ANTHROPIC_GOOGLE_CLOUD_PROJECT/locations/global/workspaces/$ANTHROPIC_GOOGLE_CLOUD_WORKSPACE_ID/invoke/v1/messages \
    -H 'Content-Type: application/json' \
    -H 'anthropic-version: 2026-10-21' \
    -H "Authorization: Bearer $(gcloud auth application-default print-access-token)" \
    --max-time 600 \
    -d '{
          "max_tokens": 1024,
          "messages": [
            {
              "content": "Hello, world",
              "role": "user"
            }
          ],
          "model": "claude-opus-5-5",
          "stream": false,
          "system": [
            {
              "text": "Today'\''s date is 2024-06-01.",
              "type": "text"
            }
          ],
          "thinking": {
            "type": "adaptive"
          },
          "tools": [
            {
              "input_schema": {
                "type": "object",
                "properties": {
                  "location": {
                    "description": "The city and state, e.g. San Francisco, CA",
                    "type": "string"
                  },
                  "unit": {
                    "description": "Unit for the output - one of (celsius, fahrenheit)",
                    "type": "string"
                  }
                },
                "required": [
                  "location"
                ]
              },
              "name": "name"
            }
          ]
        }'
```

#### Example (Microsoft Foundry)

```bash
curl https://$ANTHROPIC_FOUNDRY_RESOURCE.services.ai.azure.com/anthropic/v1/messages \
    -H 'Content-Type: application/json' \
    -H 'anthropic-version: 2026-10-21' \
    -H "api-key: $ANTHROPIC_FOUNDRY_API_KEY" \
    --max-time 600 \
    -d '{
          "max_tokens": 1024,
          "messages": [
            {
              "content": "Hello, world",
              "role": "user"
            }
          ],
          "model": "claude-opus-5-5",
          "stream": false,
          "system": [
            {
              "text": "Today'\''s date is 2024-06-01.",
              "type": "text"
            }
          ],
          "thinking": {
            "type": "adaptive"
          },
          "tools": [
            {
              "input_schema": {
                "type": "object",
                "properties": {
                  "location": {
                    "description": "The city and state, e.g. San Francisco, CA",
                    "type": "string"
                  },
                  "unit": {
                    "description": "Unit for the output - one of (celsius, fahrenheit)",
                    "type": "string"
                  }
                },
                "required": [
                  "location"
                ]
              },
              "name": "name"
            }
          ]
        }'
```

#### Example (Google Cloud, Google managed)

```bash
curl https://aiplatform.googleapis.com/v1/projects/$ANTHROPIC_VERTEX_PROJECT_ID/locations/global/publishers/anthropic/models/claude-opus-5-5:rawPredict \
    -H 'Content-Type: application/json' \
    -H "Authorization: Bearer $(gcloud auth application-default print-access-token)" \
    --max-time 600 \
    -d '{
          "anthropic_version": "2026-10-21",
          "max_tokens": 1024,
          "messages": [
            {
              "content": "Hello, world",
              "role": "user"
            }
          ],
          "stream": false,
          "system": [
            {
              "text": "Today'\''s date is 2024-06-01.",
              "type": "text"
            }
          ],
          "thinking": {
            "type": "adaptive"
          },
          "tools": [
            {
              "input_schema": {
                "type": "object",
                "properties": {
                  "location": {
                    "description": "The city and state, e.g. San Francisco, CA",
                    "type": "string"
                  },
                  "unit": {
                    "description": "Unit for the output - one of (celsius, fahrenheit)",
                    "type": "string"
                  }
                },
                "required": [
                  "location"
                ]
              },
              "name": "name"
            }
          ]
        }'
```

### Count tokens in a Message

**POST** `/v1/messages/count_tokens`

Count the number of tokens in a Message.

The Token Count API can be used to count the number of tokens in a Message, including tools, images, and documents, without creating it.

Learn more about token counting in our [user guide](https://platform.claude.com/docs/en/build-with-claude/token-counting?sdk=http)

#### Headers

- `"anthropic-version": optional string`

  The version of the Claude API you want to use.

  Read more about versioning and our version history [here](https://platform.claude.com/docs/en/api/versioning?sdk=http).

- `"anthropic-beta": optional array of AnthropicBeta`

  Optional header to specify the beta version(s) you want to use.

  - `string`

  - `"computer-use-2024-10-22"`

  - `"computer-use-2025-01-24"`

  - `"output-128k-2025-02-19"`

  - `"mcp-client-2025-04-04"`

  - `"mcp-client-2025-11-20"`

  - `"dev-full-thinking-2025-05-14"`

  - `"interleaved-thinking-2025-05-14"`

  - `"code-execution-2025-05-22"`

  - `"context-1m-2025-08-07"`

  - `"context-management-2025-06-27"`

  - `"model-context-window-exceeded-2025-08-26"`

  - `"fast-mode-2026-02-01"`

  - `"output-300k-2026-03-24"`

  - `"user-profiles-2026-03-24"`

  - `"user-profiles-2026-08-18"`

  - `"user-profiles-2026-09-04"`

  - `"advisor-tool-2026-03-01"`

  - `"managed-agents-2026-04-01"`

  - `"dreaming-2026-04-21"`

  - `"thinking-token-count-2026-05-13"`

  - `"server-side-fallback-2026-06-01"`

  - `"server-side-fallback-2026-07-01"`

  - `"fallback-credit-2026-06-01"`

  - `"fallback-credit-2026-07-01"`

  - `"agent-memory-2026-07-22"`

  - `"mid-conversation-tool-changes-2026-07-01"`

  - `"compact-2026-01-12"`

  - `"computer-use-2025-11-24"`

  - `"mcp-tunnels-2026-06-22"`

  - `"structured-outputs-2025-11-13"`

  - `"task-budgets-2026-03-13"`

  - `"thinking-display-updates-2026-08-18"`

  - `"mid-conversation-output-config-2026-07-01"`

  - `"thinking-binding-controls-2026-08-01"`

  - `"mid-conversation-system-clear-at-2026-08-21"`

  - `"compact-2026-09-04"`

  - `"inline-tools-2026-09-15"`

  - `"mcp-client-2026-09-15"`

  - `"ce-plugins-2026-09-01"`

  - `"spend-limit-reads-2026-09-26"`

  - `"telemetry-destinations-2026-08-11"`

  - `"webhooks-2026-10-07"`

  - `"admin-user-sign-out-2026-10-08"`

  - `"message-threads-2026-08-12"`

  - `"analytics-usage-cost-2026-08-24"`

  - `"experimental-claude-tag-2026-10-21"`

  - `"admin-ip-allowlist-2026-10-22"`

  - `"ce-claude-code-managed-settings-2026-10-06"`

  - `"ce-connectors-2026-09-16"`

  - `"ce-project-tags-2026-10-09"`

  - `"efs-2026-10-01"`

  - `"google-managed-data-controls-2026-09-01"`

  - `"mcp-client-2026-11-21"`

  - `"platform-efs-attestation-2026-11-05"`

  - `"resumption-2026-10-08"`

  - `"thinking-display-titles-2026-12-01"`

  - `"user-profiles-billing-2026-10-01"`

- `"anthropic-user-profile-id": optional string`

  The user profile ID to attribute this request to. Use when acting on behalf of a party other than your organization.

- `"anthropic-workspace-id": optional string`

  Optional header to select the Workspace for this request. The value is a Workspace ID (for example, `wrkspc_011CZkZaBF1tNoB5wlCeusgy`).

  Only needed for credentials that can act on more than one Workspace. A credential that belongs to a specific Workspace may omit it; if sent, it must match that Workspace.

#### Body parameters

- `messages: array of BetaMessageParam`

  Input messages.

  Our models are trained to operate on alternating `user` and `assistant` conversational turns. When creating a new `Message`, you specify the prior conversational turns with the `messages` parameter, and the model then generates the next `Message` in the conversation. Consecutive `user` or `assistant` turns in your request will be combined into a single turn.

  Each input message must be an object with a `role` and `content`. You can specify a single `user`-role message, or you can include multiple `user` and `assistant` messages.

  If the final message uses the `assistant` role, the response content will continue immediately from the content in that message. This can be used to constrain part of the model's response. This is called prefill. On models that don't support prefill, creating a message that ends with a partial `assistant` response returns a 400 error. See [Prefill not supported](https://platform.claude.com/docs/en/api/errors?sdk=http#prefill-not-supported).

  Example with a single `user` message:

  ```json
  [{"role": "user", "content": "Hello, Claude"}]
  ```

  Example with multiple conversational turns:

  ```json
  [
    {"role": "user", "content": "Hello there."},
    {"role": "assistant", "content": "Hi, I'm Claude. How can I help you?"},
    {"role": "user", "content": "Can you explain LLMs in plain English?"},
  ]
  ```

  Example with a partially-filled response from Claude, for models that support prefill:

  ```json
  [
    {"role": "user", "content": "What's the Greek name for Sun? (A) Sol (B) Helios (C) Sun"},
    {"role": "assistant", "content": "The best answer is ("},
  ]
  ```

  Each input message `content` may be either a single `string` or an array of content blocks, where each block has a specific `type`. Using a `string` for `content` is shorthand for an array of one content block of type `"text"`. The following input messages are equivalent:

  ```json
  {"role": "user", "content": "Hello, Claude"}
  ```

  ```json
  {"role": "user", "content": [{"type": "text", "text": "Hello, Claude"}]}
  ```

  See [input examples](https://platform.claude.com/docs/en/build-with-claude/working-with-messages?sdk=http).

  Note that if you want to include a [system prompt](https://platform.claude.com/docs/en/build-with-claude/prompt-engineering/claude-prompting-best-practices?sdk=http#give-claude-a-role), you can use the top-level `system` parameter.

  There is a limit of 100,000 messages in a single request.

  - `BetaUserMessageParam object`

    - `content: BetaMessageContentParam`

      - `string`

      - `array of BetaContentBlockParam`

        - `BetaTextBlockParam object`

          - `type: "text"`

          - `text: string`

            minLength: 1

          - `cache_control: optional BetaCacheControlEphemeral or null`

            Create a cache control breakpoint at this content block.

            - `type: "ephemeral"`

            - `ttl: optional "5m" or "1h"`

              The time-to-live for the cache control breakpoint.

              This may be one the following values:

              - `5m`: 5 minutes
              - `1h`: 1 hour

              Defaults to `5m`. See [prompt caching pricing](https://platform.claude.com/docs/en/build-with-claude/prompt-caching?sdk=http) for details.

              - `"5m"`

              - `"1h"`

          - `citations: optional array of BetaTextCitationParam or null`

            - `BetaCitationCharLocationParam object`

              - `type: "char_location"`

              - `cited_text: string`

              - `document_index: number`

                minimum: 0

              - `document_title: string or null`

                minLength: 1, maxLength: 500

              - `end_char_index: number`

              - `start_char_index: number`

                minimum: 0

            - `BetaCitationPageLocationParam object`

              - `type: "page_location"`

              - `cited_text: string`

              - `document_index: number`

                minimum: 0

              - `document_title: string or null`

                minLength: 1, maxLength: 500

              - `end_page_number: number`

              - `start_page_number: number`

                minimum: 1

            - `BetaCitationContentBlockLocationParam object`

              - `type: "content_block_location"`

              - `cited_text: string`

                The full text of the cited block range, concatenated.

                Always equals the contents of `content[start_block_index:end_block_index]` joined together. The text block is the minimal citable unit; this field is never a substring of a single block. Not counted toward output tokens, and not counted toward input tokens when sent back in subsequent turns.

              - `document_index: number`

                minimum: 0

              - `document_title: string or null`

                minLength: 1, maxLength: 500

              - `end_block_index: number`

                Exclusive 0-based end index of the cited block range in the source's `content` array.

                Always greater than `start_block_index`; a single-block citation has `end_block_index = start_block_index + 1`.

              - `start_block_index: number`

                0-based index of the first cited block in the source's `content` array.

                minimum: 0

            - `BetaCitationWebSearchResultLocationParam object`

              - `type: "web_search_result_location"`

              - `cited_text: string`

              - `encrypted_index: string`

              - `title: string or null`

                minLength: 1, maxLength: 512

              - `url: string`

                minLength: 1

            - `BetaCitationSearchResultLocationParam object`

              - `type: "search_result_location"`

              - `cited_text: string`

                The full text of the cited block range, concatenated.

                Always equals the contents of `content[start_block_index:end_block_index]` joined together. The text block is the minimal citable unit; this field is never a substring of a single block. Not counted toward output tokens, and not counted toward input tokens when sent back in subsequent turns.

              - `end_block_index: number`

                Exclusive 0-based end index of the cited block range in the source's `content` array.

                Always greater than `start_block_index`; a single-block citation has `end_block_index = start_block_index + 1`.

              - `search_result_index: number`

                0-based index of the cited search result among all `search_result` content blocks in the request, in the order they appear across messages and tool results.

                Counted separately from `document_index`; server-side web search results are not included in this count.

                minimum: 0

              - `source: string`

              - `start_block_index: number`

                0-based index of the first cited block in the source's `content` array.

                minimum: 0

              - `title: string or null`

        - `BetaImageBlockParam object`

          - `type: "image"`

          - `source: BetaBase64ImageSource or BetaURLImageSource or BetaFileImageSource`

            - `BetaBase64ImageSource object`

              - `type: "base64"`

              - `data: string`

                format: byte

              - `media_type: "image/jpeg" or "image/png" or "image/gif" or "image/webp"`

                - `"image/jpeg"`

                - `"image/png"`

                - `"image/gif"`

                - `"image/webp"`

            - `BetaURLImageSource object`

              - `type: "url"`

              - `url: string`

            - `BetaFileImageSource object`

              - `type: "file"`

              - `file_id: string`

          - `cache_control: optional BetaCacheControlEphemeral or null`

            Create a cache control breakpoint at this content block.

          - `transformations: optional BetaImageTransformationsParam or null`

            Configures the transformations the server applies to this image before the model observes it. Each key names a condition the server transforms images for; its value selects the transformation applied. Omitted keys keep their default behavior, and an empty object is equivalent to omitting the field.

            - `oversized_image: optional "downsize" or "error"`

              What the server does when this image exceeds the model's maximum image size. `"downsize"` (the default) scales the image down to fit, which changes the dimensions the model observes without telling you. `"error"` instead rejects the request with a 400 error naming the image's dimensions and the largest dimensions that fit, so you can scale the image deliberately — your image is never silently scaled down.

              - `"downsize"`

              - `"error"`

        - `BetaRequestDocumentBlock object`

          - `type: "document"`

          - `source: BetaBase64PDFSource or BetaPlainTextSource or BetaContentBlockSource or 2 more`

            - `BetaBase64PDFSource object`

              - `type: "base64"`

              - `data: string`

                format: byte

              - `media_type: "application/pdf"`

            - `BetaPlainTextSource object`

              - `type: "text"`

              - `data: string`

              - `media_type: "text/plain"`

            - `BetaContentBlockSource object`

              - `type: "content"`

              - `content: string or array of BetaContentBlockSourceContent`

                - `string`

                - `BetaContentBlockSourceContent = array of BetaContentBlockSourceContent`

                  - `BetaTextBlockParam object`

                  - `BetaImageBlockParam object`

            - `BetaURLPDFSource object`

              - `type: "url"`

              - `url: string`

            - `BetaFileDocumentSource object`

              - `type: "file"`

              - `file_id: string`

          - `cache_control: optional BetaCacheControlEphemeral or null`

            Create a cache control breakpoint at this content block.

          - `citations: optional BetaCitationsConfigParam or null`

            - `enabled: optional boolean`

          - `context: optional string or null`

            minLength: 1

          - `title: optional string or null`

            minLength: 1, maxLength: 500

        - `BetaSearchResultBlockParam object`

          - `type: "search_result"`

          - `content: array of BetaTextBlockParam`

            - `type: "text"`

            - `text: string`

              minLength: 1

            - `cache_control: optional BetaCacheControlEphemeral or null`

              Create a cache control breakpoint at this content block.

            - `citations: optional array of BetaTextCitationParam or null`

          - `source: string`

          - `title: string`

          - `cache_control: optional BetaCacheControlEphemeral or null`

            Create a cache control breakpoint at this content block.

          - `citations: optional BetaCitationsConfigParam`

        - `BetaThinkingBlockParam object`

          - `type: "thinking"`

          - `signature: string`

            The `signature` value of this thinking block, exactly as returned by the API in a previous response. Used to verify that the block was generated by Claude.

            Thinking blocks must be passed back unmodified and in their original order; a modified block results in a 400 `invalid_request_error`.

          - `thinking: string`

            The `thinking` text of this block as returned by the API.

        - `BetaRedactedThinkingBlockParam object`

          - `type: "redacted_thinking"`

          - `data: string`

            The `data` value of this redacted thinking block, exactly as returned by the API in a previous response. Opaque and encrypted; pass it back unchanged.

        - `BetaToolUseBlockParam object`

          - `type: "tool_use"`

          - `id: string`

            pattern: ^[a-zA-Z0-9_-]+$

          - `input: map[unknown]`

          - `name: string`

            minLength: 1, maxLength: 200

          - `cache_control: optional BetaCacheControlEphemeral or null`

            Create a cache control breakpoint at this content block.

          - `caller: optional BetaDirectCaller or BetaServerToolCaller or BetaServerToolCaller20260120`

            - `BetaDirectCaller object`

              Tool invocation directly from the model.

              - `type: "direct"`

            - `BetaServerToolCaller object`

              Tool invocation generated by a server-side tool.

              - `type: "code_execution_20250825"`

              - `tool_id: string`

                pattern: ^srvtoolu_[a-zA-Z0-9_]+$

            - `BetaServerToolCaller20260120 object`

              - `type: "code_execution_20260120"`

              - `tool_id: string`

                pattern: ^srvtoolu_[a-zA-Z0-9_]+$

          - `toolset_name: optional string or null`

            For a toolset member tool_use, the toolset family this member belongs to.

            minLength: 1, maxLength: 64, pattern: ^[a-zA-Z0-9_-]+$

        - `BetaToolResultBlockParam object`

          - `type: "tool_result"`

          - `tool_use_id: string`

            pattern: ^[a-zA-Z0-9_-]+$

          - `cache_control: optional BetaCacheControlEphemeral or null`

            Create a cache control breakpoint at this content block.

          - `content: optional string or array of BetaTextBlockParam or BetaImageBlockParam or BetaSearchResultBlockParam or 3 more`

            - `string`

            - `array of BetaTextBlockParam or BetaImageBlockParam or BetaSearchResultBlockParam or 3 more`

              - `BetaTextBlockParam object`

              - `BetaImageBlockParam object`

              - `BetaSearchResultBlockParam object`

              - `BetaRequestDocumentBlock object`

              - `BetaToolReferenceBlockParam object`

                Tool reference block that can be included in tool_result content.

                - `type: "tool_reference"`

                - `tool_name: string`

                  minLength: 1, maxLength: 256, pattern: ^[a-zA-Z0-9_-]{1,256}$

                - `cache_control: optional BetaCacheControlEphemeral or null`

                  Create a cache control breakpoint at this content block.

              - `BetaBrowserStateBlockParam object`

                The caller's browser state after a browser toolset member call —
                the full inventory of open tabs, which tab is active, and any side
                effects (tabs opened, download state changes) the call produced.

                At most one per `tool_result`, only on a non-error result answering a
                browser toolset member `tool_use`. The server renders the
                model-visible text from it; the model never sees the raw fields.

                - `type: "browser_state"`

                - `tabs: array of BetaBrowserStateTabEntry`

                  All tabs open in the browser after this call — the full inventory, not a delta. May be empty. Whenever non-empty, exactly one entry carries `active: true`.

                  maxItems: 100

                  - `tab_id: string`

                    The caller-assigned identifier for this tab, unique within the inventory.

                    minLength: 1, maxLength: 4096, pattern: ^[^\x00-\x1f\x7f-\x9f\u2028\u2029]*$

                  - `title: string`

                    The title of the page the tab is showing. May be empty.

                    maxLength: 4096, pattern: ^[^\x00-\x1f\x7f-\x9f\u2028\u2029]*$

                  - `url: string`

                    The URL of the page the tab is showing. May be empty.

                    maxLength: 4096, pattern: ^[^\x00-\x1f\x7f-\x9f\u2028\u2029]*$

                  - `active: optional boolean`

                    Whether this tab is the active tab after this call. Whenever `tabs` is non-empty, exactly one entry is marked `active: true`.

                - `cache_control: optional BetaCacheControlEphemeral or null`

                  Create a cache control breakpoint at this content block.

                - `state_changes: optional array of BetaBrowserStateChange or null`

                  Tabs opened and download state changes during this call. "Nothing to report" is expressed by omitting the field, never by an empty list.

                  minItems: 1, maxItems: 200

                  - `BetaBrowserStateChangeTabOpened object`

                    A tab this call's execution opened that remains open at its end —
                    the creation delta of the `tabs` inventory, not an event log.

                    Carries only the `tab_id`; the tab's `title` and `url` live on its
                    `tabs` entry, which must include the same `tab_id`. A tab opened
                    during a failed call gets no deferred `tab_opened`; it simply appears
                    in the next result's `tabs` inventory.

                    - `type: "tab_opened"`

                    - `tab_id: string`

                      The `tab_id` of the opened tab, present in `tabs`.

                      minLength: 1, maxLength: 4096, pattern: ^[^\x00-\x1f\x7f-\x9f\u2028\u2029]*$

                  - `BetaBrowserStateChangeDownloadStarted object`

                    A file download that started during this call.

                    - `type: "download_started"`

                    - `download_id: string`

                      The caller-assigned identifier for this download, stable across the state changes reporting it.

                      minLength: 1, maxLength: 4096, pattern: ^[^\x00-\x1f\x7f-\x9f\u2028\u2029]*$

                    - `url: string`

                      The final post-redirect URL the download was served from.

                      maxLength: 4096, pattern: ^[^\x00-\x1f\x7f-\x9f\u2028\u2029]*$

                  - `BetaBrowserStateChangeDownloadCompleted object`

                    A file download that finished during this call, reported with the
                    same `download_id` as its `download_started` — or without a prior
                    `download_started`, when the download finished during the call that
                    started it (at most one state change per `download_id` per result).

                    - `type: "download_completed"`

                    - `download_id: string`

                      The caller-assigned identifier for this download, stable across the state changes reporting it.

                      minLength: 1, maxLength: 4096, pattern: ^[^\x00-\x1f\x7f-\x9f\u2028\u2029]*$

                    - `url: string`

                      The final post-redirect URL the download was served from.

                      maxLength: 4096, pattern: ^[^\x00-\x1f\x7f-\x9f\u2028\u2029]*$

                    - `path: optional string or null`

                      Where the executor saved the file, on the executor's filesystem. Only included when another tool in the same environment can read the file at that path.

                      maxLength: 4096, pattern: ^[^\x00-\x1f\x7f-\x9f\u2028\u2029]*$

                    - `size_bytes: optional number or null`

                      The completed download's size.

                      minimum: 0

                  - `BetaBrowserStateChangeDownloadFailed object`

                    A file download that failed — or was cancelled — during this call.

                    - `type: "download_failed"`

                    - `download_id: string`

                      The caller-assigned identifier for this download, stable across the state changes reporting it.

                      minLength: 1, maxLength: 4096, pattern: ^[^\x00-\x1f\x7f-\x9f\u2028\u2029]*$

                    - `url: string`

                      The final post-redirect URL the download was served from.

                      maxLength: 4096, pattern: ^[^\x00-\x1f\x7f-\x9f\u2028\u2029]*$

                    - `error: optional string or null`

                      The failure or cancellation detail, when known.

                      maxLength: 4096, pattern: ^[^\x00-\x1f\x7f-\x9f\u2028\u2029]*$

          - `is_error: optional boolean`

          - `status: optional "running" or "completed" or "failed"`

            The state of the tool call after this result. `running` keeps the call open, so that later `user` messages can send more results for it. `running` works only for a call to a custom tool that the request defines, and only when the model made that call directly, not from code execution. The request must then declare the `wait_20261101` tool. `completed` and `failed` end the call, and `failed` means the same as `is_error: true`. `status` and `is_error` cannot be sent together. Without `status`, the call ends as `failed` if `is_error` is true, and as `completed` otherwise.

            - `"running"`

            - `"completed"`

            - `"failed"`

          - `toolset_name: optional string or null`

            For a toolset member tool_result, the toolset family of the paired tool_use.

            minLength: 1, maxLength: 64, pattern: ^[a-zA-Z0-9_-]+$

        - `BetaServerToolUseBlockParam object`

          - `type: "server_tool_use"`

          - `id: string`

            pattern: ^srvtoolu_[a-zA-Z0-9_]+$

          - `input: map[unknown]`

          - `name: "advisor" or "web_search" or "web_fetch" or 5 more`

            - `"advisor"`

            - `"web_search"`

            - `"web_fetch"`

            - `"code_execution"`

            - `"bash_code_execution"`

            - `"text_editor_code_execution"`

            - `"tool_search_tool_regex"`

            - `"tool_search_tool_bm25"`

          - `cache_control: optional BetaCacheControlEphemeral or null`

            Create a cache control breakpoint at this content block.

          - `caller: optional BetaDirectCaller or BetaServerToolCaller or BetaServerToolCaller20260120`

            - `BetaDirectCaller object`

              Tool invocation directly from the model.

            - `BetaServerToolCaller object`

              Tool invocation generated by a server-side tool.

            - `BetaServerToolCaller20260120 object`

        - `BetaWebSearchToolResultBlockParam object`

          - `type: "web_search_tool_result"`

          - `content: BetaWebSearchToolResultBlockParamContent`

            - `ResultBlock = array of BetaWebSearchResultBlockParam`

              - `type: "web_search_result"`

              - `encrypted_content: string`

              - `title: string`

              - `url: string`

              - `page_age: optional string or null`

            - `BetaWebSearchToolRequestErrorObject object`

              - `type: "web_search_tool_result_error"`

              - `error_code: BetaWebSearchToolResultErrorCode`

                - `"invalid_tool_input"`

                - `"unavailable"`

                - `"max_uses_exceeded"`

                - `"too_many_requests"`

                - `"query_too_long"`

                - `"request_too_large"`

          - `tool_use_id: string`

            pattern: ^srvtoolu_[a-zA-Z0-9_]+$

          - `cache_control: optional BetaCacheControlEphemeral or null`

            Create a cache control breakpoint at this content block.

          - `caller: optional BetaDirectCaller or BetaServerToolCaller or BetaServerToolCaller20260120`

            - `BetaDirectCaller object`

              Tool invocation directly from the model.

            - `BetaServerToolCaller object`

              Tool invocation generated by a server-side tool.

            - `BetaServerToolCaller20260120 object`

        - `BetaWebFetchToolResultBlockParam object`

          - `type: "web_fetch_tool_result"`

          - `content: BetaWebFetchToolResultErrorBlockParam or BetaWebFetchBlockParam`

            - `BetaWebFetchToolResultErrorBlockParam object`

              - `type: "web_fetch_tool_result_error"`

              - `error_code: BetaWebFetchToolResultErrorCode`

                - `"invalid_tool_input"`

                - `"url_too_long"`

                - `"url_not_allowed"`

                - `"url_not_in_prior_context"`

                - `"url_not_accessible"`

                - `"unsupported_content_type"`

                - `"too_many_requests"`

                - `"max_uses_exceeded"`

                - `"unavailable"`

                - `"content_too_large"`

            - `BetaWebFetchBlockParam object`

              - `type: "web_fetch_result"`

              - `content: BetaRequestDocumentBlock`

              - `url: string`

                Fetched content URL

              - `retrieved_at: optional string or null`

                ISO 8601 timestamp when the content was retrieved

          - `tool_use_id: string`

            pattern: ^srvtoolu_[a-zA-Z0-9_]+$

          - `cache_control: optional BetaCacheControlEphemeral or null`

            Create a cache control breakpoint at this content block.

          - `caller: optional BetaDirectCaller or BetaServerToolCaller or BetaServerToolCaller20260120`

            - `BetaDirectCaller object`

              Tool invocation directly from the model.

            - `BetaServerToolCaller object`

              Tool invocation generated by a server-side tool.

            - `BetaServerToolCaller20260120 object`

        - `BetaAdvisorToolResultBlockParam object`

          - `type: "advisor_tool_result"`

          - `content: BetaAdvisorToolResultErrorParam or BetaAdvisorResultBlockParam or BetaAdvisorRedactedResultBlockParam`

            - `BetaAdvisorToolResultErrorParam object`

              - `type: "advisor_tool_result_error"`

              - `error_code: "max_uses_exceeded" or "prompt_too_long" or "too_many_requests" or 4 more`

                - `"max_uses_exceeded"`

                - `"prompt_too_long"`

                - `"too_many_requests"`

                - `"overloaded"`

                - `"unavailable"`

                - `"execution_time_exceeded"`

                - `"model_not_found"`

            - `BetaAdvisorResultBlockParam object`

              - `type: "advisor_result"`

              - `text: string`

              - `stop_reason: optional string or null`

            - `BetaAdvisorRedactedResultBlockParam object`

              - `type: "advisor_redacted_result"`

              - `encrypted_content: string`

                Opaque blob produced by a prior response; must be round-tripped verbatim.

              - `stop_reason: optional string or null`

          - `tool_use_id: string`

            pattern: ^srvtoolu_[a-zA-Z0-9_]+$

          - `cache_control: optional BetaCacheControlEphemeral or null`

            Create a cache control breakpoint at this content block.

        - `BetaCodeExecutionToolResultBlockParam object`

          - `type: "code_execution_tool_result"`

          - `content: BetaCodeExecutionToolResultBlockParamContent`

            - `BetaCodeExecutionToolResultErrorParam object`

              - `type: "code_execution_tool_result_error"`

              - `error_code: BetaCodeExecutionToolResultErrorCode`

                - `"invalid_tool_input"`

                - `"unavailable"`

                - `"too_many_requests"`

                - `"execution_time_exceeded"`

            - `BetaCodeExecutionResultBlockParam object`

              - `type: "code_execution_result"`

              - `content: array of BetaCodeExecutionOutputBlockParam`

                - `type: "code_execution_output"`

                - `file_id: string`

              - `return_code: number`

              - `stderr: string`

              - `stdout: string`

            - `BetaEncryptedCodeExecutionResultBlockParam object`

              The output and exit code of Python code that Claude ran with the code execution tool, with standard output in encrypted form, sent back in a later request.

              - `type: "encrypted_code_execution_result"`

              - `content: array of BetaCodeExecutionOutputBlockParam`

                - `type: "code_execution_output"`

                - `file_id: string`

              - `encrypted_stdout: string`

              - `return_code: number`

              - `stderr: string`

          - `tool_use_id: string`

            pattern: ^srvtoolu_[a-zA-Z0-9_]+$

          - `cache_control: optional BetaCacheControlEphemeral or null`

            Create a cache control breakpoint at this content block.

        - `BetaBashCodeExecutionToolResultBlockParam object`

          - `type: "bash_code_execution_tool_result"`

          - `content: BetaBashCodeExecutionToolResultErrorParam or BetaBashCodeExecutionResultBlockParam`

            - `BetaBashCodeExecutionToolResultErrorParam object`

              - `type: "bash_code_execution_tool_result_error"`

              - `error_code: "invalid_tool_input" or "unavailable" or "too_many_requests" or 2 more`

                - `"invalid_tool_input"`

                - `"unavailable"`

                - `"too_many_requests"`

                - `"execution_time_exceeded"`

                - `"output_file_too_large"`

            - `BetaBashCodeExecutionResultBlockParam object`

              - `type: "bash_code_execution_result"`

              - `content: array of BetaBashCodeExecutionOutputBlockParam`

                - `type: "bash_code_execution_output"`

                - `file_id: string`

              - `return_code: number`

              - `stderr: string`

              - `stdout: string`

          - `tool_use_id: string`

            pattern: ^srvtoolu_[a-zA-Z0-9_]+$

          - `cache_control: optional BetaCacheControlEphemeral or null`

            Create a cache control breakpoint at this content block.

        - `BetaTextEditorCodeExecutionToolResultBlockParam object`

          - `type: "text_editor_code_execution_tool_result"`

          - `content: BetaTextEditorCodeExecutionToolResultErrorParam or BetaTextEditorCodeExecutionViewResultBlockParam or BetaTextEditorCodeExecutionCreateResultBlockParam or BetaTextEditorCodeExecutionStrReplaceResultBlockParam`

            - `BetaTextEditorCodeExecutionToolResultErrorParam object`

              - `type: "text_editor_code_execution_tool_result_error"`

              - `error_code: "invalid_tool_input" or "unavailable" or "too_many_requests" or 2 more`

                - `"invalid_tool_input"`

                - `"unavailable"`

                - `"too_many_requests"`

                - `"execution_time_exceeded"`

                - `"file_not_found"`

              - `error_message: optional string or null`

            - `BetaTextEditorCodeExecutionViewResultBlockParam object`

              - `type: "text_editor_code_execution_view_result"`

              - `content: string`

              - `file_type: "text" or "image" or "pdf"`

                - `"text"`

                - `"image"`

                - `"pdf"`

              - `num_lines: optional number or null`

              - `start_line: optional number or null`

              - `total_lines: optional number or null`

            - `BetaTextEditorCodeExecutionCreateResultBlockParam object`

              - `type: "text_editor_code_execution_create_result"`

              - `is_file_update: boolean`

            - `BetaTextEditorCodeExecutionStrReplaceResultBlockParam object`

              - `type: "text_editor_code_execution_str_replace_result"`

              - `lines: optional array of string or null`

              - `new_lines: optional number or null`

              - `new_start: optional number or null`

              - `old_lines: optional number or null`

              - `old_start: optional number or null`

          - `tool_use_id: string`

            pattern: ^srvtoolu_[a-zA-Z0-9_]+$

          - `cache_control: optional BetaCacheControlEphemeral or null`

            Create a cache control breakpoint at this content block.

        - `BetaToolSearchToolResultBlockParam object`

          - `type: "tool_search_tool_result"`

          - `content: BetaToolSearchToolResultErrorParam or BetaToolSearchToolSearchResultBlockParam`

            - `BetaToolSearchToolResultErrorParam object`

              - `type: "tool_search_tool_result_error"`

              - `error_code: "invalid_tool_input" or "unavailable" or "too_many_requests" or "execution_time_exceeded"`

                - `"invalid_tool_input"`

                - `"unavailable"`

                - `"too_many_requests"`

                - `"execution_time_exceeded"`

              - `error_message: optional string or null`

            - `BetaToolSearchToolSearchResultBlockParam object`

              - `type: "tool_search_tool_search_result"`

              - `tool_references: array of BetaToolReferenceBlockParam`

                - `type: "tool_reference"`

                - `tool_name: string`

                  minLength: 1, maxLength: 256, pattern: ^[a-zA-Z0-9_-]{1,256}$

                - `cache_control: optional BetaCacheControlEphemeral or null`

                  Create a cache control breakpoint at this content block.

          - `tool_use_id: string`

            pattern: ^srvtoolu_[a-zA-Z0-9_]+$

          - `cache_control: optional BetaCacheControlEphemeral or null`

            Create a cache control breakpoint at this content block.

        - `BetaMCPToolUseBlockParam object`

          - `type: "mcp_tool_use"`

          - `id: string`

            pattern: ^[a-zA-Z0-9_-]+$

          - `input: map[unknown]`

          - `name: string`

          - `server_name: string`

            The name of the MCP server

          - `cache_control: optional BetaCacheControlEphemeral or null`

            Create a cache control breakpoint at this content block.

        - `BetaRequestMCPToolResultBlockParam object`

          - `type: "mcp_tool_result"`

          - `tool_use_id: string`

            pattern: ^[a-zA-Z0-9_-]+$

          - `cache_control: optional BetaCacheControlEphemeral or null`

            Create a cache control breakpoint at this content block.

          - `content: optional string or array of BetaMCPToolResultContentParam`

            - `string`

            - `BetaMCPToolResultBlockParamContent = array of BetaMCPToolResultContentParam`

              - `BetaTextBlockParam object`

              - `BetaMCPToolResultImageBlockParam object`

                An image from an MCP tool's result, sent back from an earlier response.

                - `type: "image"`

                - `source: BetaBase64ImageSource`

                  The image's media type and base64 data.

                  - `BetaBase64ImageSource object`

                - `transformations: optional BetaImageTransformationsParam or null`

                  Configures the transformations the server applies to this image before the model observes it.

          - `is_error: optional boolean`

        - `BetaContainerUploadBlockParam object`

          A content block that represents a file to be uploaded to the container
          Files uploaded via this block will be available in the container's input directory.

          - `type: "container_upload"`

          - `file_id: string`

          - `cache_control: optional BetaCacheControlEphemeral or null`

            Create a cache control breakpoint at this content block.

        - `BetaCompactionBlockParam object`

          A compaction block containing summary of previous context.

          Users should round-trip these blocks from responses to subsequent requests
          to maintain context across compaction boundaries.

          When content is None, the block represents a failed compaction. The server
          treats these as no-ops. Empty string content is not allowed.

          - `type: "compaction"`

          - `cache_control: optional BetaCacheControlEphemeral or null`

            Create a cache control breakpoint at this content block.

          - `content: optional string or null`

            Summary of previously compacted content, or null if compaction failed

          - `encrypted_content: optional string or null`

            Opaque metadata from prior compaction, to be round-tripped verbatim

          - `signature: optional string or null`

            The block's signature as returned, to be sent back verbatim

          - `tool_changes: optional array of BetaRequestToolAdditionBlock or BetaRequestToolRemovalBlock or null`

            The tool changes of the compacted range, as the server returned them on this block: the `tool_addition` and `tool_removal` entries that take the request's `tools` to the tool set in effect at the end of the range. Send them back unchanged with the block.

            - `BetaRequestToolAdditionBlock object`

              Mid-conversation directive to make a tool available.

              `tool` is a reference to a tool (or MCP toolset) declared in the
              request's `tools`. Under the `inline-tools-2026-09-15` beta it may
              instead be a reference to a tool defined earlier in `messages`, or a
              `tool_definition` object that carries an inline tool definition in
              `definition` (the same object a `tools` entry holds). An `mcp_toolset`
              definition also requires `mcp-client-2026-09-15` or a later MCP beta. The tool is
              offered to the model from this point in the conversation onward.

              - `type: "tool_addition"`

              - `tool: BetaToolChangeToolReference or BetaToolChangeMCPToolReference or BetaToolChangeMCPToolsetReference or BetaToolChangeToolDefinitionParam`

                - `BetaToolChangeToolReference object`

                  Reference to a single tool, by the name the model uses to call it: a
                  tool declared in `tools` or defined by an earlier `tool_addition`
                  block. Does not accept the composed `{server}_{name}` form the server
                  assigns to MCP-resolved tools; use `mcp_tool_reference` or
                  `mcp_toolset_reference` for those.

                  - `type: "tool_reference"`

                  - `name: string`

                    pattern: ^[a-zA-Z0-9_-]{1,128}$

                - `BetaToolChangeMCPToolReference object`

                  Reference to a single MCP tool by its server and remote name; the
                  same `server_name`/`name` pair `mcp_tool_use` carries.

                  - `type: "mcp_tool_reference"`

                  - `name: string`

                  - `server_name: string`

                - `BetaToolChangeMCPToolsetReference object`

                  Reference to every tool in the named MCP server's toolset.

                  - `type: "mcp_toolset_reference"`

                  - `server_name: string`

                - `BetaToolChangeToolDefinitionParam object`

                  A tool defined by value: `definition` is a `tools` entry (any kind
                  `tools` accepts, an MCP toolset included). An `mcp_toolset` given here
                  also requires `mcp-client-2026-09-15` or a later MCP beta.

                  - `type: "tool_definition"`

                  - `definition: BetaToolUnion`

                    - `BetaTool object`

                      - `type: optional "custom" or null`

                      - `input_schema: object`

                        [JSON schema](https://json-schema.org/draft/2020-12) for this tool's input.

                        This defines the shape of the `input` that your tool accepts and that the model will produce.

                        - `type: "object"`

                        - `properties: optional map[unknown] or null`

                        - `required: optional array of string or null`

                      - `name: string`

                        Name of the tool.

                        This is how the tool will be called by the model and in `tool_use` blocks.

                        minLength: 1, maxLength: 128, pattern: ^[a-zA-Z0-9_-]{1,128}$

                      - `allowed_callers: optional array of "direct" or "code_execution_20250825" or "code_execution_20260120" or "code_execution_20260521"`

                        - `"direct"`

                        - `"code_execution_20250825"`

                        - `"code_execution_20260120"`

                        - `"code_execution_20260521"`

                      - `cache_control: optional BetaCacheControlEphemeral or null`

                        Create a cache control breakpoint at this content block.

                      - `defer_loading: optional boolean`

                        If true, tool will not be included in initial system prompt. Only loaded when returned via tool_reference from tool search.

                      - `description: optional string`

                        Description of what this tool does.

                        Tool descriptions should be as detailed as possible. The more information that the model has about what the tool is and how to use it, the better it will perform. You can use natural language descriptions to reinforce important aspects of the tool input JSON schema.

                      - `eager_input_streaming: optional boolean or null`

                        Enable eager input streaming for this tool. When true, tool input parameters will be streamed incrementally as they are generated, and types will be inferred on-the-fly rather than buffering the full JSON output. When false, streaming is disabled for this tool even if the fine-grained-tool-streaming beta is active. When null (default), uses the default behavior based on beta headers.

                      - `input_examples: optional array of map[unknown]`

                      - `strict: optional boolean`

                        When true, guarantees schema validation on tool names and inputs

                    - `BetaToolBash20241022 object`

                      - `type: "bash_20241022"`

                      - `name: "bash"`

                        Name of the tool.

                        This is how the tool will be called by the model and in `tool_use` blocks.

                      - `allowed_callers: optional array of "direct" or "code_execution_20250825" or "code_execution_20260120" or "code_execution_20260521"`

                        - `"direct"`

                        - `"code_execution_20250825"`

                        - `"code_execution_20260120"`

                        - `"code_execution_20260521"`

                      - `cache_control: optional BetaCacheControlEphemeral or null`

                        Create a cache control breakpoint at this content block.

                      - `defer_loading: optional boolean`

                        If true, tool will not be included in initial system prompt. Only loaded when returned via tool_reference from tool search.

                      - `input_examples: optional array of map[unknown]`

                      - `strict: optional boolean`

                        When true, guarantees schema validation on tool names and inputs

                    - `BetaToolBash20250124 object`

                      - `type: "bash_20250124"`

                      - `name: "bash"`

                        Name of the tool.

                        This is how the tool will be called by the model and in `tool_use` blocks.

                      - `allowed_callers: optional array of "direct" or "code_execution_20250825" or "code_execution_20260120" or "code_execution_20260521"`

                        - `"direct"`

                        - `"code_execution_20250825"`

                        - `"code_execution_20260120"`

                        - `"code_execution_20260521"`

                      - `cache_control: optional BetaCacheControlEphemeral or null`

                        Create a cache control breakpoint at this content block.

                      - `defer_loading: optional boolean`

                        If true, tool will not be included in initial system prompt. Only loaded when returned via tool_reference from tool search.

                      - `input_examples: optional array of map[unknown]`

                      - `strict: optional boolean`

                        When true, guarantees schema validation on tool names and inputs

                    - `BetaCodeExecutionTool20250522 object`

                      - `type: "code_execution_20250522"`

                      - `name: "code_execution"`

                        Name of the tool.

                        This is how the tool will be called by the model and in `tool_use` blocks.

                      - `allowed_callers: optional array of "direct" or "code_execution_20250825" or "code_execution_20260120" or "code_execution_20260521"`

                        - `"direct"`

                        - `"code_execution_20250825"`

                        - `"code_execution_20260120"`

                        - `"code_execution_20260521"`

                      - `cache_control: optional BetaCacheControlEphemeral or null`

                        Create a cache control breakpoint at this content block.

                      - `defer_loading: optional boolean`

                        If true, tool will not be included in initial system prompt. Only loaded when returned via tool_reference from tool search.

                      - `strict: optional boolean`

                        When true, guarantees schema validation on tool names and inputs

                    - `BetaCodeExecutionTool20250825 object`

                      - `type: "code_execution_20250825"`

                      - `name: "code_execution"`

                        Name of the tool.

                        This is how the tool will be called by the model and in `tool_use` blocks.

                      - `allowed_callers: optional array of "direct" or "code_execution_20250825" or "code_execution_20260120" or "code_execution_20260521"`

                        - `"direct"`

                        - `"code_execution_20250825"`

                        - `"code_execution_20260120"`

                        - `"code_execution_20260521"`

                      - `cache_control: optional BetaCacheControlEphemeral or null`

                        Create a cache control breakpoint at this content block.

                      - `defer_loading: optional boolean`

                        If true, tool will not be included in initial system prompt. Only loaded when returned via tool_reference from tool search.

                      - `strict: optional boolean`

                        When true, guarantees schema validation on tool names and inputs

                    - `BetaCodeExecutionTool20260120 object`

                      A `tools` entry for the code execution tool, version `code_execution_20260120`. It adds REPL state persistence to version `code_execution_20250825`.

                      REPL state persistence applies with programmatic tool calling. With it, the Python interpreter state, such as variable bindings, persists across requests that reuse the container.

                      See the [code execution tool guide](https://platform.claude.com/docs/en/agents-and-tools/tool-use/code-execution-tool?sdk=http#tool-versions) to learn what each tool version adds.

                      - `type: "code_execution_20260120"`

                      - `name: "code_execution"`

                        Name of the tool.

                        This is how the tool will be called by the model and in `tool_use` blocks.

                      - `allowed_callers: optional array of "direct" or "code_execution_20250825" or "code_execution_20260120" or "code_execution_20260521"`

                        - `"direct"`

                        - `"code_execution_20250825"`

                        - `"code_execution_20260120"`

                        - `"code_execution_20260521"`

                      - `cache_control: optional BetaCacheControlEphemeral or null`

                        Create a cache control breakpoint at this content block.

                      - `defer_loading: optional boolean`

                        If true, tool will not be included in initial system prompt. Only loaded when returned via tool_reference from tool search.

                      - `strict: optional boolean`

                        When true, guarantees schema validation on tool names and inputs

                    - `BetaCodeExecutionTool20260521 object`

                      Code execution tool with REPL state persistence.

                      - `type: "code_execution_20260521"`

                      - `name: "code_execution"`

                        Name of the tool.

                        This is how the tool will be called by the model and in `tool_use` blocks.

                      - `allowed_callers: optional array of "direct" or "code_execution_20250825" or "code_execution_20260120" or "code_execution_20260521"`

                        - `"direct"`

                        - `"code_execution_20250825"`

                        - `"code_execution_20260120"`

                        - `"code_execution_20260521"`

                      - `cache_control: optional BetaCacheControlEphemeral or null`

                        Create a cache control breakpoint at this content block.

                      - `defer_loading: optional boolean`

                        If true, tool will not be included in initial system prompt. Only loaded when returned via tool_reference from tool search.

                      - `strict: optional boolean`

                        When true, guarantees schema validation on tool names and inputs

                    - `BetaBrowserToolset20260801 object`

                      The browser toolset: a single `tools[]` entry (carrying no
                      `name`) that declares the browser tool family. The model is served
                      the family's tool with any members disabled via `configs` removed
                      from its schema.

                      - `type: "browser_toolset_20260801"`

                      - `cache_control: optional BetaCacheControlEphemeral or null`

                        Create a cache control breakpoint at this content block.

                      - `configs: optional BetaBrowserToolsetConfigs or null`

                        Sparse per-member overrides, keyed by member name. Absent, null, and {} are equivalent; a member's defaults apply wherever its key is absent.

                        - `type: optional BetaBrowserTypeConfig or null`

                          `type`'s config overrides.

                          - `defer_loading: optional boolean or null`

                            Defer loading for this member. Must resolve to the same value on every enabled member of the toolset.

                          - `enabled: optional boolean or null`

                            Whether this member is offered to the model. Default is per member, per the toolset's documentation. A member whose enabled resolves false is withheld from the served schema.

                        - `close_tab: optional BetaBrowserCloseTabConfig or null`

                          `close_tab`'s config overrides.

                          - `defer_loading: optional boolean or null`

                            Defer loading for this member. Must resolve to the same value on every enabled member of the toolset.

                          - `enabled: optional boolean or null`

                            Whether this member is offered to the model. Default is per member, per the toolset's documentation. A member whose enabled resolves false is withheld from the served schema.

                        - `double_click: optional BetaBrowserDoubleClickConfig or null`

                          `double_click`'s config overrides.

                          - `defer_loading: optional boolean or null`

                            Defer loading for this member. Must resolve to the same value on every enabled member of the toolset.

                          - `enabled: optional boolean or null`

                            Whether this member is offered to the model. Default is per member, per the toolset's documentation. A member whose enabled resolves false is withheld from the served schema.

                        - `file_upload: optional BetaBrowserFileUploadConfig or null`

                          `file_upload`'s config overrides.

                          - `defer_loading: optional boolean or null`

                            Defer loading for this member. Must resolve to the same value on every enabled member of the toolset.

                          - `enabled: optional boolean or null`

                            Whether this member is offered to the model. Default is per member, per the toolset's documentation. A member whose enabled resolves false is withheld from the served schema.

                        - `find: optional BetaBrowserFindConfig or null`

                          `find`'s config overrides.

                          - `defer_loading: optional boolean or null`

                            Defer loading for this member. Must resolve to the same value on every enabled member of the toolset.

                          - `enabled: optional boolean or null`

                            Whether this member is offered to the model. Default is per member, per the toolset's documentation. A member whose enabled resolves false is withheld from the served schema.

                        - `form_input: optional BetaBrowserFormInputConfig or null`

                          `form_input`'s config overrides.

                          - `defer_loading: optional boolean or null`

                            Defer loading for this member. Must resolve to the same value on every enabled member of the toolset.

                          - `enabled: optional boolean or null`

                            Whether this member is offered to the model. Default is per member, per the toolset's documentation. A member whose enabled resolves false is withheld from the served schema.

                        - `get_page_text: optional BetaBrowserGetPageTextConfig or null`

                          `get_page_text`'s config overrides.

                          - `defer_loading: optional boolean or null`

                            Defer loading for this member. Must resolve to the same value on every enabled member of the toolset.

                          - `enabled: optional boolean or null`

                            Whether this member is offered to the model. Default is per member, per the toolset's documentation. A member whose enabled resolves false is withheld from the served schema.

                        - `hold_key: optional BetaBrowserHoldKeyConfig or null`

                          `hold_key`'s config overrides.

                          - `defer_loading: optional boolean or null`

                            Defer loading for this member. Must resolve to the same value on every enabled member of the toolset.

                          - `enabled: optional boolean or null`

                            Whether this member is offered to the model. Default is per member, per the toolset's documentation. A member whose enabled resolves false is withheld from the served schema.

                        - `hover: optional BetaBrowserHoverConfig or null`

                          `hover`'s config overrides.

                          - `defer_loading: optional boolean or null`

                            Defer loading for this member. Must resolve to the same value on every enabled member of the toolset.

                          - `enabled: optional boolean or null`

                            Whether this member is offered to the model. Default is per member, per the toolset's documentation. A member whose enabled resolves false is withheld from the served schema.

                        - `javascript_exec: optional BetaBrowserJavaScriptExecConfig or null`

                          `javascript_exec`'s config overrides.

                          - `defer_loading: optional boolean or null`

                            Defer loading for this member. Must resolve to the same value on every enabled member of the toolset.

                          - `enabled: optional boolean or null`

                            Whether this member is offered to the model. Default is per member, per the toolset's documentation. A member whose enabled resolves false is withheld from the served schema.

                        - `key: optional BetaBrowserKeyConfig or null`

                          `key`'s config overrides.

                          - `defer_loading: optional boolean or null`

                            Defer loading for this member. Must resolve to the same value on every enabled member of the toolset.

                          - `enabled: optional boolean or null`

                            Whether this member is offered to the model. Default is per member, per the toolset's documentation. A member whose enabled resolves false is withheld from the served schema.

                        - `left_click: optional BetaBrowserLeftClickConfig or null`

                          `left_click`'s config overrides.

                          - `defer_loading: optional boolean or null`

                            Defer loading for this member. Must resolve to the same value on every enabled member of the toolset.

                          - `enabled: optional boolean or null`

                            Whether this member is offered to the model. Default is per member, per the toolset's documentation. A member whose enabled resolves false is withheld from the served schema.

                        - `left_click_drag: optional BetaBrowserLeftClickDragConfig or null`

                          `left_click_drag`'s config overrides.

                          - `defer_loading: optional boolean or null`

                            Defer loading for this member. Must resolve to the same value on every enabled member of the toolset.

                          - `enabled: optional boolean or null`

                            Whether this member is offered to the model. Default is per member, per the toolset's documentation. A member whose enabled resolves false is withheld from the served schema.

                        - `left_mouse_down: optional BetaBrowserLeftMouseDownConfig or null`

                          `left_mouse_down`'s config overrides.

                          - `defer_loading: optional boolean or null`

                            Defer loading for this member. Must resolve to the same value on every enabled member of the toolset.

                          - `enabled: optional boolean or null`

                            Whether this member is offered to the model. Default is per member, per the toolset's documentation. A member whose enabled resolves false is withheld from the served schema.

                        - `left_mouse_up: optional BetaBrowserLeftMouseUpConfig or null`

                          `left_mouse_up`'s config overrides.

                          - `defer_loading: optional boolean or null`

                            Defer loading for this member. Must resolve to the same value on every enabled member of the toolset.

                          - `enabled: optional boolean or null`

                            Whether this member is offered to the model. Default is per member, per the toolset's documentation. A member whose enabled resolves false is withheld from the served schema.

                        - `list_tabs: optional BetaBrowserListTabsConfig or null`

                          `list_tabs`'s config overrides.

                          - `defer_loading: optional boolean or null`

                            Defer loading for this member. Must resolve to the same value on every enabled member of the toolset.

                          - `enabled: optional boolean or null`

                            Whether this member is offered to the model. Default is per member, per the toolset's documentation. A member whose enabled resolves false is withheld from the served schema.

                        - `middle_click: optional BetaBrowserMiddleClickConfig or null`

                          `middle_click`'s config overrides.

                          - `defer_loading: optional boolean or null`

                            Defer loading for this member. Must resolve to the same value on every enabled member of the toolset.

                          - `enabled: optional boolean or null`

                            Whether this member is offered to the model. Default is per member, per the toolset's documentation. A member whose enabled resolves false is withheld from the served schema.

                        - `mouse_move: optional BetaBrowserMouseMoveConfig or null`

                          `mouse_move`'s config overrides.

                          - `defer_loading: optional boolean or null`

                            Defer loading for this member. Must resolve to the same value on every enabled member of the toolset.

                          - `enabled: optional boolean or null`

                            Whether this member is offered to the model. Default is per member, per the toolset's documentation. A member whose enabled resolves false is withheld from the served schema.

                        - `navigate: optional BetaBrowserNavigateConfig or null`

                          `navigate`'s config overrides.

                          - `defer_loading: optional boolean or null`

                            Defer loading for this member. Must resolve to the same value on every enabled member of the toolset.

                          - `enabled: optional boolean or null`

                            Whether this member is offered to the model. Default is per member, per the toolset's documentation. A member whose enabled resolves false is withheld from the served schema.

                        - `new_tab: optional BetaBrowserNewTabConfig or null`

                          `new_tab`'s config overrides.

                          - `defer_loading: optional boolean or null`

                            Defer loading for this member. Must resolve to the same value on every enabled member of the toolset.

                          - `enabled: optional boolean or null`

                            Whether this member is offered to the model. Default is per member, per the toolset's documentation. A member whose enabled resolves false is withheld from the served schema.

                        - `read_console: optional BetaBrowserReadConsoleConfig or null`

                          `read_console`'s config overrides.

                          - `defer_loading: optional boolean or null`

                            Defer loading for this member. Must resolve to the same value on every enabled member of the toolset.

                          - `enabled: optional boolean or null`

                            Whether this member is offered to the model. Default is per member, per the toolset's documentation. A member whose enabled resolves false is withheld from the served schema.

                        - `read_network: optional BetaBrowserReadNetworkConfig or null`

                          `read_network`'s config overrides.

                          - `defer_loading: optional boolean or null`

                            Defer loading for this member. Must resolve to the same value on every enabled member of the toolset.

                          - `enabled: optional boolean or null`

                            Whether this member is offered to the model. Default is per member, per the toolset's documentation. A member whose enabled resolves false is withheld from the served schema.

                        - `read_page: optional BetaBrowserReadPageConfig or null`

                          `read_page`'s config overrides.

                          - `defer_loading: optional boolean or null`

                            Defer loading for this member. Must resolve to the same value on every enabled member of the toolset.

                          - `enabled: optional boolean or null`

                            Whether this member is offered to the model. Default is per member, per the toolset's documentation. A member whose enabled resolves false is withheld from the served schema.

                        - `right_click: optional BetaBrowserRightClickConfig or null`

                          `right_click`'s config overrides.

                          - `defer_loading: optional boolean or null`

                            Defer loading for this member. Must resolve to the same value on every enabled member of the toolset.

                          - `enabled: optional boolean or null`

                            Whether this member is offered to the model. Default is per member, per the toolset's documentation. A member whose enabled resolves false is withheld from the served schema.

                        - `screenshot: optional BetaBrowserScreenshotConfig or null`

                          `screenshot`'s config overrides.

                          - `defer_loading: optional boolean or null`

                            Defer loading for this member. Must resolve to the same value on every enabled member of the toolset.

                          - `enabled: optional boolean or null`

                            Whether this member is offered to the model. Default is per member, per the toolset's documentation. A member whose enabled resolves false is withheld from the served schema.

                        - `scroll: optional BetaBrowserScrollConfig or null`

                          `scroll`'s config overrides.

                          - `defer_loading: optional boolean or null`

                            Defer loading for this member. Must resolve to the same value on every enabled member of the toolset.

                          - `enabled: optional boolean or null`

                            Whether this member is offered to the model. Default is per member, per the toolset's documentation. A member whose enabled resolves false is withheld from the served schema.

                        - `scroll_to: optional BetaBrowserScrollToConfig or null`

                          `scroll_to`'s config overrides.

                          - `defer_loading: optional boolean or null`

                            Defer loading for this member. Must resolve to the same value on every enabled member of the toolset.

                          - `enabled: optional boolean or null`

                            Whether this member is offered to the model. Default is per member, per the toolset's documentation. A member whose enabled resolves false is withheld from the served schema.

                        - `switch_tab: optional BetaBrowserSwitchTabConfig or null`

                          `switch_tab`'s config overrides.

                          - `defer_loading: optional boolean or null`

                            Defer loading for this member. Must resolve to the same value on every enabled member of the toolset.

                          - `enabled: optional boolean or null`

                            Whether this member is offered to the model. Default is per member, per the toolset's documentation. A member whose enabled resolves false is withheld from the served schema.

                        - `triple_click: optional BetaBrowserTripleClickConfig or null`

                          `triple_click`'s config overrides.

                          - `defer_loading: optional boolean or null`

                            Defer loading for this member. Must resolve to the same value on every enabled member of the toolset.

                          - `enabled: optional boolean or null`

                            Whether this member is offered to the model. Default is per member, per the toolset's documentation. A member whose enabled resolves false is withheld from the served schema.

                        - `wait: optional BetaBrowserWaitConfig or null`

                          `wait`'s config overrides.

                          - `defer_loading: optional boolean or null`

                            Defer loading for this member. Must resolve to the same value on every enabled member of the toolset.

                          - `enabled: optional boolean or null`

                            Whether this member is offered to the model. Default is per member, per the toolset's documentation. A member whose enabled resolves false is withheld from the served schema.

                        - `zoom: optional BetaBrowserZoomConfig or null`

                          `zoom`'s config overrides.

                          - `defer_loading: optional boolean or null`

                            Defer loading for this member. Must resolve to the same value on every enabled member of the toolset.

                          - `enabled: optional boolean or null`

                            Whether this member is offered to the model. Default is per member, per the toolset's documentation. A member whose enabled resolves false is withheld from the served schema.

                    - `BetaToolComputerUse20241022 object`

                      - `type: "computer_20241022"`

                      - `display_height_px: number`

                        The height of the display in pixels.

                        minimum: 1

                      - `display_width_px: number`

                        The width of the display in pixels.

                        minimum: 1

                      - `name: "computer"`

                        Name of the tool.

                        This is how the tool will be called by the model and in `tool_use` blocks.

                      - `allowed_callers: optional array of "direct" or "code_execution_20250825" or "code_execution_20260120" or "code_execution_20260521"`

                        - `"direct"`

                        - `"code_execution_20250825"`

                        - `"code_execution_20260120"`

                        - `"code_execution_20260521"`

                      - `cache_control: optional BetaCacheControlEphemeral or null`

                        Create a cache control breakpoint at this content block.

                      - `defer_loading: optional boolean`

                        If true, tool will not be included in initial system prompt. Only loaded when returned via tool_reference from tool search.

                      - `display_number: optional number or null`

                        The X11 display number (e.g. 0, 1) for the display.

                        minimum: 0

                      - `input_examples: optional array of map[unknown]`

                      - `strict: optional boolean`

                        When true, guarantees schema validation on tool names and inputs

                    - `BetaMemoryTool20250818 object`

                      - `type: "memory_20250818"`

                      - `name: "memory"`

                        Name of the tool.

                        This is how the tool will be called by the model and in `tool_use` blocks.

                      - `allowed_callers: optional array of "direct" or "code_execution_20250825" or "code_execution_20260120" or "code_execution_20260521"`

                        - `"direct"`

                        - `"code_execution_20250825"`

                        - `"code_execution_20260120"`

                        - `"code_execution_20260521"`

                      - `cache_control: optional BetaCacheControlEphemeral or null`

                        Create a cache control breakpoint at this content block.

                      - `defer_loading: optional boolean`

                        If true, tool will not be included in initial system prompt. Only loaded when returned via tool_reference from tool search.

                      - `input_examples: optional array of map[unknown]`

                      - `strict: optional boolean`

                        When true, guarantees schema validation on tool names and inputs

                    - `BetaToolComputerUse20250124 object`

                      - `type: "computer_20250124"`

                      - `display_height_px: number`

                        The height of the display in pixels.

                        minimum: 1

                      - `display_width_px: number`

                        The width of the display in pixels.

                        minimum: 1

                      - `name: "computer"`

                        Name of the tool.

                        This is how the tool will be called by the model and in `tool_use` blocks.

                      - `allowed_callers: optional array of "direct" or "code_execution_20250825" or "code_execution_20260120" or "code_execution_20260521"`

                        - `"direct"`

                        - `"code_execution_20250825"`

                        - `"code_execution_20260120"`

                        - `"code_execution_20260521"`

                      - `cache_control: optional BetaCacheControlEphemeral or null`

                        Create a cache control breakpoint at this content block.

                      - `defer_loading: optional boolean`

                        If true, tool will not be included in initial system prompt. Only loaded when returned via tool_reference from tool search.

                      - `display_number: optional number or null`

                        The X11 display number (e.g. 0, 1) for the display.

                        minimum: 0

                      - `input_examples: optional array of map[unknown]`

                      - `strict: optional boolean`

                        When true, guarantees schema validation on tool names and inputs

                    - `BetaToolTextEditor20241022 object`

                      - `type: "text_editor_20241022"`

                      - `name: "str_replace_editor"`

                        Name of the tool.

                        This is how the tool will be called by the model and in `tool_use` blocks.

                      - `allowed_callers: optional array of "direct" or "code_execution_20250825" or "code_execution_20260120" or "code_execution_20260521"`

                        - `"direct"`

                        - `"code_execution_20250825"`

                        - `"code_execution_20260120"`

                        - `"code_execution_20260521"`

                      - `cache_control: optional BetaCacheControlEphemeral or null`

                        Create a cache control breakpoint at this content block.

                      - `defer_loading: optional boolean`

                        If true, tool will not be included in initial system prompt. Only loaded when returned via tool_reference from tool search.

                      - `input_examples: optional array of map[unknown]`

                      - `strict: optional boolean`

                        When true, guarantees schema validation on tool names and inputs

                    - `BetaToolComputerUse20251124 object`

                      - `type: "computer_20251124"`

                      - `display_height_px: number`

                        The height of the display in pixels.

                        minimum: 1

                      - `display_width_px: number`

                        The width of the display in pixels.

                        minimum: 1

                      - `name: "computer"`

                        Name of the tool.

                        This is how the tool will be called by the model and in `tool_use` blocks.

                      - `allowed_callers: optional array of "direct" or "code_execution_20250825" or "code_execution_20260120" or "code_execution_20260521"`

                        - `"direct"`

                        - `"code_execution_20250825"`

                        - `"code_execution_20260120"`

                        - `"code_execution_20260521"`

                      - `cache_control: optional BetaCacheControlEphemeral or null`

                        Create a cache control breakpoint at this content block.

                      - `defer_loading: optional boolean`

                        If true, tool will not be included in initial system prompt. Only loaded when returned via tool_reference from tool search.

                      - `display_number: optional number or null`

                        The X11 display number (e.g. 0, 1) for the display.

                        minimum: 0

                      - `enable_zoom: optional boolean`

                        Whether to enable an action to take a zoomed-in screenshot of the screen.

                      - `input_examples: optional array of map[unknown]`

                      - `strict: optional boolean`

                        When true, guarantees schema validation on tool names and inputs

                    - `BetaComputerToolset20260801 object`

                      The computer toolset: a single `tools[]` entry (carrying no
                      `name`) that declares the computer tool family. The model is
                      served the family's tool with any members disabled via `configs`
                      removed from its schema. Every member is enabled by default, zoom
                      included. The single-tool options `display_number` and
                      `enable_zoom` are not fields of a toolset entry — it carries only
                      `type`, `configs`, and `cache_control`; zoom is controlled
                      via `configs.zoom.enabled`.

                      - `type: "computer_toolset_20260801"`

                      - `cache_control: optional BetaCacheControlEphemeral or null`

                        Create a cache control breakpoint at this content block.

                      - `configs: optional BetaComputerToolsetConfigs or null`

                        Sparse per-member overrides, keyed by member name. Absent, null, and {} are equivalent; a member's defaults apply wherever its key is absent.

                        - `type: optional BetaComputerTypeConfig or null`

                          `type`'s config overrides.

                          - `defer_loading: optional boolean or null`

                            Defer loading for this member. Must resolve to the same value on every enabled member of the toolset.

                          - `enabled: optional boolean or null`

                            Whether this member is offered to the model. Default is per member, per the toolset's documentation. A member whose enabled resolves false is withheld from the served schema.

                        - `cursor_position: optional BetaComputerCursorPositionConfig or null`

                          `cursor_position`'s config overrides.

                          - `defer_loading: optional boolean or null`

                            Defer loading for this member. Must resolve to the same value on every enabled member of the toolset.

                          - `enabled: optional boolean or null`

                            Whether this member is offered to the model. Default is per member, per the toolset's documentation. A member whose enabled resolves false is withheld from the served schema.

                        - `double_click: optional BetaComputerDoubleClickConfig or null`

                          `double_click`'s config overrides.

                          - `defer_loading: optional boolean or null`

                            Defer loading for this member. Must resolve to the same value on every enabled member of the toolset.

                          - `enabled: optional boolean or null`

                            Whether this member is offered to the model. Default is per member, per the toolset's documentation. A member whose enabled resolves false is withheld from the served schema.

                        - `hold_key: optional BetaComputerHoldKeyConfig or null`

                          `hold_key`'s config overrides.

                          - `defer_loading: optional boolean or null`

                            Defer loading for this member. Must resolve to the same value on every enabled member of the toolset.

                          - `enabled: optional boolean or null`

                            Whether this member is offered to the model. Default is per member, per the toolset's documentation. A member whose enabled resolves false is withheld from the served schema.

                        - `key: optional BetaComputerKeyConfig or null`

                          `key`'s config overrides.

                          - `defer_loading: optional boolean or null`

                            Defer loading for this member. Must resolve to the same value on every enabled member of the toolset.

                          - `enabled: optional boolean or null`

                            Whether this member is offered to the model. Default is per member, per the toolset's documentation. A member whose enabled resolves false is withheld from the served schema.

                        - `left_click: optional BetaComputerLeftClickConfig or null`

                          `left_click`'s config overrides.

                          - `defer_loading: optional boolean or null`

                            Defer loading for this member. Must resolve to the same value on every enabled member of the toolset.

                          - `enabled: optional boolean or null`

                            Whether this member is offered to the model. Default is per member, per the toolset's documentation. A member whose enabled resolves false is withheld from the served schema.

                        - `left_click_drag: optional BetaComputerLeftClickDragConfig or null`

                          `left_click_drag`'s config overrides.

                          - `defer_loading: optional boolean or null`

                            Defer loading for this member. Must resolve to the same value on every enabled member of the toolset.

                          - `enabled: optional boolean or null`

                            Whether this member is offered to the model. Default is per member, per the toolset's documentation. A member whose enabled resolves false is withheld from the served schema.

                        - `left_mouse_down: optional BetaComputerLeftMouseDownConfig or null`

                          `left_mouse_down`'s config overrides.

                          - `defer_loading: optional boolean or null`

                            Defer loading for this member. Must resolve to the same value on every enabled member of the toolset.

                          - `enabled: optional boolean or null`

                            Whether this member is offered to the model. Default is per member, per the toolset's documentation. A member whose enabled resolves false is withheld from the served schema.

                        - `left_mouse_up: optional BetaComputerLeftMouseUpConfig or null`

                          `left_mouse_up`'s config overrides.

                          - `defer_loading: optional boolean or null`

                            Defer loading for this member. Must resolve to the same value on every enabled member of the toolset.

                          - `enabled: optional boolean or null`

                            Whether this member is offered to the model. Default is per member, per the toolset's documentation. A member whose enabled resolves false is withheld from the served schema.

                        - `middle_click: optional BetaComputerMiddleClickConfig or null`

                          `middle_click`'s config overrides.

                          - `defer_loading: optional boolean or null`

                            Defer loading for this member. Must resolve to the same value on every enabled member of the toolset.

                          - `enabled: optional boolean or null`

                            Whether this member is offered to the model. Default is per member, per the toolset's documentation. A member whose enabled resolves false is withheld from the served schema.

                        - `mouse_move: optional BetaComputerMouseMoveConfig or null`

                          `mouse_move`'s config overrides.

                          - `defer_loading: optional boolean or null`

                            Defer loading for this member. Must resolve to the same value on every enabled member of the toolset.

                          - `enabled: optional boolean or null`

                            Whether this member is offered to the model. Default is per member, per the toolset's documentation. A member whose enabled resolves false is withheld from the served schema.

                        - `right_click: optional BetaComputerRightClickConfig or null`

                          `right_click`'s config overrides.

                          - `defer_loading: optional boolean or null`

                            Defer loading for this member. Must resolve to the same value on every enabled member of the toolset.

                          - `enabled: optional boolean or null`

                            Whether this member is offered to the model. Default is per member, per the toolset's documentation. A member whose enabled resolves false is withheld from the served schema.

                        - `screenshot: optional BetaComputerScreenshotConfig or null`

                          `screenshot`'s config overrides.

                          - `defer_loading: optional boolean or null`

                            Defer loading for this member. Must resolve to the same value on every enabled member of the toolset.

                          - `enabled: optional boolean or null`

                            Whether this member is offered to the model. Default is per member, per the toolset's documentation. A member whose enabled resolves false is withheld from the served schema.

                        - `scroll: optional BetaComputerScrollConfig or null`

                          `scroll`'s config overrides.

                          - `defer_loading: optional boolean or null`

                            Defer loading for this member. Must resolve to the same value on every enabled member of the toolset.

                          - `enabled: optional boolean or null`

                            Whether this member is offered to the model. Default is per member, per the toolset's documentation. A member whose enabled resolves false is withheld from the served schema.

                        - `triple_click: optional BetaComputerTripleClickConfig or null`

                          `triple_click`'s config overrides.

                          - `defer_loading: optional boolean or null`

                            Defer loading for this member. Must resolve to the same value on every enabled member of the toolset.

                          - `enabled: optional boolean or null`

                            Whether this member is offered to the model. Default is per member, per the toolset's documentation. A member whose enabled resolves false is withheld from the served schema.

                        - `wait: optional BetaComputerWaitConfig or null`

                          `wait`'s config overrides.

                          - `defer_loading: optional boolean or null`

                            Defer loading for this member. Must resolve to the same value on every enabled member of the toolset.

                          - `enabled: optional boolean or null`

                            Whether this member is offered to the model. Default is per member, per the toolset's documentation. A member whose enabled resolves false is withheld from the served schema.

                        - `zoom: optional BetaComputerZoomConfig or null`

                          `zoom`'s config overrides.

                          - `defer_loading: optional boolean or null`

                            Defer loading for this member. Must resolve to the same value on every enabled member of the toolset.

                          - `enabled: optional boolean or null`

                            Whether this member is offered to the model. Default is per member, per the toolset's documentation. A member whose enabled resolves false is withheld from the served schema.

                    - `BetaToolTextEditor20250124 object`

                      - `type: "text_editor_20250124"`

                      - `name: "str_replace_editor"`

                        Name of the tool.

                        This is how the tool will be called by the model and in `tool_use` blocks.

                      - `allowed_callers: optional array of "direct" or "code_execution_20250825" or "code_execution_20260120" or "code_execution_20260521"`

                        - `"direct"`

                        - `"code_execution_20250825"`

                        - `"code_execution_20260120"`

                        - `"code_execution_20260521"`

                      - `cache_control: optional BetaCacheControlEphemeral or null`

                        Create a cache control breakpoint at this content block.

                      - `defer_loading: optional boolean`

                        If true, tool will not be included in initial system prompt. Only loaded when returned via tool_reference from tool search.

                      - `input_examples: optional array of map[unknown]`

                      - `strict: optional boolean`

                        When true, guarantees schema validation on tool names and inputs

                    - `BetaToolTextEditor20250429 object`

                      - `type: "text_editor_20250429"`

                      - `name: "str_replace_based_edit_tool"`

                        Name of the tool.

                        This is how the tool will be called by the model and in `tool_use` blocks.

                      - `allowed_callers: optional array of "direct" or "code_execution_20250825" or "code_execution_20260120" or "code_execution_20260521"`

                        - `"direct"`

                        - `"code_execution_20250825"`

                        - `"code_execution_20260120"`

                        - `"code_execution_20260521"`

                      - `cache_control: optional BetaCacheControlEphemeral or null`

                        Create a cache control breakpoint at this content block.

                      - `defer_loading: optional boolean`

                        If true, tool will not be included in initial system prompt. Only loaded when returned via tool_reference from tool search.

                      - `input_examples: optional array of map[unknown]`

                      - `strict: optional boolean`

                        When true, guarantees schema validation on tool names and inputs

                    - `BetaToolTextEditor20250728 object`

                      - `type: "text_editor_20250728"`

                      - `name: "str_replace_based_edit_tool"`

                        Name of the tool.

                        This is how the tool will be called by the model and in `tool_use` blocks.

                      - `allowed_callers: optional array of "direct" or "code_execution_20250825" or "code_execution_20260120" or "code_execution_20260521"`

                        - `"direct"`

                        - `"code_execution_20250825"`

                        - `"code_execution_20260120"`

                        - `"code_execution_20260521"`

                      - `cache_control: optional BetaCacheControlEphemeral or null`

                        Create a cache control breakpoint at this content block.

                      - `defer_loading: optional boolean`

                        If true, tool will not be included in initial system prompt. Only loaded when returned via tool_reference from tool search.

                      - `input_examples: optional array of map[unknown]`

                      - `max_characters: optional number or null`

                        Maximum number of characters to display when viewing a file. If not specified, defaults to displaying the full file.

                        minimum: 1

                      - `strict: optional boolean`

                        When true, guarantees schema validation on tool names and inputs

                    - `BetaWebSearchTool20250305 object`

                      - `type: "web_search_20250305"`

                      - `name: "web_search"`

                        Name of the tool.

                        This is how the tool will be called by the model and in `tool_use` blocks.

                      - `allowed_callers: optional array of "direct" or "code_execution_20250825" or "code_execution_20260120" or "code_execution_20260521"`

                        - `"direct"`

                        - `"code_execution_20250825"`

                        - `"code_execution_20260120"`

                        - `"code_execution_20260521"`

                      - `allowed_domains: optional array of string or null`

                        If provided, only these domains will be included in results. Cannot be used alongside `blocked_domains`.

                      - `blocked_domains: optional array of string or null`

                        If provided, these domains will never appear in results. Cannot be used alongside `allowed_domains`.

                      - `cache_control: optional BetaCacheControlEphemeral or null`

                        Create a cache control breakpoint at this content block.

                      - `defer_loading: optional boolean`

                        If true, tool will not be included in initial system prompt. Only loaded when returned via tool_reference from tool search.

                      - `max_uses: optional number or null`

                        Maximum number of times the tool can be used in the API request.

                        minimum: 1

                      - `strict: optional boolean`

                        When true, guarantees schema validation on tool names and inputs

                      - `user_location: optional BetaUserLocation or null`

                        Parameters for the user's location. Used to provide more relevant search results.

                        - `type: "approximate"`

                        - `city: optional string or null`

                          The city of the user.

                          minLength: 1, maxLength: 255

                        - `country: optional string or null`

                          The two letter [ISO country code](https://en.wikipedia.org/wiki/ISO_3166-1_alpha-2) of the user.

                          minLength: 2, maxLength: 2

                        - `region: optional string or null`

                          The region of the user.

                          minLength: 1, maxLength: 255

                        - `timezone: optional string or null`

                          The [IANA timezone](https://nodatime.org/TimeZones) of the user.

                          minLength: 1, maxLength: 255

                    - `BetaWebFetchTool20250910 object`

                      - `type: "web_fetch_20250910"`

                      - `name: "web_fetch"`

                        Name of the tool.

                        This is how the tool will be called by the model and in `tool_use` blocks.

                      - `allowed_callers: optional array of "direct" or "code_execution_20250825" or "code_execution_20260120" or "code_execution_20260521"`

                        - `"direct"`

                        - `"code_execution_20250825"`

                        - `"code_execution_20260120"`

                        - `"code_execution_20260521"`

                      - `allowed_domains: optional array of string or null`

                        List of domains to allow fetching from

                      - `blocked_domains: optional array of string or null`

                        List of domains to block fetching from

                      - `cache_control: optional BetaCacheControlEphemeral or null`

                        Create a cache control breakpoint at this content block.

                      - `citations: optional BetaCitationsConfigParam or null`

                        Citations configuration for fetched documents. Citations are disabled by default.

                      - `defer_loading: optional boolean`

                        If true, tool will not be included in initial system prompt. Only loaded when returned via tool_reference from tool search.

                      - `max_content_tokens: optional number or null`

                        Maximum number of tokens used by including web page text content in the context. The limit is approximate and does not apply to binary content such as PDFs.

                        minimum: 1

                      - `max_uses: optional number or null`

                        Maximum number of times the tool can be used in the API request.

                        minimum: 1

                      - `strict: optional boolean`

                        When true, guarantees schema validation on tool names and inputs

                      - `url_sources: optional BetaWebFetchURLSources or null`

                        Which sources contribute to the set of URLs the tool may fetch. Omitted means every source.

                        - `client_tool_results: optional BetaWebFetchURLSourceAll or BetaWebFetchURLSourceNone or BetaWebFetchURLSourceOnly or BetaWebFetchURLSourceExcept`

                          Which client tools' results contribute fetchable URLs: "all", "none", or an only or except list of client tool names from tools[].

                          - `BetaWebFetchURLSourceAll object`

                            The `url_sources` variant under which a source contributes in
                            full: every result of the tool filter's source, or all user input.

                            - `type: "all"`

                          - `BetaWebFetchURLSourceNone object`

                            The `url_sources` variant under which a source contributes nothing:
                            no result of the tool filter's source, or no user input.

                            - `type: "none"`

                          - `BetaWebFetchURLSourceOnly object`

                            The tool filter variant under which only the named tools' results
                            contribute.

                            - `type: "only"`

                            - `tools: array of BetaWebFetchURLSourceToolReference`

                              - `type: "tool_reference"`

                              - `name: string`

                          - `BetaWebFetchURLSourceExcept object`

                            The tool filter variant under which every result but the named
                            tools' contributes.

                            - `type: "except"`

                            - `tools: array of BetaWebFetchURLSourceToolReference`

                              - `type: "tool_reference"`

                              - `name: string`

                        - `server_tool_results: optional BetaWebFetchURLSourceAll or BetaWebFetchURLSourceNone or BetaWebFetchURLSourceOnly or BetaWebFetchURLSourceExcept`

                          Which server tools' results contribute fetchable URLs: "all", "none", or an only or except list of server tool names from tools[]; only web_search and web_fetch results ever contribute.

                          - `BetaWebFetchURLSourceAll object`

                            The `url_sources` variant under which a source contributes in
                            full: every result of the tool filter's source, or all user input.

                          - `BetaWebFetchURLSourceNone object`

                            The `url_sources` variant under which a source contributes nothing:
                            no result of the tool filter's source, or no user input.

                          - `BetaWebFetchURLSourceOnly object`

                            The tool filter variant under which only the named tools' results
                            contribute.

                          - `BetaWebFetchURLSourceExcept object`

                            The tool filter variant under which every result but the named
                            tools' contributes.

                        - `user_input: optional BetaWebFetchURLSourceAll or BetaWebFetchURLSourceNone`

                          Whether URLs in user messages are fetchable: "all" or "none".

                          - `BetaWebFetchURLSourceAll object`

                            The `url_sources` variant under which a source contributes in
                            full: every result of the tool filter's source, or all user input.

                          - `BetaWebFetchURLSourceNone object`

                            The `url_sources` variant under which a source contributes nothing:
                            no result of the tool filter's source, or no user input.

                    - `BetaWebSearchTool20260209 object`

                      - `type: "web_search_20260209"`

                      - `name: "web_search"`

                        Name of the tool.

                        This is how the tool will be called by the model and in `tool_use` blocks.

                      - `allowed_callers: optional array of "direct" or "code_execution_20250825" or "code_execution_20260120" or "code_execution_20260521"`

                        - `"direct"`

                        - `"code_execution_20250825"`

                        - `"code_execution_20260120"`

                        - `"code_execution_20260521"`

                      - `allowed_domains: optional array of string or null`

                        If provided, only these domains will be included in results. Cannot be used alongside `blocked_domains`.

                      - `blocked_domains: optional array of string or null`

                        If provided, these domains will never appear in results. Cannot be used alongside `allowed_domains`.

                      - `cache_control: optional BetaCacheControlEphemeral or null`

                        Create a cache control breakpoint at this content block.

                      - `defer_loading: optional boolean`

                        If true, tool will not be included in initial system prompt. Only loaded when returned via tool_reference from tool search.

                      - `max_uses: optional number or null`

                        Maximum number of times the tool can be used in the API request.

                        minimum: 1

                      - `strict: optional boolean`

                        When true, guarantees schema validation on tool names and inputs

                      - `user_location: optional BetaUserLocation or null`

                        Parameters for the user's location. Used to provide more relevant search results.

                    - `BetaWebFetchTool20260209 object`

                      - `type: "web_fetch_20260209"`

                      - `name: "web_fetch"`

                        Name of the tool.

                        This is how the tool will be called by the model and in `tool_use` blocks.

                      - `allowed_callers: optional array of "direct" or "code_execution_20250825" or "code_execution_20260120" or "code_execution_20260521"`

                        - `"direct"`

                        - `"code_execution_20250825"`

                        - `"code_execution_20260120"`

                        - `"code_execution_20260521"`

                      - `allowed_domains: optional array of string or null`

                        List of domains to allow fetching from

                      - `blocked_domains: optional array of string or null`

                        List of domains to block fetching from

                      - `cache_control: optional BetaCacheControlEphemeral or null`

                        Create a cache control breakpoint at this content block.

                      - `citations: optional BetaCitationsConfigParam or null`

                        Citations configuration for fetched documents. Citations are disabled by default.

                      - `defer_loading: optional boolean`

                        If true, tool will not be included in initial system prompt. Only loaded when returned via tool_reference from tool search.

                      - `max_content_tokens: optional number or null`

                        Maximum number of tokens used by including web page text content in the context. The limit is approximate and does not apply to binary content such as PDFs.

                        minimum: 1

                      - `max_uses: optional number or null`

                        Maximum number of times the tool can be used in the API request.

                        minimum: 1

                      - `strict: optional boolean`

                        When true, guarantees schema validation on tool names and inputs

                      - `url_sources: optional BetaWebFetchURLSources or null`

                        Which sources contribute to the set of URLs the tool may fetch. Omitted means every source.

                    - `BetaWebFetchTool20260309 object`

                      Web fetch tool with use_cache parameter for bypassing cached content.

                      - `type: "web_fetch_20260309"`

                      - `name: "web_fetch"`

                        Name of the tool.

                        This is how the tool will be called by the model and in `tool_use` blocks.

                      - `allowed_callers: optional array of "direct" or "code_execution_20250825" or "code_execution_20260120" or "code_execution_20260521"`

                        - `"direct"`

                        - `"code_execution_20250825"`

                        - `"code_execution_20260120"`

                        - `"code_execution_20260521"`

                      - `allowed_domains: optional array of string or null`

                        List of domains to allow fetching from

                      - `blocked_domains: optional array of string or null`

                        List of domains to block fetching from

                      - `cache_control: optional BetaCacheControlEphemeral or null`

                        Create a cache control breakpoint at this content block.

                      - `citations: optional BetaCitationsConfigParam or null`

                        Citations configuration for fetched documents. Citations are disabled by default.

                      - `defer_loading: optional boolean`

                        If true, tool will not be included in initial system prompt. Only loaded when returned via tool_reference from tool search.

                      - `max_content_tokens: optional number or null`

                        Maximum number of tokens used by including web page text content in the context. The limit is approximate and does not apply to binary content such as PDFs.

                        minimum: 1

                      - `max_uses: optional number or null`

                        Maximum number of times the tool can be used in the API request.

                        minimum: 1

                      - `strict: optional boolean`

                        When true, guarantees schema validation on tool names and inputs

                      - `url_sources: optional BetaWebFetchURLSources or null`

                        Which sources contribute to the set of URLs the tool may fetch. Omitted means every source.

                      - `use_cache: optional boolean`

                        Whether to use cached content. Set to false to bypass the cache and fetch fresh content. Only set to false when the user explicitly requests fresh content or when fetching rapidly-changing sources.

                    - `BetaWebSearchTool20260318 object`

                      - `type: "web_search_20260318"`

                      - `name: "web_search"`

                        Name of the tool.

                        This is how the tool will be called by the model and in `tool_use` blocks.

                      - `allowed_callers: optional array of "direct" or "code_execution_20250825" or "code_execution_20260120" or "code_execution_20260521"`

                        - `"direct"`

                        - `"code_execution_20250825"`

                        - `"code_execution_20260120"`

                        - `"code_execution_20260521"`

                      - `allowed_domains: optional array of string or null`

                        If provided, only these domains will be included in results. Cannot be used alongside `blocked_domains`.

                      - `blocked_domains: optional array of string or null`

                        If provided, these domains will never appear in results. Cannot be used alongside `allowed_domains`.

                      - `cache_control: optional BetaCacheControlEphemeral or null`

                        Create a cache control breakpoint at this content block.

                      - `defer_loading: optional boolean`

                        If true, tool will not be included in initial system prompt. Only loaded when returned via tool_reference from tool search.

                      - `max_uses: optional number or null`

                        Maximum number of times the tool can be used in the API request.

                        minimum: 1

                      - `response_inclusion: optional "full" or "excluded"`

                        How this tool's result blocks appear in the API response when the result was consumed by a completed code_execution call in the same turn. 'full' returns the complete content (default). 'excluded' drops the nested server_tool_use and result block pair entirely. Results from direct calls, or from code_execution calls that paused before completing, are always returned in full so they can be sent back on the next turn.

                        - `"full"`

                        - `"excluded"`

                      - `strict: optional boolean`

                        When true, guarantees schema validation on tool names and inputs

                      - `user_location: optional BetaUserLocation or null`

                        Parameters for the user's location. Used to provide more relevant search results.

                    - `BetaWebFetchTool20260318 object`

                      - `type: "web_fetch_20260318"`

                      - `name: "web_fetch"`

                        Name of the tool.

                        This is how the tool will be called by the model and in `tool_use` blocks.

                      - `allowed_callers: optional array of "direct" or "code_execution_20250825" or "code_execution_20260120" or "code_execution_20260521"`

                        - `"direct"`

                        - `"code_execution_20250825"`

                        - `"code_execution_20260120"`

                        - `"code_execution_20260521"`

                      - `allowed_domains: optional array of string or null`

                        List of domains to allow fetching from

                      - `blocked_domains: optional array of string or null`

                        List of domains to block fetching from

                      - `cache_control: optional BetaCacheControlEphemeral or null`

                        Create a cache control breakpoint at this content block.

                      - `citations: optional BetaCitationsConfigParam or null`

                        Citations configuration for fetched documents. Citations are disabled by default.

                      - `defer_loading: optional boolean`

                        If true, tool will not be included in initial system prompt. Only loaded when returned via tool_reference from tool search.

                      - `max_content_tokens: optional number or null`

                        Maximum number of tokens used by including web page text content in the context. The limit is approximate and does not apply to binary content such as PDFs.

                        minimum: 1

                      - `max_uses: optional number or null`

                        Maximum number of times the tool can be used in the API request.

                        minimum: 1

                      - `response_inclusion: optional "full" or "excluded"`

                        How this tool's result blocks appear in the API response when the result was consumed by a completed code_execution call in the same turn. 'full' returns the complete content (default). 'excluded' drops the nested server_tool_use and result block pair entirely. Results from direct calls, or from code_execution calls that paused before completing, are always returned in full so they can be sent back on the next turn.

                        - `"full"`

                        - `"excluded"`

                      - `strict: optional boolean`

                        When true, guarantees schema validation on tool names and inputs

                      - `url_sources: optional BetaWebFetchURLSources or null`

                        Which sources contribute to the set of URLs the tool may fetch. Omitted means every source.

                      - `use_cache: optional boolean`

                        Whether to use cached content. Set to false to bypass the cache and fetch fresh content. Only set to false when the user explicitly requests fresh content or when fetching rapidly-changing sources.

                    - `BetaAdvisorTool20260301 object`

                      - `type: "advisor_20260301"`

                      - `model: Model`

                        The model that will complete your prompt.

                        See [models](https://docs.anthropic.com/en/docs/models-overview) for additional details and options.

                        - `"claude-opus-5-6"`

                          Powerful intelligence for coding, knowledge work, and long-running agents

                        - `"claude-sonnet-5-6"`

                          Efficient model for coding and agents

                        - `"claude-fable-5-2"`

                          Built for the most ambitious work in coding, enterprise workflows, and the sciences

                        - `"claude-mythos-5-2"`

                          Built for the most demanding cybersecurity and life sciences research, available through verification programs

                        - `"claude-haiku-5-5"`

                          Fastest model for high-volume, real-time tasks

                        - `"claude-sonnet-5-5"`

                          Efficient model for coding and agents

                        - `"claude-fable-5-1"`

                          Frontier intelligence for ambitious tasks across coding, scientific discovery, and enterprise workflows

                        - `"claude-opus-5-5"`

                          Powerful intelligence for coding, knowledge work, and long-running agents

                        - `"claude-mythos-5-1"`

                          Our most capable model for cybersecurity and biology research, available through trusted access programs

                        - `"claude-sonnet-5"`

                          Efficient model for coding and agents

                        - `"claude-fable-5"`

                          Next generation of intelligence for the hardest knowledge work and coding problems

                        - `"claude-mythos-5"`

                          Most capable model for cybersecurity and biology research

                        - `"claude-opus-5"`

                          Powerful intelligence for long-running agents and coding

                        - `"claude-opus-4-8"`

                          Powerful intelligence for long-running agents and coding

                        - `"claude-opus-4-7"`

                          Powerful intelligence for long-running agents and coding

                        - `"claude-opus-4-6"`

                          Powerful intelligence for long-running agents and coding

                        - `"claude-sonnet-4-6"`

                          Best combination of speed and intelligence

                        - `"claude-haiku-4-5"`

                        - `"claude-haiku-4-5-20251001"`

                        - `"claude-opus-4-5"`

                          **Deprecated**: Will reach end-of-life on January 22, 2027. Please migrate to claude-opus-5-5. Visit https://docs.anthropic.com/en/docs/resources/model-deprecations for more information.

                          Powerful intelligence for long-running agents and coding

                        - `"claude-opus-4-5-20251101"`

                          **Deprecated**: Will reach end-of-life on January 22, 2027. Please migrate to claude-opus-5-5. Visit https://docs.anthropic.com/en/docs/resources/model-deprecations for more information.

                          Powerful intelligence for long-running agents and coding

                        - `string`

                      - `name: "advisor"`

                        Name of the tool.

                        This is how the tool will be called by the model and in `tool_use` blocks.

                      - `allowed_callers: optional array of "direct" or "code_execution_20250825" or "code_execution_20260120" or "code_execution_20260521"`

                        - `"direct"`

                        - `"code_execution_20250825"`

                        - `"code_execution_20260120"`

                        - `"code_execution_20260521"`

                      - `cache_control: optional BetaCacheControlEphemeral or null`

                        Create a cache control breakpoint at this content block.

                      - `caching: optional BetaCacheControlEphemeral or null`

                        Caching for the advisor's own prompt. When set, each advisor call writes a cache entry at the given TTL so subsequent calls in the same conversation read the stable prefix. When omitted, the advisor prompt is not cached.

                      - `defer_loading: optional boolean`

                        If true, tool will not be included in initial system prompt. Only loaded when returned via tool_reference from tool search.

                      - `max_tokens: optional number or null`

                        Bounds the advisor's total output (thinking + text) per call. When the advisor hits this cap, the returned advisor_result or advisor_redacted_result block carries stop_reason='max_tokens', and a truncation note is appended to the advice text the worker model sees (inside the encrypted blob in redacted mode). When set, the API also passes the advisor its remaining-token budget, so the advisor shapes its output toward the cap. When omitted, the advisor model's default output cap applies and the API doesn't pass a budget.

                        minimum: 1024

                      - `max_uses: optional number or null`

                        Maximum number of times the tool can be used in the API request.

                        minimum: 1

                      - `strict: optional boolean`

                        When true, guarantees schema validation on tool names and inputs

                    - `BetaToolSearchToolBM25_20251119 object`

                      - `type: "tool_search_tool_bm25_20251119" or "tool_search_tool_bm25"`

                        - `"tool_search_tool_bm25_20251119"`

                        - `"tool_search_tool_bm25"`

                      - `name: "tool_search_tool_bm25"`

                        Name of the tool.

                        This is how the tool will be called by the model and in `tool_use` blocks.

                      - `allowed_callers: optional array of "direct" or "code_execution_20250825" or "code_execution_20260120" or "code_execution_20260521"`

                        - `"direct"`

                        - `"code_execution_20250825"`

                        - `"code_execution_20260120"`

                        - `"code_execution_20260521"`

                      - `cache_control: optional BetaCacheControlEphemeral or null`

                        Create a cache control breakpoint at this content block.

                      - `defer_loading: optional boolean`

                        If true, tool will not be included in initial system prompt. Only loaded when returned via tool_reference from tool search.

                      - `strict: optional boolean`

                        When true, guarantees schema validation on tool names and inputs

                    - `BetaToolSearchToolRegex20251119 object`

                      - `type: "tool_search_tool_regex_20251119" or "tool_search_tool_regex"`

                        - `"tool_search_tool_regex_20251119"`

                        - `"tool_search_tool_regex"`

                      - `name: "tool_search_tool_regex"`

                        Name of the tool.

                        This is how the tool will be called by the model and in `tool_use` blocks.

                      - `allowed_callers: optional array of "direct" or "code_execution_20250825" or "code_execution_20260120" or "code_execution_20260521"`

                        - `"direct"`

                        - `"code_execution_20250825"`

                        - `"code_execution_20260120"`

                        - `"code_execution_20260521"`

                      - `cache_control: optional BetaCacheControlEphemeral or null`

                        Create a cache control breakpoint at this content block.

                      - `defer_loading: optional boolean`

                        If true, tool will not be included in initial system prompt. Only loaded when returned via tool_reference from tool search.

                      - `strict: optional boolean`

                        When true, guarantees schema validation on tool names and inputs

                    - `BetaMCPToolset object`

                      Configuration for a group of tools from an MCP server.

                      Allows configuring enabled status and defer_loading for all tools
                      from an MCP server, with optional per-tool overrides.

                      - `type: "mcp_toolset"`

                      - `mcp_server_name: string`

                        Name of the MCP server to configure tools for

                        minLength: 1, maxLength: 255

                      - `cache_control: optional BetaCacheControlEphemeral or null`

                        Create a cache control breakpoint at this content block.

                      - `configs: optional map[BetaMCPToolConfig] or null`

                        Configuration overrides for specific tools, keyed by tool name

                        - `defer_loading: optional boolean`

                        - `enabled: optional boolean`

                      - `default_config: optional BetaMCPToolDefaultConfig`

                        Default configuration applied to all tools from this server

                        - `defer_loading: optional boolean`

                        - `enabled: optional boolean`

                      - `tools: optional array of BetaMCPToolParam or null`

                        The server's tool listing, pinned: when present, the server is not asked for its tools before sampling and exactly these entries, with `default_config` and `configs` applied, are the toolset's tools. Copy it from the `mcp_tool_listing` block of an earlier response.

                        - `input_schema: map[unknown]`

                          The tool's input schema as the MCP server lists it, verbatim.

                        - `name: string`

                          The tool's name as the MCP server lists it (not prefixed with the server name).

                          minLength: 1

                        - `description: optional string or null`

                          The tool's description as the MCP server lists it.

                    - `BetaWaitTool20261101 object`

                      The tool that the model calls when it has nothing to do until a running
                      tool call has a result.

                      Declare it from the first request of a conversation, so that `tools` does not
                      change midway. A request must declare it once `messages` holds a `tool_result`
                      whose `status` is `running`, or a later result for the same call.

                      The API does not wait. After a `wait` call, send your next request when a
                      result is ready, or when any `timeout_seconds` in the `wait` call's input or
                      your `max_wait_seconds` has passed. In that request, answer the `wait` call
                      with a `tool_result` of its own, and send each ready result as a `tool_result`
                      with the `tool_use_id` of the call that it belongs to.

                      - `type: "wait_20261101"`

                      - `name: "wait"`

                        Name of the tool.

                        This is how the tool will be called by the model and in `tool_use` blocks.

                      - `cache_control: optional BetaCacheControlEphemeral or null`

                        Create a cache control breakpoint at this content block.

                      - `max_wait_seconds: optional number`

                        The longest that one wait may last, in seconds. The model is told this limit. The API does not enforce it, so your code must end the wait.

                        minimum: 1, maximum: 86400

              - `cache_control: optional BetaCacheControlEphemeral or null`

                Create a cache control breakpoint at this content block.

            - `BetaRequestToolRemovalBlock object`

              Mid-conversation directive to withdraw a tool.

              `tool` references a tool (or MCP toolset) by name: one declared in the
              request's `tools` or defined earlier in `messages`. It is no longer
              offered to the model from this point in the conversation onward.

              - `type: "tool_removal"`

              - `tool: BetaToolChangeToolReference or BetaToolChangeMCPToolReference or BetaToolChangeMCPToolsetReference`

                - `BetaToolChangeToolReference object`

                  Reference to a single tool, by the name the model uses to call it: a
                  tool declared in `tools` or defined by an earlier `tool_addition`
                  block. Does not accept the composed `{server}_{name}` form the server
                  assigns to MCP-resolved tools; use `mcp_tool_reference` or
                  `mcp_toolset_reference` for those.

                - `BetaToolChangeMCPToolReference object`

                  Reference to a single MCP tool by its server and remote name; the
                  same `server_name`/`name` pair `mcp_tool_use` carries.

                - `BetaToolChangeMCPToolsetReference object`

                  Reference to every tool in the named MCP server's toolset.

              - `cache_control: optional BetaCacheControlEphemeral or null`

                Create a cache control breakpoint at this content block.

        - `BetaRequestToolAdditionBlock object`

          Mid-conversation directive to make a tool available.

          `tool` is a reference to a tool (or MCP toolset) declared in the
          request's `tools`. Under the `inline-tools-2026-09-15` beta it may
          instead be a reference to a tool defined earlier in `messages`, or a
          `tool_definition` object that carries an inline tool definition in
          `definition` (the same object a `tools` entry holds). An `mcp_toolset`
          definition also requires `mcp-client-2026-09-15` or a later MCP beta. The tool is
          offered to the model from this point in the conversation onward.

        - `BetaRequestToolRemovalBlock object`

          Mid-conversation directive to withdraw a tool.

          `tool` references a tool (or MCP toolset) by name: one declared in the
          request's `tools` or defined earlier in `messages`. It is no longer
          offered to the model from this point in the conversation onward.

        - `BetaMCPToolListingBlockParam object`

          The tool listing an MCP server returned while an earlier response was
          produced, as that response carried it. Send the assistant message back
          unchanged, this block included, and the server uses this listing for the
          matching `mcp_toolset` instead of asking the MCP server again.

          - `type: "mcp_tool_listing"`

          - `mcp_server_name: string`

            The name of the MCP server this listing came from, as `mcp_servers` declares it.

            minLength: 1, maxLength: 255

          - `tools: array of BetaMCPToolParam`

            The server's tools, exactly as the response listed them.

            - `input_schema: map[unknown]`

              The tool's input schema as the MCP server lists it, verbatim.

            - `name: string`

              The tool's name as the MCP server lists it (not prefixed with the server name).

              minLength: 1

            - `description: optional string or null`

              The tool's description as the MCP server lists it.

        - `BetaFallbackBlockParam object`

          A `fallback` block echoed back from a prior response.

          Accepted in `messages[].content` and not rendered into the prompt; not
          validated against the request's `fallbacks` chain or top-level `model`.

          When you send the assistant turn back, keep this block in its
          original position. The block marks the boundary between content produced
          before and after a fallback hop, and the server relies on that boundary
          to validate the turn: when thinking runs flank the boundary, omitting
          the block merges them into one span the server cannot validate (the
          request is rejected), and moving it into the middle of a single run is
          likewise rejected; between non-thinking blocks the block's placement has
          no effect on thinking validation.

          Some blocks from before the turn's final `fallback` block must be left
          out when you send the turn back, and no `tool_result` is sent for a
          `tool_use` block you left out.

          See the [refusals and fallback guide](https://platform.claude.com/docs/en/build-with-claude/refusals-and-fallback?sdk=http#continuing-the-conversation) to learn which blocks to keep.

          - `type: "fallback"`

          - `from: BetaFallbackInfoParam`

            Identifies one hop of a fallback transition.

            - `model: Model`

              The model that will complete your prompt.

              See [models](https://docs.anthropic.com/en/docs/models-overview) for additional details and options.

          - `to: BetaFallbackInfoParam`

            Identifies one hop of a fallback transition.

          - `trigger: optional unknown`

            The response block's `trigger`, echoed verbatim. Accepted and ignored by the server; any object or `null` is allowed.

    - `role: "user"`

  - `BetaAssistantMessageParam object`

    - `content: BetaMessageContentParam`

    - `role: "assistant"`

  - `BetaSystemMessageParam object`

    - `role: "system"`

    - `clear_at: optional "next_user_message" or "never" or null`

      How long this system message's text stays in front of the model. `"never"` (the default) renders it on every request that includes it. `"next_user_message"` renders it only for the user turn it follows: once a later `role: "user"` message exists in `messages` the message stays in the array (send it unchanged) but is no longer shown to the model. Only permitted on `role: "system"` messages.

      - `"next_user_message"`

      - `"never"`

    - `content: optional string or array of BetaTextBlockParam or BetaRequestToolAdditionBlock or BetaRequestToolRemovalBlock`

      - `string`

      - `Blocks = array of BetaTextBlockParam or BetaRequestToolAdditionBlock or BetaRequestToolRemovalBlock`

        - `BetaTextBlockParam object`

        - `BetaRequestToolAdditionBlock object`

          Mid-conversation directive to make a tool available.

          `tool` is a reference to a tool (or MCP toolset) declared in the
          request's `tools`. Under the `inline-tools-2026-09-15` beta it may
          instead be a reference to a tool defined earlier in `messages`, or a
          `tool_definition` object that carries an inline tool definition in
          `definition` (the same object a `tools` entry holds). An `mcp_toolset`
          definition also requires `mcp-client-2026-09-15` or a later MCP beta. The tool is
          offered to the model from this point in the conversation onward.

        - `BetaRequestToolRemovalBlock object`

          Mid-conversation directive to withdraw a tool.

          `tool` references a tool (or MCP toolset) by name: one declared in the
          request's `tools` or defined earlier in `messages`. It is no longer
          offered to the model from this point in the conversation onward.

    - `output_config: optional BetaSystemMessageOutputConfig or null`

      Per-message output configuration on a role:"system" input message.

      Fields here apply per-turn; `format` remains top-level only. An
      empty `{}` is accepted on a message that carries content; a message
      with neither content nor output_config fields is rejected.

      - `effort: optional "low" or "medium" or "high" or 2 more or null`

        How much effort the model should put into its response. Higher effort levels may result in more thorough analysis but take longer.

        Valid values are `low`, `medium`, `high`, `xhigh`, or `max`.

        - `"low"`

        - `"medium"`

        - `"high"`

        - `"xhigh"`

        - `"max"`

- `model: Model`

  The model that will complete your prompt.

  See [models](https://docs.anthropic.com/en/docs/models-overview) for additional details and options.

- `billing_policy: optional BetaBillingPolicy or null`

  Declares which organization is billed when this body is sent to `/v1/messages`. Accepted here so that you can count the tokens of the exact body you will send, and otherwise ignored: counting tokens bills nobody, so no user profile is required.

  - `type: "billing_policy"`

  - `bill_to: optional BetaBillTo`

    Who is billed. `self`, the default, bills your organization, as if `billing_policy` were omitted. `user_profile` bills the customer behind the user profile the request names; if that customer has not linked an Anthropic organization to the profile, or has not allowed your organization to bill it, the request is rejected rather than billed to you.

    - `"self"`

    - `"user_profile"`

- `cache_control: optional BetaCacheControlEphemeral or null`

  Top-level cache control automatically applies a cache_control marker to the last cacheable block in the request.

- `compaction: optional BetaCompactionConfig or null`

  Compaction configuration.

  When set on `POST /v1/messages`, the request is a compaction request: the conversation in `messages` is summarized and the response holds only the resulting `compaction` block (`stop_reason` `"compaction"`), which later requests send first in `messages` in place of the messages it summarizes. `POST /v1/messages/count_tokens` accepts this parameter and ignores it: the count it returns is for the conversation in `messages` as sent. Cannot be combined with `context_management`.

  - `type: "summarize"`

  - `instructions: optional string or null`

    Replaces the server's default summarization prompt for this request. An empty or whitespace-only value counts as absent.

    maxLength: 16384

- `context_management: optional BetaContextManagementConfig or null`

  Context management configuration.

  This allows you to control how Claude manages context across multiple requests, such as whether to clear function results or not.

  - `edits: optional array of BetaClearToolUses20250919Edit or BetaClearThinking20251015Edit or BetaCompact20260112Edit`

    List of context management edits to apply

    - `BetaClearToolUses20250919Edit object`

      - `type: "clear_tool_uses_20250919"`

      - `clear_at_least: optional BetaInputTokensClearAtLeast or null`

        Minimum number of tokens that must be cleared when triggered. Context will only be modified if at least this many tokens can be removed.

        - `type: "input_tokens"`

        - `value: number`

          minimum: 0

      - `clear_tool_inputs: optional boolean or array of string or null`

        Whether to clear all tool inputs (bool) or specific tool inputs to clear (list)

        - `boolean`

        - `array of string`

      - `exclude_tools: optional array of string or null`

        Tool names whose uses are preserved from clearing

      - `keep: optional BetaToolUsesKeep`

        Number of tool uses to retain in the conversation

        - `type: "tool_uses"`

        - `value: number`

          minimum: 0

      - `trigger: optional BetaInputTokensTrigger or BetaToolUsesTrigger`

        Condition that triggers the context management strategy

        - `BetaInputTokensTrigger object`

          - `type: "input_tokens"`

          - `value: number`

            minimum: 1

        - `BetaToolUsesTrigger object`

          - `type: "tool_uses"`

          - `value: number`

            minimum: 1

    - `BetaClearThinking20251015Edit object`

      - `type: "clear_thinking_20251015"`

      - `keep: optional BetaThinkingTurns or BetaAllThinkingTurns or "all"`

        Number of most recent assistant turns to keep thinking blocks for. Older turns will have their thinking blocks removed.

        - `BetaThinkingTurns object`

          - `type: "thinking_turns"`

          - `value: number`

            minimum: 1

        - `BetaAllThinkingTurns object`

          - `type: "all"`

        - `"all"`

    - `BetaCompact20260112Edit object`

      Automatically compact older context when reaching the configured trigger threshold.

      - `type: "compact_20260112"`

      - `instructions: optional string or null`

        Additional instructions for summarization.

      - `pause_after_compaction: optional boolean`

        Whether to pause after compaction and return the compaction block to the user.

      - `trigger: optional BetaInputTokensTrigger or null`

        When to trigger compaction. Defaults to 150000 input tokens.

- `mcp_servers: optional array of BetaRequestMCPServerURLDefinition`

  MCP servers to be utilized in this request

  maxItems: 20

  - `type: "url"`

  - `name: string`

  - `url: string`

  - `authorization_token: optional string or null`

  - `tool_configuration: optional BetaRequestMCPServerToolConfiguration or null`

    - `allowed_tools: optional array of string or null`

    - `enabled: optional boolean or null`

- `output_config: optional BetaOutputConfig`

  Configuration options for the model's output, such as the output format.

  - `effort: optional "low" or "medium" or "high" or 2 more or null`

    How much effort the model should put into its response. Higher effort levels may result in more thorough analysis but take longer.

    Valid values are `low`, `medium`, `high`, `xhigh`, or `max`.

    - `"low"`

    - `"medium"`

    - `"high"`

    - `"xhigh"`

    - `"max"`

  - `format: optional BetaJSONOutputFormat or null`

    A schema to specify Claude's output format in responses. See [structured outputs](https://platform.claude.com/docs/en/build-with-claude/structured-outputs?sdk=http)

    - `type: "json_schema"`

    - `schema: map[unknown]`

      The JSON schema of the format

  - `task_budget: optional BetaTokenTaskBudget or null`

    Configuration for token budget tracking across contexts.

    - `type: "tokens"`

      The budget type. Currently only 'tokens' is supported.

    - `total: number`

      Total token budget across all contexts in the session.

      minimum: 1024

    - `remaining: optional number or null`

      Remaining tokens in the budget. Use this to track usage across contexts when implementing compaction client-side. Defaults to total if not provided.

      minimum: 0

- `resumption: optional BetaResumptionParam or null`

  Accepted here so that you can count the request that continues a paused turn. The request must match the paused request in the fields that this endpoint accepts. The block that the token stands for is counted. Counting does not use the token up.

  - `BetaResumptionEnabled object`

    Pause the turn at a limit.

    - `type: "enabled"`

    - `token: optional string or null`

      The token in `stop_details.resumption` of the response that this request continues.

  - `BetaResumptionDisabled object`

    End the response at a limit.

    - `type: "disabled"`

- `speed: optional "standard" or "fast" or null`

  The inference speed mode for this request. `"fast"` enables high output-tokens-per-second inference.

  Some models require the `fast-mode-2026-02-01` beta header when `speed` is `"fast"`. See [fast mode](https://platform.claude.com/docs/en/build-with-claude/fast-mode?sdk=http) for which models.

  - `"standard"`

  - `"fast"`

- `system: optional string or array of BetaTextBlockParam`

  System prompt.

  A system prompt is a way of providing context and instructions to Claude, such as specifying a particular goal or role. See our [guide to system prompts](https://platform.claude.com/docs/en/build-with-claude/prompt-engineering/claude-prompting-best-practices?sdk=http#give-claude-a-role).

  - `string`

  - `array of BetaTextBlockParam`

    - `type: "text"`

    - `text: string`

      minLength: 1

    - `cache_control: optional BetaCacheControlEphemeral or null`

      Create a cache control breakpoint at this content block.

    - `citations: optional array of BetaTextCitationParam or null`

- `thinking: optional BetaThinkingConfigParam`

  Configuration for Claude's thinking.

  With `{"type": "adaptive"}`, Claude decides when and how much to think. With `{"type": "enabled"}` (manual extended thinking), you set a `budget_tokens` of at least 1,024. Thinking tokens count toward your `max_tokens` limit.

  Which `type` values are accepted, and what happens when you omit `thinking`, depend on the model. See [thinking](https://platform.claude.com/docs/en/build-with-claude/thinking?sdk=http#configuring-thinking) for each model's behavior.

  - `BetaThinkingConfigEnabled object`

    - `type: "enabled"`

    - `budget_tokens: number`

      Determines how many tokens Claude can use for its internal reasoning process. Larger budgets can enable more thorough analysis for complex problems, improving response quality.

      Must be ≥1024 and less than `max_tokens`.

      See [extended thinking](https://platform.claude.com/docs/en/build-with-claude/extended-thinking?sdk=http) for details.

      minimum: 1024

    - `block_binding: optional BetaThinkingBlockBinding or null`

      Controls for block binding: what happens when a thinking block this request sends back fails the conversation check. `null`, absent or an empty object means every default.

      - `prefix_mismatch_behavior: optional BetaThinkingPrefixMismatchBehavior or null`

        "error" (default) | "drop_block". What happens when a thinking block in `messages` fails the conversation check (it was created in a different conversation, or the messages before it have changed since). "error" fails the request with a 400 error. "drop_block" removes the failing blocks and the request proceeds; each removal is reported in `input_transformations`.

        - `"error"`

        - `"drop_block"`

    - `display: optional "summarized" or "omitted" or "updates" or "titles" or null`

      Controls how thinking content appears in the response. When set to `summarized`, thinking is returned normally. When set to `omitted`, thinking content is redacted but a signature is returned for multi-turn continuity. The default depends on the model; see [Controlling thinking display](https://platform.claude.com/docs/en/build-with-claude/thinking?sdk=http#controlling-thinking-display).

      - `"summarized"`

      - `"omitted"`

      - `"updates"`

      - `"titles"`

  - `BetaThinkingConfigDisabled object`

    - `type: "disabled"`

  - `BetaThinkingConfigBetweenTools object`

    - `type: "between_tools"`

  - `BetaThinkingConfigAdaptive object`

    - `type: "adaptive"`

    - `block_binding: optional BetaThinkingBlockBinding or null`

      Controls for block binding: what happens when a thinking block this request sends back fails the conversation check. `null`, absent or an empty object means every default.

    - `display: optional "summarized" or "omitted" or "updates" or "titles" or null`

      Controls how thinking content appears in the response. When set to `summarized`, thinking is returned normally. When set to `omitted`, thinking content is redacted but a signature is returned for multi-turn continuity. The default depends on the model; see [Controlling thinking display](https://platform.claude.com/docs/en/build-with-claude/thinking?sdk=http#controlling-thinking-display).

      - `"summarized"`

      - `"omitted"`

      - `"updates"`

      - `"titles"`

- `tool_choice: optional BetaToolChoice`

  How the model should use the provided tools. The model can use a specific tool, any available tool, decide by itself, or not use tools at all.

  - `BetaToolChoiceAuto object`

    The model will automatically decide whether to use tools.

    - `type: "auto"`

    - `disable_parallel_tool_use: optional boolean`

      Whether to disable parallel tool use.

      Defaults to `false`. If set to `true`, the model will output at most one tool use.

  - `BetaToolChoiceAny object`

    The model will use any available tools.

    - `type: "any"`

    - `disable_parallel_tool_use: optional boolean`

      Whether to disable parallel tool use.

      Defaults to `false`. If set to `true`, the model will output exactly one tool use.

  - `BetaToolChoiceTool object`

    The model will use the specified tool with `tool_choice.name`.

    - `type: "tool"`

    - `name: string`

      The name of the tool to use.

    - `disable_parallel_tool_use: optional boolean`

      Whether to disable parallel tool use.

      Defaults to `false`. If set to `true`, the model will output exactly one tool use.

  - `BetaToolChoiceNone object`

    The model will not be allowed to use tools.

    - `type: "none"`

- `tools: optional array of BetaTool or BetaToolBash20241022 or BetaToolBash20250124 or 26 more`

  Definitions of tools that the model may use.

  If you include `tools` in your API request, the model may return `tool_use` content blocks that represent the model's use of those tools. You can then run those tools using the tool input generated by the model and then optionally return results back to the model using `tool_result` content blocks.

  There are two types of tools: **client tools** and **server tools**. The behavior described below applies to client tools. For [server tools](https://platform.claude.com/docs/en/agents-and-tools/tool-use/server-tools?sdk=http), see their individual documentation as each has its own behavior (e.g., the [web search tool](https://platform.claude.com/docs/en/agents-and-tools/tool-use/web-search-tool?sdk=http)).

  Each tool definition includes:

  * `name`: Name of the tool.
  * `description`: Optional, but strongly-recommended description of the tool.
  * `input_schema`: [JSON schema](https://json-schema.org/draft/2020-12) for the tool `input` shape that the model will produce in `tool_use` output content blocks.

  For example, if you defined `tools` as:

  ```json
  [
    {
      "name": "get_stock_price",
      "description": "Get the current stock price for a given ticker symbol.",
      "input_schema": {
        "type": "object",
        "properties": {
          "ticker": {
            "type": "string",
            "description": "The stock ticker symbol, e.g. AAPL for Apple Inc."
          }
        },
        "required": ["ticker"]
      }
    }
  ]
  ```

  And then asked the model "What's the S&P 500 at today?", the model might produce `tool_use` content blocks in the response like this:

  ```json
  [
    {
      "type": "tool_use",
      "id": "toolu_01D7FLrfh4GYq7yT1ULFeyMV",
      "name": "get_stock_price",
      "input": { "ticker": "^GSPC" }
    }
  ]
  ```

  You might then run your `get_stock_price` tool with `{"ticker": "^GSPC"}` as an input, and return the following back to the model in a subsequent `user` message:

  ```json
  [
    {
      "type": "tool_result",
      "tool_use_id": "toolu_01D7FLrfh4GYq7yT1ULFeyMV",
      "content": "259.75 USD"
    }
  ]
  ```

  Tools can be used for workflows that include running client-side tools and functions, or more generally whenever you want the model to produce a particular JSON structure of output.

  See our [guide](https://platform.claude.com/docs/en/agents-and-tools/tool-use/overview?sdk=http) for more details.

  - `BetaTool object`

  - `BetaToolBash20241022 object`

  - `BetaToolBash20250124 object`

  - `BetaCodeExecutionTool20250522 object`

  - `BetaCodeExecutionTool20250825 object`

  - `BetaCodeExecutionTool20260120 object`

    A `tools` entry for the code execution tool, version `code_execution_20260120`. It adds REPL state persistence to version `code_execution_20250825`.

    REPL state persistence applies with programmatic tool calling. With it, the Python interpreter state, such as variable bindings, persists across requests that reuse the container.

    See the [code execution tool guide](https://platform.claude.com/docs/en/agents-and-tools/tool-use/code-execution-tool?sdk=http#tool-versions) to learn what each tool version adds.

  - `BetaCodeExecutionTool20260521 object`

    Code execution tool with REPL state persistence.

  - `BetaBrowserToolset20260801 object`

    The browser toolset: a single `tools[]` entry (carrying no
    `name`) that declares the browser tool family. The model is served
    the family's tool with any members disabled via `configs` removed
    from its schema.

  - `BetaToolComputerUse20241022 object`

  - `BetaMemoryTool20250818 object`

  - `BetaToolComputerUse20250124 object`

  - `BetaToolTextEditor20241022 object`

  - `BetaToolComputerUse20251124 object`

  - `BetaComputerToolset20260801 object`

    The computer toolset: a single `tools[]` entry (carrying no
    `name`) that declares the computer tool family. The model is
    served the family's tool with any members disabled via `configs`
    removed from its schema. Every member is enabled by default, zoom
    included. The single-tool options `display_number` and
    `enable_zoom` are not fields of a toolset entry — it carries only
    `type`, `configs`, and `cache_control`; zoom is controlled
    via `configs.zoom.enabled`.

  - `BetaToolTextEditor20250124 object`

  - `BetaToolTextEditor20250429 object`

  - `BetaToolTextEditor20250728 object`

  - `BetaWebSearchTool20250305 object`

  - `BetaWebFetchTool20250910 object`

  - `BetaWebSearchTool20260209 object`

  - `BetaWebFetchTool20260209 object`

  - `BetaWebFetchTool20260309 object`

    Web fetch tool with use_cache parameter for bypassing cached content.

  - `BetaWebSearchTool20260318 object`

  - `BetaWebFetchTool20260318 object`

  - `BetaAdvisorTool20260301 object`

  - `BetaToolSearchToolBM25_20251119 object`

  - `BetaToolSearchToolRegex20251119 object`

  - `BetaMCPToolset object`

    Configuration for a group of tools from an MCP server.

    Allows configuring enabled status and defer_loading for all tools
    from an MCP server, with optional per-tool overrides.

  - `BetaWaitTool20261101 object`

    The tool that the model calls when it has nothing to do until a running
    tool call has a result.

    Declare it from the first request of a conversation, so that `tools` does not
    change midway. A request must declare it once `messages` holds a `tool_result`
    whose `status` is `running`, or a later result for the same call.

    The API does not wait. After a `wait` call, send your next request when a
    result is ready, or when any `timeout_seconds` in the `wait` call's input or
    your `max_wait_seconds` has passed. In that request, answer the `wait` call
    with a `tool_result` of its own, and send each ready result as a `tool_result`
    with the `tool_use_id` of the call that it belongs to.

- `output_format: optional BetaJSONOutputFormat or null`

  **Deprecated**: Use `output_config.format` instead. This parameter will be removed in a future release.

  A schema to specify Claude's output format in responses. `output_config.format` replaces this parameter. See [structured outputs](https://platform.claude.com/docs/en/build-with-claude/structured-outputs?sdk=http)

#### Returns

- `BetaMessageTokensCount object`

  - `context_management: BetaCountTokensContextManagementResponse or null`

    Information about context management applied to the message.

    - `original_input_tokens: number`

      The original token count before context management was applied

  - `input_tokens: number`

    The total number of tokens across the provided list of messages, system prompt, and tools.

#### Errors

Any method can also return the general [HTTP errors](https://platform.claude.com/docs/en/api/errors?sdk=http).

Each code below is the value of `error.details.error_code` in the response body.

- `available_tools_limit_exceeded` (HTTP status 400)

  The tools available after a message exceed a limit on their number or their size.

- `claude_code_key_creator_not_member` (HTTP status 400)

  The API key belongs to the Claude Code workspace, and the user who created it is no longer a member of the organization or of that workspace.

- `compaction_block_ambiguous` (HTTP status 400)

  `messages` holds more than one `compaction` block with content. Send only the block the conversation returned last.

- `compaction_block_misplaced` (HTTP status 400)

  The `compaction` block is not the first block of the conversation, or is in a `system` message.

- `compaction_content_mismatch` (HTTP status 400)

  The `compaction` block's `content` differs from the text its `signature` recorded.

- `compaction_nothing_to_summarize` (HTTP status 400)

  `messages` holds no `user` or `assistant` content to summarize or adopt.

- `compaction_signature_invalid` (HTTP status 400)

  The `compaction` block's `signature` does not verify.

- `compaction_tool_changes_mismatch` (HTTP status 400)

  The `compaction` block's `tool_changes` differs from what was returned with the block.

- `document_text_limit_exceeded` (HTTP status 400)

  The request's PDFs hold too much text, or its cited documents and web search results could be split into too many sentences. Send less text.

- `mcp_server_name_invalid` (HTTP status 400)

  The model does not accept the name of an MCP server that the request names, in `mcp_servers` or in an `mcp_tool_use` block. Rename the server everywhere the request names it, then retry.

- `media_processing_failed` (HTTP status 400)

  The content of one or more images or documents in the request is corrupt, is not the kind of file that the block takes, or cannot be rendered. Replace or remove each block in `paths`, then retry. Token counting stops at the first PDF that fails, and then lists only that block.

- `organization_on_hold` (HTTP status 400)

  Anthropic has disabled the organization for trust and safety reasons. An organization disabled for any other reason, such as billing, does not get this code. `appeal_url`, when present, is where the organization can appeal.

- `organization_url_fetch_disabled` (HTTP status 400)

  Anthropic has turned off URL image and document sources, the `web_fetch` tool and `mcp_servers` for the organization, so the request cannot use them.

- `request_body_encoding_invalid` (HTTP status 400)

  The request body is not valid for its `Content-Encoding`.

- `request_body_encoding_unsupported` (HTTP status 400)

  The request's `Content-Encoding` is not supported.

- `request_json_values_limit_exceeded` (HTTP status 400)

  The request body holds more JSON values than the limit. Each string, number, boolean, null, array and object counts, at any depth; object keys do not. Send a request with fewer values.

- `resumption_request_changed` (HTTP status 400)

  The request differs from the paused request in a field that it must keep, or the blocks you appended are not the complete blocks returned before the pause. The message names the first field that differs. Send the same value, or the complete blocks.

- `resumption_token_invalid` (HTTP status 400)

  `resumption.token` is malformed or was not issued by Anthropic. Send the token from the paused response, unchanged.

- `resumption_token_required` (HTTP status 400)

  With `resumption` enabled, only a token can continue this response. Send the token from the paused response. If it has no token, start a new turn or disable `resumption`.

- `resumption_token_unusable` (HTTP status 400)

  The request could not continue from `resumption.token`. To start a new turn, remove the token and the blocks you appended, or on a Thread, create a new Thread.

- `tool_name_conflict` (HTTP status 400)

  A tool made available in `messages` takes a name that an available tool of another kind, or of another MCP server, already holds.

- `tool_reference_unresolved` (HTTP status 400)

  A tool change or MCP tool listing references a tool or MCP server that is not defined at that position in the conversation.

- `organization_mcp_servers_disabled` (HTTP status 403)

  An admin of the organization has turned off MCP servers in the Console, so the request cannot use `mcp_servers`.

- `organization_media_urls_disabled` (HTTP status 403)

  An admin of the organization has turned off URL sources in the Console, so the request cannot give an image or document by URL.

- `request_body_too_large_after_decoding` (HTTP status 413)

  The compressed request body exceeds the request size limit once decoded.

- `enforced_spend_limit_reached` (HTTP status 429)

  The organization has crossed the monthly API usage threshold of its API tier.

- `compaction_unavailable` (HTTP status 529)

  The compaction could not be completed for a transient server reason. Retry the request.

- `resumption_token_check_unavailable` (HTTP status 529)

  The server cannot check `resumption.token`, for a temporary reason. The token stays usable. Send the same request again.

#### Example

```bash
curl https://api.anthropic.com/v1/messages/count_tokens \
    -H 'Content-Type: application/json' \
    -H 'anthropic-version: 2026-10-21' \
    -H "Authorization: Bearer $ANTHROPIC_API_KEY" \
    -d '{
          "messages": [
            {
              "content": "Hello, world",
              "role": "user"
            }
          ],
          "model": "claude-opus-5-5",
          "system": [
            {
              "text": "Today'\''s date is 2024-06-01.",
              "type": "text"
            }
          ],
          "thinking": {
            "type": "adaptive"
          },
          "tools": [
            {
              "input_schema": {
                "type": "object",
                "properties": {
                  "location": {
                    "description": "The city and state, e.g. San Francisco, CA",
                    "type": "string"
                  },
                  "unit": {
                    "description": "Unit for the output - one of (celsius, fahrenheit)",
                    "type": "string"
                  }
                },
                "required": [
                  "location"
                ]
              },
              "name": "name"
            }
          ]
        }'
```

##### Response (200)

```json
{
  "context_management": {
    "original_input_tokens": 0
  },
  "input_tokens": 2095
}
```

#### Example (Amazon Bedrock)

```bash
curl https://bedrock-mantle.$AWS_REGION.api.aws/anthropic/v1/messages/count_tokens \
    -H 'Content-Type: application/json' \
    -H 'anthropic-version: 2026-10-21' \
    --aws-sigv4 "aws:amz:$AWS_REGION:bedrock-mantle" \
    --user "$AWS_ACCESS_KEY_ID:$AWS_SECRET_ACCESS_KEY" \
    -H "x-amz-security-token: $AWS_SESSION_TOKEN" \
    -d '{
          "messages": [
            {
              "content": "Hello, world",
              "role": "user"
            }
          ],
          "model": "anthropic.claude-opus-5-5",
          "system": [
            {
              "text": "Today'\''s date is 2024-06-01.",
              "type": "text"
            }
          ],
          "thinking": {
            "type": "adaptive"
          },
          "tools": [
            {
              "input_schema": {
                "type": "object",
                "properties": {
                  "location": {
                    "description": "The city and state, e.g. San Francisco, CA",
                    "type": "string"
                  },
                  "unit": {
                    "description": "Unit for the output - one of (celsius, fahrenheit)",
                    "type": "string"
                  }
                },
                "required": [
                  "location"
                ]
              },
              "name": "name"
            }
          ]
        }'
```

#### Example (Claude Platform on AWS)

```bash
curl https://aws-external-anthropic.$AWS_REGION.api.aws/v1/messages/count_tokens \
    -H 'Content-Type: application/json' \
    -H 'anthropic-version: 2026-10-21' \
    --aws-sigv4 "aws:amz:$AWS_REGION:aws-external-anthropic" \
    --user "$AWS_ACCESS_KEY_ID:$AWS_SECRET_ACCESS_KEY" \
    -H "x-amz-security-token: $AWS_SESSION_TOKEN" \
    -H "anthropic-workspace-id: $ANTHROPIC_AWS_WORKSPACE_ID" \
    -d '{
          "messages": [
            {
              "content": "Hello, world",
              "role": "user"
            }
          ],
          "model": "claude-opus-5-5",
          "system": [
            {
              "text": "Today'\''s date is 2024-06-01.",
              "type": "text"
            }
          ],
          "thinking": {
            "type": "adaptive"
          },
          "tools": [
            {
              "input_schema": {
                "type": "object",
                "properties": {
                  "location": {
                    "description": "The city and state, e.g. San Francisco, CA",
                    "type": "string"
                  },
                  "unit": {
                    "description": "Unit for the output - one of (celsius, fahrenheit)",
                    "type": "string"
                  }
                },
                "required": [
                  "location"
                ]
              },
              "name": "name"
            }
          ]
        }'
```

#### Example (Google Cloud, Anthropic managed)

```bash
curl https://claude.googleapis.com/v1/projects/$ANTHROPIC_GOOGLE_CLOUD_PROJECT/locations/global/workspaces/$ANTHROPIC_GOOGLE_CLOUD_WORKSPACE_ID/invoke/v1/messages/count_tokens \
    -H 'Content-Type: application/json' \
    -H 'anthropic-version: 2026-10-21' \
    -H "Authorization: Bearer $(gcloud auth application-default print-access-token)" \
    -d '{
          "messages": [
            {
              "content": "Hello, world",
              "role": "user"
            }
          ],
          "model": "claude-opus-5-5",
          "system": [
            {
              "text": "Today'\''s date is 2024-06-01.",
              "type": "text"
            }
          ],
          "thinking": {
            "type": "adaptive"
          },
          "tools": [
            {
              "input_schema": {
                "type": "object",
                "properties": {
                  "location": {
                    "description": "The city and state, e.g. San Francisco, CA",
                    "type": "string"
                  },
                  "unit": {
                    "description": "Unit for the output - one of (celsius, fahrenheit)",
                    "type": "string"
                  }
                },
                "required": [
                  "location"
                ]
              },
              "name": "name"
            }
          ]
        }'
```

#### Example (Microsoft Foundry)

```bash
curl https://$ANTHROPIC_FOUNDRY_RESOURCE.services.ai.azure.com/anthropic/v1/messages/count_tokens \
    -H 'Content-Type: application/json' \
    -H 'anthropic-version: 2026-10-21' \
    -H "api-key: $ANTHROPIC_FOUNDRY_API_KEY" \
    -d '{
          "messages": [
            {
              "content": "Hello, world",
              "role": "user"
            }
          ],
          "model": "claude-opus-5-5",
          "system": [
            {
              "text": "Today'\''s date is 2024-06-01.",
              "type": "text"
            }
          ],
          "thinking": {
            "type": "adaptive"
          },
          "tools": [
            {
              "input_schema": {
                "type": "object",
                "properties": {
                  "location": {
                    "description": "The city and state, e.g. San Francisco, CA",
                    "type": "string"
                  },
                  "unit": {
                    "description": "Unit for the output - one of (celsius, fahrenheit)",
                    "type": "string"
                  }
                },
                "required": [
                  "location"
                ]
              },
              "name": "name"
            }
          ]
        }'
```

#### Example (Google Cloud, Google managed)

```bash
curl https://aiplatform.googleapis.com/v1/projects/$ANTHROPIC_VERTEX_PROJECT_ID/locations/global/publishers/anthropic/models/count-tokens:rawPredict \
    -H 'Content-Type: application/json' \
    -H "Authorization: Bearer $(gcloud auth application-default print-access-token)" \
    -d '{
          "anthropic_version": "2026-10-21",
          "model": "claude-opus-5-5",
          "messages": [
            {
              "content": "Hello, world",
              "role": "user"
            }
          ],
          "system": [
            {
              "text": "Today'\''s date is 2024-06-01.",
              "type": "text"
            }
          ],
          "thinking": {
            "type": "adaptive"
          },
          "tools": [
            {
              "input_schema": {
                "type": "object",
                "properties": {
                  "location": {
                    "description": "The city and state, e.g. San Francisco, CA",
                    "type": "string"
                  },
                  "unit": {
                    "description": "Unit for the output - one of (celsius, fahrenheit)",
                    "type": "string"
                  }
                },
                "required": [
                  "location"
                ]
              },
              "name": "name"
            }
          ]
        }'
```

## Beta › Messages › Batches

### Create a Message Batch

**POST** `/v1/messages/batches`

Send a batch of Message creation requests.

The Message Batches API can be used to process multiple Messages API requests at once. Once a Message Batch is created, it begins processing immediately. Batches can take up to 24 hours to complete.

Learn more about the Message Batches API in our [user guide](https://platform.claude.com/docs/en/build-with-claude/batch-processing?sdk=http)

#### Headers

- `"anthropic-version": optional string`

  The version of the Claude API you want to use.

  Read more about versioning and our version history [here](https://platform.claude.com/docs/en/api/versioning?sdk=http).

- `"anthropic-beta": optional array of AnthropicBeta`

  Optional header to specify the beta version(s) you want to use.

  - `string`

  - `"computer-use-2024-10-22"`

  - `"computer-use-2025-01-24"`

  - `"output-128k-2025-02-19"`

  - `"mcp-client-2025-04-04"`

  - `"mcp-client-2025-11-20"`

  - `"dev-full-thinking-2025-05-14"`

  - `"interleaved-thinking-2025-05-14"`

  - `"code-execution-2025-05-22"`

  - `"context-1m-2025-08-07"`

  - `"context-management-2025-06-27"`

  - `"model-context-window-exceeded-2025-08-26"`

  - `"fast-mode-2026-02-01"`

  - `"output-300k-2026-03-24"`

  - `"user-profiles-2026-03-24"`

  - `"user-profiles-2026-08-18"`

  - `"user-profiles-2026-09-04"`

  - `"advisor-tool-2026-03-01"`

  - `"managed-agents-2026-04-01"`

  - `"dreaming-2026-04-21"`

  - `"thinking-token-count-2026-05-13"`

  - `"server-side-fallback-2026-06-01"`

  - `"server-side-fallback-2026-07-01"`

  - `"fallback-credit-2026-06-01"`

  - `"fallback-credit-2026-07-01"`

  - `"agent-memory-2026-07-22"`

  - `"mid-conversation-tool-changes-2026-07-01"`

  - `"compact-2026-01-12"`

  - `"computer-use-2025-11-24"`

  - `"mcp-tunnels-2026-06-22"`

  - `"structured-outputs-2025-11-13"`

  - `"task-budgets-2026-03-13"`

  - `"thinking-display-updates-2026-08-18"`

  - `"mid-conversation-output-config-2026-07-01"`

  - `"thinking-binding-controls-2026-08-01"`

  - `"mid-conversation-system-clear-at-2026-08-21"`

  - `"compact-2026-09-04"`

  - `"inline-tools-2026-09-15"`

  - `"mcp-client-2026-09-15"`

  - `"ce-plugins-2026-09-01"`

  - `"spend-limit-reads-2026-09-26"`

  - `"telemetry-destinations-2026-08-11"`

  - `"webhooks-2026-10-07"`

  - `"admin-user-sign-out-2026-10-08"`

  - `"message-threads-2026-08-12"`

  - `"analytics-usage-cost-2026-08-24"`

  - `"experimental-claude-tag-2026-10-21"`

  - `"admin-ip-allowlist-2026-10-22"`

  - `"ce-claude-code-managed-settings-2026-10-06"`

  - `"ce-connectors-2026-09-16"`

  - `"ce-project-tags-2026-10-09"`

  - `"efs-2026-10-01"`

  - `"google-managed-data-controls-2026-09-01"`

  - `"mcp-client-2026-11-21"`

  - `"platform-efs-attestation-2026-11-05"`

  - `"resumption-2026-10-08"`

  - `"thinking-display-titles-2026-12-01"`

  - `"user-profiles-billing-2026-10-01"`

- `"anthropic-user-profile-id": optional string`

  The user profile ID to attribute the requests in this batch to. Use when acting on behalf of a party other than your organization. Applies to every request in the batch; an individual request whose `user_profile_id` body field conflicts with this header is errored.

- `"anthropic-workspace-id": optional string`

  Optional header to select the Workspace for this request. The value is a Workspace ID (for example, `wrkspc_011CZkZaBF1tNoB5wlCeusgy`).

  Only needed for credentials that can act on more than one Workspace. A credential that belongs to a specific Workspace may omit it; if sent, it must match that Workspace.

#### Body parameters

- `requests: array of object`

  List of requests for prompt completion. Each is an individual request to create a Message.

  minItems: 1, maxItems: 100000

  - `custom_id: string`

    Developer-provided ID created for each request in a Message Batch. Useful for matching results to requests, as results may be given out of request order.

    Must be unique for each request within the Message Batch.

    minLength: 1, maxLength: 64, pattern: ^[a-zA-Z0-9_-]{1,64}$

  - `params: object`

    Messages API creation parameters for the individual request.

    See the [Messages API reference](https://platform.claude.com/docs/en/api/messages?sdk=http) for full documentation on available parameters.

    - `max_tokens: number`

      The maximum number of tokens to generate before stopping.

      Note that our models may stop _before_ reaching this maximum. The limit applies to each call to the requested model. A request that uses server tools can call the model more than once, so `usage.output_tokens` can exceed `max_tokens`.

      Set to `0` to populate the [prompt cache](https://platform.claude.com/docs/en/build-with-claude/prompt-caching?sdk=http#pre-warming-the-cache) without generating a response.

      Different models have different maximum values for this parameter.  See [models](https://platform.claude.com/docs/en/about-claude/models/overview?sdk=http) for details.

      minimum: 0

    - `messages: array of BetaMessageParam`

      Input messages.

      Our models are trained to operate on alternating `user` and `assistant` conversational turns. When creating a new `Message`, you specify the prior conversational turns with the `messages` parameter, and the model then generates the next `Message` in the conversation. Consecutive `user` or `assistant` turns in your request will be combined into a single turn.

      Each input message must be an object with a `role` and `content`. You can specify a single `user`-role message, or you can include multiple `user` and `assistant` messages.

      If the final message uses the `assistant` role, the response content will continue immediately from the content in that message. This can be used to constrain part of the model's response. This is called prefill. On models that don't support prefill, creating a message that ends with a partial `assistant` response returns a 400 error. See [Prefill not supported](https://platform.claude.com/docs/en/api/errors?sdk=http#prefill-not-supported).

      Example with a single `user` message:

      ```json
      [{"role": "user", "content": "Hello, Claude"}]
      ```

      Example with multiple conversational turns:

      ```json
      [
        {"role": "user", "content": "Hello there."},
        {"role": "assistant", "content": "Hi, I'm Claude. How can I help you?"},
        {"role": "user", "content": "Can you explain LLMs in plain English?"},
      ]
      ```

      Example with a partially-filled response from Claude, for models that support prefill:

      ```json
      [
        {"role": "user", "content": "What's the Greek name for Sun? (A) Sol (B) Helios (C) Sun"},
        {"role": "assistant", "content": "The best answer is ("},
      ]
      ```

      Each input message `content` may be either a single `string` or an array of content blocks, where each block has a specific `type`. Using a `string` for `content` is shorthand for an array of one content block of type `"text"`. The following input messages are equivalent:

      ```json
      {"role": "user", "content": "Hello, Claude"}
      ```

      ```json
      {"role": "user", "content": [{"type": "text", "text": "Hello, Claude"}]}
      ```

      See [input examples](https://platform.claude.com/docs/en/build-with-claude/working-with-messages?sdk=http).

      Note that if you want to include a [system prompt](https://platform.claude.com/docs/en/build-with-claude/prompt-engineering/claude-prompting-best-practices?sdk=http#give-claude-a-role), you can use the top-level `system` parameter.

      There is a limit of 100,000 messages in a single request.

      - `BetaUserMessageParam object`

        - `content: BetaMessageContentParam`

          - `string`

          - `array of BetaContentBlockParam`

            - `BetaTextBlockParam object`

              - `type: "text"`

              - `text: string`

                minLength: 1

              - `cache_control: optional BetaCacheControlEphemeral or null`

                Create a cache control breakpoint at this content block.

                - `type: "ephemeral"`

                - `ttl: optional "5m" or "1h"`

                  The time-to-live for the cache control breakpoint.

                  This may be one the following values:

                  - `5m`: 5 minutes
                  - `1h`: 1 hour

                  Defaults to `5m`. See [prompt caching pricing](https://platform.claude.com/docs/en/build-with-claude/prompt-caching?sdk=http) for details.

                  - `"5m"`

                  - `"1h"`

              - `citations: optional array of BetaTextCitationParam or null`

                - `BetaCitationCharLocationParam object`

                  - `type: "char_location"`

                  - `cited_text: string`

                  - `document_index: number`

                    minimum: 0

                  - `document_title: string or null`

                    minLength: 1, maxLength: 500

                  - `end_char_index: number`

                  - `start_char_index: number`

                    minimum: 0

                - `BetaCitationPageLocationParam object`

                  - `type: "page_location"`

                  - `cited_text: string`

                  - `document_index: number`

                    minimum: 0

                  - `document_title: string or null`

                    minLength: 1, maxLength: 500

                  - `end_page_number: number`

                  - `start_page_number: number`

                    minimum: 1

                - `BetaCitationContentBlockLocationParam object`

                  - `type: "content_block_location"`

                  - `cited_text: string`

                    The full text of the cited block range, concatenated.

                    Always equals the contents of `content[start_block_index:end_block_index]` joined together. The text block is the minimal citable unit; this field is never a substring of a single block. Not counted toward output tokens, and not counted toward input tokens when sent back in subsequent turns.

                  - `document_index: number`

                    minimum: 0

                  - `document_title: string or null`

                    minLength: 1, maxLength: 500

                  - `end_block_index: number`

                    Exclusive 0-based end index of the cited block range in the source's `content` array.

                    Always greater than `start_block_index`; a single-block citation has `end_block_index = start_block_index + 1`.

                  - `start_block_index: number`

                    0-based index of the first cited block in the source's `content` array.

                    minimum: 0

                - `BetaCitationWebSearchResultLocationParam object`

                  - `type: "web_search_result_location"`

                  - `cited_text: string`

                  - `encrypted_index: string`

                  - `title: string or null`

                    minLength: 1, maxLength: 512

                  - `url: string`

                    minLength: 1

                - `BetaCitationSearchResultLocationParam object`

                  - `type: "search_result_location"`

                  - `cited_text: string`

                    The full text of the cited block range, concatenated.

                    Always equals the contents of `content[start_block_index:end_block_index]` joined together. The text block is the minimal citable unit; this field is never a substring of a single block. Not counted toward output tokens, and not counted toward input tokens when sent back in subsequent turns.

                  - `end_block_index: number`

                    Exclusive 0-based end index of the cited block range in the source's `content` array.

                    Always greater than `start_block_index`; a single-block citation has `end_block_index = start_block_index + 1`.

                  - `search_result_index: number`

                    0-based index of the cited search result among all `search_result` content blocks in the request, in the order they appear across messages and tool results.

                    Counted separately from `document_index`; server-side web search results are not included in this count.

                    minimum: 0

                  - `source: string`

                  - `start_block_index: number`

                    0-based index of the first cited block in the source's `content` array.

                    minimum: 0

                  - `title: string or null`

            - `BetaImageBlockParam object`

              - `type: "image"`

              - `source: BetaBase64ImageSource or BetaURLImageSource or BetaFileImageSource`

                - `BetaBase64ImageSource object`

                  - `type: "base64"`

                  - `data: string`

                    format: byte

                  - `media_type: "image/jpeg" or "image/png" or "image/gif" or "image/webp"`

                    - `"image/jpeg"`

                    - `"image/png"`

                    - `"image/gif"`

                    - `"image/webp"`

                - `BetaURLImageSource object`

                  - `type: "url"`

                  - `url: string`

                - `BetaFileImageSource object`

                  - `type: "file"`

                  - `file_id: string`

              - `cache_control: optional BetaCacheControlEphemeral or null`

                Create a cache control breakpoint at this content block.

              - `transformations: optional BetaImageTransformationsParam or null`

                Configures the transformations the server applies to this image before the model observes it. Each key names a condition the server transforms images for; its value selects the transformation applied. Omitted keys keep their default behavior, and an empty object is equivalent to omitting the field.

                - `oversized_image: optional "downsize" or "error"`

                  What the server does when this image exceeds the model's maximum image size. `"downsize"` (the default) scales the image down to fit, which changes the dimensions the model observes without telling you. `"error"` instead rejects the request with a 400 error naming the image's dimensions and the largest dimensions that fit, so you can scale the image deliberately — your image is never silently scaled down.

                  - `"downsize"`

                  - `"error"`

            - `BetaRequestDocumentBlock object`

              - `type: "document"`

              - `source: BetaBase64PDFSource or BetaPlainTextSource or BetaContentBlockSource or 2 more`

                - `BetaBase64PDFSource object`

                  - `type: "base64"`

                  - `data: string`

                    format: byte

                  - `media_type: "application/pdf"`

                - `BetaPlainTextSource object`

                  - `type: "text"`

                  - `data: string`

                  - `media_type: "text/plain"`

                - `BetaContentBlockSource object`

                  - `type: "content"`

                  - `content: string or array of BetaContentBlockSourceContent`

                    - `string`

                    - `BetaContentBlockSourceContent = array of BetaContentBlockSourceContent`

                      - `BetaTextBlockParam object`

                      - `BetaImageBlockParam object`

                - `BetaURLPDFSource object`

                  - `type: "url"`

                  - `url: string`

                - `BetaFileDocumentSource object`

                  - `type: "file"`

                  - `file_id: string`

              - `cache_control: optional BetaCacheControlEphemeral or null`

                Create a cache control breakpoint at this content block.

              - `citations: optional BetaCitationsConfigParam or null`

                - `enabled: optional boolean`

              - `context: optional string or null`

                minLength: 1

              - `title: optional string or null`

                minLength: 1, maxLength: 500

            - `BetaSearchResultBlockParam object`

              - `type: "search_result"`

              - `content: array of BetaTextBlockParam`

                - `type: "text"`

                - `text: string`

                  minLength: 1

                - `cache_control: optional BetaCacheControlEphemeral or null`

                  Create a cache control breakpoint at this content block.

                - `citations: optional array of BetaTextCitationParam or null`

              - `source: string`

              - `title: string`

              - `cache_control: optional BetaCacheControlEphemeral or null`

                Create a cache control breakpoint at this content block.

              - `citations: optional BetaCitationsConfigParam`

            - `BetaThinkingBlockParam object`

              - `type: "thinking"`

              - `signature: string`

                The `signature` value of this thinking block, exactly as returned by the API in a previous response. Used to verify that the block was generated by Claude.

                Thinking blocks must be passed back unmodified and in their original order; a modified block results in a 400 `invalid_request_error`.

              - `thinking: string`

                The `thinking` text of this block as returned by the API.

            - `BetaRedactedThinkingBlockParam object`

              - `type: "redacted_thinking"`

              - `data: string`

                The `data` value of this redacted thinking block, exactly as returned by the API in a previous response. Opaque and encrypted; pass it back unchanged.

            - `BetaToolUseBlockParam object`

              - `type: "tool_use"`

              - `id: string`

                pattern: ^[a-zA-Z0-9_-]+$

              - `input: map[unknown]`

              - `name: string`

                minLength: 1, maxLength: 200

              - `cache_control: optional BetaCacheControlEphemeral or null`

                Create a cache control breakpoint at this content block.

              - `caller: optional BetaDirectCaller or BetaServerToolCaller or BetaServerToolCaller20260120`

                - `BetaDirectCaller object`

                  Tool invocation directly from the model.

                  - `type: "direct"`

                - `BetaServerToolCaller object`

                  Tool invocation generated by a server-side tool.

                  - `type: "code_execution_20250825"`

                  - `tool_id: string`

                    pattern: ^srvtoolu_[a-zA-Z0-9_]+$

                - `BetaServerToolCaller20260120 object`

                  - `type: "code_execution_20260120"`

                  - `tool_id: string`

                    pattern: ^srvtoolu_[a-zA-Z0-9_]+$

              - `toolset_name: optional string or null`

                For a toolset member tool_use, the toolset family this member belongs to.

                minLength: 1, maxLength: 64, pattern: ^[a-zA-Z0-9_-]+$

            - `BetaToolResultBlockParam object`

              - `type: "tool_result"`

              - `tool_use_id: string`

                pattern: ^[a-zA-Z0-9_-]+$

              - `cache_control: optional BetaCacheControlEphemeral or null`

                Create a cache control breakpoint at this content block.

              - `content: optional string or array of BetaTextBlockParam or BetaImageBlockParam or BetaSearchResultBlockParam or 3 more`

                - `string`

                - `array of BetaTextBlockParam or BetaImageBlockParam or BetaSearchResultBlockParam or 3 more`

                  - `BetaTextBlockParam object`

                  - `BetaImageBlockParam object`

                  - `BetaSearchResultBlockParam object`

                  - `BetaRequestDocumentBlock object`

                  - `BetaToolReferenceBlockParam object`

                    Tool reference block that can be included in tool_result content.

                    - `type: "tool_reference"`

                    - `tool_name: string`

                      minLength: 1, maxLength: 256, pattern: ^[a-zA-Z0-9_-]{1,256}$

                    - `cache_control: optional BetaCacheControlEphemeral or null`

                      Create a cache control breakpoint at this content block.

                  - `BetaBrowserStateBlockParam object`

                    The caller's browser state after a browser toolset member call —
                    the full inventory of open tabs, which tab is active, and any side
                    effects (tabs opened, download state changes) the call produced.

                    At most one per `tool_result`, only on a non-error result answering a
                    browser toolset member `tool_use`. The server renders the
                    model-visible text from it; the model never sees the raw fields.

                    - `type: "browser_state"`

                    - `tabs: array of BetaBrowserStateTabEntry`

                      All tabs open in the browser after this call — the full inventory, not a delta. May be empty. Whenever non-empty, exactly one entry carries `active: true`.

                      maxItems: 100

                      - `tab_id: string`

                        The caller-assigned identifier for this tab, unique within the inventory.

                        minLength: 1, maxLength: 4096, pattern: ^[^\x00-\x1f\x7f-\x9f\u2028\u2029]*$

                      - `title: string`

                        The title of the page the tab is showing. May be empty.

                        maxLength: 4096, pattern: ^[^\x00-\x1f\x7f-\x9f\u2028\u2029]*$

                      - `url: string`

                        The URL of the page the tab is showing. May be empty.

                        maxLength: 4096, pattern: ^[^\x00-\x1f\x7f-\x9f\u2028\u2029]*$

                      - `active: optional boolean`

                        Whether this tab is the active tab after this call. Whenever `tabs` is non-empty, exactly one entry is marked `active: true`.

                    - `cache_control: optional BetaCacheControlEphemeral or null`

                      Create a cache control breakpoint at this content block.

                    - `state_changes: optional array of BetaBrowserStateChange or null`

                      Tabs opened and download state changes during this call. "Nothing to report" is expressed by omitting the field, never by an empty list.

                      minItems: 1, maxItems: 200

                      - `BetaBrowserStateChangeTabOpened object`

                        A tab this call's execution opened that remains open at its end —
                        the creation delta of the `tabs` inventory, not an event log.

                        Carries only the `tab_id`; the tab's `title` and `url` live on its
                        `tabs` entry, which must include the same `tab_id`. A tab opened
                        during a failed call gets no deferred `tab_opened`; it simply appears
                        in the next result's `tabs` inventory.

                        - `type: "tab_opened"`

                        - `tab_id: string`

                          The `tab_id` of the opened tab, present in `tabs`.

                          minLength: 1, maxLength: 4096, pattern: ^[^\x00-\x1f\x7f-\x9f\u2028\u2029]*$

                      - `BetaBrowserStateChangeDownloadStarted object`

                        A file download that started during this call.

                        - `type: "download_started"`

                        - `download_id: string`

                          The caller-assigned identifier for this download, stable across the state changes reporting it.

                          minLength: 1, maxLength: 4096, pattern: ^[^\x00-\x1f\x7f-\x9f\u2028\u2029]*$

                        - `url: string`

                          The final post-redirect URL the download was served from.

                          maxLength: 4096, pattern: ^[^\x00-\x1f\x7f-\x9f\u2028\u2029]*$

                      - `BetaBrowserStateChangeDownloadCompleted object`

                        A file download that finished during this call, reported with the
                        same `download_id` as its `download_started` — or without a prior
                        `download_started`, when the download finished during the call that
                        started it (at most one state change per `download_id` per result).

                        - `type: "download_completed"`

                        - `download_id: string`

                          The caller-assigned identifier for this download, stable across the state changes reporting it.

                          minLength: 1, maxLength: 4096, pattern: ^[^\x00-\x1f\x7f-\x9f\u2028\u2029]*$

                        - `url: string`

                          The final post-redirect URL the download was served from.

                          maxLength: 4096, pattern: ^[^\x00-\x1f\x7f-\x9f\u2028\u2029]*$

                        - `path: optional string or null`

                          Where the executor saved the file, on the executor's filesystem. Only included when another tool in the same environment can read the file at that path.

                          maxLength: 4096, pattern: ^[^\x00-\x1f\x7f-\x9f\u2028\u2029]*$

                        - `size_bytes: optional number or null`

                          The completed download's size.

                          minimum: 0

                      - `BetaBrowserStateChangeDownloadFailed object`

                        A file download that failed — or was cancelled — during this call.

                        - `type: "download_failed"`

                        - `download_id: string`

                          The caller-assigned identifier for this download, stable across the state changes reporting it.

                          minLength: 1, maxLength: 4096, pattern: ^[^\x00-\x1f\x7f-\x9f\u2028\u2029]*$

                        - `url: string`

                          The final post-redirect URL the download was served from.

                          maxLength: 4096, pattern: ^[^\x00-\x1f\x7f-\x9f\u2028\u2029]*$

                        - `error: optional string or null`

                          The failure or cancellation detail, when known.

                          maxLength: 4096, pattern: ^[^\x00-\x1f\x7f-\x9f\u2028\u2029]*$

              - `is_error: optional boolean`

              - `status: optional "running" or "completed" or "failed"`

                The state of the tool call after this result. `running` keeps the call open, so that later `user` messages can send more results for it. `running` works only for a call to a custom tool that the request defines, and only when the model made that call directly, not from code execution. The request must then declare the `wait_20261101` tool. `completed` and `failed` end the call, and `failed` means the same as `is_error: true`. `status` and `is_error` cannot be sent together. Without `status`, the call ends as `failed` if `is_error` is true, and as `completed` otherwise.

                - `"running"`

                - `"completed"`

                - `"failed"`

              - `toolset_name: optional string or null`

                For a toolset member tool_result, the toolset family of the paired tool_use.

                minLength: 1, maxLength: 64, pattern: ^[a-zA-Z0-9_-]+$

            - `BetaServerToolUseBlockParam object`

              - `type: "server_tool_use"`

              - `id: string`

                pattern: ^srvtoolu_[a-zA-Z0-9_]+$

              - `input: map[unknown]`

              - `name: "advisor" or "web_search" or "web_fetch" or 5 more`

                - `"advisor"`

                - `"web_search"`

                - `"web_fetch"`

                - `"code_execution"`

                - `"bash_code_execution"`

                - `"text_editor_code_execution"`

                - `"tool_search_tool_regex"`

                - `"tool_search_tool_bm25"`

              - `cache_control: optional BetaCacheControlEphemeral or null`

                Create a cache control breakpoint at this content block.

              - `caller: optional BetaDirectCaller or BetaServerToolCaller or BetaServerToolCaller20260120`

                - `BetaDirectCaller object`

                  Tool invocation directly from the model.

                - `BetaServerToolCaller object`

                  Tool invocation generated by a server-side tool.

                - `BetaServerToolCaller20260120 object`

            - `BetaWebSearchToolResultBlockParam object`

              - `type: "web_search_tool_result"`

              - `content: BetaWebSearchToolResultBlockParamContent`

                - `ResultBlock = array of BetaWebSearchResultBlockParam`

                  - `type: "web_search_result"`

                  - `encrypted_content: string`

                  - `title: string`

                  - `url: string`

                  - `page_age: optional string or null`

                - `BetaWebSearchToolRequestErrorObject object`

                  - `type: "web_search_tool_result_error"`

                  - `error_code: BetaWebSearchToolResultErrorCode`

                    - `"invalid_tool_input"`

                    - `"unavailable"`

                    - `"max_uses_exceeded"`

                    - `"too_many_requests"`

                    - `"query_too_long"`

                    - `"request_too_large"`

              - `tool_use_id: string`

                pattern: ^srvtoolu_[a-zA-Z0-9_]+$

              - `cache_control: optional BetaCacheControlEphemeral or null`

                Create a cache control breakpoint at this content block.

              - `caller: optional BetaDirectCaller or BetaServerToolCaller or BetaServerToolCaller20260120`

                - `BetaDirectCaller object`

                  Tool invocation directly from the model.

                - `BetaServerToolCaller object`

                  Tool invocation generated by a server-side tool.

                - `BetaServerToolCaller20260120 object`

            - `BetaWebFetchToolResultBlockParam object`

              - `type: "web_fetch_tool_result"`

              - `content: BetaWebFetchToolResultErrorBlockParam or BetaWebFetchBlockParam`

                - `BetaWebFetchToolResultErrorBlockParam object`

                  - `type: "web_fetch_tool_result_error"`

                  - `error_code: BetaWebFetchToolResultErrorCode`

                    - `"invalid_tool_input"`

                    - `"url_too_long"`

                    - `"url_not_allowed"`

                    - `"url_not_in_prior_context"`

                    - `"url_not_accessible"`

                    - `"unsupported_content_type"`

                    - `"too_many_requests"`

                    - `"max_uses_exceeded"`

                    - `"unavailable"`

                    - `"content_too_large"`

                - `BetaWebFetchBlockParam object`

                  - `type: "web_fetch_result"`

                  - `content: BetaRequestDocumentBlock`

                  - `url: string`

                    Fetched content URL

                  - `retrieved_at: optional string or null`

                    ISO 8601 timestamp when the content was retrieved

              - `tool_use_id: string`

                pattern: ^srvtoolu_[a-zA-Z0-9_]+$

              - `cache_control: optional BetaCacheControlEphemeral or null`

                Create a cache control breakpoint at this content block.

              - `caller: optional BetaDirectCaller or BetaServerToolCaller or BetaServerToolCaller20260120`

                - `BetaDirectCaller object`

                  Tool invocation directly from the model.

                - `BetaServerToolCaller object`

                  Tool invocation generated by a server-side tool.

                - `BetaServerToolCaller20260120 object`

            - `BetaAdvisorToolResultBlockParam object`

              - `type: "advisor_tool_result"`

              - `content: BetaAdvisorToolResultErrorParam or BetaAdvisorResultBlockParam or BetaAdvisorRedactedResultBlockParam`

                - `BetaAdvisorToolResultErrorParam object`

                  - `type: "advisor_tool_result_error"`

                  - `error_code: "max_uses_exceeded" or "prompt_too_long" or "too_many_requests" or 4 more`

                    - `"max_uses_exceeded"`

                    - `"prompt_too_long"`

                    - `"too_many_requests"`

                    - `"overloaded"`

                    - `"unavailable"`

                    - `"execution_time_exceeded"`

                    - `"model_not_found"`

                - `BetaAdvisorResultBlockParam object`

                  - `type: "advisor_result"`

                  - `text: string`

                  - `stop_reason: optional string or null`

                - `BetaAdvisorRedactedResultBlockParam object`

                  - `type: "advisor_redacted_result"`

                  - `encrypted_content: string`

                    Opaque blob produced by a prior response; must be round-tripped verbatim.

                  - `stop_reason: optional string or null`

              - `tool_use_id: string`

                pattern: ^srvtoolu_[a-zA-Z0-9_]+$

              - `cache_control: optional BetaCacheControlEphemeral or null`

                Create a cache control breakpoint at this content block.

            - `BetaCodeExecutionToolResultBlockParam object`

              - `type: "code_execution_tool_result"`

              - `content: BetaCodeExecutionToolResultBlockParamContent`

                - `BetaCodeExecutionToolResultErrorParam object`

                  - `type: "code_execution_tool_result_error"`

                  - `error_code: BetaCodeExecutionToolResultErrorCode`

                    - `"invalid_tool_input"`

                    - `"unavailable"`

                    - `"too_many_requests"`

                    - `"execution_time_exceeded"`

                - `BetaCodeExecutionResultBlockParam object`

                  - `type: "code_execution_result"`

                  - `content: array of BetaCodeExecutionOutputBlockParam`

                    - `type: "code_execution_output"`

                    - `file_id: string`

                  - `return_code: number`

                  - `stderr: string`

                  - `stdout: string`

                - `BetaEncryptedCodeExecutionResultBlockParam object`

                  The output and exit code of Python code that Claude ran with the code execution tool, with standard output in encrypted form, sent back in a later request.

                  - `type: "encrypted_code_execution_result"`

                  - `content: array of BetaCodeExecutionOutputBlockParam`

                    - `type: "code_execution_output"`

                    - `file_id: string`

                  - `encrypted_stdout: string`

                  - `return_code: number`

                  - `stderr: string`

              - `tool_use_id: string`

                pattern: ^srvtoolu_[a-zA-Z0-9_]+$

              - `cache_control: optional BetaCacheControlEphemeral or null`

                Create a cache control breakpoint at this content block.

            - `BetaBashCodeExecutionToolResultBlockParam object`

              - `type: "bash_code_execution_tool_result"`

              - `content: BetaBashCodeExecutionToolResultErrorParam or BetaBashCodeExecutionResultBlockParam`

                - `BetaBashCodeExecutionToolResultErrorParam object`

                  - `type: "bash_code_execution_tool_result_error"`

                  - `error_code: "invalid_tool_input" or "unavailable" or "too_many_requests" or 2 more`

                    - `"invalid_tool_input"`

                    - `"unavailable"`

                    - `"too_many_requests"`

                    - `"execution_time_exceeded"`

                    - `"output_file_too_large"`

                - `BetaBashCodeExecutionResultBlockParam object`

                  - `type: "bash_code_execution_result"`

                  - `content: array of BetaBashCodeExecutionOutputBlockParam`

                    - `type: "bash_code_execution_output"`

                    - `file_id: string`

                  - `return_code: number`

                  - `stderr: string`

                  - `stdout: string`

              - `tool_use_id: string`

                pattern: ^srvtoolu_[a-zA-Z0-9_]+$

              - `cache_control: optional BetaCacheControlEphemeral or null`

                Create a cache control breakpoint at this content block.

            - `BetaTextEditorCodeExecutionToolResultBlockParam object`

              - `type: "text_editor_code_execution_tool_result"`

              - `content: BetaTextEditorCodeExecutionToolResultErrorParam or BetaTextEditorCodeExecutionViewResultBlockParam or BetaTextEditorCodeExecutionCreateResultBlockParam or BetaTextEditorCodeExecutionStrReplaceResultBlockParam`

                - `BetaTextEditorCodeExecutionToolResultErrorParam object`

                  - `type: "text_editor_code_execution_tool_result_error"`

                  - `error_code: "invalid_tool_input" or "unavailable" or "too_many_requests" or 2 more`

                    - `"invalid_tool_input"`

                    - `"unavailable"`

                    - `"too_many_requests"`

                    - `"execution_time_exceeded"`

                    - `"file_not_found"`

                  - `error_message: optional string or null`

                - `BetaTextEditorCodeExecutionViewResultBlockParam object`

                  - `type: "text_editor_code_execution_view_result"`

                  - `content: string`

                  - `file_type: "text" or "image" or "pdf"`

                    - `"text"`

                    - `"image"`

                    - `"pdf"`

                  - `num_lines: optional number or null`

                  - `start_line: optional number or null`

                  - `total_lines: optional number or null`

                - `BetaTextEditorCodeExecutionCreateResultBlockParam object`

                  - `type: "text_editor_code_execution_create_result"`

                  - `is_file_update: boolean`

                - `BetaTextEditorCodeExecutionStrReplaceResultBlockParam object`

                  - `type: "text_editor_code_execution_str_replace_result"`

                  - `lines: optional array of string or null`

                  - `new_lines: optional number or null`

                  - `new_start: optional number or null`

                  - `old_lines: optional number or null`

                  - `old_start: optional number or null`

              - `tool_use_id: string`

                pattern: ^srvtoolu_[a-zA-Z0-9_]+$

              - `cache_control: optional BetaCacheControlEphemeral or null`

                Create a cache control breakpoint at this content block.

            - `BetaToolSearchToolResultBlockParam object`

              - `type: "tool_search_tool_result"`

              - `content: BetaToolSearchToolResultErrorParam or BetaToolSearchToolSearchResultBlockParam`

                - `BetaToolSearchToolResultErrorParam object`

                  - `type: "tool_search_tool_result_error"`

                  - `error_code: "invalid_tool_input" or "unavailable" or "too_many_requests" or "execution_time_exceeded"`

                    - `"invalid_tool_input"`

                    - `"unavailable"`

                    - `"too_many_requests"`

                    - `"execution_time_exceeded"`

                  - `error_message: optional string or null`

                - `BetaToolSearchToolSearchResultBlockParam object`

                  - `type: "tool_search_tool_search_result"`

                  - `tool_references: array of BetaToolReferenceBlockParam`

                    - `type: "tool_reference"`

                    - `tool_name: string`

                      minLength: 1, maxLength: 256, pattern: ^[a-zA-Z0-9_-]{1,256}$

                    - `cache_control: optional BetaCacheControlEphemeral or null`

                      Create a cache control breakpoint at this content block.

              - `tool_use_id: string`

                pattern: ^srvtoolu_[a-zA-Z0-9_]+$

              - `cache_control: optional BetaCacheControlEphemeral or null`

                Create a cache control breakpoint at this content block.

            - `BetaMCPToolUseBlockParam object`

              - `type: "mcp_tool_use"`

              - `id: string`

                pattern: ^[a-zA-Z0-9_-]+$

              - `input: map[unknown]`

              - `name: string`

              - `server_name: string`

                The name of the MCP server

              - `cache_control: optional BetaCacheControlEphemeral or null`

                Create a cache control breakpoint at this content block.

            - `BetaRequestMCPToolResultBlockParam object`

              - `type: "mcp_tool_result"`

              - `tool_use_id: string`

                pattern: ^[a-zA-Z0-9_-]+$

              - `cache_control: optional BetaCacheControlEphemeral or null`

                Create a cache control breakpoint at this content block.

              - `content: optional string or array of BetaMCPToolResultContentParam`

                - `string`

                - `BetaMCPToolResultBlockParamContent = array of BetaMCPToolResultContentParam`

                  - `BetaTextBlockParam object`

                  - `BetaMCPToolResultImageBlockParam object`

                    An image from an MCP tool's result, sent back from an earlier response.

                    - `type: "image"`

                    - `source: BetaBase64ImageSource`

                      The image's media type and base64 data.

                      - `BetaBase64ImageSource object`

                    - `transformations: optional BetaImageTransformationsParam or null`

                      Configures the transformations the server applies to this image before the model observes it.

              - `is_error: optional boolean`

            - `BetaContainerUploadBlockParam object`

              A content block that represents a file to be uploaded to the container
              Files uploaded via this block will be available in the container's input directory.

              - `type: "container_upload"`

              - `file_id: string`

              - `cache_control: optional BetaCacheControlEphemeral or null`

                Create a cache control breakpoint at this content block.

            - `BetaCompactionBlockParam object`

              A compaction block containing summary of previous context.

              Users should round-trip these blocks from responses to subsequent requests
              to maintain context across compaction boundaries.

              When content is None, the block represents a failed compaction. The server
              treats these as no-ops. Empty string content is not allowed.

              - `type: "compaction"`

              - `cache_control: optional BetaCacheControlEphemeral or null`

                Create a cache control breakpoint at this content block.

              - `content: optional string or null`

                Summary of previously compacted content, or null if compaction failed

              - `encrypted_content: optional string or null`

                Opaque metadata from prior compaction, to be round-tripped verbatim

              - `signature: optional string or null`

                The block's signature as returned, to be sent back verbatim

              - `tool_changes: optional array of BetaRequestToolAdditionBlock or BetaRequestToolRemovalBlock or null`

                The tool changes of the compacted range, as the server returned them on this block: the `tool_addition` and `tool_removal` entries that take the request's `tools` to the tool set in effect at the end of the range. Send them back unchanged with the block.

                - `BetaRequestToolAdditionBlock object`

                  Mid-conversation directive to make a tool available.

                  `tool` is a reference to a tool (or MCP toolset) declared in the
                  request's `tools`. Under the `inline-tools-2026-09-15` beta it may
                  instead be a reference to a tool defined earlier in `messages`, or a
                  `tool_definition` object that carries an inline tool definition in
                  `definition` (the same object a `tools` entry holds). An `mcp_toolset`
                  definition also requires `mcp-client-2026-09-15` or a later MCP beta. The tool is
                  offered to the model from this point in the conversation onward.

                  - `type: "tool_addition"`

                  - `tool: BetaToolChangeToolReference or BetaToolChangeMCPToolReference or BetaToolChangeMCPToolsetReference or BetaToolChangeToolDefinitionParam`

                    - `BetaToolChangeToolReference object`

                      Reference to a single tool, by the name the model uses to call it: a
                      tool declared in `tools` or defined by an earlier `tool_addition`
                      block. Does not accept the composed `{server}_{name}` form the server
                      assigns to MCP-resolved tools; use `mcp_tool_reference` or
                      `mcp_toolset_reference` for those.

                      - `type: "tool_reference"`

                      - `name: string`

                        pattern: ^[a-zA-Z0-9_-]{1,128}$

                    - `BetaToolChangeMCPToolReference object`

                      Reference to a single MCP tool by its server and remote name; the
                      same `server_name`/`name` pair `mcp_tool_use` carries.

                      - `type: "mcp_tool_reference"`

                      - `name: string`

                      - `server_name: string`

                    - `BetaToolChangeMCPToolsetReference object`

                      Reference to every tool in the named MCP server's toolset.

                      - `type: "mcp_toolset_reference"`

                      - `server_name: string`

                    - `BetaToolChangeToolDefinitionParam object`

                      A tool defined by value: `definition` is a `tools` entry (any kind
                      `tools` accepts, an MCP toolset included). An `mcp_toolset` given here
                      also requires `mcp-client-2026-09-15` or a later MCP beta.

                      - `type: "tool_definition"`

                      - `definition: BetaToolUnion`

                        - `BetaTool object`

                          - `type: optional "custom" or null`

                          - `input_schema: object`

                            [JSON schema](https://json-schema.org/draft/2020-12) for this tool's input.

                            This defines the shape of the `input` that your tool accepts and that the model will produce.

                            - `type: "object"`

                            - `properties: optional map[unknown] or null`

                            - `required: optional array of string or null`

                          - `name: string`

                            Name of the tool.

                            This is how the tool will be called by the model and in `tool_use` blocks.

                            minLength: 1, maxLength: 128, pattern: ^[a-zA-Z0-9_-]{1,128}$

                          - `allowed_callers: optional array of "direct" or "code_execution_20250825" or "code_execution_20260120" or "code_execution_20260521"`

                            - `"direct"`

                            - `"code_execution_20250825"`

                            - `"code_execution_20260120"`

                            - `"code_execution_20260521"`

                          - `cache_control: optional BetaCacheControlEphemeral or null`

                            Create a cache control breakpoint at this content block.

                          - `defer_loading: optional boolean`

                            If true, tool will not be included in initial system prompt. Only loaded when returned via tool_reference from tool search.

                          - `description: optional string`

                            Description of what this tool does.

                            Tool descriptions should be as detailed as possible. The more information that the model has about what the tool is and how to use it, the better it will perform. You can use natural language descriptions to reinforce important aspects of the tool input JSON schema.

                          - `eager_input_streaming: optional boolean or null`

                            Enable eager input streaming for this tool. When true, tool input parameters will be streamed incrementally as they are generated, and types will be inferred on-the-fly rather than buffering the full JSON output. When false, streaming is disabled for this tool even if the fine-grained-tool-streaming beta is active. When null (default), uses the default behavior based on beta headers.

                          - `input_examples: optional array of map[unknown]`

                          - `strict: optional boolean`

                            When true, guarantees schema validation on tool names and inputs

                        - `BetaToolBash20241022 object`

                          - `type: "bash_20241022"`

                          - `name: "bash"`

                            Name of the tool.

                            This is how the tool will be called by the model and in `tool_use` blocks.

                          - `allowed_callers: optional array of "direct" or "code_execution_20250825" or "code_execution_20260120" or "code_execution_20260521"`

                            - `"direct"`

                            - `"code_execution_20250825"`

                            - `"code_execution_20260120"`

                            - `"code_execution_20260521"`

                          - `cache_control: optional BetaCacheControlEphemeral or null`

                            Create a cache control breakpoint at this content block.

                          - `defer_loading: optional boolean`

                            If true, tool will not be included in initial system prompt. Only loaded when returned via tool_reference from tool search.

                          - `input_examples: optional array of map[unknown]`

                          - `strict: optional boolean`

                            When true, guarantees schema validation on tool names and inputs

                        - `BetaToolBash20250124 object`

                          - `type: "bash_20250124"`

                          - `name: "bash"`

                            Name of the tool.

                            This is how the tool will be called by the model and in `tool_use` blocks.

                          - `allowed_callers: optional array of "direct" or "code_execution_20250825" or "code_execution_20260120" or "code_execution_20260521"`

                            - `"direct"`

                            - `"code_execution_20250825"`

                            - `"code_execution_20260120"`

                            - `"code_execution_20260521"`

                          - `cache_control: optional BetaCacheControlEphemeral or null`

                            Create a cache control breakpoint at this content block.

                          - `defer_loading: optional boolean`

                            If true, tool will not be included in initial system prompt. Only loaded when returned via tool_reference from tool search.

                          - `input_examples: optional array of map[unknown]`

                          - `strict: optional boolean`

                            When true, guarantees schema validation on tool names and inputs

                        - `BetaCodeExecutionTool20250522 object`

                          - `type: "code_execution_20250522"`

                          - `name: "code_execution"`

                            Name of the tool.

                            This is how the tool will be called by the model and in `tool_use` blocks.

                          - `allowed_callers: optional array of "direct" or "code_execution_20250825" or "code_execution_20260120" or "code_execution_20260521"`

                            - `"direct"`

                            - `"code_execution_20250825"`

                            - `"code_execution_20260120"`

                            - `"code_execution_20260521"`

                          - `cache_control: optional BetaCacheControlEphemeral or null`

                            Create a cache control breakpoint at this content block.

                          - `defer_loading: optional boolean`

                            If true, tool will not be included in initial system prompt. Only loaded when returned via tool_reference from tool search.

                          - `strict: optional boolean`

                            When true, guarantees schema validation on tool names and inputs

                        - `BetaCodeExecutionTool20250825 object`

                          - `type: "code_execution_20250825"`

                          - `name: "code_execution"`

                            Name of the tool.

                            This is how the tool will be called by the model and in `tool_use` blocks.

                          - `allowed_callers: optional array of "direct" or "code_execution_20250825" or "code_execution_20260120" or "code_execution_20260521"`

                            - `"direct"`

                            - `"code_execution_20250825"`

                            - `"code_execution_20260120"`

                            - `"code_execution_20260521"`

                          - `cache_control: optional BetaCacheControlEphemeral or null`

                            Create a cache control breakpoint at this content block.

                          - `defer_loading: optional boolean`

                            If true, tool will not be included in initial system prompt. Only loaded when returned via tool_reference from tool search.

                          - `strict: optional boolean`

                            When true, guarantees schema validation on tool names and inputs

                        - `BetaCodeExecutionTool20260120 object`

                          A `tools` entry for the code execution tool, version `code_execution_20260120`. It adds REPL state persistence to version `code_execution_20250825`.

                          REPL state persistence applies with programmatic tool calling. With it, the Python interpreter state, such as variable bindings, persists across requests that reuse the container.

                          See the [code execution tool guide](https://platform.claude.com/docs/en/agents-and-tools/tool-use/code-execution-tool?sdk=http#tool-versions) to learn what each tool version adds.

                          - `type: "code_execution_20260120"`

                          - `name: "code_execution"`

                            Name of the tool.

                            This is how the tool will be called by the model and in `tool_use` blocks.

                          - `allowed_callers: optional array of "direct" or "code_execution_20250825" or "code_execution_20260120" or "code_execution_20260521"`

                            - `"direct"`

                            - `"code_execution_20250825"`

                            - `"code_execution_20260120"`

                            - `"code_execution_20260521"`

                          - `cache_control: optional BetaCacheControlEphemeral or null`

                            Create a cache control breakpoint at this content block.

                          - `defer_loading: optional boolean`

                            If true, tool will not be included in initial system prompt. Only loaded when returned via tool_reference from tool search.

                          - `strict: optional boolean`

                            When true, guarantees schema validation on tool names and inputs

                        - `BetaCodeExecutionTool20260521 object`

                          Code execution tool with REPL state persistence.

                          - `type: "code_execution_20260521"`

                          - `name: "code_execution"`

                            Name of the tool.

                            This is how the tool will be called by the model and in `tool_use` blocks.

                          - `allowed_callers: optional array of "direct" or "code_execution_20250825" or "code_execution_20260120" or "code_execution_20260521"`

                            - `"direct"`

                            - `"code_execution_20250825"`

                            - `"code_execution_20260120"`

                            - `"code_execution_20260521"`

                          - `cache_control: optional BetaCacheControlEphemeral or null`

                            Create a cache control breakpoint at this content block.

                          - `defer_loading: optional boolean`

                            If true, tool will not be included in initial system prompt. Only loaded when returned via tool_reference from tool search.

                          - `strict: optional boolean`

                            When true, guarantees schema validation on tool names and inputs

                        - `BetaBrowserToolset20260801 object`

                          The browser toolset: a single `tools[]` entry (carrying no
                          `name`) that declares the browser tool family. The model is served
                          the family's tool with any members disabled via `configs` removed
                          from its schema.

                          - `type: "browser_toolset_20260801"`

                          - `cache_control: optional BetaCacheControlEphemeral or null`

                            Create a cache control breakpoint at this content block.

                          - `configs: optional BetaBrowserToolsetConfigs or null`

                            Sparse per-member overrides, keyed by member name. Absent, null, and {} are equivalent; a member's defaults apply wherever its key is absent.

                            - `type: optional BetaBrowserTypeConfig or null`

                              `type`'s config overrides.

                              - `defer_loading: optional boolean or null`

                                Defer loading for this member. Must resolve to the same value on every enabled member of the toolset.

                              - `enabled: optional boolean or null`

                                Whether this member is offered to the model. Default is per member, per the toolset's documentation. A member whose enabled resolves false is withheld from the served schema.

                            - `close_tab: optional BetaBrowserCloseTabConfig or null`

                              `close_tab`'s config overrides.

                              - `defer_loading: optional boolean or null`

                                Defer loading for this member. Must resolve to the same value on every enabled member of the toolset.

                              - `enabled: optional boolean or null`

                                Whether this member is offered to the model. Default is per member, per the toolset's documentation. A member whose enabled resolves false is withheld from the served schema.

                            - `double_click: optional BetaBrowserDoubleClickConfig or null`

                              `double_click`'s config overrides.

                              - `defer_loading: optional boolean or null`

                                Defer loading for this member. Must resolve to the same value on every enabled member of the toolset.

                              - `enabled: optional boolean or null`

                                Whether this member is offered to the model. Default is per member, per the toolset's documentation. A member whose enabled resolves false is withheld from the served schema.

                            - `file_upload: optional BetaBrowserFileUploadConfig or null`

                              `file_upload`'s config overrides.

                              - `defer_loading: optional boolean or null`

                                Defer loading for this member. Must resolve to the same value on every enabled member of the toolset.

                              - `enabled: optional boolean or null`

                                Whether this member is offered to the model. Default is per member, per the toolset's documentation. A member whose enabled resolves false is withheld from the served schema.

                            - `find: optional BetaBrowserFindConfig or null`

                              `find`'s config overrides.

                              - `defer_loading: optional boolean or null`

                                Defer loading for this member. Must resolve to the same value on every enabled member of the toolset.

                              - `enabled: optional boolean or null`

                                Whether this member is offered to the model. Default is per member, per the toolset's documentation. A member whose enabled resolves false is withheld from the served schema.

                            - `form_input: optional BetaBrowserFormInputConfig or null`

                              `form_input`'s config overrides.

                              - `defer_loading: optional boolean or null`

                                Defer loading for this member. Must resolve to the same value on every enabled member of the toolset.

                              - `enabled: optional boolean or null`

                                Whether this member is offered to the model. Default is per member, per the toolset's documentation. A member whose enabled resolves false is withheld from the served schema.

                            - `get_page_text: optional BetaBrowserGetPageTextConfig or null`

                              `get_page_text`'s config overrides.

                              - `defer_loading: optional boolean or null`

                                Defer loading for this member. Must resolve to the same value on every enabled member of the toolset.

                              - `enabled: optional boolean or null`

                                Whether this member is offered to the model. Default is per member, per the toolset's documentation. A member whose enabled resolves false is withheld from the served schema.

                            - `hold_key: optional BetaBrowserHoldKeyConfig or null`

                              `hold_key`'s config overrides.

                              - `defer_loading: optional boolean or null`

                                Defer loading for this member. Must resolve to the same value on every enabled member of the toolset.

                              - `enabled: optional boolean or null`

                                Whether this member is offered to the model. Default is per member, per the toolset's documentation. A member whose enabled resolves false is withheld from the served schema.

                            - `hover: optional BetaBrowserHoverConfig or null`

                              `hover`'s config overrides.

                              - `defer_loading: optional boolean or null`

                                Defer loading for this member. Must resolve to the same value on every enabled member of the toolset.

                              - `enabled: optional boolean or null`

                                Whether this member is offered to the model. Default is per member, per the toolset's documentation. A member whose enabled resolves false is withheld from the served schema.

                            - `javascript_exec: optional BetaBrowserJavaScriptExecConfig or null`

                              `javascript_exec`'s config overrides.

                              - `defer_loading: optional boolean or null`

                                Defer loading for this member. Must resolve to the same value on every enabled member of the toolset.

                              - `enabled: optional boolean or null`

                                Whether this member is offered to the model. Default is per member, per the toolset's documentation. A member whose enabled resolves false is withheld from the served schema.

                            - `key: optional BetaBrowserKeyConfig or null`

                              `key`'s config overrides.

                              - `defer_loading: optional boolean or null`

                                Defer loading for this member. Must resolve to the same value on every enabled member of the toolset.

                              - `enabled: optional boolean or null`

                                Whether this member is offered to the model. Default is per member, per the toolset's documentation. A member whose enabled resolves false is withheld from the served schema.

                            - `left_click: optional BetaBrowserLeftClickConfig or null`

                              `left_click`'s config overrides.

                              - `defer_loading: optional boolean or null`

                                Defer loading for this member. Must resolve to the same value on every enabled member of the toolset.

                              - `enabled: optional boolean or null`

                                Whether this member is offered to the model. Default is per member, per the toolset's documentation. A member whose enabled resolves false is withheld from the served schema.

                            - `left_click_drag: optional BetaBrowserLeftClickDragConfig or null`

                              `left_click_drag`'s config overrides.

                              - `defer_loading: optional boolean or null`

                                Defer loading for this member. Must resolve to the same value on every enabled member of the toolset.

                              - `enabled: optional boolean or null`

                                Whether this member is offered to the model. Default is per member, per the toolset's documentation. A member whose enabled resolves false is withheld from the served schema.

                            - `left_mouse_down: optional BetaBrowserLeftMouseDownConfig or null`

                              `left_mouse_down`'s config overrides.

                              - `defer_loading: optional boolean or null`

                                Defer loading for this member. Must resolve to the same value on every enabled member of the toolset.

                              - `enabled: optional boolean or null`

                                Whether this member is offered to the model. Default is per member, per the toolset's documentation. A member whose enabled resolves false is withheld from the served schema.

                            - `left_mouse_up: optional BetaBrowserLeftMouseUpConfig or null`

                              `left_mouse_up`'s config overrides.

                              - `defer_loading: optional boolean or null`

                                Defer loading for this member. Must resolve to the same value on every enabled member of the toolset.

                              - `enabled: optional boolean or null`

                                Whether this member is offered to the model. Default is per member, per the toolset's documentation. A member whose enabled resolves false is withheld from the served schema.

                            - `list_tabs: optional BetaBrowserListTabsConfig or null`

                              `list_tabs`'s config overrides.

                              - `defer_loading: optional boolean or null`

                                Defer loading for this member. Must resolve to the same value on every enabled member of the toolset.

                              - `enabled: optional boolean or null`

                                Whether this member is offered to the model. Default is per member, per the toolset's documentation. A member whose enabled resolves false is withheld from the served schema.

                            - `middle_click: optional BetaBrowserMiddleClickConfig or null`

                              `middle_click`'s config overrides.

                              - `defer_loading: optional boolean or null`

                                Defer loading for this member. Must resolve to the same value on every enabled member of the toolset.

                              - `enabled: optional boolean or null`

                                Whether this member is offered to the model. Default is per member, per the toolset's documentation. A member whose enabled resolves false is withheld from the served schema.

                            - `mouse_move: optional BetaBrowserMouseMoveConfig or null`

                              `mouse_move`'s config overrides.

                              - `defer_loading: optional boolean or null`

                                Defer loading for this member. Must resolve to the same value on every enabled member of the toolset.

                              - `enabled: optional boolean or null`

                                Whether this member is offered to the model. Default is per member, per the toolset's documentation. A member whose enabled resolves false is withheld from the served schema.

                            - `navigate: optional BetaBrowserNavigateConfig or null`

                              `navigate`'s config overrides.

                              - `defer_loading: optional boolean or null`

                                Defer loading for this member. Must resolve to the same value on every enabled member of the toolset.

                              - `enabled: optional boolean or null`

                                Whether this member is offered to the model. Default is per member, per the toolset's documentation. A member whose enabled resolves false is withheld from the served schema.

                            - `new_tab: optional BetaBrowserNewTabConfig or null`

                              `new_tab`'s config overrides.

                              - `defer_loading: optional boolean or null`

                                Defer loading for this member. Must resolve to the same value on every enabled member of the toolset.

                              - `enabled: optional boolean or null`

                                Whether this member is offered to the model. Default is per member, per the toolset's documentation. A member whose enabled resolves false is withheld from the served schema.

                            - `read_console: optional BetaBrowserReadConsoleConfig or null`

                              `read_console`'s config overrides.

                              - `defer_loading: optional boolean or null`

                                Defer loading for this member. Must resolve to the same value on every enabled member of the toolset.

                              - `enabled: optional boolean or null`

                                Whether this member is offered to the model. Default is per member, per the toolset's documentation. A member whose enabled resolves false is withheld from the served schema.

                            - `read_network: optional BetaBrowserReadNetworkConfig or null`

                              `read_network`'s config overrides.

                              - `defer_loading: optional boolean or null`

                                Defer loading for this member. Must resolve to the same value on every enabled member of the toolset.

                              - `enabled: optional boolean or null`

                                Whether this member is offered to the model. Default is per member, per the toolset's documentation. A member whose enabled resolves false is withheld from the served schema.

                            - `read_page: optional BetaBrowserReadPageConfig or null`

                              `read_page`'s config overrides.

                              - `defer_loading: optional boolean or null`

                                Defer loading for this member. Must resolve to the same value on every enabled member of the toolset.

                              - `enabled: optional boolean or null`

                                Whether this member is offered to the model. Default is per member, per the toolset's documentation. A member whose enabled resolves false is withheld from the served schema.

                            - `right_click: optional BetaBrowserRightClickConfig or null`

                              `right_click`'s config overrides.

                              - `defer_loading: optional boolean or null`

                                Defer loading for this member. Must resolve to the same value on every enabled member of the toolset.

                              - `enabled: optional boolean or null`

                                Whether this member is offered to the model. Default is per member, per the toolset's documentation. A member whose enabled resolves false is withheld from the served schema.

                            - `screenshot: optional BetaBrowserScreenshotConfig or null`

                              `screenshot`'s config overrides.

                              - `defer_loading: optional boolean or null`

                                Defer loading for this member. Must resolve to the same value on every enabled member of the toolset.

                              - `enabled: optional boolean or null`

                                Whether this member is offered to the model. Default is per member, per the toolset's documentation. A member whose enabled resolves false is withheld from the served schema.

                            - `scroll: optional BetaBrowserScrollConfig or null`

                              `scroll`'s config overrides.

                              - `defer_loading: optional boolean or null`

                                Defer loading for this member. Must resolve to the same value on every enabled member of the toolset.

                              - `enabled: optional boolean or null`

                                Whether this member is offered to the model. Default is per member, per the toolset's documentation. A member whose enabled resolves false is withheld from the served schema.

                            - `scroll_to: optional BetaBrowserScrollToConfig or null`

                              `scroll_to`'s config overrides.

                              - `defer_loading: optional boolean or null`

                                Defer loading for this member. Must resolve to the same value on every enabled member of the toolset.

                              - `enabled: optional boolean or null`

                                Whether this member is offered to the model. Default is per member, per the toolset's documentation. A member whose enabled resolves false is withheld from the served schema.

                            - `switch_tab: optional BetaBrowserSwitchTabConfig or null`

                              `switch_tab`'s config overrides.

                              - `defer_loading: optional boolean or null`

                                Defer loading for this member. Must resolve to the same value on every enabled member of the toolset.

                              - `enabled: optional boolean or null`

                                Whether this member is offered to the model. Default is per member, per the toolset's documentation. A member whose enabled resolves false is withheld from the served schema.

                            - `triple_click: optional BetaBrowserTripleClickConfig or null`

                              `triple_click`'s config overrides.

                              - `defer_loading: optional boolean or null`

                                Defer loading for this member. Must resolve to the same value on every enabled member of the toolset.

                              - `enabled: optional boolean or null`

                                Whether this member is offered to the model. Default is per member, per the toolset's documentation. A member whose enabled resolves false is withheld from the served schema.

                            - `wait: optional BetaBrowserWaitConfig or null`

                              `wait`'s config overrides.

                              - `defer_loading: optional boolean or null`

                                Defer loading for this member. Must resolve to the same value on every enabled member of the toolset.

                              - `enabled: optional boolean or null`

                                Whether this member is offered to the model. Default is per member, per the toolset's documentation. A member whose enabled resolves false is withheld from the served schema.

                            - `zoom: optional BetaBrowserZoomConfig or null`

                              `zoom`'s config overrides.

                              - `defer_loading: optional boolean or null`

                                Defer loading for this member. Must resolve to the same value on every enabled member of the toolset.

                              - `enabled: optional boolean or null`

                                Whether this member is offered to the model. Default is per member, per the toolset's documentation. A member whose enabled resolves false is withheld from the served schema.

                        - `BetaToolComputerUse20241022 object`

                          - `type: "computer_20241022"`

                          - `display_height_px: number`

                            The height of the display in pixels.

                            minimum: 1

                          - `display_width_px: number`

                            The width of the display in pixels.

                            minimum: 1

                          - `name: "computer"`

                            Name of the tool.

                            This is how the tool will be called by the model and in `tool_use` blocks.

                          - `allowed_callers: optional array of "direct" or "code_execution_20250825" or "code_execution_20260120" or "code_execution_20260521"`

                            - `"direct"`

                            - `"code_execution_20250825"`

                            - `"code_execution_20260120"`

                            - `"code_execution_20260521"`

                          - `cache_control: optional BetaCacheControlEphemeral or null`

                            Create a cache control breakpoint at this content block.

                          - `defer_loading: optional boolean`

                            If true, tool will not be included in initial system prompt. Only loaded when returned via tool_reference from tool search.

                          - `display_number: optional number or null`

                            The X11 display number (e.g. 0, 1) for the display.

                            minimum: 0

                          - `input_examples: optional array of map[unknown]`

                          - `strict: optional boolean`

                            When true, guarantees schema validation on tool names and inputs

                        - `BetaMemoryTool20250818 object`

                          - `type: "memory_20250818"`

                          - `name: "memory"`

                            Name of the tool.

                            This is how the tool will be called by the model and in `tool_use` blocks.

                          - `allowed_callers: optional array of "direct" or "code_execution_20250825" or "code_execution_20260120" or "code_execution_20260521"`

                            - `"direct"`

                            - `"code_execution_20250825"`

                            - `"code_execution_20260120"`

                            - `"code_execution_20260521"`

                          - `cache_control: optional BetaCacheControlEphemeral or null`

                            Create a cache control breakpoint at this content block.

                          - `defer_loading: optional boolean`

                            If true, tool will not be included in initial system prompt. Only loaded when returned via tool_reference from tool search.

                          - `input_examples: optional array of map[unknown]`

                          - `strict: optional boolean`

                            When true, guarantees schema validation on tool names and inputs

                        - `BetaToolComputerUse20250124 object`

                          - `type: "computer_20250124"`

                          - `display_height_px: number`

                            The height of the display in pixels.

                            minimum: 1

                          - `display_width_px: number`

                            The width of the display in pixels.

                            minimum: 1

                          - `name: "computer"`

                            Name of the tool.

                            This is how the tool will be called by the model and in `tool_use` blocks.

                          - `allowed_callers: optional array of "direct" or "code_execution_20250825" or "code_execution_20260120" or "code_execution_20260521"`

                            - `"direct"`

                            - `"code_execution_20250825"`

                            - `"code_execution_20260120"`

                            - `"code_execution_20260521"`

                          - `cache_control: optional BetaCacheControlEphemeral or null`

                            Create a cache control breakpoint at this content block.

                          - `defer_loading: optional boolean`

                            If true, tool will not be included in initial system prompt. Only loaded when returned via tool_reference from tool search.

                          - `display_number: optional number or null`

                            The X11 display number (e.g. 0, 1) for the display.

                            minimum: 0

                          - `input_examples: optional array of map[unknown]`

                          - `strict: optional boolean`

                            When true, guarantees schema validation on tool names and inputs

                        - `BetaToolTextEditor20241022 object`

                          - `type: "text_editor_20241022"`

                          - `name: "str_replace_editor"`

                            Name of the tool.

                            This is how the tool will be called by the model and in `tool_use` blocks.

                          - `allowed_callers: optional array of "direct" or "code_execution_20250825" or "code_execution_20260120" or "code_execution_20260521"`

                            - `"direct"`

                            - `"code_execution_20250825"`

                            - `"code_execution_20260120"`

                            - `"code_execution_20260521"`

                          - `cache_control: optional BetaCacheControlEphemeral or null`

                            Create a cache control breakpoint at this content block.

                          - `defer_loading: optional boolean`

                            If true, tool will not be included in initial system prompt. Only loaded when returned via tool_reference from tool search.

                          - `input_examples: optional array of map[unknown]`

                          - `strict: optional boolean`

                            When true, guarantees schema validation on tool names and inputs

                        - `BetaToolComputerUse20251124 object`

                          - `type: "computer_20251124"`

                          - `display_height_px: number`

                            The height of the display in pixels.

                            minimum: 1

                          - `display_width_px: number`

                            The width of the display in pixels.

                            minimum: 1

                          - `name: "computer"`

                            Name of the tool.

                            This is how the tool will be called by the model and in `tool_use` blocks.

                          - `allowed_callers: optional array of "direct" or "code_execution_20250825" or "code_execution_20260120" or "code_execution_20260521"`

                            - `"direct"`

                            - `"code_execution_20250825"`

                            - `"code_execution_20260120"`

                            - `"code_execution_20260521"`

                          - `cache_control: optional BetaCacheControlEphemeral or null`

                            Create a cache control breakpoint at this content block.

                          - `defer_loading: optional boolean`

                            If true, tool will not be included in initial system prompt. Only loaded when returned via tool_reference from tool search.

                          - `display_number: optional number or null`

                            The X11 display number (e.g. 0, 1) for the display.

                            minimum: 0

                          - `enable_zoom: optional boolean`

                            Whether to enable an action to take a zoomed-in screenshot of the screen.

                          - `input_examples: optional array of map[unknown]`

                          - `strict: optional boolean`

                            When true, guarantees schema validation on tool names and inputs

                        - `BetaComputerToolset20260801 object`

                          The computer toolset: a single `tools[]` entry (carrying no
                          `name`) that declares the computer tool family. The model is
                          served the family's tool with any members disabled via `configs`
                          removed from its schema. Every member is enabled by default, zoom
                          included. The single-tool options `display_number` and
                          `enable_zoom` are not fields of a toolset entry — it carries only
                          `type`, `configs`, and `cache_control`; zoom is controlled
                          via `configs.zoom.enabled`.

                          - `type: "computer_toolset_20260801"`

                          - `cache_control: optional BetaCacheControlEphemeral or null`

                            Create a cache control breakpoint at this content block.

                          - `configs: optional BetaComputerToolsetConfigs or null`

                            Sparse per-member overrides, keyed by member name. Absent, null, and {} are equivalent; a member's defaults apply wherever its key is absent.

                            - `type: optional BetaComputerTypeConfig or null`

                              `type`'s config overrides.

                              - `defer_loading: optional boolean or null`

                                Defer loading for this member. Must resolve to the same value on every enabled member of the toolset.

                              - `enabled: optional boolean or null`

                                Whether this member is offered to the model. Default is per member, per the toolset's documentation. A member whose enabled resolves false is withheld from the served schema.

                            - `cursor_position: optional BetaComputerCursorPositionConfig or null`

                              `cursor_position`'s config overrides.

                              - `defer_loading: optional boolean or null`

                                Defer loading for this member. Must resolve to the same value on every enabled member of the toolset.

                              - `enabled: optional boolean or null`

                                Whether this member is offered to the model. Default is per member, per the toolset's documentation. A member whose enabled resolves false is withheld from the served schema.

                            - `double_click: optional BetaComputerDoubleClickConfig or null`

                              `double_click`'s config overrides.

                              - `defer_loading: optional boolean or null`

                                Defer loading for this member. Must resolve to the same value on every enabled member of the toolset.

                              - `enabled: optional boolean or null`

                                Whether this member is offered to the model. Default is per member, per the toolset's documentation. A member whose enabled resolves false is withheld from the served schema.

                            - `hold_key: optional BetaComputerHoldKeyConfig or null`

                              `hold_key`'s config overrides.

                              - `defer_loading: optional boolean or null`

                                Defer loading for this member. Must resolve to the same value on every enabled member of the toolset.

                              - `enabled: optional boolean or null`

                                Whether this member is offered to the model. Default is per member, per the toolset's documentation. A member whose enabled resolves false is withheld from the served schema.

                            - `key: optional BetaComputerKeyConfig or null`

                              `key`'s config overrides.

                              - `defer_loading: optional boolean or null`

                                Defer loading for this member. Must resolve to the same value on every enabled member of the toolset.

                              - `enabled: optional boolean or null`

                                Whether this member is offered to the model. Default is per member, per the toolset's documentation. A member whose enabled resolves false is withheld from the served schema.

                            - `left_click: optional BetaComputerLeftClickConfig or null`

                              `left_click`'s config overrides.

                              - `defer_loading: optional boolean or null`

                                Defer loading for this member. Must resolve to the same value on every enabled member of the toolset.

                              - `enabled: optional boolean or null`

                                Whether this member is offered to the model. Default is per member, per the toolset's documentation. A member whose enabled resolves false is withheld from the served schema.

                            - `left_click_drag: optional BetaComputerLeftClickDragConfig or null`

                              `left_click_drag`'s config overrides.

                              - `defer_loading: optional boolean or null`

                                Defer loading for this member. Must resolve to the same value on every enabled member of the toolset.

                              - `enabled: optional boolean or null`

                                Whether this member is offered to the model. Default is per member, per the toolset's documentation. A member whose enabled resolves false is withheld from the served schema.

                            - `left_mouse_down: optional BetaComputerLeftMouseDownConfig or null`

                              `left_mouse_down`'s config overrides.

                              - `defer_loading: optional boolean or null`

                                Defer loading for this member. Must resolve to the same value on every enabled member of the toolset.

                              - `enabled: optional boolean or null`

                                Whether this member is offered to the model. Default is per member, per the toolset's documentation. A member whose enabled resolves false is withheld from the served schema.

                            - `left_mouse_up: optional BetaComputerLeftMouseUpConfig or null`

                              `left_mouse_up`'s config overrides.

                              - `defer_loading: optional boolean or null`

                                Defer loading for this member. Must resolve to the same value on every enabled member of the toolset.

                              - `enabled: optional boolean or null`

                                Whether this member is offered to the model. Default is per member, per the toolset's documentation. A member whose enabled resolves false is withheld from the served schema.

                            - `middle_click: optional BetaComputerMiddleClickConfig or null`

                              `middle_click`'s config overrides.

                              - `defer_loading: optional boolean or null`

                                Defer loading for this member. Must resolve to the same value on every enabled member of the toolset.

                              - `enabled: optional boolean or null`

                                Whether this member is offered to the model. Default is per member, per the toolset's documentation. A member whose enabled resolves false is withheld from the served schema.

                            - `mouse_move: optional BetaComputerMouseMoveConfig or null`

                              `mouse_move`'s config overrides.

                              - `defer_loading: optional boolean or null`

                                Defer loading for this member. Must resolve to the same value on every enabled member of the toolset.

                              - `enabled: optional boolean or null`

                                Whether this member is offered to the model. Default is per member, per the toolset's documentation. A member whose enabled resolves false is withheld from the served schema.

                            - `right_click: optional BetaComputerRightClickConfig or null`

                              `right_click`'s config overrides.

                              - `defer_loading: optional boolean or null`

                                Defer loading for this member. Must resolve to the same value on every enabled member of the toolset.

                              - `enabled: optional boolean or null`

                                Whether this member is offered to the model. Default is per member, per the toolset's documentation. A member whose enabled resolves false is withheld from the served schema.

                            - `screenshot: optional BetaComputerScreenshotConfig or null`

                              `screenshot`'s config overrides.

                              - `defer_loading: optional boolean or null`

                                Defer loading for this member. Must resolve to the same value on every enabled member of the toolset.

                              - `enabled: optional boolean or null`

                                Whether this member is offered to the model. Default is per member, per the toolset's documentation. A member whose enabled resolves false is withheld from the served schema.

                            - `scroll: optional BetaComputerScrollConfig or null`

                              `scroll`'s config overrides.

                              - `defer_loading: optional boolean or null`

                                Defer loading for this member. Must resolve to the same value on every enabled member of the toolset.

                              - `enabled: optional boolean or null`

                                Whether this member is offered to the model. Default is per member, per the toolset's documentation. A member whose enabled resolves false is withheld from the served schema.

                            - `triple_click: optional BetaComputerTripleClickConfig or null`

                              `triple_click`'s config overrides.

                              - `defer_loading: optional boolean or null`

                                Defer loading for this member. Must resolve to the same value on every enabled member of the toolset.

                              - `enabled: optional boolean or null`

                                Whether this member is offered to the model. Default is per member, per the toolset's documentation. A member whose enabled resolves false is withheld from the served schema.

                            - `wait: optional BetaComputerWaitConfig or null`

                              `wait`'s config overrides.

                              - `defer_loading: optional boolean or null`

                                Defer loading for this member. Must resolve to the same value on every enabled member of the toolset.

                              - `enabled: optional boolean or null`

                                Whether this member is offered to the model. Default is per member, per the toolset's documentation. A member whose enabled resolves false is withheld from the served schema.

                            - `zoom: optional BetaComputerZoomConfig or null`

                              `zoom`'s config overrides.

                              - `defer_loading: optional boolean or null`

                                Defer loading for this member. Must resolve to the same value on every enabled member of the toolset.

                              - `enabled: optional boolean or null`

                                Whether this member is offered to the model. Default is per member, per the toolset's documentation. A member whose enabled resolves false is withheld from the served schema.

                        - `BetaToolTextEditor20250124 object`

                          - `type: "text_editor_20250124"`

                          - `name: "str_replace_editor"`

                            Name of the tool.

                            This is how the tool will be called by the model and in `tool_use` blocks.

                          - `allowed_callers: optional array of "direct" or "code_execution_20250825" or "code_execution_20260120" or "code_execution_20260521"`

                            - `"direct"`

                            - `"code_execution_20250825"`

                            - `"code_execution_20260120"`

                            - `"code_execution_20260521"`

                          - `cache_control: optional BetaCacheControlEphemeral or null`

                            Create a cache control breakpoint at this content block.

                          - `defer_loading: optional boolean`

                            If true, tool will not be included in initial system prompt. Only loaded when returned via tool_reference from tool search.

                          - `input_examples: optional array of map[unknown]`

                          - `strict: optional boolean`

                            When true, guarantees schema validation on tool names and inputs

                        - `BetaToolTextEditor20250429 object`

                          - `type: "text_editor_20250429"`

                          - `name: "str_replace_based_edit_tool"`

                            Name of the tool.

                            This is how the tool will be called by the model and in `tool_use` blocks.

                          - `allowed_callers: optional array of "direct" or "code_execution_20250825" or "code_execution_20260120" or "code_execution_20260521"`

                            - `"direct"`

                            - `"code_execution_20250825"`

                            - `"code_execution_20260120"`

                            - `"code_execution_20260521"`

                          - `cache_control: optional BetaCacheControlEphemeral or null`

                            Create a cache control breakpoint at this content block.

                          - `defer_loading: optional boolean`

                            If true, tool will not be included in initial system prompt. Only loaded when returned via tool_reference from tool search.

                          - `input_examples: optional array of map[unknown]`

                          - `strict: optional boolean`

                            When true, guarantees schema validation on tool names and inputs

                        - `BetaToolTextEditor20250728 object`

                          - `type: "text_editor_20250728"`

                          - `name: "str_replace_based_edit_tool"`

                            Name of the tool.

                            This is how the tool will be called by the model and in `tool_use` blocks.

                          - `allowed_callers: optional array of "direct" or "code_execution_20250825" or "code_execution_20260120" or "code_execution_20260521"`

                            - `"direct"`

                            - `"code_execution_20250825"`

                            - `"code_execution_20260120"`

                            - `"code_execution_20260521"`

                          - `cache_control: optional BetaCacheControlEphemeral or null`

                            Create a cache control breakpoint at this content block.

                          - `defer_loading: optional boolean`

                            If true, tool will not be included in initial system prompt. Only loaded when returned via tool_reference from tool search.

                          - `input_examples: optional array of map[unknown]`

                          - `max_characters: optional number or null`

                            Maximum number of characters to display when viewing a file. If not specified, defaults to displaying the full file.

                            minimum: 1

                          - `strict: optional boolean`

                            When true, guarantees schema validation on tool names and inputs

                        - `BetaWebSearchTool20250305 object`

                          - `type: "web_search_20250305"`

                          - `name: "web_search"`

                            Name of the tool.

                            This is how the tool will be called by the model and in `tool_use` blocks.

                          - `allowed_callers: optional array of "direct" or "code_execution_20250825" or "code_execution_20260120" or "code_execution_20260521"`

                            - `"direct"`

                            - `"code_execution_20250825"`

                            - `"code_execution_20260120"`

                            - `"code_execution_20260521"`

                          - `allowed_domains: optional array of string or null`

                            If provided, only these domains will be included in results. Cannot be used alongside `blocked_domains`.

                          - `blocked_domains: optional array of string or null`

                            If provided, these domains will never appear in results. Cannot be used alongside `allowed_domains`.

                          - `cache_control: optional BetaCacheControlEphemeral or null`

                            Create a cache control breakpoint at this content block.

                          - `defer_loading: optional boolean`

                            If true, tool will not be included in initial system prompt. Only loaded when returned via tool_reference from tool search.

                          - `max_uses: optional number or null`

                            Maximum number of times the tool can be used in the API request.

                            minimum: 1

                          - `strict: optional boolean`

                            When true, guarantees schema validation on tool names and inputs

                          - `user_location: optional BetaUserLocation or null`

                            Parameters for the user's location. Used to provide more relevant search results.

                            - `type: "approximate"`

                            - `city: optional string or null`

                              The city of the user.

                              minLength: 1, maxLength: 255

                            - `country: optional string or null`

                              The two letter [ISO country code](https://en.wikipedia.org/wiki/ISO_3166-1_alpha-2) of the user.

                              minLength: 2, maxLength: 2

                            - `region: optional string or null`

                              The region of the user.

                              minLength: 1, maxLength: 255

                            - `timezone: optional string or null`

                              The [IANA timezone](https://nodatime.org/TimeZones) of the user.

                              minLength: 1, maxLength: 255

                        - `BetaWebFetchTool20250910 object`

                          - `type: "web_fetch_20250910"`

                          - `name: "web_fetch"`

                            Name of the tool.

                            This is how the tool will be called by the model and in `tool_use` blocks.

                          - `allowed_callers: optional array of "direct" or "code_execution_20250825" or "code_execution_20260120" or "code_execution_20260521"`

                            - `"direct"`

                            - `"code_execution_20250825"`

                            - `"code_execution_20260120"`

                            - `"code_execution_20260521"`

                          - `allowed_domains: optional array of string or null`

                            List of domains to allow fetching from

                          - `blocked_domains: optional array of string or null`

                            List of domains to block fetching from

                          - `cache_control: optional BetaCacheControlEphemeral or null`

                            Create a cache control breakpoint at this content block.

                          - `citations: optional BetaCitationsConfigParam or null`

                            Citations configuration for fetched documents. Citations are disabled by default.

                          - `defer_loading: optional boolean`

                            If true, tool will not be included in initial system prompt. Only loaded when returned via tool_reference from tool search.

                          - `max_content_tokens: optional number or null`

                            Maximum number of tokens used by including web page text content in the context. The limit is approximate and does not apply to binary content such as PDFs.

                            minimum: 1

                          - `max_uses: optional number or null`

                            Maximum number of times the tool can be used in the API request.

                            minimum: 1

                          - `strict: optional boolean`

                            When true, guarantees schema validation on tool names and inputs

                          - `url_sources: optional BetaWebFetchURLSources or null`

                            Which sources contribute to the set of URLs the tool may fetch. Omitted means every source.

                            - `client_tool_results: optional BetaWebFetchURLSourceAll or BetaWebFetchURLSourceNone or BetaWebFetchURLSourceOnly or BetaWebFetchURLSourceExcept`

                              Which client tools' results contribute fetchable URLs: "all", "none", or an only or except list of client tool names from tools[].

                              - `BetaWebFetchURLSourceAll object`

                                The `url_sources` variant under which a source contributes in
                                full: every result of the tool filter's source, or all user input.

                                - `type: "all"`

                              - `BetaWebFetchURLSourceNone object`

                                The `url_sources` variant under which a source contributes nothing:
                                no result of the tool filter's source, or no user input.

                                - `type: "none"`

                              - `BetaWebFetchURLSourceOnly object`

                                The tool filter variant under which only the named tools' results
                                contribute.

                                - `type: "only"`

                                - `tools: array of BetaWebFetchURLSourceToolReference`

                                  - `type: "tool_reference"`

                                  - `name: string`

                              - `BetaWebFetchURLSourceExcept object`

                                The tool filter variant under which every result but the named
                                tools' contributes.

                                - `type: "except"`

                                - `tools: array of BetaWebFetchURLSourceToolReference`

                                  - `type: "tool_reference"`

                                  - `name: string`

                            - `server_tool_results: optional BetaWebFetchURLSourceAll or BetaWebFetchURLSourceNone or BetaWebFetchURLSourceOnly or BetaWebFetchURLSourceExcept`

                              Which server tools' results contribute fetchable URLs: "all", "none", or an only or except list of server tool names from tools[]; only web_search and web_fetch results ever contribute.

                              - `BetaWebFetchURLSourceAll object`

                                The `url_sources` variant under which a source contributes in
                                full: every result of the tool filter's source, or all user input.

                              - `BetaWebFetchURLSourceNone object`

                                The `url_sources` variant under which a source contributes nothing:
                                no result of the tool filter's source, or no user input.

                              - `BetaWebFetchURLSourceOnly object`

                                The tool filter variant under which only the named tools' results
                                contribute.

                              - `BetaWebFetchURLSourceExcept object`

                                The tool filter variant under which every result but the named
                                tools' contributes.

                            - `user_input: optional BetaWebFetchURLSourceAll or BetaWebFetchURLSourceNone`

                              Whether URLs in user messages are fetchable: "all" or "none".

                              - `BetaWebFetchURLSourceAll object`

                                The `url_sources` variant under which a source contributes in
                                full: every result of the tool filter's source, or all user input.

                              - `BetaWebFetchURLSourceNone object`

                                The `url_sources` variant under which a source contributes nothing:
                                no result of the tool filter's source, or no user input.

                        - `BetaWebSearchTool20260209 object`

                          - `type: "web_search_20260209"`

                          - `name: "web_search"`

                            Name of the tool.

                            This is how the tool will be called by the model and in `tool_use` blocks.

                          - `allowed_callers: optional array of "direct" or "code_execution_20250825" or "code_execution_20260120" or "code_execution_20260521"`

                            - `"direct"`

                            - `"code_execution_20250825"`

                            - `"code_execution_20260120"`

                            - `"code_execution_20260521"`

                          - `allowed_domains: optional array of string or null`

                            If provided, only these domains will be included in results. Cannot be used alongside `blocked_domains`.

                          - `blocked_domains: optional array of string or null`

                            If provided, these domains will never appear in results. Cannot be used alongside `allowed_domains`.

                          - `cache_control: optional BetaCacheControlEphemeral or null`

                            Create a cache control breakpoint at this content block.

                          - `defer_loading: optional boolean`

                            If true, tool will not be included in initial system prompt. Only loaded when returned via tool_reference from tool search.

                          - `max_uses: optional number or null`

                            Maximum number of times the tool can be used in the API request.

                            minimum: 1

                          - `strict: optional boolean`

                            When true, guarantees schema validation on tool names and inputs

                          - `user_location: optional BetaUserLocation or null`

                            Parameters for the user's location. Used to provide more relevant search results.

                        - `BetaWebFetchTool20260209 object`

                          - `type: "web_fetch_20260209"`

                          - `name: "web_fetch"`

                            Name of the tool.

                            This is how the tool will be called by the model and in `tool_use` blocks.

                          - `allowed_callers: optional array of "direct" or "code_execution_20250825" or "code_execution_20260120" or "code_execution_20260521"`

                            - `"direct"`

                            - `"code_execution_20250825"`

                            - `"code_execution_20260120"`

                            - `"code_execution_20260521"`

                          - `allowed_domains: optional array of string or null`

                            List of domains to allow fetching from

                          - `blocked_domains: optional array of string or null`

                            List of domains to block fetching from

                          - `cache_control: optional BetaCacheControlEphemeral or null`

                            Create a cache control breakpoint at this content block.

                          - `citations: optional BetaCitationsConfigParam or null`

                            Citations configuration for fetched documents. Citations are disabled by default.

                          - `defer_loading: optional boolean`

                            If true, tool will not be included in initial system prompt. Only loaded when returned via tool_reference from tool search.

                          - `max_content_tokens: optional number or null`

                            Maximum number of tokens used by including web page text content in the context. The limit is approximate and does not apply to binary content such as PDFs.

                            minimum: 1

                          - `max_uses: optional number or null`

                            Maximum number of times the tool can be used in the API request.

                            minimum: 1

                          - `strict: optional boolean`

                            When true, guarantees schema validation on tool names and inputs

                          - `url_sources: optional BetaWebFetchURLSources or null`

                            Which sources contribute to the set of URLs the tool may fetch. Omitted means every source.

                        - `BetaWebFetchTool20260309 object`

                          Web fetch tool with use_cache parameter for bypassing cached content.

                          - `type: "web_fetch_20260309"`

                          - `name: "web_fetch"`

                            Name of the tool.

                            This is how the tool will be called by the model and in `tool_use` blocks.

                          - `allowed_callers: optional array of "direct" or "code_execution_20250825" or "code_execution_20260120" or "code_execution_20260521"`

                            - `"direct"`

                            - `"code_execution_20250825"`

                            - `"code_execution_20260120"`

                            - `"code_execution_20260521"`

                          - `allowed_domains: optional array of string or null`

                            List of domains to allow fetching from

                          - `blocked_domains: optional array of string or null`

                            List of domains to block fetching from

                          - `cache_control: optional BetaCacheControlEphemeral or null`

                            Create a cache control breakpoint at this content block.

                          - `citations: optional BetaCitationsConfigParam or null`

                            Citations configuration for fetched documents. Citations are disabled by default.

                          - `defer_loading: optional boolean`

                            If true, tool will not be included in initial system prompt. Only loaded when returned via tool_reference from tool search.

                          - `max_content_tokens: optional number or null`

                            Maximum number of tokens used by including web page text content in the context. The limit is approximate and does not apply to binary content such as PDFs.

                            minimum: 1

                          - `max_uses: optional number or null`

                            Maximum number of times the tool can be used in the API request.

                            minimum: 1

                          - `strict: optional boolean`

                            When true, guarantees schema validation on tool names and inputs

                          - `url_sources: optional BetaWebFetchURLSources or null`

                            Which sources contribute to the set of URLs the tool may fetch. Omitted means every source.

                          - `use_cache: optional boolean`

                            Whether to use cached content. Set to false to bypass the cache and fetch fresh content. Only set to false when the user explicitly requests fresh content or when fetching rapidly-changing sources.

                        - `BetaWebSearchTool20260318 object`

                          - `type: "web_search_20260318"`

                          - `name: "web_search"`

                            Name of the tool.

                            This is how the tool will be called by the model and in `tool_use` blocks.

                          - `allowed_callers: optional array of "direct" or "code_execution_20250825" or "code_execution_20260120" or "code_execution_20260521"`

                            - `"direct"`

                            - `"code_execution_20250825"`

                            - `"code_execution_20260120"`

                            - `"code_execution_20260521"`

                          - `allowed_domains: optional array of string or null`

                            If provided, only these domains will be included in results. Cannot be used alongside `blocked_domains`.

                          - `blocked_domains: optional array of string or null`

                            If provided, these domains will never appear in results. Cannot be used alongside `allowed_domains`.

                          - `cache_control: optional BetaCacheControlEphemeral or null`

                            Create a cache control breakpoint at this content block.

                          - `defer_loading: optional boolean`

                            If true, tool will not be included in initial system prompt. Only loaded when returned via tool_reference from tool search.

                          - `max_uses: optional number or null`

                            Maximum number of times the tool can be used in the API request.

                            minimum: 1

                          - `response_inclusion: optional "full" or "excluded"`

                            How this tool's result blocks appear in the API response when the result was consumed by a completed code_execution call in the same turn. 'full' returns the complete content (default). 'excluded' drops the nested server_tool_use and result block pair entirely. Results from direct calls, or from code_execution calls that paused before completing, are always returned in full so they can be sent back on the next turn.

                            - `"full"`

                            - `"excluded"`

                          - `strict: optional boolean`

                            When true, guarantees schema validation on tool names and inputs

                          - `user_location: optional BetaUserLocation or null`

                            Parameters for the user's location. Used to provide more relevant search results.

                        - `BetaWebFetchTool20260318 object`

                          - `type: "web_fetch_20260318"`

                          - `name: "web_fetch"`

                            Name of the tool.

                            This is how the tool will be called by the model and in `tool_use` blocks.

                          - `allowed_callers: optional array of "direct" or "code_execution_20250825" or "code_execution_20260120" or "code_execution_20260521"`

                            - `"direct"`

                            - `"code_execution_20250825"`

                            - `"code_execution_20260120"`

                            - `"code_execution_20260521"`

                          - `allowed_domains: optional array of string or null`

                            List of domains to allow fetching from

                          - `blocked_domains: optional array of string or null`

                            List of domains to block fetching from

                          - `cache_control: optional BetaCacheControlEphemeral or null`

                            Create a cache control breakpoint at this content block.

                          - `citations: optional BetaCitationsConfigParam or null`

                            Citations configuration for fetched documents. Citations are disabled by default.

                          - `defer_loading: optional boolean`

                            If true, tool will not be included in initial system prompt. Only loaded when returned via tool_reference from tool search.

                          - `max_content_tokens: optional number or null`

                            Maximum number of tokens used by including web page text content in the context. The limit is approximate and does not apply to binary content such as PDFs.

                            minimum: 1

                          - `max_uses: optional number or null`

                            Maximum number of times the tool can be used in the API request.

                            minimum: 1

                          - `response_inclusion: optional "full" or "excluded"`

                            How this tool's result blocks appear in the API response when the result was consumed by a completed code_execution call in the same turn. 'full' returns the complete content (default). 'excluded' drops the nested server_tool_use and result block pair entirely. Results from direct calls, or from code_execution calls that paused before completing, are always returned in full so they can be sent back on the next turn.

                            - `"full"`

                            - `"excluded"`

                          - `strict: optional boolean`

                            When true, guarantees schema validation on tool names and inputs

                          - `url_sources: optional BetaWebFetchURLSources or null`

                            Which sources contribute to the set of URLs the tool may fetch. Omitted means every source.

                          - `use_cache: optional boolean`

                            Whether to use cached content. Set to false to bypass the cache and fetch fresh content. Only set to false when the user explicitly requests fresh content or when fetching rapidly-changing sources.

                        - `BetaAdvisorTool20260301 object`

                          - `type: "advisor_20260301"`

                          - `model: Model`

                            The model that will complete your prompt.

                            See [models](https://docs.anthropic.com/en/docs/models-overview) for additional details and options.

                            - `"claude-opus-5-6"`

                              Powerful intelligence for coding, knowledge work, and long-running agents

                            - `"claude-sonnet-5-6"`

                              Efficient model for coding and agents

                            - `"claude-fable-5-2"`

                              Built for the most ambitious work in coding, enterprise workflows, and the sciences

                            - `"claude-mythos-5-2"`

                              Built for the most demanding cybersecurity and life sciences research, available through verification programs

                            - `"claude-haiku-5-5"`

                              Fastest model for high-volume, real-time tasks

                            - `"claude-sonnet-5-5"`

                              Efficient model for coding and agents

                            - `"claude-fable-5-1"`

                              Frontier intelligence for ambitious tasks across coding, scientific discovery, and enterprise workflows

                            - `"claude-opus-5-5"`

                              Powerful intelligence for coding, knowledge work, and long-running agents

                            - `"claude-mythos-5-1"`

                              Our most capable model for cybersecurity and biology research, available through trusted access programs

                            - `"claude-sonnet-5"`

                              Efficient model for coding and agents

                            - `"claude-fable-5"`

                              Next generation of intelligence for the hardest knowledge work and coding problems

                            - `"claude-mythos-5"`

                              Most capable model for cybersecurity and biology research

                            - `"claude-opus-5"`

                              Powerful intelligence for long-running agents and coding

                            - `"claude-opus-4-8"`

                              Powerful intelligence for long-running agents and coding

                            - `"claude-opus-4-7"`

                              Powerful intelligence for long-running agents and coding

                            - `"claude-opus-4-6"`

                              Powerful intelligence for long-running agents and coding

                            - `"claude-sonnet-4-6"`

                              Best combination of speed and intelligence

                            - `"claude-haiku-4-5"`

                            - `"claude-haiku-4-5-20251001"`

                            - `"claude-opus-4-5"`

                              **Deprecated**: Will reach end-of-life on January 22, 2027. Please migrate to claude-opus-5-5. Visit https://docs.anthropic.com/en/docs/resources/model-deprecations for more information.

                              Powerful intelligence for long-running agents and coding

                            - `"claude-opus-4-5-20251101"`

                              **Deprecated**: Will reach end-of-life on January 22, 2027. Please migrate to claude-opus-5-5. Visit https://docs.anthropic.com/en/docs/resources/model-deprecations for more information.

                              Powerful intelligence for long-running agents and coding

                            - `string`

                          - `name: "advisor"`

                            Name of the tool.

                            This is how the tool will be called by the model and in `tool_use` blocks.

                          - `allowed_callers: optional array of "direct" or "code_execution_20250825" or "code_execution_20260120" or "code_execution_20260521"`

                            - `"direct"`

                            - `"code_execution_20250825"`

                            - `"code_execution_20260120"`

                            - `"code_execution_20260521"`

                          - `cache_control: optional BetaCacheControlEphemeral or null`

                            Create a cache control breakpoint at this content block.

                          - `caching: optional BetaCacheControlEphemeral or null`

                            Caching for the advisor's own prompt. When set, each advisor call writes a cache entry at the given TTL so subsequent calls in the same conversation read the stable prefix. When omitted, the advisor prompt is not cached.

                          - `defer_loading: optional boolean`

                            If true, tool will not be included in initial system prompt. Only loaded when returned via tool_reference from tool search.

                          - `max_tokens: optional number or null`

                            Bounds the advisor's total output (thinking + text) per call. When the advisor hits this cap, the returned advisor_result or advisor_redacted_result block carries stop_reason='max_tokens', and a truncation note is appended to the advice text the worker model sees (inside the encrypted blob in redacted mode). When set, the API also passes the advisor its remaining-token budget, so the advisor shapes its output toward the cap. When omitted, the advisor model's default output cap applies and the API doesn't pass a budget.

                            minimum: 1024

                          - `max_uses: optional number or null`

                            Maximum number of times the tool can be used in the API request.

                            minimum: 1

                          - `strict: optional boolean`

                            When true, guarantees schema validation on tool names and inputs

                        - `BetaToolSearchToolBM25_20251119 object`

                          - `type: "tool_search_tool_bm25_20251119" or "tool_search_tool_bm25"`

                            - `"tool_search_tool_bm25_20251119"`

                            - `"tool_search_tool_bm25"`

                          - `name: "tool_search_tool_bm25"`

                            Name of the tool.

                            This is how the tool will be called by the model and in `tool_use` blocks.

                          - `allowed_callers: optional array of "direct" or "code_execution_20250825" or "code_execution_20260120" or "code_execution_20260521"`

                            - `"direct"`

                            - `"code_execution_20250825"`

                            - `"code_execution_20260120"`

                            - `"code_execution_20260521"`

                          - `cache_control: optional BetaCacheControlEphemeral or null`

                            Create a cache control breakpoint at this content block.

                          - `defer_loading: optional boolean`

                            If true, tool will not be included in initial system prompt. Only loaded when returned via tool_reference from tool search.

                          - `strict: optional boolean`

                            When true, guarantees schema validation on tool names and inputs

                        - `BetaToolSearchToolRegex20251119 object`

                          - `type: "tool_search_tool_regex_20251119" or "tool_search_tool_regex"`

                            - `"tool_search_tool_regex_20251119"`

                            - `"tool_search_tool_regex"`

                          - `name: "tool_search_tool_regex"`

                            Name of the tool.

                            This is how the tool will be called by the model and in `tool_use` blocks.

                          - `allowed_callers: optional array of "direct" or "code_execution_20250825" or "code_execution_20260120" or "code_execution_20260521"`

                            - `"direct"`

                            - `"code_execution_20250825"`

                            - `"code_execution_20260120"`

                            - `"code_execution_20260521"`

                          - `cache_control: optional BetaCacheControlEphemeral or null`

                            Create a cache control breakpoint at this content block.

                          - `defer_loading: optional boolean`

                            If true, tool will not be included in initial system prompt. Only loaded when returned via tool_reference from tool search.

                          - `strict: optional boolean`

                            When true, guarantees schema validation on tool names and inputs

                        - `BetaMCPToolset object`

                          Configuration for a group of tools from an MCP server.

                          Allows configuring enabled status and defer_loading for all tools
                          from an MCP server, with optional per-tool overrides.

                          - `type: "mcp_toolset"`

                          - `mcp_server_name: string`

                            Name of the MCP server to configure tools for

                            minLength: 1, maxLength: 255

                          - `cache_control: optional BetaCacheControlEphemeral or null`

                            Create a cache control breakpoint at this content block.

                          - `configs: optional map[BetaMCPToolConfig] or null`

                            Configuration overrides for specific tools, keyed by tool name

                            - `defer_loading: optional boolean`

                            - `enabled: optional boolean`

                          - `default_config: optional BetaMCPToolDefaultConfig`

                            Default configuration applied to all tools from this server

                            - `defer_loading: optional boolean`

                            - `enabled: optional boolean`

                          - `tools: optional array of BetaMCPToolParam or null`

                            The server's tool listing, pinned: when present, the server is not asked for its tools before sampling and exactly these entries, with `default_config` and `configs` applied, are the toolset's tools. Copy it from the `mcp_tool_listing` block of an earlier response.

                            - `input_schema: map[unknown]`

                              The tool's input schema as the MCP server lists it, verbatim.

                            - `name: string`

                              The tool's name as the MCP server lists it (not prefixed with the server name).

                              minLength: 1

                            - `description: optional string or null`

                              The tool's description as the MCP server lists it.

                        - `BetaWaitTool20261101 object`

                          The tool that the model calls when it has nothing to do until a running
                          tool call has a result.

                          Declare it from the first request of a conversation, so that `tools` does not
                          change midway. A request must declare it once `messages` holds a `tool_result`
                          whose `status` is `running`, or a later result for the same call.

                          The API does not wait. After a `wait` call, send your next request when a
                          result is ready, or when any `timeout_seconds` in the `wait` call's input or
                          your `max_wait_seconds` has passed. In that request, answer the `wait` call
                          with a `tool_result` of its own, and send each ready result as a `tool_result`
                          with the `tool_use_id` of the call that it belongs to.

                          - `type: "wait_20261101"`

                          - `name: "wait"`

                            Name of the tool.

                            This is how the tool will be called by the model and in `tool_use` blocks.

                          - `cache_control: optional BetaCacheControlEphemeral or null`

                            Create a cache control breakpoint at this content block.

                          - `max_wait_seconds: optional number`

                            The longest that one wait may last, in seconds. The model is told this limit. The API does not enforce it, so your code must end the wait.

                            minimum: 1, maximum: 86400

                  - `cache_control: optional BetaCacheControlEphemeral or null`

                    Create a cache control breakpoint at this content block.

                - `BetaRequestToolRemovalBlock object`

                  Mid-conversation directive to withdraw a tool.

                  `tool` references a tool (or MCP toolset) by name: one declared in the
                  request's `tools` or defined earlier in `messages`. It is no longer
                  offered to the model from this point in the conversation onward.

                  - `type: "tool_removal"`

                  - `tool: BetaToolChangeToolReference or BetaToolChangeMCPToolReference or BetaToolChangeMCPToolsetReference`

                    - `BetaToolChangeToolReference object`

                      Reference to a single tool, by the name the model uses to call it: a
                      tool declared in `tools` or defined by an earlier `tool_addition`
                      block. Does not accept the composed `{server}_{name}` form the server
                      assigns to MCP-resolved tools; use `mcp_tool_reference` or
                      `mcp_toolset_reference` for those.

                    - `BetaToolChangeMCPToolReference object`

                      Reference to a single MCP tool by its server and remote name; the
                      same `server_name`/`name` pair `mcp_tool_use` carries.

                    - `BetaToolChangeMCPToolsetReference object`

                      Reference to every tool in the named MCP server's toolset.

                  - `cache_control: optional BetaCacheControlEphemeral or null`

                    Create a cache control breakpoint at this content block.

            - `BetaRequestToolAdditionBlock object`

              Mid-conversation directive to make a tool available.

              `tool` is a reference to a tool (or MCP toolset) declared in the
              request's `tools`. Under the `inline-tools-2026-09-15` beta it may
              instead be a reference to a tool defined earlier in `messages`, or a
              `tool_definition` object that carries an inline tool definition in
              `definition` (the same object a `tools` entry holds). An `mcp_toolset`
              definition also requires `mcp-client-2026-09-15` or a later MCP beta. The tool is
              offered to the model from this point in the conversation onward.

            - `BetaRequestToolRemovalBlock object`

              Mid-conversation directive to withdraw a tool.

              `tool` references a tool (or MCP toolset) by name: one declared in the
              request's `tools` or defined earlier in `messages`. It is no longer
              offered to the model from this point in the conversation onward.

            - `BetaMCPToolListingBlockParam object`

              The tool listing an MCP server returned while an earlier response was
              produced, as that response carried it. Send the assistant message back
              unchanged, this block included, and the server uses this listing for the
              matching `mcp_toolset` instead of asking the MCP server again.

              - `type: "mcp_tool_listing"`

              - `mcp_server_name: string`

                The name of the MCP server this listing came from, as `mcp_servers` declares it.

                minLength: 1, maxLength: 255

              - `tools: array of BetaMCPToolParam`

                The server's tools, exactly as the response listed them.

                - `input_schema: map[unknown]`

                  The tool's input schema as the MCP server lists it, verbatim.

                - `name: string`

                  The tool's name as the MCP server lists it (not prefixed with the server name).

                  minLength: 1

                - `description: optional string or null`

                  The tool's description as the MCP server lists it.

            - `BetaFallbackBlockParam object`

              A `fallback` block echoed back from a prior response.

              Accepted in `messages[].content` and not rendered into the prompt; not
              validated against the request's `fallbacks` chain or top-level `model`.

              When you send the assistant turn back, keep this block in its
              original position. The block marks the boundary between content produced
              before and after a fallback hop, and the server relies on that boundary
              to validate the turn: when thinking runs flank the boundary, omitting
              the block merges them into one span the server cannot validate (the
              request is rejected), and moving it into the middle of a single run is
              likewise rejected; between non-thinking blocks the block's placement has
              no effect on thinking validation.

              Some blocks from before the turn's final `fallback` block must be left
              out when you send the turn back, and no `tool_result` is sent for a
              `tool_use` block you left out.

              See the [refusals and fallback guide](https://platform.claude.com/docs/en/build-with-claude/refusals-and-fallback?sdk=http#continuing-the-conversation) to learn which blocks to keep.

              - `type: "fallback"`

              - `from: BetaFallbackInfoParam`

                Identifies one hop of a fallback transition.

                - `model: Model`

                  The model that will complete your prompt.

                  See [models](https://docs.anthropic.com/en/docs/models-overview) for additional details and options.

              - `to: BetaFallbackInfoParam`

                Identifies one hop of a fallback transition.

              - `trigger: optional unknown`

                The response block's `trigger`, echoed verbatim. Accepted and ignored by the server; any object or `null` is allowed.

        - `role: "user"`

      - `BetaAssistantMessageParam object`

        - `content: BetaMessageContentParam`

        - `role: "assistant"`

      - `BetaSystemMessageParam object`

        - `role: "system"`

        - `clear_at: optional "next_user_message" or "never" or null`

          How long this system message's text stays in front of the model. `"never"` (the default) renders it on every request that includes it. `"next_user_message"` renders it only for the user turn it follows: once a later `role: "user"` message exists in `messages` the message stays in the array (send it unchanged) but is no longer shown to the model. Only permitted on `role: "system"` messages.

          - `"next_user_message"`

          - `"never"`

        - `content: optional string or array of BetaTextBlockParam or BetaRequestToolAdditionBlock or BetaRequestToolRemovalBlock`

          - `string`

          - `Blocks = array of BetaTextBlockParam or BetaRequestToolAdditionBlock or BetaRequestToolRemovalBlock`

            - `BetaTextBlockParam object`

            - `BetaRequestToolAdditionBlock object`

              Mid-conversation directive to make a tool available.

              `tool` is a reference to a tool (or MCP toolset) declared in the
              request's `tools`. Under the `inline-tools-2026-09-15` beta it may
              instead be a reference to a tool defined earlier in `messages`, or a
              `tool_definition` object that carries an inline tool definition in
              `definition` (the same object a `tools` entry holds). An `mcp_toolset`
              definition also requires `mcp-client-2026-09-15` or a later MCP beta. The tool is
              offered to the model from this point in the conversation onward.

            - `BetaRequestToolRemovalBlock object`

              Mid-conversation directive to withdraw a tool.

              `tool` references a tool (or MCP toolset) by name: one declared in the
              request's `tools` or defined earlier in `messages`. It is no longer
              offered to the model from this point in the conversation onward.

        - `output_config: optional BetaSystemMessageOutputConfig or null`

          Per-message output configuration on a role:"system" input message.

          Fields here apply per-turn; `format` remains top-level only. An
          empty `{}` is accepted on a message that carries content; a message
          with neither content nor output_config fields is rejected.

          - `effort: optional "low" or "medium" or "high" or 2 more or null`

            How much effort the model should put into its response. Higher effort levels may result in more thorough analysis but take longer.

            Valid values are `low`, `medium`, `high`, `xhigh`, or `max`.

            - `"low"`

            - `"medium"`

            - `"high"`

            - `"xhigh"`

            - `"max"`

    - `model: Model`

      The model that will complete your prompt.

      See [models](https://docs.anthropic.com/en/docs/models-overview) for additional details and options.

    - `billing_policy: optional BetaBillingPolicy or null`

      Declares which organization is billed for this request. `{"type": "billing_policy", "bill_to": "user_profile"}` bills the customer behind the user profile named in the `anthropic-user-profile-id` header, instead of your organization. If that customer has not linked an Anthropic organization to the profile, or has not allowed your organization to bill it, the request is rejected rather than billed to you. Omit the field, or send `"bill_to": "self"` (the default), to be billed as usual.

      Message Batches does not currently support billing the customer behind a user profile. In a batch, omit the field or send `"bill_to": "self"`. A request in a batch that sets `"bill_to": "user_profile"` gets an `errored` result with an `invalid_request_error`, nobody is billed for it, and the batch's other requests run as usual.

      - `type: "billing_policy"`

      - `bill_to: optional BetaBillTo`

        Who is billed. `self`, the default, bills your organization, as if `billing_policy` were omitted. `user_profile` bills the customer behind the user profile the request names; if that customer has not linked an Anthropic organization to the profile, or has not allowed your organization to bill it, the request is rejected rather than billed to you.

        - `"self"`

        - `"user_profile"`

    - `cache_control: optional BetaCacheControlEphemeral or null`

      Top-level cache control automatically applies a cache_control marker to the last cacheable block in the request.

    - `compaction: optional BetaCompactionConfig or null`

      Compaction configuration.

      When set on `POST /v1/messages`, the request is a compaction request: the conversation in `messages` is summarized and the response holds only the resulting `compaction` block (`stop_reason` `"compaction"`), which later requests send first in `messages` in place of the messages it summarizes. `POST /v1/messages/count_tokens` accepts this parameter and ignores it: the count it returns is for the conversation in `messages` as sent. Cannot be combined with `context_management`.

      - `type: "summarize"`

      - `instructions: optional string or null`

        Replaces the server's default summarization prompt for this request. An empty or whitespace-only value counts as absent.

        maxLength: 16384

    - `container: optional BetaContainerParams or string or null`

      Container identifier for reuse across requests.

      - `BetaContainerParams object`

        Container parameters with skills to be loaded.

        - `id: optional string or null`

          Container id

        - `skills: optional array of BetaSkillParams or null`

          List of skills to load in the container

          maxItems: 20

          - `type: "anthropic" or "custom"`

            Type of skill - either 'anthropic' (built-in) or 'custom' (user-defined)

            - `"anthropic"`

            - `"custom"`

          - `skill_id: string`

            Skill ID

            minLength: 1, maxLength: 64

          - `version: optional string`

            Skill version or 'latest' for most recent version

            minLength: 1, maxLength: 64

      - `string`

    - `context_management: optional BetaContextManagementConfig or null`

      Context management configuration.

      This allows you to control how Claude manages context across multiple requests, such as whether to clear function results or not.

      - `edits: optional array of BetaClearToolUses20250919Edit or BetaClearThinking20251015Edit or BetaCompact20260112Edit`

        List of context management edits to apply

        - `BetaClearToolUses20250919Edit object`

          - `type: "clear_tool_uses_20250919"`

          - `clear_at_least: optional BetaInputTokensClearAtLeast or null`

            Minimum number of tokens that must be cleared when triggered. Context will only be modified if at least this many tokens can be removed.

            - `type: "input_tokens"`

            - `value: number`

              minimum: 0

          - `clear_tool_inputs: optional boolean or array of string or null`

            Whether to clear all tool inputs (bool) or specific tool inputs to clear (list)

            - `boolean`

            - `array of string`

          - `exclude_tools: optional array of string or null`

            Tool names whose uses are preserved from clearing

          - `keep: optional BetaToolUsesKeep`

            Number of tool uses to retain in the conversation

            - `type: "tool_uses"`

            - `value: number`

              minimum: 0

          - `trigger: optional BetaInputTokensTrigger or BetaToolUsesTrigger`

            Condition that triggers the context management strategy

            - `BetaInputTokensTrigger object`

              - `type: "input_tokens"`

              - `value: number`

                minimum: 1

            - `BetaToolUsesTrigger object`

              - `type: "tool_uses"`

              - `value: number`

                minimum: 1

        - `BetaClearThinking20251015Edit object`

          - `type: "clear_thinking_20251015"`

          - `keep: optional BetaThinkingTurns or BetaAllThinkingTurns or "all"`

            Number of most recent assistant turns to keep thinking blocks for. Older turns will have their thinking blocks removed.

            - `BetaThinkingTurns object`

              - `type: "thinking_turns"`

              - `value: number`

                minimum: 1

            - `BetaAllThinkingTurns object`

              - `type: "all"`

            - `"all"`

        - `BetaCompact20260112Edit object`

          Automatically compact older context when reaching the configured trigger threshold.

          - `type: "compact_20260112"`

          - `instructions: optional string or null`

            Additional instructions for summarization.

          - `pause_after_compaction: optional boolean`

            Whether to pause after compaction and return the compaction block to the user.

          - `trigger: optional BetaInputTokensTrigger or null`

            When to trigger compaction. Defaults to 150000 input tokens.

    - `diagnostics: optional BetaDiagnosticsParam or null`

      Request-level diagnostics. Supply `previous_message_id` to have the response include `diagnostics.cache_miss_reason` explaining any prompt-cache divergence from that prior request.

      - `previous_message_id: optional string or null`

        The `id` (`msg_...`) from this client's previous /v1/messages response. The server compares that request's prompt fingerprint against this one and returns `diagnostics.cache_miss_reason` when the prompt-cache prefix could not be reused. Pass `null` on the first turn to opt in without a prior message to compare.

        maxLength: 256

    - `fallback_credit_token: optional string or BetaFallbackCreditTokenParam or null`

      The `fallback_credit_token` from a prior refusal's `stop_details`.

      When a preceding request was refused and returned a `fallback_credit_token`,
      pass that code here on the retry to have the retry's cache-creation tokens
      for the prefix that was warm on the refused model billed at the cache-read
      rate. Must be redeemed by the same organization and workspace, with the same
      request body (optionally extended by one appended `assistant` message whose
      content is the partial text — with any trailing whitespace stripped from
      the final text block — and paired server-tool blocks streamed before the
      refusal; the appended-assistant form is not available for requests with
      `output_format` set or forced `tool_choice`), on an eligible fallback
      model, on the same platform,
      and within 5 minutes of the refusal; a mismatch is a 400. A token minted
      mid-server-tool-loop whose partial content was continuable may only be
      redeemed with the appended-assistant form — if an exact-body retry is
      rejected with a 400 saying the token must be redeemed by continuing the
      partial response, retry with the appended-assistant form instead.

      When the appended-assistant form is used on a model that otherwise disallows
      assistant-turn prefill, this token also authorizes that one prefill.

      - `string`

      - `BetaFallbackCreditTokenParam object`

        Object form of `fallback_credit_token`: the token plus a redemption
        mode.

        Requires `anthropic-beta: fallback-credit-2026-07-01`; without that
        header the field accepts the bare string only. The bare string and the
        mode-less object are equivalent (both select `strict`), so wrapping
        an existing token changes nothing by itself.

        - `token: string`

          The opaque `fallback_credit_token` from a prior refusal's `stop_details` — the same string the bare-string form carries.

          minLength: 1, maxLength: 2048

        - `mode: optional "strict" or "best_effort"`

          How a failing token affects the retry. `strict` (the default, and the bare-string behavior): a failing redemption is a 400 and the retry is not served. `best_effort`: the retry is served either way — a token-layer failure no longer rejects the request; the retry proceeds at normal price and the outcome is reported on the response's `usage.fallback_credit`. Two failures stay hard in both modes: a malformed token, and combining `fallback_credit_token` with `fallbacks`.

          - `"strict"`

          - `"best_effort"`

    - `fallbacks: optional BetaFallbacksParam or null`

      Opt-in server-side retry on one or more substitute models when the requested model declines for policy reasons. Tried in order: if the first entry also declines, the second is tried, and so on. Some models don't support fallbacks; on those models, a list of fallback models returns a 400 error. See [Server-side fallback](https://platform.claude.com/docs/en/build-with-claude/refusals-and-fallback?sdk=http#server-side-fallback). The string "default" requests the requested model's server-defined default fallback configuration. On a model that doesn't support fallbacks, the request runs on the requested model alone, so a declined request stays declined.

      - `array of BetaFallbackParam`

        - `model: Model`

          The model that will complete your prompt.

          See [models](https://docs.anthropic.com/en/docs/models-overview) for additional details and options.

        - `max_tokens: optional number or null`

          The `max_tokens` for the fallback attempt that uses this `fallbacks` entry's `model`, in place of the request's `max_tokens`. If you leave it out or set it to `null`, the attempt uses the request's `max_tokens`.

          See the [refusals and fallback guide](https://platform.claude.com/docs/en/build-with-claude/refusals-and-fallback?sdk=http#naming-your-own-fallback-models) to learn more about fallback entries.

        - `output_config: optional BetaOutputConfig or null`

          Output parameters for the fallback attempt that uses this `fallbacks` entry's `model`, combined with the request's `output_config` one field at a time.

          - `format`: If you leave it out, the attempt uses the request's `format`. If you set it to `null`, the attempt runs without a format.
          - `effort`: If you leave it out, the attempt uses the request's `effort` when `model` supports that level with the attempt's `thinking`. If the request doesn't set `effort`, if `model` doesn't support the level, or if you set `effort` to `null`, the attempt runs at the default effort of `model`.
          - `task_budget`: If you leave it out, the attempt uses the request's `task_budget` when `model` accepts a task budget of that size. If the request doesn't set `task_budget`, if `model` doesn't accept it, or if you set `task_budget` to `null`, the attempt runs without a task budget.

          Set `output_config` to `null` to run the attempt without a format or a task budget, at the default effort of `model`.

          These rules apply with the `server-side-fallback-2026-07-01` beta header.

          - `effort: optional "low" or "medium" or "high" or 2 more or null`

            How much effort the model should put into its response. Higher effort levels may result in more thorough analysis but take longer.

            Valid values are `low`, `medium`, `high`, `xhigh`, or `max`.

            - `"low"`

            - `"medium"`

            - `"high"`

            - `"xhigh"`

            - `"max"`

          - `format: optional BetaJSONOutputFormat or null`

            A schema to specify Claude's output format in responses. See [structured outputs](https://platform.claude.com/docs/en/build-with-claude/structured-outputs?sdk=http)

            - `type: "json_schema"`

            - `schema: map[unknown]`

              The JSON schema of the format

          - `task_budget: optional BetaTokenTaskBudget or null`

            Configuration for token budget tracking across contexts.

            - `type: "tokens"`

              The budget type. Currently only 'tokens' is supported.

            - `total: number`

              Total token budget across all contexts in the session.

              minimum: 1024

            - `remaining: optional number or null`

              Remaining tokens in the budget. Use this to track usage across contexts when implementing compaction client-side. Defaults to total if not provided.

              minimum: 0

        - `speed: optional "standard" or "fast" or null`

          The inference speed mode for the fallback attempt that uses this `fallbacks` entry's `model`. If you leave it out, the attempt runs at `fast` speed only when the request sets `speed` to `fast` and your organization can use fast mode on `model`.

          Otherwise, or when you set this field to `null`, the attempt runs at `standard` speed.

          These rules apply with the `server-side-fallback-2026-07-01` beta header.

          - `"standard"`

          - `"fast"`

        - `thinking: optional BetaThinkingConfigEnabled or BetaThinkingConfigDisabled or BetaThinkingConfigBetweenTools or BetaThinkingConfigAdaptive or null`

          The thinking configuration for the fallback attempt that uses this `fallbacks` entry's `model`. If you leave it out, the attempt uses the request's `thinking` when `model` supports that thinking `type`.

          If you leave it out and the request's thinking `type` is `between_tools` but `model` doesn't support `between_tools`, the attempt uses `disabled` if `model` supports it. Otherwise, if `model` doesn't support the request's thinking `type`, if the request doesn't set `thinking`, or if you set this field to `null`, the attempt uses the thinking `type` that `model` uses when a request leaves out `thinking`. The request's `thinking.display` still applies where `model` allows it.

          These rules apply with the `server-side-fallback-2026-07-01` beta header.

          - `BetaThinkingConfigEnabled object`

            - `type: "enabled"`

            - `budget_tokens: number`

              Determines how many tokens Claude can use for its internal reasoning process. Larger budgets can enable more thorough analysis for complex problems, improving response quality.

              Must be ≥1024 and less than `max_tokens`.

              See [extended thinking](https://platform.claude.com/docs/en/build-with-claude/extended-thinking?sdk=http) for details.

              minimum: 1024

            - `block_binding: optional BetaThinkingBlockBinding or null`

              Controls for block binding: what happens when a thinking block this request sends back fails the conversation check. `null`, absent or an empty object means every default.

              - `prefix_mismatch_behavior: optional BetaThinkingPrefixMismatchBehavior or null`

                "error" (default) | "drop_block". What happens when a thinking block in `messages` fails the conversation check (it was created in a different conversation, or the messages before it have changed since). "error" fails the request with a 400 error. "drop_block" removes the failing blocks and the request proceeds; each removal is reported in `input_transformations`.

                - `"error"`

                - `"drop_block"`

            - `display: optional "summarized" or "omitted" or "updates" or "titles" or null`

              Controls how thinking content appears in the response. When set to `summarized`, thinking is returned normally. When set to `omitted`, thinking content is redacted but a signature is returned for multi-turn continuity. The default depends on the model; see [Controlling thinking display](https://platform.claude.com/docs/en/build-with-claude/thinking?sdk=http#controlling-thinking-display).

              - `"summarized"`

              - `"omitted"`

              - `"updates"`

              - `"titles"`

          - `BetaThinkingConfigDisabled object`

            - `type: "disabled"`

          - `BetaThinkingConfigBetweenTools object`

            - `type: "between_tools"`

          - `BetaThinkingConfigAdaptive object`

            - `type: "adaptive"`

            - `block_binding: optional BetaThinkingBlockBinding or null`

              Controls for block binding: what happens when a thinking block this request sends back fails the conversation check. `null`, absent or an empty object means every default.

            - `display: optional "summarized" or "omitted" or "updates" or "titles" or null`

              Controls how thinking content appears in the response. When set to `summarized`, thinking is returned normally. When set to `omitted`, thinking content is redacted but a signature is returned for multi-turn continuity. The default depends on the model; see [Controlling thinking display](https://platform.claude.com/docs/en/build-with-claude/thinking?sdk=http#controlling-thinking-display).

              - `"summarized"`

              - `"omitted"`

              - `"updates"`

              - `"titles"`

      - `"default"`

    - `inference_geo: optional string or null`

      Specifies the geographic region for inference processing. If not specified, the workspace's `default_inference_geo` is used.

    - `mcp_servers: optional array of BetaRequestMCPServerURLDefinition`

      MCP servers to be utilized in this request

      maxItems: 20

      - `type: "url"`

      - `name: string`

      - `url: string`

      - `authorization_token: optional string or null`

      - `tool_configuration: optional BetaRequestMCPServerToolConfiguration or null`

        - `allowed_tools: optional array of string or null`

        - `enabled: optional boolean or null`

    - `metadata: optional BetaMetadata`

      An object describing metadata about the request.

      - `user_id: optional string or null`

        An external identifier for the user who is associated with the request.

        This should be a uuid, hash value, or other opaque identifier. Anthropic may use this id to help detect abuse. Do not include any identifying information such as name, email address, or phone number.

        maxLength: 512

    - `output_config: optional BetaOutputConfig`

      Configuration options for the model's output, such as the output format.

    - `resumption: optional BetaResumptionParam or null`

      With `{"type": "enabled"}`, a response that stops at `max_tokens`, the server timeout, `pause_turn` or a refusal leaves any incomplete block out of `content`, and `stop_details.resumption` says whether a token continues the turn. After a refusal, the token is for another model. `{"type": "disabled"}`, the default, returns no token.

      - `BetaResumptionEnabled object`

        Pause the turn at a limit.

        - `type: "enabled"`

        - `token: optional string or null`

          The token in `stop_details.resumption` of the response that this request continues.

      - `BetaResumptionDisabled object`

        End the response at a limit.

        - `type: "disabled"`

    - `server_timeout_minutes: optional number or null`

      How many minutes the server works on the request: an integer from 15 to 60. The default is 60. The value is an upper bound and is not precise. A request that is still running at the timeout ends in a `timeout_error`. With `resumption` enabled, it ends with `stop_reason: "server_timeout"` instead, unless it has no new output or the server cannot stop it cleanly. A client that enables `resumption` can set its own timeout to the same value.

      minimum: 15, maximum: 60

    - `service_tier: optional "auto" or "standard_only"`

      Determines whether to use priority capacity (if available) or standard capacity for this request.

      Anthropic offers different levels of service for your API requests. See [service-tiers](https://platform.claude.com/docs/en/api/service-tiers?sdk=http) for details.

      - `"auto"`

      - `"standard_only"`

    - `speed: optional "standard" or "fast" or null`

      The inference speed mode for this request. `"fast"` enables high output-tokens-per-second inference.

      Some models require the `fast-mode-2026-02-01` beta header when `speed` is `"fast"`. See [fast mode](https://platform.claude.com/docs/en/build-with-claude/fast-mode?sdk=http) for which models.

      - `"standard"`

      - `"fast"`

    - `stop_sequences: optional array of string`

      Custom text sequences that will cause the model to stop generating.

      Our models will normally stop when they have naturally completed their turn, which will result in a response `stop_reason` of `"end_turn"`.

      If you want the model to stop generating when it encounters custom strings of text, you can use the `stop_sequences` parameter. If the model encounters one of the custom sequences, the response `stop_reason` value will be `"stop_sequence"` and the response `stop_sequence` value will contain the matched stop sequence.

    - `stream: optional boolean`

      Whether to incrementally stream the response using server-sent events. When `true`, SDKs return a raw event stream.

      In the TypeScript, Python and Ruby SDKs, the recommended way to stream is `messages.stream()`. It sets `stream` for you and accumulates the events into the final message. See [Streaming with SDKs](https://platform.claude.com/docs/en/build-with-claude/streaming?sdk=http#streaming-with-sdks) for an example in each language.

    - `system: optional string or array of BetaTextBlockParam`

      System prompt.

      A system prompt is a way of providing context and instructions to Claude, such as specifying a particular goal or role. See our [guide to system prompts](https://platform.claude.com/docs/en/build-with-claude/prompt-engineering/claude-prompting-best-practices?sdk=http#give-claude-a-role).

      - `string`

      - `array of BetaTextBlockParam`

        - `type: "text"`

        - `text: string`

          minLength: 1

        - `cache_control: optional BetaCacheControlEphemeral or null`

          Create a cache control breakpoint at this content block.

        - `citations: optional array of BetaTextCitationParam or null`

    - `thinking: optional BetaThinkingConfigParam`

      Configuration for Claude's thinking.

      With `{"type": "adaptive"}`, Claude decides when and how much to think. With `{"type": "enabled"}` (manual extended thinking), you set a `budget_tokens` of at least 1,024. Thinking tokens count toward your `max_tokens` limit.

      Which `type` values are accepted, and what happens when you omit `thinking`, depend on the model. See [thinking](https://platform.claude.com/docs/en/build-with-claude/thinking?sdk=http#configuring-thinking) for each model's behavior.

      - `BetaThinkingConfigEnabled object`

      - `BetaThinkingConfigDisabled object`

      - `BetaThinkingConfigBetweenTools object`

      - `BetaThinkingConfigAdaptive object`

    - `thread: optional BetaMessageThreadParam or null`

      Server-held conversation state (a Thread). `{"type": "create"}` asks the server to hold this conversation's state under the response's `id`; `{"type": "continue", "previous_message_id": ...}` resumes from a previous response so only the new turn's messages are sent. The response shape is unchanged.

      - `BetaThreadCreateParams object`

        Start holding conversation state under this response's `id`.

        - `type: "create"`

      - `BetaThreadContinueParams object`

        Resume from the response named by `previous_message_id`.

        - `type: "continue"`

        - `previous_message_id: string`

          The `id` of the previous response in this Thread.

    - `tool_choice: optional BetaToolChoice`

      How the model should use the provided tools. The model can use a specific tool, any available tool, decide by itself, or not use tools at all.

      - `BetaToolChoiceAuto object`

        The model will automatically decide whether to use tools.

        - `type: "auto"`

        - `disable_parallel_tool_use: optional boolean`

          Whether to disable parallel tool use.

          Defaults to `false`. If set to `true`, the model will output at most one tool use.

      - `BetaToolChoiceAny object`

        The model will use any available tools.

        - `type: "any"`

        - `disable_parallel_tool_use: optional boolean`

          Whether to disable parallel tool use.

          Defaults to `false`. If set to `true`, the model will output exactly one tool use.

      - `BetaToolChoiceTool object`

        The model will use the specified tool with `tool_choice.name`.

        - `type: "tool"`

        - `name: string`

          The name of the tool to use.

        - `disable_parallel_tool_use: optional boolean`

          Whether to disable parallel tool use.

          Defaults to `false`. If set to `true`, the model will output exactly one tool use.

      - `BetaToolChoiceNone object`

        The model will not be allowed to use tools.

        - `type: "none"`

    - `tools: optional array of BetaToolUnion`

      Definitions of tools that the model may use.

      If you include `tools` in your API request, the model may return `tool_use` content blocks that represent the model's use of those tools. You can then run those tools using the tool input generated by the model and then optionally return results back to the model using `tool_result` content blocks.

      There are two types of tools: **client tools** and **server tools**. The behavior described below applies to client tools. For [server tools](https://platform.claude.com/docs/en/agents-and-tools/tool-use/server-tools?sdk=http), see their individual documentation as each has its own behavior (e.g., the [web search tool](https://platform.claude.com/docs/en/agents-and-tools/tool-use/web-search-tool?sdk=http)).

      Each tool definition includes:

      * `name`: Name of the tool.
      * `description`: Optional, but strongly-recommended description of the tool.
      * `input_schema`: [JSON schema](https://json-schema.org/draft/2020-12) for the tool `input` shape that the model will produce in `tool_use` output content blocks.

      For example, if you defined `tools` as:

      ```json
      [
        {
          "name": "get_stock_price",
          "description": "Get the current stock price for a given ticker symbol.",
          "input_schema": {
            "type": "object",
            "properties": {
              "ticker": {
                "type": "string",
                "description": "The stock ticker symbol, e.g. AAPL for Apple Inc."
              }
            },
            "required": ["ticker"]
          }
        }
      ]
      ```

      And then asked the model "What's the S&P 500 at today?", the model might produce `tool_use` content blocks in the response like this:

      ```json
      [
        {
          "type": "tool_use",
          "id": "toolu_01D7FLrfh4GYq7yT1ULFeyMV",
          "name": "get_stock_price",
          "input": { "ticker": "^GSPC" }
        }
      ]
      ```

      You might then run your `get_stock_price` tool with `{"ticker": "^GSPC"}` as an input, and return the following back to the model in a subsequent `user` message:

      ```json
      [
        {
          "type": "tool_result",
          "tool_use_id": "toolu_01D7FLrfh4GYq7yT1ULFeyMV",
          "content": "259.75 USD"
        }
      ]
      ```

      Tools can be used for workflows that include running client-side tools and functions, or more generally whenever you want the model to produce a particular JSON structure of output.

      See our [guide](https://platform.claude.com/docs/en/agents-and-tools/tool-use/overview?sdk=http) for more details.

      - `BetaTool object`

      - `BetaToolBash20241022 object`

      - `BetaToolBash20250124 object`

      - `BetaCodeExecutionTool20250522 object`

      - `BetaCodeExecutionTool20250825 object`

      - `BetaCodeExecutionTool20260120 object`

        A `tools` entry for the code execution tool, version `code_execution_20260120`. It adds REPL state persistence to version `code_execution_20250825`.

        REPL state persistence applies with programmatic tool calling. With it, the Python interpreter state, such as variable bindings, persists across requests that reuse the container.

        See the [code execution tool guide](https://platform.claude.com/docs/en/agents-and-tools/tool-use/code-execution-tool?sdk=http#tool-versions) to learn what each tool version adds.

      - `BetaCodeExecutionTool20260521 object`

        Code execution tool with REPL state persistence.

      - `BetaBrowserToolset20260801 object`

        The browser toolset: a single `tools[]` entry (carrying no
        `name`) that declares the browser tool family. The model is served
        the family's tool with any members disabled via `configs` removed
        from its schema.

      - `BetaToolComputerUse20241022 object`

      - `BetaMemoryTool20250818 object`

      - `BetaToolComputerUse20250124 object`

      - `BetaToolTextEditor20241022 object`

      - `BetaToolComputerUse20251124 object`

      - `BetaComputerToolset20260801 object`

        The computer toolset: a single `tools[]` entry (carrying no
        `name`) that declares the computer tool family. The model is
        served the family's tool with any members disabled via `configs`
        removed from its schema. Every member is enabled by default, zoom
        included. The single-tool options `display_number` and
        `enable_zoom` are not fields of a toolset entry — it carries only
        `type`, `configs`, and `cache_control`; zoom is controlled
        via `configs.zoom.enabled`.

      - `BetaToolTextEditor20250124 object`

      - `BetaToolTextEditor20250429 object`

      - `BetaToolTextEditor20250728 object`

      - `BetaWebSearchTool20250305 object`

      - `BetaWebFetchTool20250910 object`

      - `BetaWebSearchTool20260209 object`

      - `BetaWebFetchTool20260209 object`

      - `BetaWebFetchTool20260309 object`

        Web fetch tool with use_cache parameter for bypassing cached content.

      - `BetaWebSearchTool20260318 object`

      - `BetaWebFetchTool20260318 object`

      - `BetaAdvisorTool20260301 object`

      - `BetaToolSearchToolBM25_20251119 object`

      - `BetaToolSearchToolRegex20251119 object`

      - `BetaMCPToolset object`

        Configuration for a group of tools from an MCP server.

        Allows configuring enabled status and defer_loading for all tools
        from an MCP server, with optional per-tool overrides.

      - `BetaWaitTool20261101 object`

        The tool that the model calls when it has nothing to do until a running
        tool call has a result.

        Declare it from the first request of a conversation, so that `tools` does not
        change midway. A request must declare it once `messages` holds a `tool_result`
        whose `status` is `running`, or a later result for the same call.

        The API does not wait. After a `wait` call, send your next request when a
        result is ready, or when any `timeout_seconds` in the `wait` call's input or
        your `max_wait_seconds` has passed. In that request, answer the `wait` call
        with a `tool_result` of its own, and send each ready result as a `tool_result`
        with the `tool_use_id` of the call that it belongs to.

    - `output_format: optional BetaJSONOutputFormat or null`

      **Deprecated**: Use `output_config.format` instead. This parameter will be removed in a future release.

      A schema to specify Claude's output format in responses. `output_config.format` replaces this parameter. See [structured outputs](https://platform.claude.com/docs/en/build-with-claude/structured-outputs?sdk=http)

#### Returns

- `BetaMessageBatch object`

  - `type: "message_batch"`

    Object type.

    For Message Batches, this is always `"message_batch"`.

    default: message_batch

  - `id: string`

    Unique object identifier.

    The format and length of IDs may change over time.

  - `archived_at: string or null`

    RFC 3339 datetime string representing the time at which the Message Batch was archived and its results became unavailable.

    format: date-time

  - `cancel_initiated_at: string or null`

    RFC 3339 datetime string representing the time at which cancellation was initiated for the Message Batch. Specified only if cancellation was initiated.

    format: date-time

  - `created_at: string`

    RFC 3339 datetime string representing the time at which the Message Batch was created.

    format: date-time

  - `ended_at: string or null`

    RFC 3339 datetime string representing the time at which processing for the Message Batch ended. Specified only once processing ends.

    Processing ends when every request in a Message Batch has either succeeded, errored, canceled, or expired.

    format: date-time

  - `expires_at: string`

    RFC 3339 datetime string representing the time at which the Message Batch will expire and end processing, which is 24 hours after creation.

    format: date-time

  - `processing_status: "in_progress" or "canceling" or "ended"`

    Processing status of the Message Batch.

    - `"in_progress"`

    - `"canceling"`

    - `"ended"`

  - `request_counts: BetaMessageBatchRequestCounts`

    Tallies requests within the Message Batch, categorized by their status.

    Requests start as `processing` and move to one of the other statuses only once processing of the entire batch ends. The sum of all values always matches the total number of requests in the batch.

    - `canceled: number`

      Number of requests in the Message Batch that have been canceled.

      This is zero until processing of the entire Message Batch has ended.

      default: 0

    - `errored: number`

      Number of requests in the Message Batch that encountered an error.

      This is zero until processing of the entire Message Batch has ended.

      default: 0

    - `expired: number`

      Number of requests in the Message Batch that have expired.

      This is zero until processing of the entire Message Batch has ended.

      default: 0

    - `processing: number`

      Number of requests in the Message Batch that are processing.

      default: 0

    - `succeeded: number`

      Number of requests in the Message Batch that have completed successfully.

      This is zero until processing of the entire Message Batch has ended.

      default: 0

  - `results_url: string or null`

    URL to a `.jsonl` file containing the results of the Message Batch requests. Specified only once processing ends.

    Results in the file are not guaranteed to be in the same order as requests. Use the `custom_id` field to match results to requests.

#### Errors

Any method can also return the general [HTTP errors](https://platform.claude.com/docs/en/api/errors?sdk=http).

Each code below is the value of `error.details.error_code` in the response body.

- `claude_code_key_creator_not_member` (HTTP status 400)

  The API key belongs to the Claude Code workspace, and the user who created it is no longer a member of the organization or of that workspace.

- `cmek_key_disabled` (HTTP status 400)

  The workspace's customer-managed encryption key is disabled or revoked. Re-enable the key, then retry.

- `organization_on_hold` (HTTP status 400)

  Anthropic has disabled the organization for trust and safety reasons. An organization disabled for any other reason, such as billing, does not get this code. `appeal_url`, when present, is where the organization can appeal.

- `workspace_human_review_disabled` (HTTP status 400)

  The request's Workspace has Human Review turned off, and this operation is not available there. Use a Workspace with Human Review on.

- `linked_billing_required` (HTTP status 403)

  The organization can only send requests that are billed to a customer through Linked billing. This request doesn't bill a user profile, or it bills one that's linked to the organization itself. Set `billing_policy.bill_to` to `"user_profile"` and name the customer's user profile in the `anthropic-user-profile-id` header.

- `enforced_spend_limit_reached` (HTTP status 429)

  The organization has crossed the monthly API usage threshold of its API tier.

#### Example

```bash
curl https://api.anthropic.com/v1/messages/batches \
    -H 'Content-Type: application/json' \
    -H 'anthropic-version: 2026-10-21' \
    -H "Authorization: Bearer $ANTHROPIC_API_KEY" \
    -d '{
          "requests": [
            {
              "custom_id": "my-custom-id-1",
              "params": {
                "max_tokens": 1024,
                "messages": [
                  {
                    "content": "Hello, world",
                    "role": "user"
                  }
                ],
                "model": "claude-opus-5-5"
              }
            }
          ]
        }'
```

##### Response (200)

```json
{
  "id": "msgbatch_013Zva2CMHLNnXjNJJKqJ2EF",
  "archived_at": "2024-08-20T18:37:24.100435Z",
  "cancel_initiated_at": "2024-08-20T18:37:24.100435Z",
  "created_at": "2024-08-20T18:37:24.100435Z",
  "ended_at": "2024-08-20T18:37:24.100435Z",
  "expires_at": "2024-08-20T18:37:24.100435Z",
  "processing_status": "in_progress",
  "request_counts": {
    "canceled": 10,
    "errored": 30,
    "expired": 10,
    "processing": 100,
    "succeeded": 50
  },
  "results_url": "https://api.anthropic.com/v1/messages/batches/msgbatch_013Zva2CMHLNnXjNJJKqJ2EF/results",
  "type": "message_batch"
}
```

#### Example (Claude Platform on AWS)

```bash
curl https://aws-external-anthropic.$AWS_REGION.api.aws/v1/messages/batches \
    -H 'Content-Type: application/json' \
    -H 'anthropic-version: 2026-10-21' \
    --aws-sigv4 "aws:amz:$AWS_REGION:aws-external-anthropic" \
    --user "$AWS_ACCESS_KEY_ID:$AWS_SECRET_ACCESS_KEY" \
    -H "x-amz-security-token: $AWS_SESSION_TOKEN" \
    -H "anthropic-workspace-id: $ANTHROPIC_AWS_WORKSPACE_ID" \
    -d '{
          "requests": [
            {
              "custom_id": "my-custom-id-1",
              "params": {
                "max_tokens": 1024,
                "messages": [
                  {
                    "content": "Hello, world",
                    "role": "user"
                  }
                ],
                "model": "claude-opus-5-5"
              }
            }
          ]
        }'
```

#### Example (Google Cloud, Anthropic managed)

```bash
curl https://claude.googleapis.com/v1/projects/$ANTHROPIC_GOOGLE_CLOUD_PROJECT/locations/global/workspaces/$ANTHROPIC_GOOGLE_CLOUD_WORKSPACE_ID/invoke/v1/messages/batches \
    -H 'Content-Type: application/json' \
    -H 'anthropic-version: 2026-10-21' \
    -H "Authorization: Bearer $(gcloud auth application-default print-access-token)" \
    -d '{
          "requests": [
            {
              "custom_id": "my-custom-id-1",
              "params": {
                "max_tokens": 1024,
                "messages": [
                  {
                    "content": "Hello, world",
                    "role": "user"
                  }
                ],
                "model": "claude-opus-5-5"
              }
            }
          ]
        }'
```

### Retrieve a Message Batch

**GET** `/v1/messages/batches/{message_batch_id}`

This endpoint is idempotent and can be used to poll for Message Batch completion. To access the results of a Message Batch, make a request to the `results_url` field in the response.

Learn more about the Message Batches API in our [user guide](https://platform.claude.com/docs/en/build-with-claude/batch-processing?sdk=http)

#### Path parameters

- `message_batch_id: string`

  ID of the Message Batch.

#### Headers

- `"anthropic-version": optional string`

  The version of the Claude API you want to use.

  Read more about versioning and our version history [here](https://platform.claude.com/docs/en/api/versioning?sdk=http).

- `"anthropic-beta": optional array of AnthropicBeta`

  Optional header to specify the beta version(s) you want to use.

  - `string`

  - `"computer-use-2024-10-22"`

  - `"computer-use-2025-01-24"`

  - `"output-128k-2025-02-19"`

  - `"mcp-client-2025-04-04"`

  - `"mcp-client-2025-11-20"`

  - `"dev-full-thinking-2025-05-14"`

  - `"interleaved-thinking-2025-05-14"`

  - `"code-execution-2025-05-22"`

  - `"context-1m-2025-08-07"`

  - `"context-management-2025-06-27"`

  - `"model-context-window-exceeded-2025-08-26"`

  - `"fast-mode-2026-02-01"`

  - `"output-300k-2026-03-24"`

  - `"user-profiles-2026-03-24"`

  - `"user-profiles-2026-08-18"`

  - `"user-profiles-2026-09-04"`

  - `"advisor-tool-2026-03-01"`

  - `"managed-agents-2026-04-01"`

  - `"dreaming-2026-04-21"`

  - `"thinking-token-count-2026-05-13"`

  - `"server-side-fallback-2026-06-01"`

  - `"server-side-fallback-2026-07-01"`

  - `"fallback-credit-2026-06-01"`

  - `"fallback-credit-2026-07-01"`

  - `"agent-memory-2026-07-22"`

  - `"mid-conversation-tool-changes-2026-07-01"`

  - `"compact-2026-01-12"`

  - `"computer-use-2025-11-24"`

  - `"mcp-tunnels-2026-06-22"`

  - `"structured-outputs-2025-11-13"`

  - `"task-budgets-2026-03-13"`

  - `"thinking-display-updates-2026-08-18"`

  - `"mid-conversation-output-config-2026-07-01"`

  - `"thinking-binding-controls-2026-08-01"`

  - `"mid-conversation-system-clear-at-2026-08-21"`

  - `"compact-2026-09-04"`

  - `"inline-tools-2026-09-15"`

  - `"mcp-client-2026-09-15"`

  - `"ce-plugins-2026-09-01"`

  - `"spend-limit-reads-2026-09-26"`

  - `"telemetry-destinations-2026-08-11"`

  - `"webhooks-2026-10-07"`

  - `"admin-user-sign-out-2026-10-08"`

  - `"message-threads-2026-08-12"`

  - `"analytics-usage-cost-2026-08-24"`

  - `"experimental-claude-tag-2026-10-21"`

  - `"admin-ip-allowlist-2026-10-22"`

  - `"ce-claude-code-managed-settings-2026-10-06"`

  - `"ce-connectors-2026-09-16"`

  - `"ce-project-tags-2026-10-09"`

  - `"efs-2026-10-01"`

  - `"google-managed-data-controls-2026-09-01"`

  - `"mcp-client-2026-11-21"`

  - `"platform-efs-attestation-2026-11-05"`

  - `"resumption-2026-10-08"`

  - `"thinking-display-titles-2026-12-01"`

  - `"user-profiles-billing-2026-10-01"`

- `"anthropic-workspace-id": optional string`

  Optional header to select the Workspace for this request. The value is a Workspace ID (for example, `wrkspc_011CZkZaBF1tNoB5wlCeusgy`).

  Only needed for credentials that can act on more than one Workspace. A credential that belongs to a specific Workspace may omit it; if sent, it must match that Workspace.

#### Returns

- `BetaMessageBatch object`

  - `type: "message_batch"`

    Object type.

    For Message Batches, this is always `"message_batch"`.

    default: message_batch

  - `id: string`

    Unique object identifier.

    The format and length of IDs may change over time.

  - `archived_at: string or null`

    RFC 3339 datetime string representing the time at which the Message Batch was archived and its results became unavailable.

    format: date-time

  - `cancel_initiated_at: string or null`

    RFC 3339 datetime string representing the time at which cancellation was initiated for the Message Batch. Specified only if cancellation was initiated.

    format: date-time

  - `created_at: string`

    RFC 3339 datetime string representing the time at which the Message Batch was created.

    format: date-time

  - `ended_at: string or null`

    RFC 3339 datetime string representing the time at which processing for the Message Batch ended. Specified only once processing ends.

    Processing ends when every request in a Message Batch has either succeeded, errored, canceled, or expired.

    format: date-time

  - `expires_at: string`

    RFC 3339 datetime string representing the time at which the Message Batch will expire and end processing, which is 24 hours after creation.

    format: date-time

  - `processing_status: "in_progress" or "canceling" or "ended"`

    Processing status of the Message Batch.

    - `"in_progress"`

    - `"canceling"`

    - `"ended"`

  - `request_counts: BetaMessageBatchRequestCounts`

    Tallies requests within the Message Batch, categorized by their status.

    Requests start as `processing` and move to one of the other statuses only once processing of the entire batch ends. The sum of all values always matches the total number of requests in the batch.

    - `canceled: number`

      Number of requests in the Message Batch that have been canceled.

      This is zero until processing of the entire Message Batch has ended.

      default: 0

    - `errored: number`

      Number of requests in the Message Batch that encountered an error.

      This is zero until processing of the entire Message Batch has ended.

      default: 0

    - `expired: number`

      Number of requests in the Message Batch that have expired.

      This is zero until processing of the entire Message Batch has ended.

      default: 0

    - `processing: number`

      Number of requests in the Message Batch that are processing.

      default: 0

    - `succeeded: number`

      Number of requests in the Message Batch that have completed successfully.

      This is zero until processing of the entire Message Batch has ended.

      default: 0

  - `results_url: string or null`

    URL to a `.jsonl` file containing the results of the Message Batch requests. Specified only once processing ends.

    Results in the file are not guaranteed to be in the same order as requests. Use the `custom_id` field to match results to requests.

#### Errors

Any method can also return the general [HTTP errors](https://platform.claude.com/docs/en/api/errors?sdk=http).

Each code below is the value of `error.details.error_code` in the response body.

- `claude_code_key_creator_not_member` (HTTP status 400)

  The API key belongs to the Claude Code workspace, and the user who created it is no longer a member of the organization or of that workspace.

- `organization_on_hold` (HTTP status 400)

  Anthropic has disabled the organization for trust and safety reasons. An organization disabled for any other reason, such as billing, does not get this code. `appeal_url`, when present, is where the organization can appeal.

#### Example

```bash
curl https://api.anthropic.com/v1/messages/batches/$MESSAGE_BATCH_ID \
    -H 'anthropic-version: 2026-10-21' \
    -H "Authorization: Bearer $ANTHROPIC_API_KEY"
```

##### Response (200)

```json
{
  "id": "msgbatch_013Zva2CMHLNnXjNJJKqJ2EF",
  "archived_at": "2024-08-20T18:37:24.100435Z",
  "cancel_initiated_at": "2024-08-20T18:37:24.100435Z",
  "created_at": "2024-08-20T18:37:24.100435Z",
  "ended_at": "2024-08-20T18:37:24.100435Z",
  "expires_at": "2024-08-20T18:37:24.100435Z",
  "processing_status": "in_progress",
  "request_counts": {
    "canceled": 10,
    "errored": 30,
    "expired": 10,
    "processing": 100,
    "succeeded": 50
  },
  "results_url": "https://api.anthropic.com/v1/messages/batches/msgbatch_013Zva2CMHLNnXjNJJKqJ2EF/results",
  "type": "message_batch"
}
```

#### Example (Claude Platform on AWS)

```bash
curl https://aws-external-anthropic.$AWS_REGION.api.aws/v1/messages/batches/$MESSAGE_BATCH_ID \
    -H 'anthropic-version: 2026-10-21' \
    --aws-sigv4 "aws:amz:$AWS_REGION:aws-external-anthropic" \
    --user "$AWS_ACCESS_KEY_ID:$AWS_SECRET_ACCESS_KEY" \
    -H "x-amz-security-token: $AWS_SESSION_TOKEN" \
    -H "anthropic-workspace-id: $ANTHROPIC_AWS_WORKSPACE_ID"
```

#### Example (Google Cloud, Anthropic managed)

```bash
curl https://claude.googleapis.com/v1/projects/$ANTHROPIC_GOOGLE_CLOUD_PROJECT/locations/global/workspaces/$ANTHROPIC_GOOGLE_CLOUD_WORKSPACE_ID/invoke/v1/messages/batches/$MESSAGE_BATCH_ID \
    -H 'anthropic-version: 2026-10-21' \
    -H "Authorization: Bearer $(gcloud auth application-default print-access-token)"
```

### List Message Batches

**GET** `/v1/messages/batches`

List all Message Batches within a Workspace. Most recently created batches are returned first.

Learn more about the Message Batches API in our [user guide](https://platform.claude.com/docs/en/build-with-claude/batch-processing?sdk=http)

#### Query parameters

- `after_id: optional string`

  ID of the object to use as a cursor for pagination. When provided, returns the page of results immediately after this object.

- `before_id: optional string`

  ID of the object to use as a cursor for pagination. When provided, returns the page of results immediately before this object.

- `limit: optional number`

  Number of items to return per page.

  Defaults to `20`. Ranges from `1` to `1000`.

  default: 20, minimum: 1, maximum: 1000

#### Headers

- `"anthropic-version": optional string`

  The version of the Claude API you want to use.

  Read more about versioning and our version history [here](https://platform.claude.com/docs/en/api/versioning?sdk=http).

- `"anthropic-beta": optional array of AnthropicBeta`

  Optional header to specify the beta version(s) you want to use.

  - `string`

  - `"computer-use-2024-10-22"`

  - `"computer-use-2025-01-24"`

  - `"output-128k-2025-02-19"`

  - `"mcp-client-2025-04-04"`

  - `"mcp-client-2025-11-20"`

  - `"dev-full-thinking-2025-05-14"`

  - `"interleaved-thinking-2025-05-14"`

  - `"code-execution-2025-05-22"`

  - `"context-1m-2025-08-07"`

  - `"context-management-2025-06-27"`

  - `"model-context-window-exceeded-2025-08-26"`

  - `"fast-mode-2026-02-01"`

  - `"output-300k-2026-03-24"`

  - `"user-profiles-2026-03-24"`

  - `"user-profiles-2026-08-18"`

  - `"user-profiles-2026-09-04"`

  - `"advisor-tool-2026-03-01"`

  - `"managed-agents-2026-04-01"`

  - `"dreaming-2026-04-21"`

  - `"thinking-token-count-2026-05-13"`

  - `"server-side-fallback-2026-06-01"`

  - `"server-side-fallback-2026-07-01"`

  - `"fallback-credit-2026-06-01"`

  - `"fallback-credit-2026-07-01"`

  - `"agent-memory-2026-07-22"`

  - `"mid-conversation-tool-changes-2026-07-01"`

  - `"compact-2026-01-12"`

  - `"computer-use-2025-11-24"`

  - `"mcp-tunnels-2026-06-22"`

  - `"structured-outputs-2025-11-13"`

  - `"task-budgets-2026-03-13"`

  - `"thinking-display-updates-2026-08-18"`

  - `"mid-conversation-output-config-2026-07-01"`

  - `"thinking-binding-controls-2026-08-01"`

  - `"mid-conversation-system-clear-at-2026-08-21"`

  - `"compact-2026-09-04"`

  - `"inline-tools-2026-09-15"`

  - `"mcp-client-2026-09-15"`

  - `"ce-plugins-2026-09-01"`

  - `"spend-limit-reads-2026-09-26"`

  - `"telemetry-destinations-2026-08-11"`

  - `"webhooks-2026-10-07"`

  - `"admin-user-sign-out-2026-10-08"`

  - `"message-threads-2026-08-12"`

  - `"analytics-usage-cost-2026-08-24"`

  - `"experimental-claude-tag-2026-10-21"`

  - `"admin-ip-allowlist-2026-10-22"`

  - `"ce-claude-code-managed-settings-2026-10-06"`

  - `"ce-connectors-2026-09-16"`

  - `"ce-project-tags-2026-10-09"`

  - `"efs-2026-10-01"`

  - `"google-managed-data-controls-2026-09-01"`

  - `"mcp-client-2026-11-21"`

  - `"platform-efs-attestation-2026-11-05"`

  - `"resumption-2026-10-08"`

  - `"thinking-display-titles-2026-12-01"`

  - `"user-profiles-billing-2026-10-01"`

- `"anthropic-workspace-id": optional string`

  Optional header to select the Workspace for this request. The value is a Workspace ID (for example, `wrkspc_011CZkZaBF1tNoB5wlCeusgy`).

  Only needed for credentials that can act on more than one Workspace. A credential that belongs to a specific Workspace may omit it; if sent, it must match that Workspace.

#### Returns

- `data: array of BetaMessageBatch`

  - `type: "message_batch"`

    Object type.

    For Message Batches, this is always `"message_batch"`.

    default: message_batch

  - `id: string`

    Unique object identifier.

    The format and length of IDs may change over time.

  - `archived_at: string or null`

    RFC 3339 datetime string representing the time at which the Message Batch was archived and its results became unavailable.

    format: date-time

  - `cancel_initiated_at: string or null`

    RFC 3339 datetime string representing the time at which cancellation was initiated for the Message Batch. Specified only if cancellation was initiated.

    format: date-time

  - `created_at: string`

    RFC 3339 datetime string representing the time at which the Message Batch was created.

    format: date-time

  - `ended_at: string or null`

    RFC 3339 datetime string representing the time at which processing for the Message Batch ended. Specified only once processing ends.

    Processing ends when every request in a Message Batch has either succeeded, errored, canceled, or expired.

    format: date-time

  - `expires_at: string`

    RFC 3339 datetime string representing the time at which the Message Batch will expire and end processing, which is 24 hours after creation.

    format: date-time

  - `processing_status: "in_progress" or "canceling" or "ended"`

    Processing status of the Message Batch.

    - `"in_progress"`

    - `"canceling"`

    - `"ended"`

  - `request_counts: BetaMessageBatchRequestCounts`

    Tallies requests within the Message Batch, categorized by their status.

    Requests start as `processing` and move to one of the other statuses only once processing of the entire batch ends. The sum of all values always matches the total number of requests in the batch.

    - `canceled: number`

      Number of requests in the Message Batch that have been canceled.

      This is zero until processing of the entire Message Batch has ended.

      default: 0

    - `errored: number`

      Number of requests in the Message Batch that encountered an error.

      This is zero until processing of the entire Message Batch has ended.

      default: 0

    - `expired: number`

      Number of requests in the Message Batch that have expired.

      This is zero until processing of the entire Message Batch has ended.

      default: 0

    - `processing: number`

      Number of requests in the Message Batch that are processing.

      default: 0

    - `succeeded: number`

      Number of requests in the Message Batch that have completed successfully.

      This is zero until processing of the entire Message Batch has ended.

      default: 0

  - `results_url: string or null`

    URL to a `.jsonl` file containing the results of the Message Batch requests. Specified only once processing ends.

    Results in the file are not guaranteed to be in the same order as requests. Use the `custom_id` field to match results to requests.

- `first_id: string or null`

  First ID in the `data` list. Can be used as the `before_id` for the previous page.

- `has_more: boolean`

  Indicates if there are more results in the requested page direction.

- `last_id: string or null`

  Last ID in the `data` list. Can be used as the `after_id` for the next page.

#### Errors

Any method can also return the general [HTTP errors](https://platform.claude.com/docs/en/api/errors?sdk=http).

Each code below is the value of `error.details.error_code` in the response body.

- `claude_code_key_creator_not_member` (HTTP status 400)

  The API key belongs to the Claude Code workspace, and the user who created it is no longer a member of the organization or of that workspace.

- `organization_on_hold` (HTTP status 400)

  Anthropic has disabled the organization for trust and safety reasons. An organization disabled for any other reason, such as billing, does not get this code. `appeal_url`, when present, is where the organization can appeal.

#### Example

```bash
curl https://api.anthropic.com/v1/messages/batches \
    -H 'anthropic-version: 2026-10-21' \
    -H "Authorization: Bearer $ANTHROPIC_API_KEY"
```

##### Response (200)

```json
{
  "data": [
    {
      "id": "msgbatch_013Zva2CMHLNnXjNJJKqJ2EF",
      "archived_at": "2024-08-20T18:37:24.100435Z",
      "cancel_initiated_at": "2024-08-20T18:37:24.100435Z",
      "created_at": "2024-08-20T18:37:24.100435Z",
      "ended_at": "2024-08-20T18:37:24.100435Z",
      "expires_at": "2024-08-20T18:37:24.100435Z",
      "processing_status": "in_progress",
      "request_counts": {
        "canceled": 10,
        "errored": 30,
        "expired": 10,
        "processing": 100,
        "succeeded": 50
      },
      "results_url": "https://api.anthropic.com/v1/messages/batches/msgbatch_013Zva2CMHLNnXjNJJKqJ2EF/results",
      "type": "message_batch"
    }
  ],
  "first_id": "first_id",
  "has_more": true,
  "last_id": "last_id"
}
```

#### Example (Claude Platform on AWS)

```bash
curl https://aws-external-anthropic.$AWS_REGION.api.aws/v1/messages/batches \
    -H 'anthropic-version: 2026-10-21' \
    --aws-sigv4 "aws:amz:$AWS_REGION:aws-external-anthropic" \
    --user "$AWS_ACCESS_KEY_ID:$AWS_SECRET_ACCESS_KEY" \
    -H "x-amz-security-token: $AWS_SESSION_TOKEN" \
    -H "anthropic-workspace-id: $ANTHROPIC_AWS_WORKSPACE_ID"
```

#### Example (Google Cloud, Anthropic managed)

```bash
curl https://claude.googleapis.com/v1/projects/$ANTHROPIC_GOOGLE_CLOUD_PROJECT/locations/global/workspaces/$ANTHROPIC_GOOGLE_CLOUD_WORKSPACE_ID/invoke/v1/messages/batches \
    -H 'anthropic-version: 2026-10-21' \
    -H "Authorization: Bearer $(gcloud auth application-default print-access-token)"
```

### Cancel a Message Batch

**POST** `/v1/messages/batches/{message_batch_id}/cancel`

Batches may be canceled any time before processing ends. Once cancellation is initiated, the batch enters a `canceling` state, at which time the system may complete any in-progress, non-interruptible requests before finalizing cancellation.

The number of canceled requests is specified in `request_counts`. To determine which requests were canceled, check the individual results within the batch. Note that cancellation may not result in any canceled requests if they were non-interruptible.

Learn more about the Message Batches API in our [user guide](https://platform.claude.com/docs/en/build-with-claude/batch-processing?sdk=http)

#### Path parameters

- `message_batch_id: string`

  ID of the Message Batch.

#### Headers

- `"anthropic-version": optional string`

  The version of the Claude API you want to use.

  Read more about versioning and our version history [here](https://platform.claude.com/docs/en/api/versioning?sdk=http).

- `"anthropic-beta": optional array of AnthropicBeta`

  Optional header to specify the beta version(s) you want to use.

  - `string`

  - `"computer-use-2024-10-22"`

  - `"computer-use-2025-01-24"`

  - `"output-128k-2025-02-19"`

  - `"mcp-client-2025-04-04"`

  - `"mcp-client-2025-11-20"`

  - `"dev-full-thinking-2025-05-14"`

  - `"interleaved-thinking-2025-05-14"`

  - `"code-execution-2025-05-22"`

  - `"context-1m-2025-08-07"`

  - `"context-management-2025-06-27"`

  - `"model-context-window-exceeded-2025-08-26"`

  - `"fast-mode-2026-02-01"`

  - `"output-300k-2026-03-24"`

  - `"user-profiles-2026-03-24"`

  - `"user-profiles-2026-08-18"`

  - `"user-profiles-2026-09-04"`

  - `"advisor-tool-2026-03-01"`

  - `"managed-agents-2026-04-01"`

  - `"dreaming-2026-04-21"`

  - `"thinking-token-count-2026-05-13"`

  - `"server-side-fallback-2026-06-01"`

  - `"server-side-fallback-2026-07-01"`

  - `"fallback-credit-2026-06-01"`

  - `"fallback-credit-2026-07-01"`

  - `"agent-memory-2026-07-22"`

  - `"mid-conversation-tool-changes-2026-07-01"`

  - `"compact-2026-01-12"`

  - `"computer-use-2025-11-24"`

  - `"mcp-tunnels-2026-06-22"`

  - `"structured-outputs-2025-11-13"`

  - `"task-budgets-2026-03-13"`

  - `"thinking-display-updates-2026-08-18"`

  - `"mid-conversation-output-config-2026-07-01"`

  - `"thinking-binding-controls-2026-08-01"`

  - `"mid-conversation-system-clear-at-2026-08-21"`

  - `"compact-2026-09-04"`

  - `"inline-tools-2026-09-15"`

  - `"mcp-client-2026-09-15"`

  - `"ce-plugins-2026-09-01"`

  - `"spend-limit-reads-2026-09-26"`

  - `"telemetry-destinations-2026-08-11"`

  - `"webhooks-2026-10-07"`

  - `"admin-user-sign-out-2026-10-08"`

  - `"message-threads-2026-08-12"`

  - `"analytics-usage-cost-2026-08-24"`

  - `"experimental-claude-tag-2026-10-21"`

  - `"admin-ip-allowlist-2026-10-22"`

  - `"ce-claude-code-managed-settings-2026-10-06"`

  - `"ce-connectors-2026-09-16"`

  - `"ce-project-tags-2026-10-09"`

  - `"efs-2026-10-01"`

  - `"google-managed-data-controls-2026-09-01"`

  - `"mcp-client-2026-11-21"`

  - `"platform-efs-attestation-2026-11-05"`

  - `"resumption-2026-10-08"`

  - `"thinking-display-titles-2026-12-01"`

  - `"user-profiles-billing-2026-10-01"`

- `"anthropic-workspace-id": optional string`

  Optional header to select the Workspace for this request. The value is a Workspace ID (for example, `wrkspc_011CZkZaBF1tNoB5wlCeusgy`).

  Only needed for credentials that can act on more than one Workspace. A credential that belongs to a specific Workspace may omit it; if sent, it must match that Workspace.

#### Returns

- `BetaMessageBatch object`

  - `type: "message_batch"`

    Object type.

    For Message Batches, this is always `"message_batch"`.

    default: message_batch

  - `id: string`

    Unique object identifier.

    The format and length of IDs may change over time.

  - `archived_at: string or null`

    RFC 3339 datetime string representing the time at which the Message Batch was archived and its results became unavailable.

    format: date-time

  - `cancel_initiated_at: string or null`

    RFC 3339 datetime string representing the time at which cancellation was initiated for the Message Batch. Specified only if cancellation was initiated.

    format: date-time

  - `created_at: string`

    RFC 3339 datetime string representing the time at which the Message Batch was created.

    format: date-time

  - `ended_at: string or null`

    RFC 3339 datetime string representing the time at which processing for the Message Batch ended. Specified only once processing ends.

    Processing ends when every request in a Message Batch has either succeeded, errored, canceled, or expired.

    format: date-time

  - `expires_at: string`

    RFC 3339 datetime string representing the time at which the Message Batch will expire and end processing, which is 24 hours after creation.

    format: date-time

  - `processing_status: "in_progress" or "canceling" or "ended"`

    Processing status of the Message Batch.

    - `"in_progress"`

    - `"canceling"`

    - `"ended"`

  - `request_counts: BetaMessageBatchRequestCounts`

    Tallies requests within the Message Batch, categorized by their status.

    Requests start as `processing` and move to one of the other statuses only once processing of the entire batch ends. The sum of all values always matches the total number of requests in the batch.

    - `canceled: number`

      Number of requests in the Message Batch that have been canceled.

      This is zero until processing of the entire Message Batch has ended.

      default: 0

    - `errored: number`

      Number of requests in the Message Batch that encountered an error.

      This is zero until processing of the entire Message Batch has ended.

      default: 0

    - `expired: number`

      Number of requests in the Message Batch that have expired.

      This is zero until processing of the entire Message Batch has ended.

      default: 0

    - `processing: number`

      Number of requests in the Message Batch that are processing.

      default: 0

    - `succeeded: number`

      Number of requests in the Message Batch that have completed successfully.

      This is zero until processing of the entire Message Batch has ended.

      default: 0

  - `results_url: string or null`

    URL to a `.jsonl` file containing the results of the Message Batch requests. Specified only once processing ends.

    Results in the file are not guaranteed to be in the same order as requests. Use the `custom_id` field to match results to requests.

#### Errors

Any method can also return the general [HTTP errors](https://platform.claude.com/docs/en/api/errors?sdk=http).

Each code below is the value of `error.details.error_code` in the response body.

- `claude_code_key_creator_not_member` (HTTP status 400)

  The API key belongs to the Claude Code workspace, and the user who created it is no longer a member of the organization or of that workspace.

- `organization_on_hold` (HTTP status 400)

  Anthropic has disabled the organization for trust and safety reasons. An organization disabled for any other reason, such as billing, does not get this code. `appeal_url`, when present, is where the organization can appeal.

#### Example

```bash
curl https://api.anthropic.com/v1/messages/batches/$MESSAGE_BATCH_ID/cancel \
    -X POST \
    -H 'Content-Length: 0' \
    -H 'anthropic-version: 2026-10-21' \
    -H "Authorization: Bearer $ANTHROPIC_API_KEY"
```

##### Response (200)

```json
{
  "id": "msgbatch_013Zva2CMHLNnXjNJJKqJ2EF",
  "archived_at": "2024-08-20T18:37:24.100435Z",
  "cancel_initiated_at": "2024-08-20T18:37:24.100435Z",
  "created_at": "2024-08-20T18:37:24.100435Z",
  "ended_at": "2024-08-20T18:37:24.100435Z",
  "expires_at": "2024-08-20T18:37:24.100435Z",
  "processing_status": "in_progress",
  "request_counts": {
    "canceled": 10,
    "errored": 30,
    "expired": 10,
    "processing": 100,
    "succeeded": 50
  },
  "results_url": "https://api.anthropic.com/v1/messages/batches/msgbatch_013Zva2CMHLNnXjNJJKqJ2EF/results",
  "type": "message_batch"
}
```

#### Example (Claude Platform on AWS)

```bash
curl https://aws-external-anthropic.$AWS_REGION.api.aws/v1/messages/batches/$MESSAGE_BATCH_ID/cancel \
    -X POST \
    -H 'anthropic-version: 2026-10-21' \
    --aws-sigv4 "aws:amz:$AWS_REGION:aws-external-anthropic" \
    --user "$AWS_ACCESS_KEY_ID:$AWS_SECRET_ACCESS_KEY" \
    -H "x-amz-security-token: $AWS_SESSION_TOKEN" \
    -H "anthropic-workspace-id: $ANTHROPIC_AWS_WORKSPACE_ID"
```

#### Example (Google Cloud, Anthropic managed)

```bash
curl https://claude.googleapis.com/v1/projects/$ANTHROPIC_GOOGLE_CLOUD_PROJECT/locations/global/workspaces/$ANTHROPIC_GOOGLE_CLOUD_WORKSPACE_ID/invoke/v1/messages/batches/$MESSAGE_BATCH_ID/cancel \
    -X POST \
    -H 'Content-Length: 0' \
    -H 'anthropic-version: 2026-10-21' \
    -H "Authorization: Bearer $(gcloud auth application-default print-access-token)"
```

### Delete a Message Batch

**DELETE** `/v1/messages/batches/{message_batch_id}`

Delete a Message Batch.

Message Batches can only be deleted once they've finished processing. If you'd like to delete an in-progress batch, you must first cancel it.

Learn more about the Message Batches API in our [user guide](https://platform.claude.com/docs/en/build-with-claude/batch-processing?sdk=http)

#### Path parameters

- `message_batch_id: string`

  ID of the Message Batch.

#### Headers

- `"anthropic-version": optional string`

  The version of the Claude API you want to use.

  Read more about versioning and our version history [here](https://platform.claude.com/docs/en/api/versioning?sdk=http).

- `"anthropic-beta": optional array of AnthropicBeta`

  Optional header to specify the beta version(s) you want to use.

  - `string`

  - `"computer-use-2024-10-22"`

  - `"computer-use-2025-01-24"`

  - `"output-128k-2025-02-19"`

  - `"mcp-client-2025-04-04"`

  - `"mcp-client-2025-11-20"`

  - `"dev-full-thinking-2025-05-14"`

  - `"interleaved-thinking-2025-05-14"`

  - `"code-execution-2025-05-22"`

  - `"context-1m-2025-08-07"`

  - `"context-management-2025-06-27"`

  - `"model-context-window-exceeded-2025-08-26"`

  - `"fast-mode-2026-02-01"`

  - `"output-300k-2026-03-24"`

  - `"user-profiles-2026-03-24"`

  - `"user-profiles-2026-08-18"`

  - `"user-profiles-2026-09-04"`

  - `"advisor-tool-2026-03-01"`

  - `"managed-agents-2026-04-01"`

  - `"dreaming-2026-04-21"`

  - `"thinking-token-count-2026-05-13"`

  - `"server-side-fallback-2026-06-01"`

  - `"server-side-fallback-2026-07-01"`

  - `"fallback-credit-2026-06-01"`

  - `"fallback-credit-2026-07-01"`

  - `"agent-memory-2026-07-22"`

  - `"mid-conversation-tool-changes-2026-07-01"`

  - `"compact-2026-01-12"`

  - `"computer-use-2025-11-24"`

  - `"mcp-tunnels-2026-06-22"`

  - `"structured-outputs-2025-11-13"`

  - `"task-budgets-2026-03-13"`

  - `"thinking-display-updates-2026-08-18"`

  - `"mid-conversation-output-config-2026-07-01"`

  - `"thinking-binding-controls-2026-08-01"`

  - `"mid-conversation-system-clear-at-2026-08-21"`

  - `"compact-2026-09-04"`

  - `"inline-tools-2026-09-15"`

  - `"mcp-client-2026-09-15"`

  - `"ce-plugins-2026-09-01"`

  - `"spend-limit-reads-2026-09-26"`

  - `"telemetry-destinations-2026-08-11"`

  - `"webhooks-2026-10-07"`

  - `"admin-user-sign-out-2026-10-08"`

  - `"message-threads-2026-08-12"`

  - `"analytics-usage-cost-2026-08-24"`

  - `"experimental-claude-tag-2026-10-21"`

  - `"admin-ip-allowlist-2026-10-22"`

  - `"ce-claude-code-managed-settings-2026-10-06"`

  - `"ce-connectors-2026-09-16"`

  - `"ce-project-tags-2026-10-09"`

  - `"efs-2026-10-01"`

  - `"google-managed-data-controls-2026-09-01"`

  - `"mcp-client-2026-11-21"`

  - `"platform-efs-attestation-2026-11-05"`

  - `"resumption-2026-10-08"`

  - `"thinking-display-titles-2026-12-01"`

  - `"user-profiles-billing-2026-10-01"`

- `"anthropic-workspace-id": optional string`

  Optional header to select the Workspace for this request. The value is a Workspace ID (for example, `wrkspc_011CZkZaBF1tNoB5wlCeusgy`).

  Only needed for credentials that can act on more than one Workspace. A credential that belongs to a specific Workspace may omit it; if sent, it must match that Workspace.

#### Returns

- `BetaDeletedMessageBatch object`

  - `type: "message_batch_deleted"`

    Deleted object type.

    For Message Batches, this is always `"message_batch_deleted"`.

    default: message_batch_deleted

  - `message_batch_id: string`

    ID of the Message Batch.

  - `id: string`

    **Deprecated**: Use `message_batch_id` instead; `id` always has the same value.

    ID of the Message Batch.

#### Errors

Any method can also return the general [HTTP errors](https://platform.claude.com/docs/en/api/errors?sdk=http).

Each code below is the value of `error.details.error_code` in the response body.

- `claude_code_key_creator_not_member` (HTTP status 400)

  The API key belongs to the Claude Code workspace, and the user who created it is no longer a member of the organization or of that workspace.

- `organization_on_hold` (HTTP status 400)

  Anthropic has disabled the organization for trust and safety reasons. An organization disabled for any other reason, such as billing, does not get this code. `appeal_url`, when present, is where the organization can appeal.

#### Example

```bash
curl https://api.anthropic.com/v1/messages/batches/$MESSAGE_BATCH_ID \
    -X DELETE \
    -H 'anthropic-version: 2026-10-21' \
    -H "Authorization: Bearer $ANTHROPIC_API_KEY"
```

##### Response (200)

```json
{
  "id": "msgbatch_013Zva2CMHLNnXjNJJKqJ2EF",
  "message_batch_id": "msgbatch_013Zva2CMHLNnXjNJJKqJ2EF",
  "type": "message_batch_deleted"
}
```

#### Example (Claude Platform on AWS)

```bash
curl https://aws-external-anthropic.$AWS_REGION.api.aws/v1/messages/batches/$MESSAGE_BATCH_ID \
    -X DELETE \
    -H 'anthropic-version: 2026-10-21' \
    --aws-sigv4 "aws:amz:$AWS_REGION:aws-external-anthropic" \
    --user "$AWS_ACCESS_KEY_ID:$AWS_SECRET_ACCESS_KEY" \
    -H "x-amz-security-token: $AWS_SESSION_TOKEN" \
    -H "anthropic-workspace-id: $ANTHROPIC_AWS_WORKSPACE_ID"
```

#### Example (Google Cloud, Anthropic managed)

```bash
curl https://claude.googleapis.com/v1/projects/$ANTHROPIC_GOOGLE_CLOUD_PROJECT/locations/global/workspaces/$ANTHROPIC_GOOGLE_CLOUD_WORKSPACE_ID/invoke/v1/messages/batches/$MESSAGE_BATCH_ID \
    -X DELETE \
    -H 'anthropic-version: 2026-10-21' \
    -H "Authorization: Bearer $(gcloud auth application-default print-access-token)"
```

### Retrieve Message Batch results

**GET** `/v1/messages/batches/{message_batch_id}/results`

Streams the results of a Message Batch as a `.jsonl` file.

Each line in the file is a JSON object containing the result of a single request in the Message Batch. Results are not guaranteed to be in the same order as requests. Use the `custom_id` field to match results to requests.

Learn more about the Message Batches API in our [user guide](https://platform.claude.com/docs/en/build-with-claude/batch-processing?sdk=http)

#### Path parameters

- `message_batch_id: string`

  ID of the Message Batch.

#### Headers

- `"anthropic-version": optional string`

  The version of the Claude API you want to use.

  Read more about versioning and our version history [here](https://platform.claude.com/docs/en/api/versioning?sdk=http).

- `"anthropic-beta": optional array of AnthropicBeta`

  Optional header to specify the beta version(s) you want to use.

  - `string`

  - `"computer-use-2024-10-22"`

  - `"computer-use-2025-01-24"`

  - `"output-128k-2025-02-19"`

  - `"mcp-client-2025-04-04"`

  - `"mcp-client-2025-11-20"`

  - `"dev-full-thinking-2025-05-14"`

  - `"interleaved-thinking-2025-05-14"`

  - `"code-execution-2025-05-22"`

  - `"context-1m-2025-08-07"`

  - `"context-management-2025-06-27"`

  - `"model-context-window-exceeded-2025-08-26"`

  - `"fast-mode-2026-02-01"`

  - `"output-300k-2026-03-24"`

  - `"user-profiles-2026-03-24"`

  - `"user-profiles-2026-08-18"`

  - `"user-profiles-2026-09-04"`

  - `"advisor-tool-2026-03-01"`

  - `"managed-agents-2026-04-01"`

  - `"dreaming-2026-04-21"`

  - `"thinking-token-count-2026-05-13"`

  - `"server-side-fallback-2026-06-01"`

  - `"server-side-fallback-2026-07-01"`

  - `"fallback-credit-2026-06-01"`

  - `"fallback-credit-2026-07-01"`

  - `"agent-memory-2026-07-22"`

  - `"mid-conversation-tool-changes-2026-07-01"`

  - `"compact-2026-01-12"`

  - `"computer-use-2025-11-24"`

  - `"mcp-tunnels-2026-06-22"`

  - `"structured-outputs-2025-11-13"`

  - `"task-budgets-2026-03-13"`

  - `"thinking-display-updates-2026-08-18"`

  - `"mid-conversation-output-config-2026-07-01"`

  - `"thinking-binding-controls-2026-08-01"`

  - `"mid-conversation-system-clear-at-2026-08-21"`

  - `"compact-2026-09-04"`

  - `"inline-tools-2026-09-15"`

  - `"mcp-client-2026-09-15"`

  - `"ce-plugins-2026-09-01"`

  - `"spend-limit-reads-2026-09-26"`

  - `"telemetry-destinations-2026-08-11"`

  - `"webhooks-2026-10-07"`

  - `"admin-user-sign-out-2026-10-08"`

  - `"message-threads-2026-08-12"`

  - `"analytics-usage-cost-2026-08-24"`

  - `"experimental-claude-tag-2026-10-21"`

  - `"admin-ip-allowlist-2026-10-22"`

  - `"ce-claude-code-managed-settings-2026-10-06"`

  - `"ce-connectors-2026-09-16"`

  - `"ce-project-tags-2026-10-09"`

  - `"efs-2026-10-01"`

  - `"google-managed-data-controls-2026-09-01"`

  - `"mcp-client-2026-11-21"`

  - `"platform-efs-attestation-2026-11-05"`

  - `"resumption-2026-10-08"`

  - `"thinking-display-titles-2026-12-01"`

  - `"user-profiles-billing-2026-10-01"`

- `"anthropic-workspace-id": optional string`

  Optional header to select the Workspace for this request. The value is a Workspace ID (for example, `wrkspc_011CZkZaBF1tNoB5wlCeusgy`).

  Only needed for credentials that can act on more than one Workspace. A credential that belongs to a specific Workspace may omit it; if sent, it must match that Workspace.

#### Returns

- `BetaMessageBatchIndividualResponse object`

  This is a single line in the response `.jsonl` file and does not represent the response as a whole.

  - `custom_id: string`

    Developer-provided ID created for each request in a Message Batch. Useful for matching results to requests, as results may be given out of request order.

    Must be unique for each request within the Message Batch.

  - `result: BetaMessageBatchResult`

    Processing result for this request.

    Contains a Message output if processing was successful, an error response if processing failed, or the reason why processing was not attempted, such as cancellation or expiration.

    - `BetaMessageBatchSucceededResult object`

      - `type: "succeeded"`

        default: succeeded

      - `message: BetaMessage`

        - `type: "message"`

          Object type.

          For Messages, this is always `"message"`.

          default: message

        - `id: string`

          Unique object identifier.

          The format and length of IDs may change over time.

        - `container: BetaContainer or null`

          Information about the container used in this request.

          This will be non-null if a container tool (e.g. code execution) was used.

          - `id: string`

            Identifier for the container used in this request

          - `expires_at: string`

            The time at which the container will expire.

            format: date-time

          - `skills: array of BetaContainerSkill or null`

            Skills loaded in the container

            - `type: "anthropic" or "custom"`

              Type of skill - either 'anthropic' (built-in) or 'custom' (user-defined)

              - `"anthropic"`

              - `"custom"`

            - `skill_id: string`

              Skill ID

              minLength: 1, maxLength: 64

            - `version: string`

              The resolved version: a skill version ID for custom skills.

              minLength: 1, maxLength: 64

        - `content: array of BetaContentBlock`

          Content generated by the model.

          This is an array of content blocks, each of which has a `type` that determines its shape.

          Example:

          ```json
          [{"type": "text", "text": "Hi, I'm Claude."}]
          ```

          If the request input `messages` ended with an `assistant` turn, then the response `content` will continue directly from that last turn. You can use this to constrain the model's output.

          For example, if the input `messages` were:

          ```json
          [
            {"role": "user", "content": "What's the Greek name for Sun? (A) Sol (B) Helios (C) Sun"},
            {"role": "assistant", "content": "The best answer is ("}
          ]
          ```

          Then the response `content` might be:

          ```json
          [{"type": "text", "text": "B)"}]
          ```

          - `BetaTextBlock object`

            - `type: "text"`

              default: text

            - `citations: array of BetaTextCitation or null`

              Citations supporting the text block.

              The type of citation returned will depend on the type of document being cited. Citing a PDF results in `page_location`, plain text results in `char_location`, and content document results in `content_block_location`.

              - `BetaCitationCharLocation object`

                - `type: "char_location"`

                  default: char_location

                - `cited_text: string`

                - `document_index: number`

                  minimum: 0

                - `document_title: string or null`

                - `end_char_index: number`

                - `file_id: string or null`

                - `start_char_index: number`

                  minimum: 0

              - `BetaCitationPageLocation object`

                - `type: "page_location"`

                  default: page_location

                - `cited_text: string`

                - `document_index: number`

                  minimum: 0

                - `document_title: string or null`

                - `end_page_number: number`

                - `file_id: string or null`

                - `start_page_number: number`

                  minimum: 1

              - `BetaCitationContentBlockLocation object`

                - `type: "content_block_location"`

                  default: content_block_location

                - `cited_text: string`

                  The full text of the cited block range, concatenated.

                  Always equals the contents of `content[start_block_index:end_block_index]` joined together. The text block is the minimal citable unit; this field is never a substring of a single block. Not counted toward output tokens, and not counted toward input tokens when sent back in subsequent turns.

                - `document_index: number`

                  minimum: 0

                - `document_title: string or null`

                - `end_block_index: number`

                  Exclusive 0-based end index of the cited block range in the source's `content` array.

                  Always greater than `start_block_index`; a single-block citation has `end_block_index = start_block_index + 1`.

                - `file_id: string or null`

                - `start_block_index: number`

                  0-based index of the first cited block in the source's `content` array.

                  minimum: 0

              - `BetaCitationsWebSearchResultLocation object`

                - `type: "web_search_result_location"`

                  default: web_search_result_location

                - `cited_text: string`

                - `encrypted_index: string`

                - `title: string or null`

                  maxLength: 512

                - `url: string`

              - `BetaCitationSearchResultLocation object`

                - `type: "search_result_location"`

                  default: search_result_location

                - `cited_text: string`

                  The full text of the cited block range, concatenated.

                  Always equals the contents of `content[start_block_index:end_block_index]` joined together. The text block is the minimal citable unit; this field is never a substring of a single block. Not counted toward output tokens, and not counted toward input tokens when sent back in subsequent turns.

                - `end_block_index: number`

                  Exclusive 0-based end index of the cited block range in the source's `content` array.

                  Always greater than `start_block_index`; a single-block citation has `end_block_index = start_block_index + 1`.

                - `search_result_index: number`

                  0-based index of the cited search result among all `search_result` content blocks in the request, in the order they appear across messages and tool results.

                  Counted separately from `document_index`; server-side web search results are not included in this count.

                  minimum: 0

                - `source: string`

                - `start_block_index: number`

                  0-based index of the first cited block in the source's `content` array.

                  minimum: 0

                - `title: string or null`

            - `text: string`

          - `BetaThinkingBlock object`

            - `type: "thinking"`

              default: thinking

            - `signature: string`

              A value used to verify that this thinking block was generated by Claude when it is passed back to the API.

              This is an opaque field and should not be interpreted or parsed. When passing thinking blocks back to the API (required when using tools with extended thinking), pass them back exactly as received, with this field intact.

              See [extended thinking](https://platform.claude.com/docs/en/build-with-claude/extended-thinking?sdk=http) for details.

            - `thinking: string`

              The text of Claude's thinking process for this block.

          - `BetaRedactedThinkingBlock object`

            - `type: "redacted_thinking"`

              default: redacted_thinking

            - `data: string`

              The contents of this redacted thinking block, returned when portions of the model's thinking were safety-redacted. This field is opaque and encrypted, with no readable content.

              Pass `redacted_thinking` blocks back to the API unchanged when continuing a multi-turn conversation.

              See [extended thinking](https://platform.claude.com/docs/en/build-with-claude/extended-thinking?sdk=http#redacted-thinking-blocks) for details.

          - `BetaToolUseBlock object`

            - `type: "tool_use"`

              default: tool_use

            - `id: string`

              pattern: ^[a-zA-Z0-9_-]+$

            - `input: map[unknown]`

            - `name: string`

              minLength: 1

            - `caller: optional BetaDirectCaller or BetaServerToolCaller or BetaServerToolCaller20260120`

              - `BetaDirectCaller object`

                Tool invocation directly from the model.

                - `type: "direct"`

              - `BetaServerToolCaller object`

                Tool invocation generated by a server-side tool.

                - `type: "code_execution_20250825"`

                - `tool_id: string`

                  pattern: ^srvtoolu_[a-zA-Z0-9_]+$

              - `BetaServerToolCaller20260120 object`

                - `type: "code_execution_20260120"`

                - `tool_id: string`

                  pattern: ^srvtoolu_[a-zA-Z0-9_]+$

            - `toolset_name: optional string or null`

              For a toolset member tool_use, the toolset family.

              minLength: 1, maxLength: 64, pattern: ^[a-zA-Z0-9_-]+$

          - `BetaServerToolUseBlock object`

            - `type: "server_tool_use"`

              default: server_tool_use

            - `id: string`

              pattern: ^srvtoolu_[a-zA-Z0-9_]+$

            - `input: map[unknown]`

            - `name: "advisor" or "web_search" or "web_fetch" or 5 more`

              - `"advisor"`

              - `"web_search"`

              - `"web_fetch"`

              - `"code_execution"`

              - `"bash_code_execution"`

              - `"text_editor_code_execution"`

              - `"tool_search_tool_regex"`

              - `"tool_search_tool_bm25"`

            - `caller: optional BetaDirectCaller or BetaServerToolCaller or BetaServerToolCaller20260120`

              - `BetaDirectCaller object`

                Tool invocation directly from the model.

              - `BetaServerToolCaller object`

                Tool invocation generated by a server-side tool.

              - `BetaServerToolCaller20260120 object`

          - `BetaWebSearchToolResultBlock object`

            - `type: "web_search_tool_result"`

              default: web_search_tool_result

            - `content: BetaWebSearchToolResultBlockContent`

              - `BetaWebSearchToolResultErrorObject object`

                - `type: "web_search_tool_result_error"`

                  default: web_search_tool_result_error

                - `error_code: BetaWebSearchToolResultErrorCode`

                  - `"invalid_tool_input"`

                  - `"unavailable"`

                  - `"max_uses_exceeded"`

                  - `"too_many_requests"`

                  - `"query_too_long"`

                  - `"request_too_large"`

              - `array of BetaWebSearchResultBlock`

                - `type: "web_search_result"`

                  default: web_search_result

                - `encrypted_content: string`

                - `page_age: string or null`

                - `title: string`

                - `url: string`

            - `tool_use_id: string`

              pattern: ^srvtoolu_[a-zA-Z0-9_]+$

            - `caller: optional BetaDirectCaller or BetaServerToolCaller or BetaServerToolCaller20260120`

              - `BetaDirectCaller object`

                Tool invocation directly from the model.

              - `BetaServerToolCaller object`

                Tool invocation generated by a server-side tool.

              - `BetaServerToolCaller20260120 object`

          - `BetaWebFetchToolResultBlock object`

            - `type: "web_fetch_tool_result"`

              default: web_fetch_tool_result

            - `content: BetaWebFetchToolResultErrorBlock or BetaWebFetchBlock`

              - `BetaWebFetchToolResultErrorBlock object`

                - `type: "web_fetch_tool_result_error"`

                  default: web_fetch_tool_result_error

                - `error_code: BetaWebFetchToolResultErrorCode`

                  - `"invalid_tool_input"`

                  - `"url_too_long"`

                  - `"url_not_allowed"`

                  - `"url_not_in_prior_context"`

                  - `"url_not_accessible"`

                  - `"unsupported_content_type"`

                  - `"too_many_requests"`

                  - `"max_uses_exceeded"`

                  - `"unavailable"`

                  - `"content_too_large"`

              - `BetaWebFetchBlock object`

                - `type: "web_fetch_result"`

                  default: web_fetch_result

                - `content: BetaDocumentBlock`

                  - `type: "document"`

                    default: document

                  - `citations: BetaCitationConfig or null`

                    Citation configuration for the document

                    - `enabled: boolean`

                      default: false

                  - `source: BetaBase64PDFSource or BetaPlainTextSource`

                    - `BetaBase64PDFSource object`

                      - `type: "base64"`

                      - `data: string`

                        format: byte

                      - `media_type: "application/pdf"`

                    - `BetaPlainTextSource object`

                      - `type: "text"`

                      - `data: string`

                      - `media_type: "text/plain"`

                  - `title: string or null`

                    The title of the document

                - `retrieved_at: string or null`

                  ISO 8601 timestamp when the content was retrieved

                - `url: string`

                  Fetched content URL

            - `tool_use_id: string`

              pattern: ^srvtoolu_[a-zA-Z0-9_]+$

            - `caller: optional BetaDirectCaller or BetaServerToolCaller or BetaServerToolCaller20260120`

              - `BetaDirectCaller object`

                Tool invocation directly from the model.

              - `BetaServerToolCaller object`

                Tool invocation generated by a server-side tool.

              - `BetaServerToolCaller20260120 object`

          - `BetaAdvisorToolResultBlock object`

            - `type: "advisor_tool_result"`

              default: advisor_tool_result

            - `content: BetaAdvisorToolResultErrorObject or BetaAdvisorResultBlock or BetaAdvisorRedactedResultBlock`

              - `BetaAdvisorToolResultErrorObject object`

                - `type: "advisor_tool_result_error"`

                  default: advisor_tool_result_error

                - `error_code: "max_uses_exceeded" or "prompt_too_long" or "too_many_requests" or 4 more`

                  - `"max_uses_exceeded"`

                  - `"prompt_too_long"`

                  - `"too_many_requests"`

                  - `"overloaded"`

                  - `"unavailable"`

                  - `"execution_time_exceeded"`

                  - `"model_not_found"`

              - `BetaAdvisorResultBlock object`

                - `type: "advisor_result"`

                  default: advisor_result

                - `stop_reason: string or null`

                  The advisor sub-inference's stop reason (same values as the top-level message `stop_reason`). `max_tokens` indicates the advisor's output was truncated at the tool's `max_tokens` value or the advisor model's policy cap.

                - `text: string`

              - `BetaAdvisorRedactedResultBlock object`

                - `type: "advisor_redacted_result"`

                  default: advisor_redacted_result

                - `encrypted_content: string`

                  Opaque blob containing the advisor's output. Round-trip verbatim; do not inspect or modify.

                - `stop_reason: string or null`

                  The advisor sub-inference's stop reason (same values as the top-level message `stop_reason`).

            - `tool_use_id: string`

              pattern: ^srvtoolu_[a-zA-Z0-9_]+$

          - `BetaCodeExecutionToolResultBlock object`

            - `type: "code_execution_tool_result"`

              default: code_execution_tool_result

            - `content: BetaCodeExecutionToolResultBlockContent`

              - `BetaCodeExecutionToolResultErrorObject object`

                - `type: "code_execution_tool_result_error"`

                  default: code_execution_tool_result_error

                - `error_code: BetaCodeExecutionToolResultErrorCode`

                  - `"invalid_tool_input"`

                  - `"unavailable"`

                  - `"too_many_requests"`

                  - `"execution_time_exceeded"`

              - `BetaCodeExecutionResultBlock object`

                - `type: "code_execution_result"`

                  default: code_execution_result

                - `content: array of BetaCodeExecutionOutputBlock`

                  - `type: "code_execution_output"`

                    default: code_execution_output

                  - `file_id: string`

                - `return_code: number`

                - `stderr: string`

                - `stdout: string`

              - `BetaEncryptedCodeExecutionResultBlock object`

                The output and exit code of Python code that Claude ran with the code execution tool, with standard output in encrypted form.

                The API returns this block in place of `code_execution_result` when the code called the web search tool.

                See the [programmatic tool calling guide](https://platform.claude.com/docs/en/agents-and-tools/tool-use/programmatic-tool-calling?sdk=http) to learn more about programmatic tool calling.

                - `type: "encrypted_code_execution_result"`

                  default: encrypted_code_execution_result

                - `content: array of BetaCodeExecutionOutputBlock`

                  - `type: "code_execution_output"`

                    default: code_execution_output

                  - `file_id: string`

                - `encrypted_stdout: string`

                - `return_code: number`

                - `stderr: string`

            - `tool_use_id: string`

              pattern: ^srvtoolu_[a-zA-Z0-9_]+$

          - `BetaBashCodeExecutionToolResultBlock object`

            - `type: "bash_code_execution_tool_result"`

              default: bash_code_execution_tool_result

            - `content: BetaBashCodeExecutionToolResultErrorObject or BetaBashCodeExecutionResultBlock`

              - `BetaBashCodeExecutionToolResultErrorObject object`

                - `type: "bash_code_execution_tool_result_error"`

                  default: bash_code_execution_tool_result_error

                - `error_code: "invalid_tool_input" or "unavailable" or "too_many_requests" or 2 more`

                  - `"invalid_tool_input"`

                  - `"unavailable"`

                  - `"too_many_requests"`

                  - `"execution_time_exceeded"`

                  - `"output_file_too_large"`

              - `BetaBashCodeExecutionResultBlock object`

                - `type: "bash_code_execution_result"`

                  default: bash_code_execution_result

                - `content: array of BetaBashCodeExecutionOutputBlock`

                  - `type: "bash_code_execution_output"`

                    default: bash_code_execution_output

                  - `file_id: string`

                - `return_code: number`

                - `stderr: string`

                - `stdout: string`

            - `tool_use_id: string`

              pattern: ^srvtoolu_[a-zA-Z0-9_]+$

          - `BetaTextEditorCodeExecutionToolResultBlock object`

            - `type: "text_editor_code_execution_tool_result"`

              default: text_editor_code_execution_tool_result

            - `content: BetaTextEditorCodeExecutionToolResultErrorObject or BetaTextEditorCodeExecutionViewResultBlock or BetaTextEditorCodeExecutionCreateResultBlock or BetaTextEditorCodeExecutionStrReplaceResultBlock`

              - `BetaTextEditorCodeExecutionToolResultErrorObject object`

                - `type: "text_editor_code_execution_tool_result_error"`

                  default: text_editor_code_execution_tool_result_error

                - `error_code: "invalid_tool_input" or "unavailable" or "too_many_requests" or 2 more`

                  - `"invalid_tool_input"`

                  - `"unavailable"`

                  - `"too_many_requests"`

                  - `"execution_time_exceeded"`

                  - `"file_not_found"`

                - `error_message: string or null`

              - `BetaTextEditorCodeExecutionViewResultBlock object`

                - `type: "text_editor_code_execution_view_result"`

                  default: text_editor_code_execution_view_result

                - `content: string`

                - `file_type: "text" or "image" or "pdf"`

                  - `"text"`

                  - `"image"`

                  - `"pdf"`

                - `num_lines: number or null`

                - `start_line: number or null`

                - `total_lines: number or null`

              - `BetaTextEditorCodeExecutionCreateResultBlock object`

                - `type: "text_editor_code_execution_create_result"`

                  default: text_editor_code_execution_create_result

                - `is_file_update: boolean`

              - `BetaTextEditorCodeExecutionStrReplaceResultBlock object`

                - `type: "text_editor_code_execution_str_replace_result"`

                  default: text_editor_code_execution_str_replace_result

                - `lines: array of string or null`

                - `new_lines: number or null`

                - `new_start: number or null`

                - `old_lines: number or null`

                - `old_start: number or null`

            - `tool_use_id: string`

              pattern: ^srvtoolu_[a-zA-Z0-9_]+$

          - `BetaToolSearchToolResultBlock object`

            - `type: "tool_search_tool_result"`

              default: tool_search_tool_result

            - `content: BetaToolSearchToolResultErrorObject or BetaToolSearchToolSearchResultBlock`

              - `BetaToolSearchToolResultErrorObject object`

                - `type: "tool_search_tool_result_error"`

                  default: tool_search_tool_result_error

                - `error_code: "invalid_tool_input" or "unavailable" or "too_many_requests" or "execution_time_exceeded"`

                  - `"invalid_tool_input"`

                  - `"unavailable"`

                  - `"too_many_requests"`

                  - `"execution_time_exceeded"`

                - `error_message: string or null`

              - `BetaToolSearchToolSearchResultBlock object`

                - `type: "tool_search_tool_search_result"`

                  default: tool_search_tool_search_result

                - `tool_references: array of BetaToolReferenceBlock`

                  - `type: "tool_reference"`

                    default: tool_reference

                  - `tool_name: string`

                    minLength: 1, maxLength: 256, pattern: ^[a-zA-Z0-9_-]{1,256}$

            - `tool_use_id: string`

              pattern: ^srvtoolu_[a-zA-Z0-9_]+$

          - `BetaMCPToolUseBlock object`

            - `type: "mcp_tool_use"`

              default: mcp_tool_use

            - `id: string`

              pattern: ^[a-zA-Z0-9_-]+$

            - `input: map[unknown]`

            - `name: string`

              The name of the MCP tool

            - `server_name: string`

              The name of the MCP server

          - `BetaMCPToolResultBlock object`

            - `type: "mcp_tool_result"`

              default: mcp_tool_result

            - `content: string or array of BetaMCPToolResultContent`

              - `string`

              - `BetaMCPToolResultBlockContent = array of BetaMCPToolResultContent`

                - `BetaTextBlock object`

                - `BetaMCPToolResultImageBlock object`

                  An image that an MCP tool returned. A `text` block takes the place of an image that is left out.

                  - `type: "image"`

                    default: image

                  - `source: BetaBase64ImageSource`

                    The image's media type and base64 data.

                    - `BetaBase64ImageSource object`

                      - `type: "base64"`

                      - `data: string`

                        format: byte

                      - `media_type: "image/jpeg" or "image/png" or "image/gif" or "image/webp"`

                        - `"image/jpeg"`

                        - `"image/png"`

                        - `"image/gif"`

                        - `"image/webp"`

            - `is_error: boolean`

              default: false

            - `tool_use_id: string`

              pattern: ^[a-zA-Z0-9_-]+$

          - `BetaContainerUploadBlock object`

            Response model for a file uploaded to the container.

            - `type: "container_upload"`

              default: container_upload

            - `file_id: string`

          - `BetaCompactionBlock object`

            A summary that stands in for the messages it summarizes.

            A block that carries a `signature` (the compact-2026-09-04 beta) never has
            null content. A block without a `signature` has null content when no
            summary was produced. A block with null content can be sent back as
            returned, and the server ignores it.

            - `type: "compaction"`

              default: compaction

            - `content: string or null`

              The summary text, or null when no summary was produced. Never null on a block that carries a `signature`.

            - `encrypted_content: string or null`

              Opaque metadata from prior compaction, to be round-tripped verbatim

            - `signature: optional string or null`

              Signature over the summary, to be sent back with the block verbatim

            - `tool_changes: optional array of BetaResponseToolAdditionBlock or BetaResponseToolRemovalBlock or null`

              Under compact-2026-09-04, the `tool_addition` and `tool_removal` blocks that take the request's `tools` to the tool set in effect when the summarized messages end. Absent, never `[]`, when those messages held no tool block or the server did not record the changes. The request's `tools` then apply after the summary, and a caller that still needs the changes sends them itself in a `role: "system"` message after the block. Send the block back unchanged. `null` and `[]` sent back mean absent.

              - `BetaResponseToolAdditionBlock object`

                An entry of a `compaction` block's `tool_changes`: a tool the
                compacted range made available, as a reference to a `tools` entry or
                MCP toolset, or as the tool definition in effect at the end of the
                range, by value. Send it back unchanged.

                - `type: "tool_addition"`

                  default: tool_addition

                - `tool: BetaResponseToolChangeToolReference or BetaResponseToolChangeMCPToolReference or BetaResponseToolChangeMCPToolsetReference or BetaToolChangeToolDefinition`

                  The tool made available: a reference to a `tools` entry or MCP toolset, or a `tool_definition` carrying the definition by value.

                  - `BetaResponseToolChangeToolReference object`

                    Reference to a single tool, by the name the model uses to call it, as
                    a `compaction` block's `tool_changes` entry reports it: a tool
                    declared in `tools` or defined by an earlier `tool_addition` block.
                    Send it back unchanged with the block.

                    - `type: "tool_reference"`

                      default: tool_reference

                    - `name: string`

                  - `BetaResponseToolChangeMCPToolReference object`

                    Reference to a single MCP tool, by its server and its name on that
                    server, as a `compaction` block's `tool_changes` entry reports it.
                    Send it back unchanged with the block.

                    - `type: "mcp_tool_reference"`

                      default: mcp_tool_reference

                    - `name: string`

                    - `server_name: string`

                  - `BetaResponseToolChangeMCPToolsetReference object`

                    Reference to every tool in the named MCP server's toolset, as a
                    `compaction` block's `tool_changes` entry reports it. Send it back
                    unchanged with the block.

                    - `type: "mcp_toolset_reference"`

                      default: mcp_toolset_reference

                    - `server_name: string`

                  - `BetaToolChangeToolDefinition object`

                    A tool defined by value, as a `compaction` block's `tool_changes` entry
                    reports it: `definition` is the tool's definition as it was sent, in the
                    form of a `tools` entry, without `cache_control`. Send it back unchanged
                    with the block.

                    - `type: "tool_definition"`

                      default: tool_definition

                    - `definition: BetaResponseToolUnion`

                      - `BetaResponseTool object`

                        A custom tool definition, as sent.

                        - `type: optional "custom" or null`

                        - `input_schema: BetaResponseToolInputSchema`

                          [JSON schema](https://json-schema.org/draft/2020-12) for this tool's input.

                          This defines the shape of the `input` that your tool accepts and that the model will produce.

                          - `type: "object"`

                          - `properties: optional map[unknown] or null`

                          - `required: optional array of string or null`

                        - `name: string`

                          Name of the tool.

                          This is how the tool will be called by the model and in `tool_use` blocks.

                          minLength: 1, maxLength: 128, pattern: ^[a-zA-Z0-9_-]{1,128}$

                        - `allowed_callers: optional array of "direct" or "code_execution_20250825" or "code_execution_20260120" or "code_execution_20260521"`

                          - `"direct"`

                          - `"code_execution_20250825"`

                          - `"code_execution_20260120"`

                          - `"code_execution_20260521"`

                        - `defer_loading: optional boolean`

                          If true, tool will not be included in initial system prompt. Only loaded when returned via tool_reference from tool search.

                        - `description: optional string`

                          Description of what this tool does.

                          Tool descriptions should be as detailed as possible. The more information that the model has about what the tool is and how to use it, the better it will perform. You can use natural language descriptions to reinforce important aspects of the tool input JSON schema.

                        - `eager_input_streaming: optional boolean or null`

                          Enable eager input streaming for this tool. When true, tool input parameters will be streamed incrementally as they are generated, and types will be inferred on-the-fly rather than buffering the full JSON output. When false, streaming is disabled for this tool even if the fine-grained-tool-streaming beta is active. When null (default), uses the default behavior based on beta headers.

                        - `input_examples: optional array of map[unknown]`

                        - `strict: optional boolean`

                          When true, guarantees schema validation on tool names and inputs

                      - `BetaToolBash20241022 object`

                        - `type: "bash_20241022"`

                        - `name: "bash"`

                          Name of the tool.

                          This is how the tool will be called by the model and in `tool_use` blocks.

                        - `allowed_callers: optional array of "direct" or "code_execution_20250825" or "code_execution_20260120" or "code_execution_20260521"`

                          - `"direct"`

                          - `"code_execution_20250825"`

                          - `"code_execution_20260120"`

                          - `"code_execution_20260521"`

                        - `cache_control: optional BetaCacheControlEphemeral or null`

                          Create a cache control breakpoint at this content block.

                          - `type: "ephemeral"`

                          - `ttl: optional "5m" or "1h"`

                            The time-to-live for the cache control breakpoint.

                            This may be one the following values:

                            - `5m`: 5 minutes
                            - `1h`: 1 hour

                            Defaults to `5m`. See [prompt caching pricing](https://platform.claude.com/docs/en/build-with-claude/prompt-caching?sdk=http) for details.

                            - `"5m"`

                            - `"1h"`

                        - `defer_loading: optional boolean`

                          If true, tool will not be included in initial system prompt. Only loaded when returned via tool_reference from tool search.

                        - `input_examples: optional array of map[unknown]`

                        - `strict: optional boolean`

                          When true, guarantees schema validation on tool names and inputs

                      - `BetaToolBash20250124 object`

                        - `type: "bash_20250124"`

                        - `name: "bash"`

                          Name of the tool.

                          This is how the tool will be called by the model and in `tool_use` blocks.

                        - `allowed_callers: optional array of "direct" or "code_execution_20250825" or "code_execution_20260120" or "code_execution_20260521"`

                          - `"direct"`

                          - `"code_execution_20250825"`

                          - `"code_execution_20260120"`

                          - `"code_execution_20260521"`

                        - `cache_control: optional BetaCacheControlEphemeral or null`

                          Create a cache control breakpoint at this content block.

                        - `defer_loading: optional boolean`

                          If true, tool will not be included in initial system prompt. Only loaded when returned via tool_reference from tool search.

                        - `input_examples: optional array of map[unknown]`

                        - `strict: optional boolean`

                          When true, guarantees schema validation on tool names and inputs

                      - `BetaCodeExecutionTool20250522 object`

                        - `type: "code_execution_20250522"`

                        - `name: "code_execution"`

                          Name of the tool.

                          This is how the tool will be called by the model and in `tool_use` blocks.

                        - `allowed_callers: optional array of "direct" or "code_execution_20250825" or "code_execution_20260120" or "code_execution_20260521"`

                          - `"direct"`

                          - `"code_execution_20250825"`

                          - `"code_execution_20260120"`

                          - `"code_execution_20260521"`

                        - `cache_control: optional BetaCacheControlEphemeral or null`

                          Create a cache control breakpoint at this content block.

                        - `defer_loading: optional boolean`

                          If true, tool will not be included in initial system prompt. Only loaded when returned via tool_reference from tool search.

                        - `strict: optional boolean`

                          When true, guarantees schema validation on tool names and inputs

                      - `BetaCodeExecutionTool20250825 object`

                        - `type: "code_execution_20250825"`

                        - `name: "code_execution"`

                          Name of the tool.

                          This is how the tool will be called by the model and in `tool_use` blocks.

                        - `allowed_callers: optional array of "direct" or "code_execution_20250825" or "code_execution_20260120" or "code_execution_20260521"`

                          - `"direct"`

                          - `"code_execution_20250825"`

                          - `"code_execution_20260120"`

                          - `"code_execution_20260521"`

                        - `cache_control: optional BetaCacheControlEphemeral or null`

                          Create a cache control breakpoint at this content block.

                        - `defer_loading: optional boolean`

                          If true, tool will not be included in initial system prompt. Only loaded when returned via tool_reference from tool search.

                        - `strict: optional boolean`

                          When true, guarantees schema validation on tool names and inputs

                      - `BetaCodeExecutionTool20260120 object`

                        A `tools` entry for the code execution tool, version `code_execution_20260120`. It adds REPL state persistence to version `code_execution_20250825`.

                        REPL state persistence applies with programmatic tool calling. With it, the Python interpreter state, such as variable bindings, persists across requests that reuse the container.

                        See the [code execution tool guide](https://platform.claude.com/docs/en/agents-and-tools/tool-use/code-execution-tool?sdk=http#tool-versions) to learn what each tool version adds.

                        - `type: "code_execution_20260120"`

                        - `name: "code_execution"`

                          Name of the tool.

                          This is how the tool will be called by the model and in `tool_use` blocks.

                        - `allowed_callers: optional array of "direct" or "code_execution_20250825" or "code_execution_20260120" or "code_execution_20260521"`

                          - `"direct"`

                          - `"code_execution_20250825"`

                          - `"code_execution_20260120"`

                          - `"code_execution_20260521"`

                        - `cache_control: optional BetaCacheControlEphemeral or null`

                          Create a cache control breakpoint at this content block.

                        - `defer_loading: optional boolean`

                          If true, tool will not be included in initial system prompt. Only loaded when returned via tool_reference from tool search.

                        - `strict: optional boolean`

                          When true, guarantees schema validation on tool names and inputs

                      - `BetaCodeExecutionTool20260521 object`

                        Code execution tool with REPL state persistence.

                        - `type: "code_execution_20260521"`

                        - `name: "code_execution"`

                          Name of the tool.

                          This is how the tool will be called by the model and in `tool_use` blocks.

                        - `allowed_callers: optional array of "direct" or "code_execution_20250825" or "code_execution_20260120" or "code_execution_20260521"`

                          - `"direct"`

                          - `"code_execution_20250825"`

                          - `"code_execution_20260120"`

                          - `"code_execution_20260521"`

                        - `cache_control: optional BetaCacheControlEphemeral or null`

                          Create a cache control breakpoint at this content block.

                        - `defer_loading: optional boolean`

                          If true, tool will not be included in initial system prompt. Only loaded when returned via tool_reference from tool search.

                        - `strict: optional boolean`

                          When true, guarantees schema validation on tool names and inputs

                      - `BetaBrowserToolset20260801 object`

                        The browser toolset: a single `tools[]` entry (carrying no
                        `name`) that declares the browser tool family. The model is served
                        the family's tool with any members disabled via `configs` removed
                        from its schema.

                        - `type: "browser_toolset_20260801"`

                        - `cache_control: optional BetaCacheControlEphemeral or null`

                          Create a cache control breakpoint at this content block.

                        - `configs: optional BetaBrowserToolsetConfigs or null`

                          Sparse per-member overrides, keyed by member name. Absent, null, and {} are equivalent; a member's defaults apply wherever its key is absent.

                          - `type: optional BetaBrowserTypeConfig or null`

                            `type`'s config overrides.

                            - `defer_loading: optional boolean or null`

                              Defer loading for this member. Must resolve to the same value on every enabled member of the toolset.

                            - `enabled: optional boolean or null`

                              Whether this member is offered to the model. Default is per member, per the toolset's documentation. A member whose enabled resolves false is withheld from the served schema.

                          - `close_tab: optional BetaBrowserCloseTabConfig or null`

                            `close_tab`'s config overrides.

                            - `defer_loading: optional boolean or null`

                              Defer loading for this member. Must resolve to the same value on every enabled member of the toolset.

                            - `enabled: optional boolean or null`

                              Whether this member is offered to the model. Default is per member, per the toolset's documentation. A member whose enabled resolves false is withheld from the served schema.

                          - `double_click: optional BetaBrowserDoubleClickConfig or null`

                            `double_click`'s config overrides.

                            - `defer_loading: optional boolean or null`

                              Defer loading for this member. Must resolve to the same value on every enabled member of the toolset.

                            - `enabled: optional boolean or null`

                              Whether this member is offered to the model. Default is per member, per the toolset's documentation. A member whose enabled resolves false is withheld from the served schema.

                          - `file_upload: optional BetaBrowserFileUploadConfig or null`

                            `file_upload`'s config overrides.

                            - `defer_loading: optional boolean or null`

                              Defer loading for this member. Must resolve to the same value on every enabled member of the toolset.

                            - `enabled: optional boolean or null`

                              Whether this member is offered to the model. Default is per member, per the toolset's documentation. A member whose enabled resolves false is withheld from the served schema.

                          - `find: optional BetaBrowserFindConfig or null`

                            `find`'s config overrides.

                            - `defer_loading: optional boolean or null`

                              Defer loading for this member. Must resolve to the same value on every enabled member of the toolset.

                            - `enabled: optional boolean or null`

                              Whether this member is offered to the model. Default is per member, per the toolset's documentation. A member whose enabled resolves false is withheld from the served schema.

                          - `form_input: optional BetaBrowserFormInputConfig or null`

                            `form_input`'s config overrides.

                            - `defer_loading: optional boolean or null`

                              Defer loading for this member. Must resolve to the same value on every enabled member of the toolset.

                            - `enabled: optional boolean or null`

                              Whether this member is offered to the model. Default is per member, per the toolset's documentation. A member whose enabled resolves false is withheld from the served schema.

                          - `get_page_text: optional BetaBrowserGetPageTextConfig or null`

                            `get_page_text`'s config overrides.

                            - `defer_loading: optional boolean or null`

                              Defer loading for this member. Must resolve to the same value on every enabled member of the toolset.

                            - `enabled: optional boolean or null`

                              Whether this member is offered to the model. Default is per member, per the toolset's documentation. A member whose enabled resolves false is withheld from the served schema.

                          - `hold_key: optional BetaBrowserHoldKeyConfig or null`

                            `hold_key`'s config overrides.

                            - `defer_loading: optional boolean or null`

                              Defer loading for this member. Must resolve to the same value on every enabled member of the toolset.

                            - `enabled: optional boolean or null`

                              Whether this member is offered to the model. Default is per member, per the toolset's documentation. A member whose enabled resolves false is withheld from the served schema.

                          - `hover: optional BetaBrowserHoverConfig or null`

                            `hover`'s config overrides.

                            - `defer_loading: optional boolean or null`

                              Defer loading for this member. Must resolve to the same value on every enabled member of the toolset.

                            - `enabled: optional boolean or null`

                              Whether this member is offered to the model. Default is per member, per the toolset's documentation. A member whose enabled resolves false is withheld from the served schema.

                          - `javascript_exec: optional BetaBrowserJavaScriptExecConfig or null`

                            `javascript_exec`'s config overrides.

                            - `defer_loading: optional boolean or null`

                              Defer loading for this member. Must resolve to the same value on every enabled member of the toolset.

                            - `enabled: optional boolean or null`

                              Whether this member is offered to the model. Default is per member, per the toolset's documentation. A member whose enabled resolves false is withheld from the served schema.

                          - `key: optional BetaBrowserKeyConfig or null`

                            `key`'s config overrides.

                            - `defer_loading: optional boolean or null`

                              Defer loading for this member. Must resolve to the same value on every enabled member of the toolset.

                            - `enabled: optional boolean or null`

                              Whether this member is offered to the model. Default is per member, per the toolset's documentation. A member whose enabled resolves false is withheld from the served schema.

                          - `left_click: optional BetaBrowserLeftClickConfig or null`

                            `left_click`'s config overrides.

                            - `defer_loading: optional boolean or null`

                              Defer loading for this member. Must resolve to the same value on every enabled member of the toolset.

                            - `enabled: optional boolean or null`

                              Whether this member is offered to the model. Default is per member, per the toolset's documentation. A member whose enabled resolves false is withheld from the served schema.

                          - `left_click_drag: optional BetaBrowserLeftClickDragConfig or null`

                            `left_click_drag`'s config overrides.

                            - `defer_loading: optional boolean or null`

                              Defer loading for this member. Must resolve to the same value on every enabled member of the toolset.

                            - `enabled: optional boolean or null`

                              Whether this member is offered to the model. Default is per member, per the toolset's documentation. A member whose enabled resolves false is withheld from the served schema.

                          - `left_mouse_down: optional BetaBrowserLeftMouseDownConfig or null`

                            `left_mouse_down`'s config overrides.

                            - `defer_loading: optional boolean or null`

                              Defer loading for this member. Must resolve to the same value on every enabled member of the toolset.

                            - `enabled: optional boolean or null`

                              Whether this member is offered to the model. Default is per member, per the toolset's documentation. A member whose enabled resolves false is withheld from the served schema.

                          - `left_mouse_up: optional BetaBrowserLeftMouseUpConfig or null`

                            `left_mouse_up`'s config overrides.

                            - `defer_loading: optional boolean or null`

                              Defer loading for this member. Must resolve to the same value on every enabled member of the toolset.

                            - `enabled: optional boolean or null`

                              Whether this member is offered to the model. Default is per member, per the toolset's documentation. A member whose enabled resolves false is withheld from the served schema.

                          - `list_tabs: optional BetaBrowserListTabsConfig or null`

                            `list_tabs`'s config overrides.

                            - `defer_loading: optional boolean or null`

                              Defer loading for this member. Must resolve to the same value on every enabled member of the toolset.

                            - `enabled: optional boolean or null`

                              Whether this member is offered to the model. Default is per member, per the toolset's documentation. A member whose enabled resolves false is withheld from the served schema.

                          - `middle_click: optional BetaBrowserMiddleClickConfig or null`

                            `middle_click`'s config overrides.

                            - `defer_loading: optional boolean or null`

                              Defer loading for this member. Must resolve to the same value on every enabled member of the toolset.

                            - `enabled: optional boolean or null`

                              Whether this member is offered to the model. Default is per member, per the toolset's documentation. A member whose enabled resolves false is withheld from the served schema.

                          - `mouse_move: optional BetaBrowserMouseMoveConfig or null`

                            `mouse_move`'s config overrides.

                            - `defer_loading: optional boolean or null`

                              Defer loading for this member. Must resolve to the same value on every enabled member of the toolset.

                            - `enabled: optional boolean or null`

                              Whether this member is offered to the model. Default is per member, per the toolset's documentation. A member whose enabled resolves false is withheld from the served schema.

                          - `navigate: optional BetaBrowserNavigateConfig or null`

                            `navigate`'s config overrides.

                            - `defer_loading: optional boolean or null`

                              Defer loading for this member. Must resolve to the same value on every enabled member of the toolset.

                            - `enabled: optional boolean or null`

                              Whether this member is offered to the model. Default is per member, per the toolset's documentation. A member whose enabled resolves false is withheld from the served schema.

                          - `new_tab: optional BetaBrowserNewTabConfig or null`

                            `new_tab`'s config overrides.

                            - `defer_loading: optional boolean or null`

                              Defer loading for this member. Must resolve to the same value on every enabled member of the toolset.

                            - `enabled: optional boolean or null`

                              Whether this member is offered to the model. Default is per member, per the toolset's documentation. A member whose enabled resolves false is withheld from the served schema.

                          - `read_console: optional BetaBrowserReadConsoleConfig or null`

                            `read_console`'s config overrides.

                            - `defer_loading: optional boolean or null`

                              Defer loading for this member. Must resolve to the same value on every enabled member of the toolset.

                            - `enabled: optional boolean or null`

                              Whether this member is offered to the model. Default is per member, per the toolset's documentation. A member whose enabled resolves false is withheld from the served schema.

                          - `read_network: optional BetaBrowserReadNetworkConfig or null`

                            `read_network`'s config overrides.

                            - `defer_loading: optional boolean or null`

                              Defer loading for this member. Must resolve to the same value on every enabled member of the toolset.

                            - `enabled: optional boolean or null`

                              Whether this member is offered to the model. Default is per member, per the toolset's documentation. A member whose enabled resolves false is withheld from the served schema.

                          - `read_page: optional BetaBrowserReadPageConfig or null`

                            `read_page`'s config overrides.

                            - `defer_loading: optional boolean or null`

                              Defer loading for this member. Must resolve to the same value on every enabled member of the toolset.

                            - `enabled: optional boolean or null`

                              Whether this member is offered to the model. Default is per member, per the toolset's documentation. A member whose enabled resolves false is withheld from the served schema.

                          - `right_click: optional BetaBrowserRightClickConfig or null`

                            `right_click`'s config overrides.

                            - `defer_loading: optional boolean or null`

                              Defer loading for this member. Must resolve to the same value on every enabled member of the toolset.

                            - `enabled: optional boolean or null`

                              Whether this member is offered to the model. Default is per member, per the toolset's documentation. A member whose enabled resolves false is withheld from the served schema.

                          - `screenshot: optional BetaBrowserScreenshotConfig or null`

                            `screenshot`'s config overrides.

                            - `defer_loading: optional boolean or null`

                              Defer loading for this member. Must resolve to the same value on every enabled member of the toolset.

                            - `enabled: optional boolean or null`

                              Whether this member is offered to the model. Default is per member, per the toolset's documentation. A member whose enabled resolves false is withheld from the served schema.

                          - `scroll: optional BetaBrowserScrollConfig or null`

                            `scroll`'s config overrides.

                            - `defer_loading: optional boolean or null`

                              Defer loading for this member. Must resolve to the same value on every enabled member of the toolset.

                            - `enabled: optional boolean or null`

                              Whether this member is offered to the model. Default is per member, per the toolset's documentation. A member whose enabled resolves false is withheld from the served schema.

                          - `scroll_to: optional BetaBrowserScrollToConfig or null`

                            `scroll_to`'s config overrides.

                            - `defer_loading: optional boolean or null`

                              Defer loading for this member. Must resolve to the same value on every enabled member of the toolset.

                            - `enabled: optional boolean or null`

                              Whether this member is offered to the model. Default is per member, per the toolset's documentation. A member whose enabled resolves false is withheld from the served schema.

                          - `switch_tab: optional BetaBrowserSwitchTabConfig or null`

                            `switch_tab`'s config overrides.

                            - `defer_loading: optional boolean or null`

                              Defer loading for this member. Must resolve to the same value on every enabled member of the toolset.

                            - `enabled: optional boolean or null`

                              Whether this member is offered to the model. Default is per member, per the toolset's documentation. A member whose enabled resolves false is withheld from the served schema.

                          - `triple_click: optional BetaBrowserTripleClickConfig or null`

                            `triple_click`'s config overrides.

                            - `defer_loading: optional boolean or null`

                              Defer loading for this member. Must resolve to the same value on every enabled member of the toolset.

                            - `enabled: optional boolean or null`

                              Whether this member is offered to the model. Default is per member, per the toolset's documentation. A member whose enabled resolves false is withheld from the served schema.

                          - `wait: optional BetaBrowserWaitConfig or null`

                            `wait`'s config overrides.

                            - `defer_loading: optional boolean or null`

                              Defer loading for this member. Must resolve to the same value on every enabled member of the toolset.

                            - `enabled: optional boolean or null`

                              Whether this member is offered to the model. Default is per member, per the toolset's documentation. A member whose enabled resolves false is withheld from the served schema.

                          - `zoom: optional BetaBrowserZoomConfig or null`

                            `zoom`'s config overrides.

                            - `defer_loading: optional boolean or null`

                              Defer loading for this member. Must resolve to the same value on every enabled member of the toolset.

                            - `enabled: optional boolean or null`

                              Whether this member is offered to the model. Default is per member, per the toolset's documentation. A member whose enabled resolves false is withheld from the served schema.

                      - `BetaToolComputerUse20241022 object`

                        - `type: "computer_20241022"`

                        - `display_height_px: number`

                          The height of the display in pixels.

                          minimum: 1

                        - `display_width_px: number`

                          The width of the display in pixels.

                          minimum: 1

                        - `name: "computer"`

                          Name of the tool.

                          This is how the tool will be called by the model and in `tool_use` blocks.

                        - `allowed_callers: optional array of "direct" or "code_execution_20250825" or "code_execution_20260120" or "code_execution_20260521"`

                          - `"direct"`

                          - `"code_execution_20250825"`

                          - `"code_execution_20260120"`

                          - `"code_execution_20260521"`

                        - `cache_control: optional BetaCacheControlEphemeral or null`

                          Create a cache control breakpoint at this content block.

                        - `defer_loading: optional boolean`

                          If true, tool will not be included in initial system prompt. Only loaded when returned via tool_reference from tool search.

                        - `display_number: optional number or null`

                          The X11 display number (e.g. 0, 1) for the display.

                          minimum: 0

                        - `input_examples: optional array of map[unknown]`

                        - `strict: optional boolean`

                          When true, guarantees schema validation on tool names and inputs

                      - `BetaMemoryTool20250818 object`

                        - `type: "memory_20250818"`

                        - `name: "memory"`

                          Name of the tool.

                          This is how the tool will be called by the model and in `tool_use` blocks.

                        - `allowed_callers: optional array of "direct" or "code_execution_20250825" or "code_execution_20260120" or "code_execution_20260521"`

                          - `"direct"`

                          - `"code_execution_20250825"`

                          - `"code_execution_20260120"`

                          - `"code_execution_20260521"`

                        - `cache_control: optional BetaCacheControlEphemeral or null`

                          Create a cache control breakpoint at this content block.

                        - `defer_loading: optional boolean`

                          If true, tool will not be included in initial system prompt. Only loaded when returned via tool_reference from tool search.

                        - `input_examples: optional array of map[unknown]`

                        - `strict: optional boolean`

                          When true, guarantees schema validation on tool names and inputs

                      - `BetaToolComputerUse20250124 object`

                        - `type: "computer_20250124"`

                        - `display_height_px: number`

                          The height of the display in pixels.

                          minimum: 1

                        - `display_width_px: number`

                          The width of the display in pixels.

                          minimum: 1

                        - `name: "computer"`

                          Name of the tool.

                          This is how the tool will be called by the model and in `tool_use` blocks.

                        - `allowed_callers: optional array of "direct" or "code_execution_20250825" or "code_execution_20260120" or "code_execution_20260521"`

                          - `"direct"`

                          - `"code_execution_20250825"`

                          - `"code_execution_20260120"`

                          - `"code_execution_20260521"`

                        - `cache_control: optional BetaCacheControlEphemeral or null`

                          Create a cache control breakpoint at this content block.

                        - `defer_loading: optional boolean`

                          If true, tool will not be included in initial system prompt. Only loaded when returned via tool_reference from tool search.

                        - `display_number: optional number or null`

                          The X11 display number (e.g. 0, 1) for the display.

                          minimum: 0

                        - `input_examples: optional array of map[unknown]`

                        - `strict: optional boolean`

                          When true, guarantees schema validation on tool names and inputs

                      - `BetaToolTextEditor20241022 object`

                        - `type: "text_editor_20241022"`

                        - `name: "str_replace_editor"`

                          Name of the tool.

                          This is how the tool will be called by the model and in `tool_use` blocks.

                        - `allowed_callers: optional array of "direct" or "code_execution_20250825" or "code_execution_20260120" or "code_execution_20260521"`

                          - `"direct"`

                          - `"code_execution_20250825"`

                          - `"code_execution_20260120"`

                          - `"code_execution_20260521"`

                        - `cache_control: optional BetaCacheControlEphemeral or null`

                          Create a cache control breakpoint at this content block.

                        - `defer_loading: optional boolean`

                          If true, tool will not be included in initial system prompt. Only loaded when returned via tool_reference from tool search.

                        - `input_examples: optional array of map[unknown]`

                        - `strict: optional boolean`

                          When true, guarantees schema validation on tool names and inputs

                      - `BetaToolComputerUse20251124 object`

                        - `type: "computer_20251124"`

                        - `display_height_px: number`

                          The height of the display in pixels.

                          minimum: 1

                        - `display_width_px: number`

                          The width of the display in pixels.

                          minimum: 1

                        - `name: "computer"`

                          Name of the tool.

                          This is how the tool will be called by the model and in `tool_use` blocks.

                        - `allowed_callers: optional array of "direct" or "code_execution_20250825" or "code_execution_20260120" or "code_execution_20260521"`

                          - `"direct"`

                          - `"code_execution_20250825"`

                          - `"code_execution_20260120"`

                          - `"code_execution_20260521"`

                        - `cache_control: optional BetaCacheControlEphemeral or null`

                          Create a cache control breakpoint at this content block.

                        - `defer_loading: optional boolean`

                          If true, tool will not be included in initial system prompt. Only loaded when returned via tool_reference from tool search.

                        - `display_number: optional number or null`

                          The X11 display number (e.g. 0, 1) for the display.

                          minimum: 0

                        - `enable_zoom: optional boolean`

                          Whether to enable an action to take a zoomed-in screenshot of the screen.

                        - `input_examples: optional array of map[unknown]`

                        - `strict: optional boolean`

                          When true, guarantees schema validation on tool names and inputs

                      - `BetaComputerToolset20260801 object`

                        The computer toolset: a single `tools[]` entry (carrying no
                        `name`) that declares the computer tool family. The model is
                        served the family's tool with any members disabled via `configs`
                        removed from its schema. Every member is enabled by default, zoom
                        included. The single-tool options `display_number` and
                        `enable_zoom` are not fields of a toolset entry — it carries only
                        `type`, `configs`, and `cache_control`; zoom is controlled
                        via `configs.zoom.enabled`.

                        - `type: "computer_toolset_20260801"`

                        - `cache_control: optional BetaCacheControlEphemeral or null`

                          Create a cache control breakpoint at this content block.

                        - `configs: optional BetaComputerToolsetConfigs or null`

                          Sparse per-member overrides, keyed by member name. Absent, null, and {} are equivalent; a member's defaults apply wherever its key is absent.

                          - `type: optional BetaComputerTypeConfig or null`

                            `type`'s config overrides.

                            - `defer_loading: optional boolean or null`

                              Defer loading for this member. Must resolve to the same value on every enabled member of the toolset.

                            - `enabled: optional boolean or null`

                              Whether this member is offered to the model. Default is per member, per the toolset's documentation. A member whose enabled resolves false is withheld from the served schema.

                          - `cursor_position: optional BetaComputerCursorPositionConfig or null`

                            `cursor_position`'s config overrides.

                            - `defer_loading: optional boolean or null`

                              Defer loading for this member. Must resolve to the same value on every enabled member of the toolset.

                            - `enabled: optional boolean or null`

                              Whether this member is offered to the model. Default is per member, per the toolset's documentation. A member whose enabled resolves false is withheld from the served schema.

                          - `double_click: optional BetaComputerDoubleClickConfig or null`

                            `double_click`'s config overrides.

                            - `defer_loading: optional boolean or null`

                              Defer loading for this member. Must resolve to the same value on every enabled member of the toolset.

                            - `enabled: optional boolean or null`

                              Whether this member is offered to the model. Default is per member, per the toolset's documentation. A member whose enabled resolves false is withheld from the served schema.

                          - `hold_key: optional BetaComputerHoldKeyConfig or null`

                            `hold_key`'s config overrides.

                            - `defer_loading: optional boolean or null`

                              Defer loading for this member. Must resolve to the same value on every enabled member of the toolset.

                            - `enabled: optional boolean or null`

                              Whether this member is offered to the model. Default is per member, per the toolset's documentation. A member whose enabled resolves false is withheld from the served schema.

                          - `key: optional BetaComputerKeyConfig or null`

                            `key`'s config overrides.

                            - `defer_loading: optional boolean or null`

                              Defer loading for this member. Must resolve to the same value on every enabled member of the toolset.

                            - `enabled: optional boolean or null`

                              Whether this member is offered to the model. Default is per member, per the toolset's documentation. A member whose enabled resolves false is withheld from the served schema.

                          - `left_click: optional BetaComputerLeftClickConfig or null`

                            `left_click`'s config overrides.

                            - `defer_loading: optional boolean or null`

                              Defer loading for this member. Must resolve to the same value on every enabled member of the toolset.

                            - `enabled: optional boolean or null`

                              Whether this member is offered to the model. Default is per member, per the toolset's documentation. A member whose enabled resolves false is withheld from the served schema.

                          - `left_click_drag: optional BetaComputerLeftClickDragConfig or null`

                            `left_click_drag`'s config overrides.

                            - `defer_loading: optional boolean or null`

                              Defer loading for this member. Must resolve to the same value on every enabled member of the toolset.

                            - `enabled: optional boolean or null`

                              Whether this member is offered to the model. Default is per member, per the toolset's documentation. A member whose enabled resolves false is withheld from the served schema.

                          - `left_mouse_down: optional BetaComputerLeftMouseDownConfig or null`

                            `left_mouse_down`'s config overrides.

                            - `defer_loading: optional boolean or null`

                              Defer loading for this member. Must resolve to the same value on every enabled member of the toolset.

                            - `enabled: optional boolean or null`

                              Whether this member is offered to the model. Default is per member, per the toolset's documentation. A member whose enabled resolves false is withheld from the served schema.

                          - `left_mouse_up: optional BetaComputerLeftMouseUpConfig or null`

                            `left_mouse_up`'s config overrides.

                            - `defer_loading: optional boolean or null`

                              Defer loading for this member. Must resolve to the same value on every enabled member of the toolset.

                            - `enabled: optional boolean or null`

                              Whether this member is offered to the model. Default is per member, per the toolset's documentation. A member whose enabled resolves false is withheld from the served schema.

                          - `middle_click: optional BetaComputerMiddleClickConfig or null`

                            `middle_click`'s config overrides.

                            - `defer_loading: optional boolean or null`

                              Defer loading for this member. Must resolve to the same value on every enabled member of the toolset.

                            - `enabled: optional boolean or null`

                              Whether this member is offered to the model. Default is per member, per the toolset's documentation. A member whose enabled resolves false is withheld from the served schema.

                          - `mouse_move: optional BetaComputerMouseMoveConfig or null`

                            `mouse_move`'s config overrides.

                            - `defer_loading: optional boolean or null`

                              Defer loading for this member. Must resolve to the same value on every enabled member of the toolset.

                            - `enabled: optional boolean or null`

                              Whether this member is offered to the model. Default is per member, per the toolset's documentation. A member whose enabled resolves false is withheld from the served schema.

                          - `right_click: optional BetaComputerRightClickConfig or null`

                            `right_click`'s config overrides.

                            - `defer_loading: optional boolean or null`

                              Defer loading for this member. Must resolve to the same value on every enabled member of the toolset.

                            - `enabled: optional boolean or null`

                              Whether this member is offered to the model. Default is per member, per the toolset's documentation. A member whose enabled resolves false is withheld from the served schema.

                          - `screenshot: optional BetaComputerScreenshotConfig or null`

                            `screenshot`'s config overrides.

                            - `defer_loading: optional boolean or null`

                              Defer loading for this member. Must resolve to the same value on every enabled member of the toolset.

                            - `enabled: optional boolean or null`

                              Whether this member is offered to the model. Default is per member, per the toolset's documentation. A member whose enabled resolves false is withheld from the served schema.

                          - `scroll: optional BetaComputerScrollConfig or null`

                            `scroll`'s config overrides.

                            - `defer_loading: optional boolean or null`

                              Defer loading for this member. Must resolve to the same value on every enabled member of the toolset.

                            - `enabled: optional boolean or null`

                              Whether this member is offered to the model. Default is per member, per the toolset's documentation. A member whose enabled resolves false is withheld from the served schema.

                          - `triple_click: optional BetaComputerTripleClickConfig or null`

                            `triple_click`'s config overrides.

                            - `defer_loading: optional boolean or null`

                              Defer loading for this member. Must resolve to the same value on every enabled member of the toolset.

                            - `enabled: optional boolean or null`

                              Whether this member is offered to the model. Default is per member, per the toolset's documentation. A member whose enabled resolves false is withheld from the served schema.

                          - `wait: optional BetaComputerWaitConfig or null`

                            `wait`'s config overrides.

                            - `defer_loading: optional boolean or null`

                              Defer loading for this member. Must resolve to the same value on every enabled member of the toolset.

                            - `enabled: optional boolean or null`

                              Whether this member is offered to the model. Default is per member, per the toolset's documentation. A member whose enabled resolves false is withheld from the served schema.

                          - `zoom: optional BetaComputerZoomConfig or null`

                            `zoom`'s config overrides.

                            - `defer_loading: optional boolean or null`

                              Defer loading for this member. Must resolve to the same value on every enabled member of the toolset.

                            - `enabled: optional boolean or null`

                              Whether this member is offered to the model. Default is per member, per the toolset's documentation. A member whose enabled resolves false is withheld from the served schema.

                      - `BetaToolTextEditor20250124 object`

                        - `type: "text_editor_20250124"`

                        - `name: "str_replace_editor"`

                          Name of the tool.

                          This is how the tool will be called by the model and in `tool_use` blocks.

                        - `allowed_callers: optional array of "direct" or "code_execution_20250825" or "code_execution_20260120" or "code_execution_20260521"`

                          - `"direct"`

                          - `"code_execution_20250825"`

                          - `"code_execution_20260120"`

                          - `"code_execution_20260521"`

                        - `cache_control: optional BetaCacheControlEphemeral or null`

                          Create a cache control breakpoint at this content block.

                        - `defer_loading: optional boolean`

                          If true, tool will not be included in initial system prompt. Only loaded when returned via tool_reference from tool search.

                        - `input_examples: optional array of map[unknown]`

                        - `strict: optional boolean`

                          When true, guarantees schema validation on tool names and inputs

                      - `BetaToolTextEditor20250429 object`

                        - `type: "text_editor_20250429"`

                        - `name: "str_replace_based_edit_tool"`

                          Name of the tool.

                          This is how the tool will be called by the model and in `tool_use` blocks.

                        - `allowed_callers: optional array of "direct" or "code_execution_20250825" or "code_execution_20260120" or "code_execution_20260521"`

                          - `"direct"`

                          - `"code_execution_20250825"`

                          - `"code_execution_20260120"`

                          - `"code_execution_20260521"`

                        - `cache_control: optional BetaCacheControlEphemeral or null`

                          Create a cache control breakpoint at this content block.

                        - `defer_loading: optional boolean`

                          If true, tool will not be included in initial system prompt. Only loaded when returned via tool_reference from tool search.

                        - `input_examples: optional array of map[unknown]`

                        - `strict: optional boolean`

                          When true, guarantees schema validation on tool names and inputs

                      - `BetaToolTextEditor20250728 object`

                        - `type: "text_editor_20250728"`

                        - `name: "str_replace_based_edit_tool"`

                          Name of the tool.

                          This is how the tool will be called by the model and in `tool_use` blocks.

                        - `allowed_callers: optional array of "direct" or "code_execution_20250825" or "code_execution_20260120" or "code_execution_20260521"`

                          - `"direct"`

                          - `"code_execution_20250825"`

                          - `"code_execution_20260120"`

                          - `"code_execution_20260521"`

                        - `cache_control: optional BetaCacheControlEphemeral or null`

                          Create a cache control breakpoint at this content block.

                        - `defer_loading: optional boolean`

                          If true, tool will not be included in initial system prompt. Only loaded when returned via tool_reference from tool search.

                        - `input_examples: optional array of map[unknown]`

                        - `max_characters: optional number or null`

                          Maximum number of characters to display when viewing a file. If not specified, defaults to displaying the full file.

                          minimum: 1

                        - `strict: optional boolean`

                          When true, guarantees schema validation on tool names and inputs

                      - `BetaWebSearchTool20250305 object`

                        - `type: "web_search_20250305"`

                        - `name: "web_search"`

                          Name of the tool.

                          This is how the tool will be called by the model and in `tool_use` blocks.

                        - `allowed_callers: optional array of "direct" or "code_execution_20250825" or "code_execution_20260120" or "code_execution_20260521"`

                          - `"direct"`

                          - `"code_execution_20250825"`

                          - `"code_execution_20260120"`

                          - `"code_execution_20260521"`

                        - `allowed_domains: optional array of string or null`

                          If provided, only these domains will be included in results. Cannot be used alongside `blocked_domains`.

                        - `blocked_domains: optional array of string or null`

                          If provided, these domains will never appear in results. Cannot be used alongside `allowed_domains`.

                        - `cache_control: optional BetaCacheControlEphemeral or null`

                          Create a cache control breakpoint at this content block.

                        - `defer_loading: optional boolean`

                          If true, tool will not be included in initial system prompt. Only loaded when returned via tool_reference from tool search.

                        - `max_uses: optional number or null`

                          Maximum number of times the tool can be used in the API request.

                          minimum: 1

                        - `strict: optional boolean`

                          When true, guarantees schema validation on tool names and inputs

                        - `user_location: optional BetaUserLocation or null`

                          Parameters for the user's location. Used to provide more relevant search results.

                          - `type: "approximate"`

                          - `city: optional string or null`

                            The city of the user.

                            minLength: 1, maxLength: 255

                          - `country: optional string or null`

                            The two letter [ISO country code](https://en.wikipedia.org/wiki/ISO_3166-1_alpha-2) of the user.

                            minLength: 2, maxLength: 2

                          - `region: optional string or null`

                            The region of the user.

                            minLength: 1, maxLength: 255

                          - `timezone: optional string or null`

                            The [IANA timezone](https://nodatime.org/TimeZones) of the user.

                            minLength: 1, maxLength: 255

                      - `BetaWebFetchTool20250910 object`

                        - `type: "web_fetch_20250910"`

                        - `name: "web_fetch"`

                          Name of the tool.

                          This is how the tool will be called by the model and in `tool_use` blocks.

                        - `allowed_callers: optional array of "direct" or "code_execution_20250825" or "code_execution_20260120" or "code_execution_20260521"`

                          - `"direct"`

                          - `"code_execution_20250825"`

                          - `"code_execution_20260120"`

                          - `"code_execution_20260521"`

                        - `allowed_domains: optional array of string or null`

                          List of domains to allow fetching from

                        - `blocked_domains: optional array of string or null`

                          List of domains to block fetching from

                        - `cache_control: optional BetaCacheControlEphemeral or null`

                          Create a cache control breakpoint at this content block.

                        - `citations: optional BetaCitationsConfigParam or null`

                          Citations configuration for fetched documents. Citations are disabled by default.

                          - `enabled: optional boolean`

                        - `defer_loading: optional boolean`

                          If true, tool will not be included in initial system prompt. Only loaded when returned via tool_reference from tool search.

                        - `max_content_tokens: optional number or null`

                          Maximum number of tokens used by including web page text content in the context. The limit is approximate and does not apply to binary content such as PDFs.

                          minimum: 1

                        - `max_uses: optional number or null`

                          Maximum number of times the tool can be used in the API request.

                          minimum: 1

                        - `strict: optional boolean`

                          When true, guarantees schema validation on tool names and inputs

                        - `url_sources: optional BetaWebFetchURLSources or null`

                          Which sources contribute to the set of URLs the tool may fetch. Omitted means every source.

                          - `client_tool_results: optional BetaWebFetchURLSourceAll or BetaWebFetchURLSourceNone or BetaWebFetchURLSourceOnly or BetaWebFetchURLSourceExcept`

                            Which client tools' results contribute fetchable URLs: "all", "none", or an only or except list of client tool names from tools[].

                            - `BetaWebFetchURLSourceAll object`

                              The `url_sources` variant under which a source contributes in
                              full: every result of the tool filter's source, or all user input.

                              - `type: "all"`

                            - `BetaWebFetchURLSourceNone object`

                              The `url_sources` variant under which a source contributes nothing:
                              no result of the tool filter's source, or no user input.

                              - `type: "none"`

                            - `BetaWebFetchURLSourceOnly object`

                              The tool filter variant under which only the named tools' results
                              contribute.

                              - `type: "only"`

                              - `tools: array of BetaWebFetchURLSourceToolReference`

                                - `type: "tool_reference"`

                                - `name: string`

                            - `BetaWebFetchURLSourceExcept object`

                              The tool filter variant under which every result but the named
                              tools' contributes.

                              - `type: "except"`

                              - `tools: array of BetaWebFetchURLSourceToolReference`

                                - `type: "tool_reference"`

                                - `name: string`

                          - `server_tool_results: optional BetaWebFetchURLSourceAll or BetaWebFetchURLSourceNone or BetaWebFetchURLSourceOnly or BetaWebFetchURLSourceExcept`

                            Which server tools' results contribute fetchable URLs: "all", "none", or an only or except list of server tool names from tools[]; only web_search and web_fetch results ever contribute.

                            - `BetaWebFetchURLSourceAll object`

                              The `url_sources` variant under which a source contributes in
                              full: every result of the tool filter's source, or all user input.

                            - `BetaWebFetchURLSourceNone object`

                              The `url_sources` variant under which a source contributes nothing:
                              no result of the tool filter's source, or no user input.

                            - `BetaWebFetchURLSourceOnly object`

                              The tool filter variant under which only the named tools' results
                              contribute.

                            - `BetaWebFetchURLSourceExcept object`

                              The tool filter variant under which every result but the named
                              tools' contributes.

                          - `user_input: optional BetaWebFetchURLSourceAll or BetaWebFetchURLSourceNone`

                            Whether URLs in user messages are fetchable: "all" or "none".

                            - `BetaWebFetchURLSourceAll object`

                              The `url_sources` variant under which a source contributes in
                              full: every result of the tool filter's source, or all user input.

                            - `BetaWebFetchURLSourceNone object`

                              The `url_sources` variant under which a source contributes nothing:
                              no result of the tool filter's source, or no user input.

                      - `BetaWebSearchTool20260209 object`

                        - `type: "web_search_20260209"`

                        - `name: "web_search"`

                          Name of the tool.

                          This is how the tool will be called by the model and in `tool_use` blocks.

                        - `allowed_callers: optional array of "direct" or "code_execution_20250825" or "code_execution_20260120" or "code_execution_20260521"`

                          - `"direct"`

                          - `"code_execution_20250825"`

                          - `"code_execution_20260120"`

                          - `"code_execution_20260521"`

                        - `allowed_domains: optional array of string or null`

                          If provided, only these domains will be included in results. Cannot be used alongside `blocked_domains`.

                        - `blocked_domains: optional array of string or null`

                          If provided, these domains will never appear in results. Cannot be used alongside `allowed_domains`.

                        - `cache_control: optional BetaCacheControlEphemeral or null`

                          Create a cache control breakpoint at this content block.

                        - `defer_loading: optional boolean`

                          If true, tool will not be included in initial system prompt. Only loaded when returned via tool_reference from tool search.

                        - `max_uses: optional number or null`

                          Maximum number of times the tool can be used in the API request.

                          minimum: 1

                        - `strict: optional boolean`

                          When true, guarantees schema validation on tool names and inputs

                        - `user_location: optional BetaUserLocation or null`

                          Parameters for the user's location. Used to provide more relevant search results.

                      - `BetaWebFetchTool20260209 object`

                        - `type: "web_fetch_20260209"`

                        - `name: "web_fetch"`

                          Name of the tool.

                          This is how the tool will be called by the model and in `tool_use` blocks.

                        - `allowed_callers: optional array of "direct" or "code_execution_20250825" or "code_execution_20260120" or "code_execution_20260521"`

                          - `"direct"`

                          - `"code_execution_20250825"`

                          - `"code_execution_20260120"`

                          - `"code_execution_20260521"`

                        - `allowed_domains: optional array of string or null`

                          List of domains to allow fetching from

                        - `blocked_domains: optional array of string or null`

                          List of domains to block fetching from

                        - `cache_control: optional BetaCacheControlEphemeral or null`

                          Create a cache control breakpoint at this content block.

                        - `citations: optional BetaCitationsConfigParam or null`

                          Citations configuration for fetched documents. Citations are disabled by default.

                        - `defer_loading: optional boolean`

                          If true, tool will not be included in initial system prompt. Only loaded when returned via tool_reference from tool search.

                        - `max_content_tokens: optional number or null`

                          Maximum number of tokens used by including web page text content in the context. The limit is approximate and does not apply to binary content such as PDFs.

                          minimum: 1

                        - `max_uses: optional number or null`

                          Maximum number of times the tool can be used in the API request.

                          minimum: 1

                        - `strict: optional boolean`

                          When true, guarantees schema validation on tool names and inputs

                        - `url_sources: optional BetaWebFetchURLSources or null`

                          Which sources contribute to the set of URLs the tool may fetch. Omitted means every source.

                      - `BetaWebFetchTool20260309 object`

                        Web fetch tool with use_cache parameter for bypassing cached content.

                        - `type: "web_fetch_20260309"`

                        - `name: "web_fetch"`

                          Name of the tool.

                          This is how the tool will be called by the model and in `tool_use` blocks.

                        - `allowed_callers: optional array of "direct" or "code_execution_20250825" or "code_execution_20260120" or "code_execution_20260521"`

                          - `"direct"`

                          - `"code_execution_20250825"`

                          - `"code_execution_20260120"`

                          - `"code_execution_20260521"`

                        - `allowed_domains: optional array of string or null`

                          List of domains to allow fetching from

                        - `blocked_domains: optional array of string or null`

                          List of domains to block fetching from

                        - `cache_control: optional BetaCacheControlEphemeral or null`

                          Create a cache control breakpoint at this content block.

                        - `citations: optional BetaCitationsConfigParam or null`

                          Citations configuration for fetched documents. Citations are disabled by default.

                        - `defer_loading: optional boolean`

                          If true, tool will not be included in initial system prompt. Only loaded when returned via tool_reference from tool search.

                        - `max_content_tokens: optional number or null`

                          Maximum number of tokens used by including web page text content in the context. The limit is approximate and does not apply to binary content such as PDFs.

                          minimum: 1

                        - `max_uses: optional number or null`

                          Maximum number of times the tool can be used in the API request.

                          minimum: 1

                        - `strict: optional boolean`

                          When true, guarantees schema validation on tool names and inputs

                        - `url_sources: optional BetaWebFetchURLSources or null`

                          Which sources contribute to the set of URLs the tool may fetch. Omitted means every source.

                        - `use_cache: optional boolean`

                          Whether to use cached content. Set to false to bypass the cache and fetch fresh content. Only set to false when the user explicitly requests fresh content or when fetching rapidly-changing sources.

                      - `BetaWebSearchTool20260318 object`

                        - `type: "web_search_20260318"`

                        - `name: "web_search"`

                          Name of the tool.

                          This is how the tool will be called by the model and in `tool_use` blocks.

                        - `allowed_callers: optional array of "direct" or "code_execution_20250825" or "code_execution_20260120" or "code_execution_20260521"`

                          - `"direct"`

                          - `"code_execution_20250825"`

                          - `"code_execution_20260120"`

                          - `"code_execution_20260521"`

                        - `allowed_domains: optional array of string or null`

                          If provided, only these domains will be included in results. Cannot be used alongside `blocked_domains`.

                        - `blocked_domains: optional array of string or null`

                          If provided, these domains will never appear in results. Cannot be used alongside `allowed_domains`.

                        - `cache_control: optional BetaCacheControlEphemeral or null`

                          Create a cache control breakpoint at this content block.

                        - `defer_loading: optional boolean`

                          If true, tool will not be included in initial system prompt. Only loaded when returned via tool_reference from tool search.

                        - `max_uses: optional number or null`

                          Maximum number of times the tool can be used in the API request.

                          minimum: 1

                        - `response_inclusion: optional "full" or "excluded"`

                          How this tool's result blocks appear in the API response when the result was consumed by a completed code_execution call in the same turn. 'full' returns the complete content (default). 'excluded' drops the nested server_tool_use and result block pair entirely. Results from direct calls, or from code_execution calls that paused before completing, are always returned in full so they can be sent back on the next turn.

                          - `"full"`

                          - `"excluded"`

                        - `strict: optional boolean`

                          When true, guarantees schema validation on tool names and inputs

                        - `user_location: optional BetaUserLocation or null`

                          Parameters for the user's location. Used to provide more relevant search results.

                      - `BetaWebFetchTool20260318 object`

                        - `type: "web_fetch_20260318"`

                        - `name: "web_fetch"`

                          Name of the tool.

                          This is how the tool will be called by the model and in `tool_use` blocks.

                        - `allowed_callers: optional array of "direct" or "code_execution_20250825" or "code_execution_20260120" or "code_execution_20260521"`

                          - `"direct"`

                          - `"code_execution_20250825"`

                          - `"code_execution_20260120"`

                          - `"code_execution_20260521"`

                        - `allowed_domains: optional array of string or null`

                          List of domains to allow fetching from

                        - `blocked_domains: optional array of string or null`

                          List of domains to block fetching from

                        - `cache_control: optional BetaCacheControlEphemeral or null`

                          Create a cache control breakpoint at this content block.

                        - `citations: optional BetaCitationsConfigParam or null`

                          Citations configuration for fetched documents. Citations are disabled by default.

                        - `defer_loading: optional boolean`

                          If true, tool will not be included in initial system prompt. Only loaded when returned via tool_reference from tool search.

                        - `max_content_tokens: optional number or null`

                          Maximum number of tokens used by including web page text content in the context. The limit is approximate and does not apply to binary content such as PDFs.

                          minimum: 1

                        - `max_uses: optional number or null`

                          Maximum number of times the tool can be used in the API request.

                          minimum: 1

                        - `response_inclusion: optional "full" or "excluded"`

                          How this tool's result blocks appear in the API response when the result was consumed by a completed code_execution call in the same turn. 'full' returns the complete content (default). 'excluded' drops the nested server_tool_use and result block pair entirely. Results from direct calls, or from code_execution calls that paused before completing, are always returned in full so they can be sent back on the next turn.

                          - `"full"`

                          - `"excluded"`

                        - `strict: optional boolean`

                          When true, guarantees schema validation on tool names and inputs

                        - `url_sources: optional BetaWebFetchURLSources or null`

                          Which sources contribute to the set of URLs the tool may fetch. Omitted means every source.

                        - `use_cache: optional boolean`

                          Whether to use cached content. Set to false to bypass the cache and fetch fresh content. Only set to false when the user explicitly requests fresh content or when fetching rapidly-changing sources.

                      - `BetaAdvisorTool20260301 object`

                        - `type: "advisor_20260301"`

                        - `model: Model`

                          The model that will complete your prompt.

                          See [models](https://docs.anthropic.com/en/docs/models-overview) for additional details and options.

                          - `"claude-opus-5-6"`

                            Powerful intelligence for coding, knowledge work, and long-running agents

                          - `"claude-sonnet-5-6"`

                            Efficient model for coding and agents

                          - `"claude-fable-5-2"`

                            Built for the most ambitious work in coding, enterprise workflows, and the sciences

                          - `"claude-mythos-5-2"`

                            Built for the most demanding cybersecurity and life sciences research, available through verification programs

                          - `"claude-haiku-5-5"`

                            Fastest model for high-volume, real-time tasks

                          - `"claude-sonnet-5-5"`

                            Efficient model for coding and agents

                          - `"claude-fable-5-1"`

                            Frontier intelligence for ambitious tasks across coding, scientific discovery, and enterprise workflows

                          - `"claude-opus-5-5"`

                            Powerful intelligence for coding, knowledge work, and long-running agents

                          - `"claude-mythos-5-1"`

                            Our most capable model for cybersecurity and biology research, available through trusted access programs

                          - `"claude-sonnet-5"`

                            Efficient model for coding and agents

                          - `"claude-fable-5"`

                            Next generation of intelligence for the hardest knowledge work and coding problems

                          - `"claude-mythos-5"`

                            Most capable model for cybersecurity and biology research

                          - `"claude-opus-5"`

                            Powerful intelligence for long-running agents and coding

                          - `"claude-opus-4-8"`

                            Powerful intelligence for long-running agents and coding

                          - `"claude-opus-4-7"`

                            Powerful intelligence for long-running agents and coding

                          - `"claude-opus-4-6"`

                            Powerful intelligence for long-running agents and coding

                          - `"claude-sonnet-4-6"`

                            Best combination of speed and intelligence

                          - `"claude-haiku-4-5"`

                          - `"claude-haiku-4-5-20251001"`

                          - `"claude-opus-4-5"`

                            **Deprecated**: Will reach end-of-life on January 22, 2027. Please migrate to claude-opus-5-5. Visit https://docs.anthropic.com/en/docs/resources/model-deprecations for more information.

                            Powerful intelligence for long-running agents and coding

                          - `"claude-opus-4-5-20251101"`

                            **Deprecated**: Will reach end-of-life on January 22, 2027. Please migrate to claude-opus-5-5. Visit https://docs.anthropic.com/en/docs/resources/model-deprecations for more information.

                            Powerful intelligence for long-running agents and coding

                          - `string`

                        - `name: "advisor"`

                          Name of the tool.

                          This is how the tool will be called by the model and in `tool_use` blocks.

                        - `allowed_callers: optional array of "direct" or "code_execution_20250825" or "code_execution_20260120" or "code_execution_20260521"`

                          - `"direct"`

                          - `"code_execution_20250825"`

                          - `"code_execution_20260120"`

                          - `"code_execution_20260521"`

                        - `cache_control: optional BetaCacheControlEphemeral or null`

                          Create a cache control breakpoint at this content block.

                        - `caching: optional BetaCacheControlEphemeral or null`

                          Caching for the advisor's own prompt. When set, each advisor call writes a cache entry at the given TTL so subsequent calls in the same conversation read the stable prefix. When omitted, the advisor prompt is not cached.

                        - `defer_loading: optional boolean`

                          If true, tool will not be included in initial system prompt. Only loaded when returned via tool_reference from tool search.

                        - `max_tokens: optional number or null`

                          Bounds the advisor's total output (thinking + text) per call. When the advisor hits this cap, the returned advisor_result or advisor_redacted_result block carries stop_reason='max_tokens', and a truncation note is appended to the advice text the worker model sees (inside the encrypted blob in redacted mode). When set, the API also passes the advisor its remaining-token budget, so the advisor shapes its output toward the cap. When omitted, the advisor model's default output cap applies and the API doesn't pass a budget.

                          minimum: 1024

                        - `max_uses: optional number or null`

                          Maximum number of times the tool can be used in the API request.

                          minimum: 1

                        - `strict: optional boolean`

                          When true, guarantees schema validation on tool names and inputs

                      - `BetaToolSearchToolBM25_20251119 object`

                        - `type: "tool_search_tool_bm25_20251119" or "tool_search_tool_bm25"`

                          - `"tool_search_tool_bm25_20251119"`

                          - `"tool_search_tool_bm25"`

                        - `name: "tool_search_tool_bm25"`

                          Name of the tool.

                          This is how the tool will be called by the model and in `tool_use` blocks.

                        - `allowed_callers: optional array of "direct" or "code_execution_20250825" or "code_execution_20260120" or "code_execution_20260521"`

                          - `"direct"`

                          - `"code_execution_20250825"`

                          - `"code_execution_20260120"`

                          - `"code_execution_20260521"`

                        - `cache_control: optional BetaCacheControlEphemeral or null`

                          Create a cache control breakpoint at this content block.

                        - `defer_loading: optional boolean`

                          If true, tool will not be included in initial system prompt. Only loaded when returned via tool_reference from tool search.

                        - `strict: optional boolean`

                          When true, guarantees schema validation on tool names and inputs

                      - `BetaToolSearchToolRegex20251119 object`

                        - `type: "tool_search_tool_regex_20251119" or "tool_search_tool_regex"`

                          - `"tool_search_tool_regex_20251119"`

                          - `"tool_search_tool_regex"`

                        - `name: "tool_search_tool_regex"`

                          Name of the tool.

                          This is how the tool will be called by the model and in `tool_use` blocks.

                        - `allowed_callers: optional array of "direct" or "code_execution_20250825" or "code_execution_20260120" or "code_execution_20260521"`

                          - `"direct"`

                          - `"code_execution_20250825"`

                          - `"code_execution_20260120"`

                          - `"code_execution_20260521"`

                        - `cache_control: optional BetaCacheControlEphemeral or null`

                          Create a cache control breakpoint at this content block.

                        - `defer_loading: optional boolean`

                          If true, tool will not be included in initial system prompt. Only loaded when returned via tool_reference from tool search.

                        - `strict: optional boolean`

                          When true, guarantees schema validation on tool names and inputs

                      - `BetaMCPToolset object`

                        Configuration for a group of tools from an MCP server.

                        Allows configuring enabled status and defer_loading for all tools
                        from an MCP server, with optional per-tool overrides.

                        - `type: "mcp_toolset"`

                        - `mcp_server_name: string`

                          Name of the MCP server to configure tools for

                          minLength: 1, maxLength: 255

                        - `cache_control: optional BetaCacheControlEphemeral or null`

                          Create a cache control breakpoint at this content block.

                        - `configs: optional map[BetaMCPToolConfig] or null`

                          Configuration overrides for specific tools, keyed by tool name

                          - `defer_loading: optional boolean`

                          - `enabled: optional boolean`

                        - `default_config: optional BetaMCPToolDefaultConfig`

                          Default configuration applied to all tools from this server

                          - `defer_loading: optional boolean`

                          - `enabled: optional boolean`

                        - `tools: optional array of BetaMCPToolParam or null`

                          The server's tool listing, pinned: when present, the server is not asked for its tools before sampling and exactly these entries, with `default_config` and `configs` applied, are the toolset's tools. Copy it from the `mcp_tool_listing` block of an earlier response.

                          - `input_schema: map[unknown]`

                            The tool's input schema as the MCP server lists it, verbatim.

                          - `name: string`

                            The tool's name as the MCP server lists it (not prefixed with the server name).

                            minLength: 1

                          - `description: optional string or null`

                            The tool's description as the MCP server lists it.

                      - `BetaWaitTool20261101 object`

                        The tool that the model calls when it has nothing to do until a running
                        tool call has a result.

                        Declare it from the first request of a conversation, so that `tools` does not
                        change midway. A request must declare it once `messages` holds a `tool_result`
                        whose `status` is `running`, or a later result for the same call.

                        The API does not wait. After a `wait` call, send your next request when a
                        result is ready, or when any `timeout_seconds` in the `wait` call's input or
                        your `max_wait_seconds` has passed. In that request, answer the `wait` call
                        with a `tool_result` of its own, and send each ready result as a `tool_result`
                        with the `tool_use_id` of the call that it belongs to.

                        - `type: "wait_20261101"`

                        - `name: "wait"`

                          Name of the tool.

                          This is how the tool will be called by the model and in `tool_use` blocks.

                        - `cache_control: optional BetaCacheControlEphemeral or null`

                          Create a cache control breakpoint at this content block.

                        - `max_wait_seconds: optional number`

                          The longest that one wait may last, in seconds. The model is told this limit. The API does not enforce it, so your code must end the wait.

                          minimum: 1, maximum: 86400

              - `BetaResponseToolRemovalBlock object`

                An entry of a `compaction` block's `tool_changes`: a tool of the
                request's `tools` (or an MCP tool or toolset) that the compacted range
                withdrew. Send it back unchanged.

                - `type: "tool_removal"`

                  default: tool_removal

                - `tool: BetaResponseToolChangeToolReference or BetaResponseToolChangeMCPToolReference or BetaResponseToolChangeMCPToolsetReference`

                  A reference to the withdrawn `tools` entry, MCP tool or MCP toolset.

                  - `BetaResponseToolChangeToolReference object`

                    Reference to a single tool, by the name the model uses to call it, as
                    a `compaction` block's `tool_changes` entry reports it: a tool
                    declared in `tools` or defined by an earlier `tool_addition` block.
                    Send it back unchanged with the block.

                  - `BetaResponseToolChangeMCPToolReference object`

                    Reference to a single MCP tool, by its server and its name on that
                    server, as a `compaction` block's `tool_changes` entry reports it.
                    Send it back unchanged with the block.

                  - `BetaResponseToolChangeMCPToolsetReference object`

                    Reference to every tool in the named MCP server's toolset, as a
                    `compaction` block's `tool_changes` entry reports it. Send it back
                    unchanged with the block.

          - `BetaFallbackBlock object`

            Marks the point in `content` where one model's output gives way to the next.

            One block appears per hop where a preceding model actually ran this turn and
            declined. A turn where no preceding model ran and declined has no such
            boundary and carries no block — the signal for whether a fallback model
            served the response is the presence of a `fallback_message` entry in
            `usage.iterations`, not this block.

            The block is treated like a server-tool content block for streaming: it
            arrives via the standard `content_block_start` / `content_block_stop`
            pair and carries no deltas.

            - `type: "fallback"`

              default: fallback

            - `from: BetaFallbackInfo`

              The model whose output ends at this point — the model that declined at this hop. When the declining hop is the requested model, its `model` echoes the top-level `model` string the caller sent (alias or canonical); when the declining hop is a fallback model, its `model` is that model's canonical id.

              - `model: Model`

                The model that will complete your prompt.

                See [models](https://docs.anthropic.com/en/docs/models-overview) for additional details and options.

            - `to: BetaFallbackInfo`

              The fallback model producing the content that follows this block. Its `model` is always the canonical id.

            - `trigger: BetaFallbackRefusalTrigger`

              What caused the `from` model to hand over at this hop.

              - `type: "refusal"`

                default: refusal

              - `category: "cyber" or "bio" or "frontier_llm" or 3 more or null`

                The policy category that triggered the `from` model's refusal at this hop. `null` when the refusal doesn't map to a named category. Same vocabulary as `stop_details.category`.

                - `"cyber"`

                  The request could enable cyber harm, such as malware or exploit development. Benign cybersecurity work can also trigger this category.

                - `"bio"`

                  The request could enable biological harm, such as dangerous lab methods. Beneficial life sciences work can also trigger this category.

                - `"frontier_llm"`

                  The request may involve work that could speed up frontier AI development. Adjacent AI research work can also trigger this category.

                - `"reasoning_extraction"`

                  The request asks the model to reproduce its internal reasoning in the response text. To get reasoning in a structured form instead, use [adaptive thinking](https://platform.claude.com/docs/en/build-with-claude/adaptive-thinking?sdk=http).

                - `"general_harms"`

                  The request could be related to an area that was determined as harmful. Benign work might sometimes trigger this category.

                - `"cryptanalysis"`

                  The request could help with research aimed at breaking widely used cryptography deployed in real-world systems, including legacy or deprecated schemes, or at solving the math problems that this cryptography relies on. Benign math and cybersecurity work can also trigger this category.

          - `BetaMCPToolListingBlock object`

            The tool listing the server fetched from an MCP server while producing
            this response. Send the assistant message back unchanged, this block
            included, so later requests use this listing instead of asking the MCP
            server again.

            - `type: "mcp_tool_listing"`

              default: mcp_tool_listing

            - `mcp_server_name: string`

            - `tools: array of BetaMCPTool`

              - `input_schema: map[unknown]`

              - `name: string`

              - `description: optional string`

        - `context_management: BetaContextManagementResponse or null`

          Context management response.

          Information about context management strategies applied during the request.

          - `applied_edits: array of BetaClearToolUses20250919EditResponse or BetaClearThinking20251015EditResponse`

            List of context management edits that were applied.

            - `BetaClearToolUses20250919EditResponse object`

              - `type: "clear_tool_uses_20250919"`

                The type of context management edit applied.

                default: clear_tool_uses_20250919

              - `cleared_input_tokens: number`

                Number of input tokens cleared by this edit.

                minimum: 0

              - `cleared_tool_uses: number`

                Number of tool uses that were cleared.

                minimum: 0

            - `BetaClearThinking20251015EditResponse object`

              - `type: "clear_thinking_20251015"`

                The type of context management edit applied.

                default: clear_thinking_20251015

              - `cleared_input_tokens: number`

                Number of input tokens cleared by this edit.

                minimum: 0

              - `cleared_thinking_turns: number`

                Number of thinking turns that were cleared.

                minimum: 0

        - `diagnostics: BetaDiagnostics or null`

          Request-level diagnostics. `null` when the request did not supply `diagnostics`, or when it did and no prompt-cache divergence was detected.

          - `cache_miss_reason: BetaCacheMissReason or null`

            Explains why the prompt cache could not fully reuse the prefix from the request identified by `diagnostics.previous_message_id`. `null` means diagnosis is still pending — the response was serialized before the background comparison completed.

            - `BetaCacheMissModelChanged object`

              A `cache_miss_reason` for a request whose `model` or `speed` differs from the previous request's.

              See the [cache diagnostics guide](https://platform.claude.com/docs/en/build-with-claude/cache-diagnostics?sdk=http#cache-miss-reason-types) to learn what to change for each reason.

              - `type: "model_changed"`

                default: model_changed

              - `cache_missed_input_tokens: number`

                Approximate number of input tokens that would have been read from cache had the prefix matched the previous request.

            - `BetaCacheMissSystemChanged object`

              A `cache_miss_reason` for a request whose `system` differs from the previous request's.

              See the [cache diagnostics guide](https://platform.claude.com/docs/en/build-with-claude/cache-diagnostics?sdk=http#cache-miss-reason-types) to learn what to change for each reason.

              - `type: "system_changed"`

                default: system_changed

              - `cache_missed_input_tokens: number`

                Approximate number of input tokens that would have been read from cache had the prefix matched the previous request.

            - `BetaCacheMissToolsChanged object`

              A `cache_miss_reason` for a request whose `tools` differ from the previous request's, for example because tools were added, removed, or reordered.

              See the [cache diagnostics guide](https://platform.claude.com/docs/en/build-with-claude/cache-diagnostics?sdk=http#cache-miss-reason-types) to learn what to change for each reason.

              - `type: "tools_changed"`

                default: tools_changed

              - `cache_missed_input_tokens: number`

                Approximate number of input tokens that would have been read from cache had the prefix matched the previous request.

            - `BetaCacheMissMessagesChanged object`

              A `cache_miss_reason` for a request whose `messages` differ from the previous request's in an earlier entry, instead of only having entries appended. The `model`, `system`, and `tools` match.

              See the [cache diagnostics guide](https://platform.claude.com/docs/en/build-with-claude/cache-diagnostics?sdk=http#cache-miss-reason-types) to learn what to change for each reason.

              - `type: "messages_changed"`

                default: messages_changed

              - `cache_missed_input_tokens: number`

                Approximate number of input tokens that would have been read from cache had the prefix matched the previous request.

            - `BetaCacheMissPreviousMessageNotFound object`

              A `cache_miss_reason` for when the API doesn't have a stored record of the request that `diagnostics.previous_message_id` references.

              This doesn't mean that this request changed.

              See the [cache diagnostics guide](https://platform.claude.com/docs/en/build-with-claude/cache-diagnostics?sdk=http#cache-miss-reason-types) to learn what to change for each reason.

              - `type: "previous_message_not_found"`

                default: previous_message_not_found

            - `BetaCacheMissUnavailable object`

              A `cache_miss_reason` for when the API can't give a diagnosis. The request itself was processed normally.

              This includes a request whose `model`, `system`, and `tools` match the previous request's but whose other prompt-affecting parameters, such as `thinking` or `tool_choice`, differ.

              See the [cache diagnostics guide](https://platform.claude.com/docs/en/build-with-claude/cache-diagnostics?sdk=http#cache-miss-reason-types) to learn what to change for each reason.

              - `type: "unavailable"`

                default: unavailable

        - `model: Model`

          The model that will complete your prompt.

          See [models](https://docs.anthropic.com/en/docs/models-overview) for additional details and options.

        - `role: "assistant"`

          Conversational role of the generated message.

          This will always be `"assistant"`.

          default: assistant

        - `stop_details: BetaStopDetails or null`

          Structured information about why model output stopped.

          This is `null` when the `stop_reason` has no additional detail to report.

          - `BetaRefusalStopDetails object`

            Structured information about a refusal.

            - `type: "refusal"`

              default: refusal

            - `category: "cyber" or "bio" or "frontier_llm" or 3 more or null`

              The policy category that triggered the refusal.

              `null` when the refusal doesn't map to a named category.

              - `"cyber"`

                The request could enable cyber harm, such as malware or exploit development. Benign cybersecurity work can also trigger this category.

              - `"bio"`

                The request could enable biological harm, such as dangerous lab methods. Beneficial life sciences work can also trigger this category.

              - `"frontier_llm"`

                The request may involve work that could speed up frontier AI development. Adjacent AI research work can also trigger this category.

              - `"reasoning_extraction"`

                The request asks the model to reproduce its internal reasoning in the response text. To get reasoning in a structured form instead, use [adaptive thinking](https://platform.claude.com/docs/en/build-with-claude/adaptive-thinking?sdk=http).

              - `"general_harms"`

                The request could be related to an area that was determined as harmful. Benign work might sometimes trigger this category.

              - `"cryptanalysis"`

                The request could help with research aimed at breaking widely used cryptography deployed in real-world systems, including legacy or deprecated schemes, or at solving the math problems that this cryptography relies on. Benign math and cybersecurity work can also trigger this category.

            - `explanation: string or null`

              Human-readable explanation of the refusal.

              This text is not guaranteed to be stable. `null` when no explanation is available for the category.

            - `fallback_credit_token: string or null`

              Opaque code that refunds the cache-miss cost when retrying this refused
              request on the fallback model. Pass it as `fallback_credit_token` on the
              retry request. Expires 5 minutes after the refusal.

              The retry is sent either with the same request body (`system`, `messages`,
              `tools`, and other render-shaping fields), or with the same body plus one
              appended `assistant` message whose content is the partial text (with any
              trailing whitespace stripped from the final text block) and paired
              server-tool blocks from this refusal — which also authorizes that
              appended turn as an assistant-prefill continuation on models that otherwise
              disallow prefill. A token minted mid-server-tool-loop whose partial content
              was continuable may only be redeemed the second way — if a same-body retry
              is rejected with a 400 saying the token must be redeemed by continuing the
              partial response, retry the second way instead. Either way: same workspace,
              same platform; a mismatch is a 400. Resending a token for an already-warm
              prefix is permitted but yields no additional credit.

              `null` when the refused model isn't eligible for a fallback credit.

            - `fallback_has_prefill_claim: boolean or null`

              Whether the accompanying `fallback_credit_token` may be redeemed with the
              appended-assistant retry form. Only set when `fallback_credit_token` is
              present.

              `true`: retry by resending the same request body plus one appended
              `assistant` message whose content is this response's `content` with any
              trailing whitespace stripped from the final text block and unpaired
              `tool_use` blocks omitted (the same appended-turn shape described on
              `fallback_credit_token`), with the token attached. `false`: retry by
              resending the original request body unchanged, with the token attached —
              the appended-assistant form is not available for this refusal (no
              continuable partial content, or the request uses `output_format` or a
              `tool_choice` that forces tool use). One exception: when the request used
              `output_format` or a forced `tool_choice` and the refusal arrived after
              server tools (including MCP connector tools) had already executed, the
              token may not be redeemable by either retry form; if the exact-body retry
              is then rejected with a 400 saying the token must be redeemed by
              continuing the partial response, discard the token and retry without it.

              Advisory: if an appended-assistant retry is rejected with a 400 despite
              `true`, fall back to resending the original request body with the token.

            - `recommended_model: string or null`

              The server's suggested retry target for this refusal. Populated when a fallback attempt could not be made (the fallback model's rate limit was exhausted, or it was overloaded); names the fallback model the caller can retry directly. Null otherwise.

            - `resumption: BetaRefusalStopDetailsResumption or null`

              Whether another model can take over the turn with a token. `null` when the request does not enable `resumption`. When it is set, `fallback_credit_token` and `fallback_has_prefill_claim` are `null`.

              - `BetaResumptionAvailableOnOtherModel object`

                This refusal has a token for another model.

                - `type: "available_on_other_model"`

                  default: available_on_other_model

                - `token: string`

                  Opaque token that lets another model take over the turn. Send the request again with `model` set to a permitted fallback target of the model that refused, without `fallbacks`, and with `resumption` set to `{"type": "enabled", "token": "..."}`, using this value as the token. To continue the turn, end `messages` in all of the complete blocks of the turn. To start again, send none of them. The token expires 5 minutes after the refusal.

              - `BetaResumptionUnavailable object`

                This stop has no token.

                - `type: "unavailable"`

                  default: unavailable

          - `BetaPauseStopDetails object`

            The server paused the turn. The caller continues it by sending the request again with the response's content at the end of `messages` in an `assistant` message. That request also sends the token, or disables `resumption`.

            - `type: "pause_turn"`

              default: pause_turn

            - `resumption: BetaStopDetailsResumption`

              Whether this stop has a token.

              - `BetaResumptionAvailable object`

                This stop has a token.

                - `type: "available"`

                  default: available

                - `token: string`

                  Opaque token that continues the turn. Send the request again with the response's content at the end of `messages` in an `assistant` message, and `resumption` set to `{"type": "enabled", "token": "..."}`, using this value as the token.

                  Store the token and send it back unchanged, within 24 hours. It can be far larger than the rest of the response, and its size and encoding can change.

              - `BetaResumptionUnavailable object`

                This stop has no token.

          - `BetaMaxTokensStopDetails object`

            The response reached `max_tokens`.

            - `type: "max_tokens"`

              default: max_tokens

            - `resumption: BetaStopDetailsResumption`

              Whether this stop has a token.

          - `BetaServerTimeoutStopDetails object`

            The response reached the server timeout.

            - `type: "server_timeout"`

              default: server_timeout

            - `resumption: BetaStopDetailsResumption`

              Whether this stop has a token.

          - `BetaEndTurnStopDetails object`

            The model reached a natural stopping point.

            - `type: "end_turn"`

              default: end_turn

          - `BetaToolUseStopDetails object`

            The model called one or more tools.

            - `type: "tool_use"`

              default: tool_use

          - `BetaStopSequenceStopDetails object`

            The model wrote a stop sequence.

            - `type: "stop_sequence"`

              default: stop_sequence

          - `BetaCompactionStopDetails object`

            The server compacted the conversation.

            - `type: "compaction"`

              default: compaction

          - `BetaModelContextWindowExceededStopDetails object`

            The turn filled the model's context window.

            - `type: "model_context_window_exceeded"`

              default: model_context_window_exceeded

          - `BetaSchemaEnforcementFailedStopDetails object`

            The model's output didn't match your schema.

            - `type: "schema_enforcement_failed"`

              default: schema_enforcement_failed

        - `stop_reason: BetaStopReason or null`

          The reason the response stopped.

          Possible values:

          * `"end_turn"`: The model reached a natural stopping point.
          * `"max_tokens"`: The response reached your `max_tokens` limit or the model's maximum.
          * `"stop_sequence"`: The model generated one of your `stop_sequences`.
          * `"tool_use"`: The model called one or more tools.
          * `"pause_turn"`: The API paused a long-running turn. To continue, send the response back as-is in another request.
          * `"refusal"`: Streaming classifiers intervened to handle a possible policy violation.
          * `"model_context_window_exceeded"`: The model reached its context window limit.
          * `"schema_enforcement_failed"`: The model's output didn't match the schema of your output format or strict tool. Discard the response, and don't run its tool calls.

          This value is null only in the `message_start` event of a streaming response.

          - `"end_turn"`

          - `"max_tokens"`

          - `"stop_sequence"`

          - `"tool_use"`

          - `"pause_turn"`

          - `"server_timeout"`

          - `"compaction"`

          - `"refusal"`

          - `"model_context_window_exceeded"`

          - `"schema_enforcement_failed"`

        - `stop_sequence: string or null`

          Which custom stop sequence was generated, if any.

          This value will be a non-null string if one of your custom stop sequences was generated.

        - `usage: BetaUsage`

          Billing and rate-limit usage.

          Anthropic's API bills and rate-limits by token counts, as tokens represent the underlying cost to our systems.

          Under the hood, the API transforms requests into a format suitable for the model. The model's output then goes through a parsing stage before becoming an API response. As a result, the token counts in `usage` will not match one-to-one with the exact visible content of an API request or response.

          For example, `output_tokens` will be non-zero, even for an empty string response from Claude.

          Total input tokens in a request is the summation of `input_tokens`, `cache_creation_input_tokens`, and `cache_read_input_tokens`.

          - `cache_creation: BetaCacheCreation or null`

            Breakdown of cached tokens by TTL

            - `ephemeral_1h_input_tokens: number`

              The number of input tokens used to create the 1 hour cache entry.

              default: 0, minimum: 0

            - `ephemeral_5m_input_tokens: number`

              The number of input tokens used to create the 5 minute cache entry.

              default: 0, minimum: 0

          - `cache_creation_input_tokens: number or null`

            The number of input tokens used to create the cache entry.

            minimum: 0

          - `cache_read_input_tokens: number or null`

            The number of input tokens read from the cache.

            minimum: 0

          - `fallback_credit: BetaFallbackCreditUsage or null`

            Outcome of the `fallback_credit_token` presented on this request.

            Present on every response to a non-batch request that carried a
            `fallback_credit_token`, in either redemption mode; absent otherwise (batch
            items accept and ignore the token and carry no outcome object).

            - `status: BetaFallbackCreditRedeemed or BetaFallbackCreditNotApplied`

              Whether the fallback-credit reprice was applied to this response's billing.

              A union discriminated on `type`. `redeemed`: the retry is billed as if
              the conversation had been on the retry model all along — including when the
              resulting shift is zero because there was nothing to move. `not_applied`:
              no reprice was applied; the arm's `reason` says why.

              - `BetaFallbackCreditRedeemed object`

                The reprice was applied: the retry is billed as if the conversation
                had been on the retry model all along.

                - `type: "redeemed"`

                  default: redeemed

              - `BetaFallbackCreditNotApplied object`

                No reprice was applied; `reason` says why.

                - `type: "not_applied"`

                  default: not_applied

                - `reason: "body_mismatch" or "continuation_excluded" or "continuation_only" or 9 more`

                  Why the reprice was not applied.

                  A closed enum; additions to the redemption-check vocabulary arrive as
                  deliberate schema updates.

                  - `"body_mismatch"`

                  - `"continuation_excluded"`

                  - `"continuation_only"`

                  - `"expired"`

                  - `"invalid_target_model"`

                  - `"not_enabled"`

                  - `"reprice_unavailable"`

                  - `"temporarily_unavailable"`

                  - `"variant_fields_present"`

                  - `"wrong_organization"`

                  - `"wrong_platform"`

                  - `"wrong_workspace"`

                - `remove_to_redeem: optional array of string or null`

                  Request fields to remove before retrying, so the retry can redeem this
                  token.

                  Present exactly when `reason` is `variant_fields_present` — never null,
                  never an empty array; absent otherwise. Fields are named only from your own request, and only after
                  the sealed variant hash matched. A served best-effort retry has already
                  been billed at normal price; nothing redeems retroactively, but a corrected
                  re-send inside the token's five-minute window can still redeem.

          - `inference_geo: string or null`

            The geographic region where inference was performed for this request.

          - `input_tokens: number`

            The number of input tokens which were used.

            minimum: 0

          - `iterations: BetaIterationsUsage or null`

            Per-iteration token usage breakdown.

            Each entry represents one sampling iteration, with its own input/output token counts and cache statistics, discriminated by `type`. For `message` entries (model sampling iterations, such as the turns of a server-side tool use loop), this allows you to:

            - Calculate the context window size from the last `message` entry
            - Understand token accumulation across server-side tool use loops

            A `compaction` entry reports the token usage of the compaction operation itself — the server-side request that summarizes the context being closed — NOT the size of the context that was compacted away, and its token counts can be much smaller than that closed context (for example, a compaction that closes a ~200k-token context can report only a few thousand tokens). Do not derive the context window size from a `compaction` entry, even when it is the last entry. A `compaction` entry's tokens are not included in the top-level `usage` fields. When an input-token trigger is in effect (the default — 150,000 tokens unless configured otherwise), each `compaction` entry closes a context that had reached at least that threshold, though the context can exceed it by the final iteration's output and tool results.

            - `BetaMessageIterationUsage object`

              Token usage for a sampling iteration.

              - `type: "message"`

                Usage for a sampling iteration

                default: message

              - `cache_creation: BetaCacheCreation or null`

                Breakdown of cached tokens by TTL

              - `cache_creation_input_tokens: number`

                The number of input tokens used to create the cache entry.

                default: 0, minimum: 0

              - `cache_read_input_tokens: number`

                The number of input tokens read from the cache.

                default: 0, minimum: 0

              - `input_tokens: number`

                The number of input tokens which were used.

                minimum: 0

              - `model: Model or null`

                The model that will complete your prompt.

                See [models](https://docs.anthropic.com/en/docs/models-overview) for additional details and options.

              - `output_tokens: number`

                The number of output tokens which were used.

                minimum: 0

            - `BetaCompactionIterationUsage object`

              Token usage for a compaction iteration.

              - `type: "compaction"`

                Usage for a compaction iteration

                default: compaction

              - `cache_creation: BetaCacheCreation or null`

                Breakdown of cached tokens by TTL

              - `cache_creation_input_tokens: number`

                The number of input tokens used to create the cache entry.

                default: 0, minimum: 0

              - `cache_read_input_tokens: number`

                The number of input tokens read from the cache.

                default: 0, minimum: 0

              - `input_tokens: number`

                The number of input tokens which were used.

                minimum: 0

              - `output_tokens: number`

                The number of output tokens which were used.

                minimum: 0

            - `BetaAdvisorMessageIterationUsage object`

              Token usage for an advisor sub-inference iteration.

              - `type: "advisor_message"`

                Usage for an advisor sub-inference iteration

                default: advisor_message

              - `cache_creation: BetaCacheCreation or null`

                Breakdown of cached tokens by TTL

              - `cache_creation_input_tokens: number`

                The number of input tokens used to create the cache entry.

                default: 0, minimum: 0

              - `cache_read_input_tokens: number`

                The number of input tokens read from the cache.

                default: 0, minimum: 0

              - `input_tokens: number`

                The number of input tokens which were used.

                minimum: 0

              - `model: Model`

                The model that will complete your prompt.

                See [models](https://docs.anthropic.com/en/docs/models-overview) for additional details and options.

              - `output_tokens: number`

                The number of output tokens which were used.

                minimum: 0

            - `BetaFallbackMessageIterationUsage object`

              Token usage for the fallback-model attempt of a server-side fallback request.

              The terminal entry of a fallback-served turn: when a fallback hop's
              output is the returned message, the entry for the iteration that
              completed it carries this type in place of `message`. A declined hop
              and the serving hop's earlier tool-loop iterations produce `message`
              entries. Whether a fallback model served the response is signalled by
              the presence of this entry in `usage.iterations`.

              - `type: "fallback_message"`

                Usage for the fallback-model attempt that served the response

                default: fallback_message

              - `cache_creation: BetaCacheCreation or null`

                Breakdown of cached tokens by TTL

              - `cache_creation_input_tokens: number`

                The number of input tokens used to create the cache entry.

                default: 0, minimum: 0

              - `cache_read_input_tokens: number`

                The number of input tokens read from the cache.

                default: 0, minimum: 0

              - `input_tokens: number`

                The number of input tokens which were used.

                minimum: 0

              - `model: Model`

                The model that will complete your prompt.

                See [models](https://docs.anthropic.com/en/docs/models-overview) for additional details and options.

              - `output_tokens: number`

                The number of output tokens which were used.

                minimum: 0

          - `output_tokens: number`

            The number of output tokens which were used.

            minimum: 0

          - `output_tokens_details: BetaOutputTokensDetails or null`

            Breakdown of output tokens by category.

            `output_tokens` remains the inclusive, authoritative total used for billing.
            This object provides a read-only decomposition for observability — for example,
            how many of the billed output tokens were spent on internal reasoning that may
            have been summarized before being returned to you.

            - `thinking_tokens: number`

              Number of output tokens the model generated as internal reasoning, including
              the thinking-block delimiter tokens.

              Reflects the raw reasoning the model produced, not the (possibly shorter)
              summarized thinking text returned in the response body. It may differ from the model's exact
              generation count by a small number of tokens. Always ≤ `output_tokens`;
              `output_tokens - thinking_tokens` approximates the non-reasoning output.

              default: 0, minimum: 0

          - `server_tool_use: BetaServerToolUsage or null`

            The number of server tool requests.

            - `web_fetch_requests: number`

              The number of web fetch tool requests.

              default: 0, minimum: 0

            - `web_search_requests: number`

              The number of web search tool requests.

              default: 0, minimum: 0

          - `service_tier: "standard" or "priority" or "batch" or null`

            If the request used the priority, standard, or batch tier.

            - `"standard"`

            - `"priority"`

            - `"batch"`

          - `speed: "standard" or "fast" or null`

            The inference speed mode used for this request.

            - `"standard"`

            - `"fast"`

        - `incomplete_content: optional array of BetaIncompleteContentBlock`

          The block that was left out of `content` because the response stopped before the block finished. `[]` when no block was left out or the block is not shown, and in `message_start`: a streaming client builds the list from the block that closes with `incomplete: true`. Do not send an item back in a request.

          - `BetaIncompleteTextBlock object`

            - `type: "incomplete_text"`

              default: incomplete_text

            - `citations: array of BetaTextCitation or null`

              - `BetaCitationCharLocation object`

              - `BetaCitationPageLocation object`

              - `BetaCitationContentBlockLocation object`

              - `BetaCitationsWebSearchResultLocation object`

              - `BetaCitationSearchResultLocation object`

            - `text: string`

          - `BetaIncompleteThinkingBlock object`

            - `type: "incomplete_thinking"`

              default: incomplete_thinking

            - `thinking: string`

          - `BetaIncompleteToolUseBlock object`

            - `type: "incomplete_tool_use"`

              default: incomplete_tool_use

            - `name: string`

            - `partial_json: string`

              The input so far. It can be empty, and it can be invalid JSON.

            - `tool_use_id: string`

            - `toolset_name: string or null`

            - `caller: optional BetaToolUseCaller`

              Which party invoked the tool call: the model directly, or a server tool on its behalf.

              - `BetaDirectCaller object`

                Tool invocation directly from the model.

              - `BetaServerToolCaller object`

                Tool invocation generated by a server-side tool.

              - `BetaServerToolCaller20260120 object`

          - `BetaIncompleteServerToolUseBlock object`

            - `type: "incomplete_server_tool_use"`

              default: incomplete_server_tool_use

            - `name: string`

            - `partial_json: string`

              The input so far. It can be empty, and it can be invalid JSON.

            - `tool_use_id: string`

            - `caller: optional BetaToolUseCaller`

              Which party invoked the tool call: the model directly, or a server tool on its behalf.

          - `BetaIncompleteMCPToolUseBlock object`

            - `type: "incomplete_mcp_tool_use"`

              default: incomplete_mcp_tool_use

            - `name: string`

            - `partial_json: string`

              The input so far. It can be empty, and it can be invalid JSON.

            - `server_name: string`

            - `tool_use_id: string`

        - `input_transformations: optional array of BetaInputTransformation or null`

          Changes the API made to the request's input before showing it to the model,
          and blocks that failed a binding check but were left unchanged: one entry per
          block, in request order. Two entry types today. `thinking_dropped` — a
          `thinking`, `redacted_thinking` or `connector_text` block from the request's
          `messages` that was removed from the prompt instead of being shown to the
          model because it failed a binding check. `thinking_mismatch_allowed` — a
          `thinking` or `redacted_thinking` block that failed the conversation check
          (the conversation before it differs from the one it was created in, or it
          carries no record of one on a model that requires it) and was shown to the
          model all the same, because that check is not enforced for this request.
          More entry types may be added over time; ignore types you do not recognize.

          Requires `anthropic-beta: thinking-binding-controls-2026-08-01`. With this
          header, models that support extended thinking always return this array, even
          if it's empty (`[]`). Without the header, the API can still remove blocks but
          won't report them. Removed blocks don't count toward `usage.input_tokens`;
          blocks left in place do. When streaming, the array arrives in `message_start`.
          If a `message_delta` event sends the array again, use the last copy. After a
          mid-stream server-side model fallback, that copy lists the entries for the
          model that served the response.

          - `BetaThinkingDroppedInputTransformation object`

            - `type: "thinking_dropped"`

              Always `thinking_dropped` for this entry type.

              default: thinking_dropped

            - `path: string`

              Where the removed block was in your request, as `messages.{i}.content.{j}`:
              `i` indexes the `messages` array you sent and `j` that message's `content`
              array — the same form error messages use.

            - `reason: "model_binding_mismatch" or "prefix_binding_mismatch" or "organization_binding_mismatch" or "end_user_binding_mismatch"`

              Which binding check removed the block: `model_binding_mismatch` — it was
              created by a model whose reasoning the requested model may not read;
              `prefix_binding_mismatch` — the conversation before it differs from the
              conversation it was created in (the rest of that turn's consecutive thinking
              blocks are removed with it, each with this reason);
              `organization_binding_mismatch` — it was created under a different
              organization (an Anthropic organization, AWS account or Google Cloud project)
              and this organization is not one of its additional organizations;
              `end_user_binding_mismatch` — it was created for a different end user, or
              was removed by the consumer-organization binding. A block that would fail
              several checks reports one reason, in this order of precedence:
              `organization_binding_mismatch`, `end_user_binding_mismatch`,
              `model_binding_mismatch`, `prefix_binding_mismatch`.

              - `"model_binding_mismatch"`

              - `"prefix_binding_mismatch"`

              - `"organization_binding_mismatch"`

              - `"end_user_binding_mismatch"`

          - `BetaThinkingMismatchAllowedInputTransformation object`

            - `type: "thinking_mismatch_allowed"`

              Always `thinking_mismatch_allowed` for this entry type.

              default: thinking_mismatch_allowed

            - `path: string`

              Where the block is in your request, as `messages.{i}.content.{j}`:
              `i` indexes the `messages` array you sent and `j` that message's `content`
              array — the same form error messages use.

            - `reason: "model_binding_mismatch" or "prefix_binding_mismatch" or "organization_binding_mismatch" or "end_user_binding_mismatch"`

              Which binding check the block failed; the block was shown to the model all
              the same. Always `prefix_binding_mismatch` today — the conversation before
              the block differs from the conversation it was created in, or the block
              carries no record of one on a model that requires it. Were the check
              enforced for this request, the block would have been removed or the request
              rejected (`thinking.block_binding.prefix_mismatch_behavior`). A removal also
              takes the rest of that turn's consecutive thinking blocks, whereas here each
              block is checked on its own, so `thinking_mismatch_allowed` entries are a
              lower bound on what enforcement would remove.

              - `"model_binding_mismatch"`

              - `"prefix_binding_mismatch"`

              - `"organization_binding_mismatch"`

              - `"end_user_binding_mismatch"`

    - `BetaMessageBatchErroredResult object`

      - `type: "errored"`

        default: errored

      - `error: BetaErrorResponse`

        - `type: "error"`

          default: error

        - `error: BetaErrorObject`

          - `BetaInvalidRequestErrorObject object`

            - `type: "invalid_request_error"`

              The broad category of the error.

              default: invalid_request_error

            - `message: string`

              A human-readable explanation of the error. Its wording can change, so don't match on it.

              default: Invalid request

          - `BetaAuthenticationErrorObject object`

            - `type: "authentication_error"`

              The broad category of the error.

              default: authentication_error

            - `message: string`

              A human-readable explanation of the error. Its wording can change, so don't match on it.

              default: Authentication error

          - `BetaBillingErrorObject object`

            - `type: "billing_error"`

              The broad category of the error.

              default: billing_error

            - `message: string`

              A human-readable explanation of the error. Its wording can change, so don't match on it.

              default: Billing error

          - `BetaPermissionErrorObject object`

            - `type: "permission_error"`

              The broad category of the error.

              default: permission_error

            - `message: string`

              A human-readable explanation of the error. Its wording can change, so don't match on it.

              default: Permission denied

          - `BetaNotFoundErrorObject object`

            - `type: "not_found_error"`

              The broad category of the error.

              default: not_found_error

            - `message: string`

              A human-readable explanation of the error. Its wording can change, so don't match on it.

              default: Not found

          - `BetaRateLimitErrorObject object`

            - `type: "rate_limit_error"`

              The broad category of the error.

              default: rate_limit_error

            - `message: string`

              A human-readable explanation of the error. Its wording can change, so don't match on it.

              default: Rate limited

          - `BetaGatewayTimeoutErrorObject object`

            - `type: "timeout_error"`

              The broad category of the error.

              default: timeout_error

            - `message: string`

              A human-readable explanation of the error. Its wording can change, so don't match on it.

              default: Request timeout

          - `BetaAPIErrorObject object`

            - `type: "api_error"`

              The broad category of the error.

              default: api_error

            - `message: string`

              A human-readable explanation of the error. Its wording can change, so don't match on it.

              default: Internal server error

          - `BetaOverloadedErrorObject object`

            - `type: "overloaded_error"`

              The broad category of the error.

              default: overloaded_error

            - `message: string`

              A human-readable explanation of the error. Its wording can change, so don't match on it.

              default: Overloaded

        - `request_id: string or null`

    - `BetaMessageBatchCanceledResult object`

      - `type: "canceled"`

        default: canceled

    - `BetaMessageBatchExpiredResult object`

      - `type: "expired"`

        default: expired

#### Errors

Any method can also return the general [HTTP errors](https://platform.claude.com/docs/en/api/errors?sdk=http).

Each code below is the value of `error.details.error_code` in the response body.

- `claude_code_key_creator_not_member` (HTTP status 400)

  The API key belongs to the Claude Code workspace, and the user who created it is no longer a member of the organization or of that workspace.

- `cmek_key_disabled` (HTTP status 400)

  The workspace's customer-managed encryption key is disabled or revoked. Re-enable the key, then retry.

- `organization_on_hold` (HTTP status 400)

  Anthropic has disabled the organization for trust and safety reasons. An organization disabled for any other reason, such as billing, does not get this code. `appeal_url`, when present, is where the organization can appeal.

#### Example

```bash
curl https://api.anthropic.com/v1/messages/batches/$MESSAGE_BATCH_ID/results \
    -H 'anthropic-version: 2026-10-21' \
    -H "Authorization: Bearer $ANTHROPIC_API_KEY"
```

#### Example (Claude Platform on AWS)

```bash
curl https://aws-external-anthropic.$AWS_REGION.api.aws/v1/messages/batches/$MESSAGE_BATCH_ID/results \
    -H 'anthropic-version: 2026-10-21' \
    --aws-sigv4 "aws:amz:$AWS_REGION:aws-external-anthropic" \
    --user "$AWS_ACCESS_KEY_ID:$AWS_SECRET_ACCESS_KEY" \
    -H "x-amz-security-token: $AWS_SESSION_TOKEN" \
    -H "anthropic-workspace-id: $ANTHROPIC_AWS_WORKSPACE_ID"
```

#### Example (Google Cloud, Anthropic managed)

```bash
curl https://claude.googleapis.com/v1/projects/$ANTHROPIC_GOOGLE_CLOUD_PROJECT/locations/global/workspaces/$ANTHROPIC_GOOGLE_CLOUD_WORKSPACE_ID/invoke/v1/messages/batches/$MESSAGE_BATCH_ID/results \
    -H 'anthropic-version: 2026-10-21' \
    -H "Authorization: Bearer $(gcloud auth application-default print-access-token)"
```

## Beta › Agents

### Create Agent

**POST** `/v1/agents`

Create Agent

#### Headers

- `"anthropic-version": optional string`

  The version of the Claude API you want to use.

  Read more about versioning and our version history [here](https://platform.claude.com/docs/en/api/versioning?sdk=http).

- `"anthropic-beta": optional array of AnthropicBeta`

  This endpoint is in beta: requests must send `managed-agents-2026-04-01` in this header.

  - `string`

  - `"computer-use-2024-10-22"`

  - `"computer-use-2025-01-24"`

  - `"output-128k-2025-02-19"`

  - `"mcp-client-2025-04-04"`

  - `"mcp-client-2025-11-20"`

  - `"dev-full-thinking-2025-05-14"`

  - `"interleaved-thinking-2025-05-14"`

  - `"code-execution-2025-05-22"`

  - `"context-1m-2025-08-07"`

  - `"context-management-2025-06-27"`

  - `"model-context-window-exceeded-2025-08-26"`

  - `"fast-mode-2026-02-01"`

  - `"output-300k-2026-03-24"`

  - `"user-profiles-2026-03-24"`

  - `"user-profiles-2026-08-18"`

  - `"user-profiles-2026-09-04"`

  - `"advisor-tool-2026-03-01"`

  - `"managed-agents-2026-04-01"`

  - `"dreaming-2026-04-21"`

  - `"thinking-token-count-2026-05-13"`

  - `"server-side-fallback-2026-06-01"`

  - `"server-side-fallback-2026-07-01"`

  - `"fallback-credit-2026-06-01"`

  - `"fallback-credit-2026-07-01"`

  - `"agent-memory-2026-07-22"`

  - `"mid-conversation-tool-changes-2026-07-01"`

  - `"compact-2026-01-12"`

  - `"computer-use-2025-11-24"`

  - `"mcp-tunnels-2026-06-22"`

  - `"structured-outputs-2025-11-13"`

  - `"task-budgets-2026-03-13"`

  - `"thinking-display-updates-2026-08-18"`

  - `"mid-conversation-output-config-2026-07-01"`

  - `"thinking-binding-controls-2026-08-01"`

  - `"mid-conversation-system-clear-at-2026-08-21"`

  - `"compact-2026-09-04"`

  - `"inline-tools-2026-09-15"`

  - `"mcp-client-2026-09-15"`

  - `"ce-plugins-2026-09-01"`

  - `"spend-limit-reads-2026-09-26"`

  - `"telemetry-destinations-2026-08-11"`

  - `"webhooks-2026-10-07"`

  - `"admin-user-sign-out-2026-10-08"`

  - `"message-threads-2026-08-12"`

  - `"analytics-usage-cost-2026-08-24"`

  - `"experimental-claude-tag-2026-10-21"`

  - `"admin-ip-allowlist-2026-10-22"`

  - `"ce-claude-code-managed-settings-2026-10-06"`

  - `"ce-connectors-2026-09-16"`

  - `"ce-project-tags-2026-10-09"`

  - `"efs-2026-10-01"`

  - `"google-managed-data-controls-2026-09-01"`

  - `"mcp-client-2026-11-21"`

  - `"platform-efs-attestation-2026-11-05"`

  - `"resumption-2026-10-08"`

  - `"thinking-display-titles-2026-12-01"`

  - `"user-profiles-billing-2026-10-01"`

- `"anthropic-workspace-id": optional string`

  Optional header to select the Workspace for this request. The value is a Workspace ID (for example, `wrkspc_011CZkZaBF1tNoB5wlCeusgy`).

  Only needed for credentials that can act on more than one Workspace. A credential that belongs to a specific Workspace may omit it; if sent, it must match that Workspace.

#### Body parameters

- `model: BetaManagedAgentsModel or BetaManagedAgentsModelConfigParams`

  Model identifier. Accepts the [model string](https://platform.claude.com/docs/en/about-claude/models/overview?sdk=http#latest-models-comparison), e.g. `claude-opus-5-5`, or a `model_config` object for additional configuration control

  - `BetaManagedAgentsModel = "claude-opus-5-6" or "claude-sonnet-5-6" or "claude-fable-5-2" or 15 more or string`

    The model that will power your agent.

    See [models](https://docs.anthropic.com/en/docs/models-overview) for additional details and options.

    - `"claude-opus-5-6"`

      Powerful intelligence for coding, knowledge work, and long-running agents

    - `"claude-sonnet-5-6"`

      Efficient model for coding and agents

    - `"claude-fable-5-2"`

      Built for the most ambitious work in coding, enterprise workflows, and the sciences

    - `"claude-haiku-5-5"`

      Fastest model for high-volume, real-time tasks

    - `"claude-sonnet-5-5"`

      Efficient model for coding and agents

    - `"claude-opus-5-5"`

      Powerful intelligence for coding, knowledge work, and long-running agents

    - `"claude-fable-5-1"`

      Frontier intelligence for ambitious tasks across coding, scientific discovery, and enterprise workflows

    - `"claude-sonnet-5"`

      Efficient model for coding and agents

    - `"claude-fable-5"`

      Next generation of intelligence for the hardest knowledge work and coding problems

    - `"claude-opus-5"`

      Powerful intelligence for long-running agents and coding

    - `"claude-opus-4-8"`

      Powerful intelligence for long-running agents and coding

    - `"claude-opus-4-7"`

      Powerful intelligence for long-running agents and coding

    - `"claude-opus-4-6"`

      Powerful intelligence for long-running agents and coding

    - `"claude-sonnet-4-6"`

      Best combination of speed and intelligence

    - `"claude-haiku-4-5"`

    - `"claude-haiku-4-5-20251001"`

    - `"claude-opus-4-5"`

      **Deprecated**: Will reach end-of-life on January 22, 2027. Please migrate to claude-opus-5-5. Visit https://docs.anthropic.com/en/docs/resources/model-deprecations for more information.

      Powerful intelligence for long-running agents and coding

    - `"claude-opus-4-5-20251101"`

      **Deprecated**: Will reach end-of-life on January 22, 2027. Please migrate to claude-opus-5-5. Visit https://docs.anthropic.com/en/docs/resources/model-deprecations for more information.

      Powerful intelligence for long-running agents and coding

    - `string`

  - `BetaManagedAgentsModelConfigParams object`

    An object that defines additional configuration control over model use

    - `id: BetaManagedAgentsModel`

      The model that will power your agent.

      See [models](https://docs.anthropic.com/en/docs/models-overview) for additional details and options.

    - `effort: optional "low" or "medium" or "high" or 2 more or BetaManagedAgentsEffortLow or BetaManagedAgentsEffortMedium or 3 more or null`

      How hard Claude works on each inference call. Accepts a bare level string (`"high"`) or `{"type": "high"}`. On create, omitting it resolves the per-model default; on update, omitting it leaves the stored value unchanged.

      - `"low"`

        Low effort. Favors latency over reasoning depth.

      - `"medium"`

        Medium effort. Balances latency and reasoning depth.

      - `"high"`

        High effort. Favors reasoning depth.

      - `"xhigh"`

        Extra-high effort. Not all models accept this level.

      - `"max"`

        Maximum effort. Favors reasoning depth over latency.

      - `BetaManagedAgentsEffortLow object`

        Low effort. Favors latency over reasoning depth.

        - `type: "low"`

      - `BetaManagedAgentsEffortMedium object`

        Medium effort. Balances latency and reasoning depth.

        - `type: "medium"`

      - `BetaManagedAgentsEffortHigh object`

        High effort. Favors reasoning depth.

        - `type: "high"`

      - `BetaManagedAgentsEffortXHigh object`

        Extra-high effort. Not all models accept this level.

        - `type: "xhigh"`

      - `BetaManagedAgentsEffortMax object`

        Maximum effort. Favors reasoning depth over latency.

        - `type: "max"`

    - `inference_geo: optional string or null`

      Geographic region for model inference. When unset, requests fall through to the workspace's default_inference_geo. On update, `model` is whole-object replacement — omitting inference_geo clears it.

    - `speed: optional "standard" or "fast" or null`

      Inference speed mode. `fast` provides significantly faster output token generation at premium pricing. Defaults to `standard`. Not all models support `fast`; invalid combinations are rejected at create time.

      - `"standard"`

      - `"fast"`

- `name: string`

  Human-readable name for the agent.

  minLength: 1, maxLength: 256

- `description: optional string or null`

  Description of what the agent does.

  maxLength: 2048

- `execution_identity: optional BetaManagedAgentsExecutionIdentityParams or null`

  Execution principal for runs of this agent. Omitting it, sending null, or sending `{"type": "service_account"}` stores the default.

  - `BetaManagedAgentsAWSRoleExecutionIdentityParams object`

    An AWS IAM role principal.

    - `type: "aws_role"`

    - `role_arn: string`

      The IAM role's ARN, e.g. "arn:aws:iam::123456789012:role/my-agent-runner". Maximum 2048 characters.

      maxLength: 2048, pattern: ^arn:aws(-[a-z]+)*:iam::[0-9]{12}:role/[\w+=,.@/-]+$

  - `BetaManagedAgentsServiceAccountExecutionIdentityParams object`

    The Anthropic-managed service account — the default execution principal. Carries no identifier.

    - `type: "service_account"`

- `mcp_servers: optional array of BetaManagedAgentsURLMCPServerParams`

  MCP servers this agent connects to. Maximum 20. Names must be unique within the array. Every server must be referenced by an `mcp_toolset` in `tools`; unreferenced servers are rejected. See the [MCP connector guide](https://platform.claude.com/docs/en/managed-agents/mcp-connector?sdk=http).

  - `type: "url"`

  - `name: string`

    Unique name for this server, referenced by mcp_toolset configurations. 1-255 characters.

    minLength: 1, maxLength: 255

  - `url: string`

    Endpoint URL for the MCP server.

    maxLength: 2048

- `metadata: optional map[string]`

  Arbitrary key-value metadata. Maximum 16 pairs, keys up to 64 chars, values up to 512 chars.

- `multiagent: optional BetaManagedAgentsMultiagentParams or null`

  Multiagent orchestration configuration.

  - `BetaManagedAgentsMultiagentCoordinatorParams object`

    Recommendation: use `multiagent_20261001` instead of `coordinator`. A coordinator topology: the session's primary thread orchestrates work by spawning session threads, each running an agent drawn from the `agents` roster.

    - `type: "coordinator"`

    - `agents: array of BetaManagedAgentsMultiagentRosterEntryParams`

      Agents the coordinator may spawn as session threads. 1–20 entries. Each entry is an agent ID string, a versioned `{"type":"agent","id","version"}` reference, or `{"type":"self"}` to allow recursive self-invocation. Entries must reference distinct agents (after resolving `self` and string forms); at most one `self`. Referenced agents must exist, must not be archived, and must not themselves have `multiagent` set (depth limit 1).

      - `string`

      - `BetaManagedAgentsAgentParams object`

        Specification for an Agent. Provide a specific `version` or use the short-form `agent="agent_id"` for the most recent version

        - `type: "agent"`

        - `id: string`

          The `agent` ID.

          minLength: 1, maxLength: 128

        - `version: optional number`

          The specific `agent` version to use. Omit to use the latest version. Must be at least 1 if specified.

          format: int32

      - `BetaManagedAgentsMultiagentSelfParams object`

        Sentinel roster entry meaning "the agent that owns this configuration". Resolved server-side to a concrete agent reference.

        - `type: "self"`

      - `BetaManagedAgentsAdvisorParams object`

        Platform advisor roster entry: a model the session's primary thread may consult mid-turn. At most one per roster; the entry occupies the roster name `anthropic.advisor`.

        - `type: "advisor"`

        - `model: string`

          A Claude model id. The model must be permitted as an advisor for this agent's model.

          minLength: 1, maxLength: 256

  - `BetaManagedAgentsMultiagent20261001Params object`

    Multiagent configuration with three members, each enabled or disabled on its own. On an update, if the agent's stored `multiagent` also has type `multiagent_20261001`, this configuration is merged into the stored one, level by level, instead of replacing it. A key that the update omits keeps its stored value. A key sent as null takes its default, on create as well, so `"workflows": null` enables workflows. An object sent with a `type` other than the stored one replaces the stored object, and the keys that it omits take their defaults. A `predefined_agents` list that is sent replaces the stored list. Every object that is sent needs its `type`, and an enabled `advisor` needs its `model`. Other validation applies to the merged result.

    - `type: "multiagent_20261001"`

    - `advisor: optional BetaManagedAgentsMultiagentAdvisorParams or null`

      Whether the session's primary thread can consult an advisor model. Defaults to disabled.

      - `BetaManagedAgentsMultiagentAdvisorEnabledParams object`

        The session's primary thread can consult `model` mid-turn.

        - `type: "enabled"`

        - `model: string`

          A Claude model id. The model must be permitted as an advisor for this agent's model.

          minLength: 1, maxLength: 256

      - `BetaManagedAgentsMultiagentAdvisorDisabledParams object`

        The agent has no advisor.

        - `type: "disabled"`

    - `subagents: optional BetaManagedAgentsMultiagentSubagentsParams or null`

      Whether the agent can spawn session threads. Defaults to enabled.

      - `BetaManagedAgentsMultiagentSubagentsEnabledParams object`

        The agent can spawn session threads. Each thread runs a predefined agent, which is a saved agent in `predefined_agents`, or an inline agent, which the agent defines when it spawns the thread and which is not saved. If `inline_agents` is disabled, `predefined_agents` must name at least one agent.

        - `type: "enabled"`

        - `inline_agents: optional BetaManagedAgentsMultiagentInlineAgentsParams or null`

          Whether the agent can define inline agents when it spawns session threads. Defaults to enabled.

          - `BetaManagedAgentsMultiagentInlineAgentsEnabledParams object`

            The agent can define inline agents.

            - `type: "enabled"`

          - `BetaManagedAgentsMultiagentInlineAgentsDisabledParams object`

            The agent cannot define inline agents.

            - `type: "disabled"`

        - `predefined_agents: optional array of BetaManagedAgentsMultiagentPredefinedAgentParams or null`

          Predefined agents that this agent can spawn as session threads. At most 20. Defaults to null. Null and an empty list both mean no predefined agents. This list is separate from `workflows.predefined_agents`, and an agent in one list is not added to the other.

          - `string`

          - `BetaManagedAgentsAgentParams object`

            Specification for an Agent. Provide a specific `version` or use the short-form `agent="agent_id"` for the most recent version

          - `BetaManagedAgentsMultiagentSelfParams object`

            Sentinel roster entry meaning "the agent that owns this configuration". Resolved server-side to a concrete agent reference.

      - `BetaManagedAgentsMultiagentSubagentsDisabledParams object`

        The agent cannot spawn session threads.

        - `type: "disabled"`

    - `workflows: optional BetaManagedAgentsMultiagentWorkflowsParams or null`

      Whether the agent can start workflow runs. Defaults to enabled.

      - `BetaManagedAgentsMultiagentWorkflowsEnabledParams object`

        The agent can start workflow runs. Each run follows a plan, a program that the agent writes. A plan can use predefined agents, which are the saved agents in `predefined_agents`, and inline agents, which it defines itself and which are not saved. If `inline_agents` is disabled, `predefined_agents` must name at least one agent.

        - `type: "enabled"`

        - `inline_agents: optional BetaManagedAgentsMultiagentInlineAgentsParams or null`

          Whether a run's plan can define inline agents. Defaults to enabled.

        - `predefined_agents: optional array of BetaManagedAgentsMultiagentPredefinedAgentParams or null`

          Predefined agents that a run's plan can use. At most 20. Defaults to null. Null and an empty list both mean no predefined agents. This list is separate from `subagents.predefined_agents`, and an agent in one list is not added to the other.

          - `string`

          - `BetaManagedAgentsAgentParams object`

            Specification for an Agent. Provide a specific `version` or use the short-form `agent="agent_id"` for the most recent version

          - `BetaManagedAgentsMultiagentSelfParams object`

            Sentinel roster entry meaning "the agent that owns this configuration". Resolved server-side to a concrete agent reference.

      - `BetaManagedAgentsMultiagentWorkflowsDisabledParams object`

        The agent cannot start workflow runs.

        - `type: "disabled"`

- `skills: optional array of BetaManagedAgentsSkillParams`

  Skills available to the agent.

  - `BetaManagedAgentsAnthropicSkillParams object`

    An Anthropic-managed skill.

    - `type: "anthropic"`

    - `skill_id: string`

      Identifier of the Anthropic skill (e.g., "xlsx").

      minLength: 1, maxLength: 64

    - `version: optional string or null`

      Version to pin. Defaults to latest if omitted.

      minLength: 1, maxLength: 64

  - `BetaManagedAgentsCustomSkillParams object`

    A user-created custom skill.

    - `type: "custom"`

    - `skill_id: string`

      Tagged ID of the custom skill (e.g., "skill_01XJ5...").

      minLength: 1, maxLength: 64

    - `version: optional string or null`

      Version to pin. Defaults to latest if omitted.

      minLength: 1, maxLength: 64

- `system: optional string or null`

  System prompt for the agent. Up to 400,000 bytes of UTF-8 text.

- `tools: optional array of BetaManagedAgentsAgentToolset20260401Params or BetaManagedAgentsMCPToolsetParams or BetaManagedAgentsCustomToolParams`

  Tool configurations available to the agent. Maximum of 256 tools across all toolsets allowed.

  - `BetaManagedAgentsAgentToolset20260401Params object`

    Configuration for built-in agent tools. Use this to enable or disable groups of tools available to the agent.

    - `type: "agent_toolset_20260401"`

    - `configs: optional array of BetaManagedAgentsAgentToolConfigParams`

      Per-tool configuration overrides.

      - `BetaManagedAgentsBashToolConfigParams object`

        Configuration override for the bash tool.

        - `type: optional "bash"`

        - `name: "bash"`

          Must be "bash".

        - `enabled: optional boolean or null`

          Whether this tool is enabled and available to Claude. Overrides the default_config setting.

        - `permission_policy: optional BetaManagedAgentsAlwaysAllowPolicy or BetaManagedAgentsAlwaysAskPolicy or BetaManagedAgentsAutoPolicy or null`

          Permission policy for this tool. Controls whether tool calls are auto-approved or require confirmation.

          - `BetaManagedAgentsAlwaysAllowPolicy object`

            Tool calls are automatically approved without user confirmation.

            - `type: "always_allow"`

          - `BetaManagedAgentsAlwaysAskPolicy object`

            Tool calls require user confirmation before execution.

            - `type: "always_ask"`

          - `BetaManagedAgentsAutoPolicy object`

            The server decides each tool call individually: it judges, from the tool, its input, and the session content so far, whether the call is safe to execute or high-risk, and evaluates it to allow when judged safe and to deny when judged high-risk. A call the server cannot reach a judgement on evaluates to ask, or for some causes to deny, for example when the organization is out of credits or has reached a spend limit.

            - `type: "auto"`

      - `BetaManagedAgentsEditToolConfigParams object`

        Configuration override for the edit tool.

        - `type: optional "edit"`

        - `name: "edit"`

          Must be "edit".

        - `enabled: optional boolean or null`

          Whether this tool is enabled and available to Claude. Overrides the default_config setting.

        - `permission_policy: optional BetaManagedAgentsAlwaysAllowPolicy or BetaManagedAgentsAlwaysAskPolicy or BetaManagedAgentsAutoPolicy or null`

          Permission policy for this tool. Controls whether tool calls are auto-approved or require confirmation.

          - `BetaManagedAgentsAlwaysAllowPolicy object`

            Tool calls are automatically approved without user confirmation.

          - `BetaManagedAgentsAlwaysAskPolicy object`

            Tool calls require user confirmation before execution.

          - `BetaManagedAgentsAutoPolicy object`

            The server decides each tool call individually: it judges, from the tool, its input, and the session content so far, whether the call is safe to execute or high-risk, and evaluates it to allow when judged safe and to deny when judged high-risk. A call the server cannot reach a judgement on evaluates to ask, or for some causes to deny, for example when the organization is out of credits or has reached a spend limit.

      - `BetaManagedAgentsReadToolConfigParams object`

        Configuration override for the read tool.

        - `type: optional "read"`

        - `name: "read"`

          Must be "read".

        - `enabled: optional boolean or null`

          Whether this tool is enabled and available to Claude. Overrides the default_config setting.

        - `permission_policy: optional BetaManagedAgentsAlwaysAllowPolicy or BetaManagedAgentsAlwaysAskPolicy or BetaManagedAgentsAutoPolicy or null`

          Permission policy for this tool. Controls whether tool calls are auto-approved or require confirmation.

          - `BetaManagedAgentsAlwaysAllowPolicy object`

            Tool calls are automatically approved without user confirmation.

          - `BetaManagedAgentsAlwaysAskPolicy object`

            Tool calls require user confirmation before execution.

          - `BetaManagedAgentsAutoPolicy object`

            The server decides each tool call individually: it judges, from the tool, its input, and the session content so far, whether the call is safe to execute or high-risk, and evaluates it to allow when judged safe and to deny when judged high-risk. A call the server cannot reach a judgement on evaluates to ask, or for some causes to deny, for example when the organization is out of credits or has reached a spend limit.

      - `BetaManagedAgentsWriteToolConfigParams object`

        Configuration override for the write tool.

        - `type: optional "write"`

        - `name: "write"`

          Must be "write".

        - `enabled: optional boolean or null`

          Whether this tool is enabled and available to Claude. Overrides the default_config setting.

        - `permission_policy: optional BetaManagedAgentsAlwaysAllowPolicy or BetaManagedAgentsAlwaysAskPolicy or BetaManagedAgentsAutoPolicy or null`

          Permission policy for this tool. Controls whether tool calls are auto-approved or require confirmation.

          - `BetaManagedAgentsAlwaysAllowPolicy object`

            Tool calls are automatically approved without user confirmation.

          - `BetaManagedAgentsAlwaysAskPolicy object`

            Tool calls require user confirmation before execution.

          - `BetaManagedAgentsAutoPolicy object`

            The server decides each tool call individually: it judges, from the tool, its input, and the session content so far, whether the call is safe to execute or high-risk, and evaluates it to allow when judged safe and to deny when judged high-risk. A call the server cannot reach a judgement on evaluates to ask, or for some causes to deny, for example when the organization is out of credits or has reached a spend limit.

      - `BetaManagedAgentsGlobToolConfigParams object`

        Configuration override for the glob tool.

        - `type: optional "glob"`

        - `name: "glob"`

          Must be "glob".

        - `enabled: optional boolean or null`

          Whether this tool is enabled and available to Claude. Overrides the default_config setting.

        - `permission_policy: optional BetaManagedAgentsAlwaysAllowPolicy or BetaManagedAgentsAlwaysAskPolicy or BetaManagedAgentsAutoPolicy or null`

          Permission policy for this tool. Controls whether tool calls are auto-approved or require confirmation.

          - `BetaManagedAgentsAlwaysAllowPolicy object`

            Tool calls are automatically approved without user confirmation.

          - `BetaManagedAgentsAlwaysAskPolicy object`

            Tool calls require user confirmation before execution.

          - `BetaManagedAgentsAutoPolicy object`

            The server decides each tool call individually: it judges, from the tool, its input, and the session content so far, whether the call is safe to execute or high-risk, and evaluates it to allow when judged safe and to deny when judged high-risk. A call the server cannot reach a judgement on evaluates to ask, or for some causes to deny, for example when the organization is out of credits or has reached a spend limit.

      - `BetaManagedAgentsGrepToolConfigParams object`

        Configuration override for the grep tool.

        - `type: optional "grep"`

        - `name: "grep"`

          Must be "grep".

        - `enabled: optional boolean or null`

          Whether this tool is enabled and available to Claude. Overrides the default_config setting.

        - `permission_policy: optional BetaManagedAgentsAlwaysAllowPolicy or BetaManagedAgentsAlwaysAskPolicy or BetaManagedAgentsAutoPolicy or null`

          Permission policy for this tool. Controls whether tool calls are auto-approved or require confirmation.

          - `BetaManagedAgentsAlwaysAllowPolicy object`

            Tool calls are automatically approved without user confirmation.

          - `BetaManagedAgentsAlwaysAskPolicy object`

            Tool calls require user confirmation before execution.

          - `BetaManagedAgentsAutoPolicy object`

            The server decides each tool call individually: it judges, from the tool, its input, and the session content so far, whether the call is safe to execute or high-risk, and evaluates it to allow when judged safe and to deny when judged high-risk. A call the server cannot reach a judgement on evaluates to ask, or for some causes to deny, for example when the organization is out of credits or has reached a spend limit.

      - `BetaManagedAgentsWebFetchToolConfigParams object`

        Configuration override for the web_fetch tool.

        - `type: optional "web_fetch"`

        - `name: "web_fetch"`

          Must be "web_fetch".

        - `allowed_domains: optional array of string`

          Only fetch URLs whose host is one of these domains or a subdomain of one. Each entry is a plain hostname like "docs.example.com" (no scheme, port, or path). At most 64 entries; an empty list is rejected (omit the field instead). Cannot be combined with blocked_domains.

        - `blocked_domains: optional array of string`

          Never fetch URLs whose host is one of these domains or a subdomain of one. Each entry is a plain hostname like "ads.example.com" (no scheme, port, or path). At most 64 entries; an empty list is rejected (omit the field instead). Cannot be combined with allowed_domains.

        - `enabled: optional boolean or null`

          Whether this tool is enabled and available to Claude. Overrides the default_config setting.

        - `max_content_tokens: optional number or null`

          Maximum number of tokens of fetched text content to include in context per call. Does not apply to binary content such as PDFs.

          format: int32

        - `permission_policy: optional BetaManagedAgentsAlwaysAllowPolicy or BetaManagedAgentsAlwaysAskPolicy or BetaManagedAgentsAutoPolicy or null`

          Permission policy for this tool. Controls whether tool calls are auto-approved or require confirmation.

          - `BetaManagedAgentsAlwaysAllowPolicy object`

            Tool calls are automatically approved without user confirmation.

          - `BetaManagedAgentsAlwaysAskPolicy object`

            Tool calls require user confirmation before execution.

          - `BetaManagedAgentsAutoPolicy object`

            The server decides each tool call individually: it judges, from the tool, its input, and the session content so far, whether the call is safe to execute or high-risk, and evaluates it to allow when judged safe and to deny when judged high-risk. A call the server cannot reach a judgement on evaluates to ask, or for some causes to deny, for example when the organization is out of credits or has reached a spend limit.

        - `url_sources: optional BetaManagedAgentsWebFetchURLSourcesParams or null`

          Which sources contribute URLs the tool may fetch. Omit to allow every source.

          - `client_tool_results: optional BetaManagedAgentsWebFetchURLSourceToolFilterParams or null`

            Which custom tools' results contribute URLs that may be fetched: "all" (the default), "none", or an only or except list. Each name in a list must be a custom tool in the same tools array.

            - `BetaManagedAgentsWebFetchURLSourceShorthand = "all" or "none"`

              String form of a url_sources value that has no field other than its type: "all" means {"type": "all"} and "none" means {"type": "none"}.

              - `"all"`

              - `"none"`

            - `BetaManagedAgentsWebFetchURLSourceToolFilter = BetaManagedAgentsWebFetchURLSourceAll or BetaManagedAgentsWebFetchURLSourceNone or BetaManagedAgentsWebFetchURLSourceOnly or BetaManagedAgentsWebFetchURLSourceExcept`

              Which tools' results contribute URLs that may be fetched.

              - `BetaManagedAgentsWebFetchURLSourceAll object`

                Every URL from this source may be fetched. This is the default.

                - `type: "all"`

              - `BetaManagedAgentsWebFetchURLSourceNone object`

                This source contributes no URLs that may be fetched.

                - `type: "none"`

              - `BetaManagedAgentsWebFetchURLSourceOnly object`

                Only the named tools' results contribute URLs that may be fetched.

                - `type: "only"`

                - `tools: array of BetaManagedAgentsWebFetchURLSourceToolReference`

                  The tools whose results contribute. Between 1 and 128 entries, each with a different name. An empty list is rejected; use "none" to allow no tool's results.

                  - `type: "tool_reference"`

                    Must be "tool_reference".

                  - `name: string`

                    Name of the tool. Compared exactly, so upper and lower case letters are different.

                    minLength: 1, maxLength: 128

              - `BetaManagedAgentsWebFetchURLSourceExcept object`

                Every tool's results contribute URLs that may be fetched, except the named tools' results.

                - `type: "except"`

                - `tools: array of BetaManagedAgentsWebFetchURLSourceToolReference`

                  The tools whose results do not contribute. Between 1 and 128 entries, each with a different name. An empty list is rejected; use "all" to leave out no tool's results.

                  - `type: "tool_reference"`

                    Must be "tool_reference".

                  - `name: string`

                    Name of the tool. Compared exactly, so upper and lower case letters are different.

                    minLength: 1, maxLength: 128

          - `server_tool_results: optional BetaManagedAgentsWebFetchURLSourceToolFilterParams or null`

            Which of the web_search and web_fetch tools' results contribute URLs that may be fetched: "all" (the default), "none", or an only or except list. Each name in a list must be "web_search" or "web_fetch".

          - `user_input: optional BetaManagedAgentsWebFetchURLSourceUserInputParams or null`

            Whether URLs in the text of user messages may be fetched: "all" (the default) or "none".

            - `BetaManagedAgentsWebFetchURLSourceShorthand = "all" or "none"`

              String form of a url_sources value that has no field other than its type: "all" means {"type": "all"} and "none" means {"type": "none"}.

            - `BetaManagedAgentsWebFetchURLSourceUserInput = BetaManagedAgentsWebFetchURLSourceAll or BetaManagedAgentsWebFetchURLSourceNone`

              Whether URLs in the text of user messages may be fetched.

              - `BetaManagedAgentsWebFetchURLSourceAll object`

                Every URL from this source may be fetched. This is the default.

              - `BetaManagedAgentsWebFetchURLSourceNone object`

                This source contributes no URLs that may be fetched.

      - `BetaManagedAgentsWebSearchToolConfigParams object`

        Configuration override for the web_search tool.

        - `type: optional "web_search"`

        - `name: "web_search"`

          Must be "web_search".

        - `allowed_domains: optional array of string`

          Only return search results whose host is one of these domains or a subdomain of one. Each entry is a plain hostname like "docs.example.com" (no scheme or port; an optional path suffix is accepted). At most 64 entries; an empty list is rejected (omit the field instead). Cannot be combined with blocked_domains.

        - `blocked_domains: optional array of string`

          Never return search results whose host is one of these domains or a subdomain of one. Each entry is a plain hostname like "ads.example.com" (no scheme or port; an optional path suffix is accepted). At most 64 entries; an empty list is rejected (omit the field instead). Cannot be combined with allowed_domains.

        - `enabled: optional boolean or null`

          Whether this tool is enabled and available to Claude. Overrides the default_config setting.

        - `permission_policy: optional BetaManagedAgentsAlwaysAllowPolicy or BetaManagedAgentsAlwaysAskPolicy or BetaManagedAgentsAutoPolicy or null`

          Permission policy for this tool. Controls whether tool calls are auto-approved or require confirmation.

          - `BetaManagedAgentsAlwaysAllowPolicy object`

            Tool calls are automatically approved without user confirmation.

          - `BetaManagedAgentsAlwaysAskPolicy object`

            Tool calls require user confirmation before execution.

          - `BetaManagedAgentsAutoPolicy object`

            The server decides each tool call individually: it judges, from the tool, its input, and the session content so far, whether the call is safe to execute or high-risk, and evaluates it to allow when judged safe and to deny when judged high-risk. A call the server cannot reach a judgement on evaluates to ask, or for some causes to deny, for example when the organization is out of credits or has reached a spend limit.

        - `user_location: optional BetaManagedAgentsUserLocation or null`

          Approximate user location for search result localization.

          - `type: "approximate"`

            Location precision. Only "approximate" is supported.

          - `city: optional string or null`

            City name.

            minLength: 1, maxLength: 255

          - `country: optional string or null`

            Two-letter ISO 3166-1 country code, uppercase.

            pattern: ^[A-Z]{2}$

          - `region: optional string or null`

            Region or state name.

            minLength: 1, maxLength: 255

          - `timezone: optional string or null`

            IANA timezone identifier, e.g. "America/Los_Angeles".

            minLength: 1, maxLength: 255

    - `default_config: optional BetaManagedAgentsAgentToolsetDefaultConfigParams or null`

      Default configuration applied to all tools in this set.

      - `enabled: optional boolean or null`

        Whether tools are enabled and available to Claude by default. Defaults to true if not specified.

      - `permission_policy: optional BetaManagedAgentsAlwaysAllowPolicy or BetaManagedAgentsAlwaysAskPolicy or BetaManagedAgentsAutoPolicy or null`

        Default permission policy for tools. Controls whether tool calls are auto-approved or require confirmation.

        - `BetaManagedAgentsAlwaysAllowPolicy object`

          Tool calls are automatically approved without user confirmation.

        - `BetaManagedAgentsAlwaysAskPolicy object`

          Tool calls require user confirmation before execution.

        - `BetaManagedAgentsAutoPolicy object`

          The server decides each tool call individually: it judges, from the tool, its input, and the session content so far, whether the call is safe to execute or high-risk, and evaluates it to allow when judged safe and to deny when judged high-risk. A call the server cannot reach a judgement on evaluates to ask, or for some causes to deny, for example when the organization is out of credits or has reached a spend limit.

  - `BetaManagedAgentsMCPToolsetParams object`

    Configuration for tools from an MCP server defined in `mcp_servers`.

    - `type: "mcp_toolset"`

    - `mcp_server_name: string`

      Name of the MCP server. Must match a server name from the mcp_servers array. 1-255 characters.

      minLength: 1, maxLength: 255

    - `configs: optional array of BetaManagedAgentsMCPToolConfigParams`

      Per-tool configuration overrides.

      - `name: string`

        Name of the MCP tool to configure. 1-128 characters.

        minLength: 1, maxLength: 128

      - `enabled: optional boolean or null`

        Whether this tool is enabled. Overrides the `default_config` setting.

      - `permission_policy: optional BetaManagedAgentsAlwaysAllowPolicy or BetaManagedAgentsAlwaysAskPolicy or BetaManagedAgentsAutoPolicy or null`

        Permission policy for this tool. Overrides the `default_config` setting.

        - `BetaManagedAgentsAlwaysAllowPolicy object`

          Tool calls are automatically approved without user confirmation.

        - `BetaManagedAgentsAlwaysAskPolicy object`

          Tool calls require user confirmation before execution.

        - `BetaManagedAgentsAutoPolicy object`

          The server decides each tool call individually: it judges, from the tool, its input, and the session content so far, whether the call is safe to execute or high-risk, and evaluates it to allow when judged safe and to deny when judged high-risk. A call the server cannot reach a judgement on evaluates to ask, or for some causes to deny, for example when the organization is out of credits or has reached a spend limit.

    - `default_config: optional BetaManagedAgentsMCPToolsetDefaultConfigParams or null`

      Default configuration for all tools from this server.

      - `enabled: optional boolean or null`

        Whether tools are enabled by default. Defaults to true if not specified.

      - `permission_policy: optional BetaManagedAgentsAlwaysAllowPolicy or BetaManagedAgentsAlwaysAskPolicy or BetaManagedAgentsAutoPolicy or null`

        Default permission policy for tools from this server.

        - `BetaManagedAgentsAlwaysAllowPolicy object`

          Tool calls are automatically approved without user confirmation.

        - `BetaManagedAgentsAlwaysAskPolicy object`

          Tool calls require user confirmation before execution.

        - `BetaManagedAgentsAutoPolicy object`

          The server decides each tool call individually: it judges, from the tool, its input, and the session content so far, whether the call is safe to execute or high-risk, and evaluates it to allow when judged safe and to deny when judged high-risk. A call the server cannot reach a judgement on evaluates to ask, or for some causes to deny, for example when the organization is out of credits or has reached a spend limit.

  - `BetaManagedAgentsCustomToolParams object`

    A custom tool that the API client runs rather than the agent. Calls reach the client as `agent.custom_tool_use` events, and each event says what the client does next. The tool's `permission_policy` sets how the server decides each call: it allows the call (`always_allow`), asks for a `user.tool_confirmation` first (`always_ask`), or judges each call and can allow it, ask or refuse it (`auto`).

    - `type: "custom"`

    - `description: string`

      Description of what the tool does, shown to the agent to help it decide when to use the tool.

      minLength: 1

    - `input_schema: BetaManagedAgentsCustomToolInputSchema`

      JSON Schema defining the expected input parameters for the tool.

      - `type: "object"`

      - `properties: optional map[unknown] or null`

      - `required: optional array of string or null`

    - `name: string`

      Unique name for the tool. 1-128 characters; letters, digits, underscores, and hyphens.

      minLength: 1, maxLength: 128, pattern: ^[a-zA-Z0-9_-]{1,128}$

    - `permission_policy: optional BetaManagedAgentsAlwaysAllowPolicy or BetaManagedAgentsAlwaysAskPolicy or BetaManagedAgentsAutoPolicy or null`

      Permission policy for this tool, evaluated by the server for each call. The decision is in `evaluated_permission` on the call's `agent.custom_tool_use` event. On allow the client runs the tool and sends `user.custom_tool_result`. On ask the client first answers with `user.tool_confirmation` naming the event id and, if it allowed the call, runs the tool and sends `user.custom_tool_result` for the same id. On deny the client does not run the tool: the server closes the call with an error result itself, any result the client sends for that id has no effect, and the agent continues. Defaults to always_allow.

      - `BetaManagedAgentsAlwaysAllowPolicy object`

        Tool calls are automatically approved without user confirmation.

      - `BetaManagedAgentsAlwaysAskPolicy object`

        Tool calls require user confirmation before execution.

      - `BetaManagedAgentsAutoPolicy object`

        The server decides each tool call individually: it judges, from the tool, its input, and the session content so far, whether the call is safe to execute or high-risk, and evaluates it to allow when judged safe and to deny when judged high-risk. A call the server cannot reach a judgement on evaluates to ask, or for some causes to deny, for example when the organization is out of credits or has reached a spend limit.

#### Returns

- `BetaManagedAgentsAgent object`

  A Managed Agents `agent`.

  - `type: "agent"`

  - `id: string`

  - `archived_at: string or null`

    When the agent was archived. Null if not archived.

    format: date-time

  - `created_at: string`

    A timestamp in RFC 3339 format

    format: date-time

  - `description: string or null`

  - `execution_identity: BetaManagedAgentsExecutionIdentity`

    Execution principal for runs of this agent. Always present; `{"type": "service_account"}` when runs carry no customer-named principal.

    - `BetaManagedAgentsAWSRoleExecutionIdentity object`

      An AWS IAM role principal as returned in API responses.

      - `type: "aws_role"`

      - `role_arn: string`

        The IAM role's ARN.

    - `BetaManagedAgentsServiceAccountExecutionIdentity object`

      The Anthropic-managed service account as returned in API responses.

      - `type: "service_account"`

  - `mcp_servers: array of BetaManagedAgentsMCPServerURLDefinition`

    - `type: "url"`

    - `name: string`

    - `url: string`

  - `metadata: map[string]`

  - `model: BetaManagedAgentsModelConfig`

    Model identifier and configuration.

    - `id: BetaManagedAgentsModel`

      The model that will power your agent.

      See [models](https://docs.anthropic.com/en/docs/models-overview) for additional details and options.

      - `"claude-opus-5-6"`

        Powerful intelligence for coding, knowledge work, and long-running agents

      - `"claude-sonnet-5-6"`

        Efficient model for coding and agents

      - `"claude-fable-5-2"`

        Built for the most ambitious work in coding, enterprise workflows, and the sciences

      - `"claude-haiku-5-5"`

        Fastest model for high-volume, real-time tasks

      - `"claude-sonnet-5-5"`

        Efficient model for coding and agents

      - `"claude-opus-5-5"`

        Powerful intelligence for coding, knowledge work, and long-running agents

      - `"claude-fable-5-1"`

        Frontier intelligence for ambitious tasks across coding, scientific discovery, and enterprise workflows

      - `"claude-sonnet-5"`

        Efficient model for coding and agents

      - `"claude-fable-5"`

        Next generation of intelligence for the hardest knowledge work and coding problems

      - `"claude-opus-5"`

        Powerful intelligence for long-running agents and coding

      - `"claude-opus-4-8"`

        Powerful intelligence for long-running agents and coding

      - `"claude-opus-4-7"`

        Powerful intelligence for long-running agents and coding

      - `"claude-opus-4-6"`

        Powerful intelligence for long-running agents and coding

      - `"claude-sonnet-4-6"`

        Best combination of speed and intelligence

      - `"claude-haiku-4-5"`

      - `"claude-haiku-4-5-20251001"`

      - `"claude-opus-4-5"`

        **Deprecated**: Will reach end-of-life on January 22, 2027. Please migrate to claude-opus-5-5. Visit https://docs.anthropic.com/en/docs/resources/model-deprecations for more information.

        Powerful intelligence for long-running agents and coding

      - `"claude-opus-4-5-20251101"`

        **Deprecated**: Will reach end-of-life on January 22, 2027. Please migrate to claude-opus-5-5. Visit https://docs.anthropic.com/en/docs/resources/model-deprecations for more information.

        Powerful intelligence for long-running agents and coding

      - `string`

    - `effort: optional BetaManagedAgentsEffortLow or BetaManagedAgentsEffortMedium or BetaManagedAgentsEffortHigh or 2 more`

      How hard Claude works on each inference call. One of `low`, `medium`, `high`, `xhigh`, `max`. Always present; resolved to the per-model default at save time when not supplied.

      - `BetaManagedAgentsEffortLow object`

        Low effort. Favors latency over reasoning depth.

        - `type: "low"`

      - `BetaManagedAgentsEffortMedium object`

        Medium effort. Balances latency and reasoning depth.

        - `type: "medium"`

      - `BetaManagedAgentsEffortHigh object`

        High effort. Favors reasoning depth.

        - `type: "high"`

      - `BetaManagedAgentsEffortXHigh object`

        Extra-high effort. Not all models accept this level.

        - `type: "xhigh"`

      - `BetaManagedAgentsEffortMax object`

        Maximum effort. Favors reasoning depth over latency.

        - `type: "max"`

    - `inference_geo: optional string`

      Geographic region for model inference. When unset, requests fall through to the workspace's default_inference_geo.

    - `speed: optional "standard" or "fast"`

      Inference speed mode. `fast` provides significantly faster output token generation at premium pricing. Defaults to `standard`. Not all models support `fast`; invalid combinations are rejected at create time.

      - `"standard"`

      - `"fast"`

  - `multiagent: BetaManagedAgentsMultiagent or null`

    Multiagent orchestration configuration. Null when the agent is single-threaded.

    - `BetaManagedAgentsMultiagentCoordinator object`

      Resolved coordinator topology with a concrete agent roster.

      - `type: "coordinator"`

      - `agents: array of BetaManagedAgentsAgentReference or BetaManagedAgentsAdvisor`

        Agents the coordinator may spawn as session threads, each resolved to a specific version.

        - `BetaManagedAgentsAgentReference object`

          A resolved agent reference with a concrete version.

          - `type: "agent"`

          - `id: string`

          - `version: number`

            format: int32

        - `BetaManagedAgentsAdvisor object`

          Platform advisor roster entry: a model the session's primary thread may consult mid-turn.

          - `type: "advisor"`

          - `model: string`

            The advisor model id.

    - `BetaManagedAgentsMultiagent20261001 object`

      Resolved multiagent configuration with three members, each enabled or disabled on its own.

      - `type: "multiagent_20261001"`

      - `advisor: BetaManagedAgentsMultiagentAdvisor`

        Whether the session's primary thread can consult an advisor model.

        - `BetaManagedAgentsMultiagentAdvisorEnabled object`

          The session's primary thread can consult `model` mid-turn.

          - `type: "enabled"`

          - `model: string`

            The advisor model id.

        - `BetaManagedAgentsMultiagentAdvisorDisabled object`

          The agent has no advisor.

          - `type: "disabled"`

      - `subagents: BetaManagedAgentsMultiagentSubagents`

        Whether the agent can spawn session threads.

        - `BetaManagedAgentsMultiagentSubagentsEnabled object`

          The agent can spawn session threads.

          - `type: "enabled"`

          - `inline_agents: BetaManagedAgentsMultiagentInlineAgents`

            Whether the agent can define inline agents, which are not saved, when it spawns session threads.

            - `BetaManagedAgentsMultiagentInlineAgentsEnabled object`

              The agent can define inline agents.

              - `type: "enabled"`

            - `BetaManagedAgentsMultiagentInlineAgentsDisabled object`

              The agent cannot define inline agents.

              - `type: "disabled"`

          - `predefined_agents: array of BetaManagedAgentsAgentReference`

            Predefined agents, which are saved agents that this agent can spawn as session threads, each resolved to a specific version.

            - `type: "agent"`

            - `id: string`

            - `version: number`

              format: int32

        - `BetaManagedAgentsMultiagentSubagentsDisabled object`

          The agent cannot spawn session threads.

          - `type: "disabled"`

      - `workflows: BetaManagedAgentsMultiagentWorkflows`

        Whether the agent can start workflow runs.

        - `BetaManagedAgentsMultiagentWorkflowsEnabled object`

          The agent can start workflow runs.

          - `type: "enabled"`

          - `inline_agents: BetaManagedAgentsMultiagentInlineAgents`

            Whether a run's plan can define inline agents, which are not saved.

          - `predefined_agents: array of BetaManagedAgentsAgentReference`

            Predefined agents, which are saved agents that a run's plan can use, each resolved to a specific version.

            - `type: "agent"`

            - `id: string`

            - `version: number`

              format: int32

        - `BetaManagedAgentsMultiagentWorkflowsDisabled object`

          The agent cannot start workflow runs.

          - `type: "disabled"`

  - `name: string`

  - `skills: array of BetaManagedAgentsAnthropicSkill or BetaManagedAgentsCustomSkill`

    - `BetaManagedAgentsAnthropicSkill object`

      A resolved Anthropic-managed skill.

      - `type: "anthropic"`

      - `skill_id: string`

      - `version: string`

    - `BetaManagedAgentsCustomSkill object`

      A resolved user-created custom skill.

      - `type: "custom"`

      - `skill_id: string`

      - `version: string`

  - `system: string or null`

  - `tools: array of BetaManagedAgentsAgentToolset20260401 or BetaManagedAgentsMCPToolset or BetaManagedAgentsCustomTool`

    - `BetaManagedAgentsAgentToolset20260401 object`

      - `type: "agent_toolset_20260401"`

      - `configs: array of BetaManagedAgentsAgentToolConfig`

        - `BetaManagedAgentsBashToolConfig object`

          Configuration for the bash tool.

          - `type: "bash"`

          - `enabled: boolean`

          - `name: "bash"`

          - `permission_policy: BetaManagedAgentsAlwaysAllowPolicy or BetaManagedAgentsAlwaysAskPolicy or BetaManagedAgentsAutoPolicy`

            Permission policy for tool execution.

            - `BetaManagedAgentsAlwaysAllowPolicy object`

              Tool calls are automatically approved without user confirmation.

              - `type: "always_allow"`

            - `BetaManagedAgentsAlwaysAskPolicy object`

              Tool calls require user confirmation before execution.

              - `type: "always_ask"`

            - `BetaManagedAgentsAutoPolicy object`

              The server decides each tool call individually: it judges, from the tool, its input, and the session content so far, whether the call is safe to execute or high-risk, and evaluates it to allow when judged safe and to deny when judged high-risk. A call the server cannot reach a judgement on evaluates to ask, or for some causes to deny, for example when the organization is out of credits or has reached a spend limit.

              - `type: "auto"`

        - `BetaManagedAgentsEditToolConfig object`

          Configuration for the edit tool.

          - `type: "edit"`

          - `enabled: boolean`

          - `name: "edit"`

          - `permission_policy: BetaManagedAgentsAlwaysAllowPolicy or BetaManagedAgentsAlwaysAskPolicy or BetaManagedAgentsAutoPolicy`

            Permission policy for tool execution.

            - `BetaManagedAgentsAlwaysAllowPolicy object`

              Tool calls are automatically approved without user confirmation.

            - `BetaManagedAgentsAlwaysAskPolicy object`

              Tool calls require user confirmation before execution.

            - `BetaManagedAgentsAutoPolicy object`

              The server decides each tool call individually: it judges, from the tool, its input, and the session content so far, whether the call is safe to execute or high-risk, and evaluates it to allow when judged safe and to deny when judged high-risk. A call the server cannot reach a judgement on evaluates to ask, or for some causes to deny, for example when the organization is out of credits or has reached a spend limit.

        - `BetaManagedAgentsReadToolConfig object`

          Configuration for the read tool.

          - `type: "read"`

          - `enabled: boolean`

          - `name: "read"`

          - `permission_policy: BetaManagedAgentsAlwaysAllowPolicy or BetaManagedAgentsAlwaysAskPolicy or BetaManagedAgentsAutoPolicy`

            Permission policy for tool execution.

            - `BetaManagedAgentsAlwaysAllowPolicy object`

              Tool calls are automatically approved without user confirmation.

            - `BetaManagedAgentsAlwaysAskPolicy object`

              Tool calls require user confirmation before execution.

            - `BetaManagedAgentsAutoPolicy object`

              The server decides each tool call individually: it judges, from the tool, its input, and the session content so far, whether the call is safe to execute or high-risk, and evaluates it to allow when judged safe and to deny when judged high-risk. A call the server cannot reach a judgement on evaluates to ask, or for some causes to deny, for example when the organization is out of credits or has reached a spend limit.

        - `BetaManagedAgentsWriteToolConfig object`

          Configuration for the write tool.

          - `type: "write"`

          - `enabled: boolean`

          - `name: "write"`

          - `permission_policy: BetaManagedAgentsAlwaysAllowPolicy or BetaManagedAgentsAlwaysAskPolicy or BetaManagedAgentsAutoPolicy`

            Permission policy for tool execution.

            - `BetaManagedAgentsAlwaysAllowPolicy object`

              Tool calls are automatically approved without user confirmation.

            - `BetaManagedAgentsAlwaysAskPolicy object`

              Tool calls require user confirmation before execution.

            - `BetaManagedAgentsAutoPolicy object`

              The server decides each tool call individually: it judges, from the tool, its input, and the session content so far, whether the call is safe to execute or high-risk, and evaluates it to allow when judged safe and to deny when judged high-risk. A call the server cannot reach a judgement on evaluates to ask, or for some causes to deny, for example when the organization is out of credits or has reached a spend limit.

        - `BetaManagedAgentsGlobToolConfig object`

          Configuration for the glob tool.

          - `type: "glob"`

          - `enabled: boolean`

          - `name: "glob"`

          - `permission_policy: BetaManagedAgentsAlwaysAllowPolicy or BetaManagedAgentsAlwaysAskPolicy or BetaManagedAgentsAutoPolicy`

            Permission policy for tool execution.

            - `BetaManagedAgentsAlwaysAllowPolicy object`

              Tool calls are automatically approved without user confirmation.

            - `BetaManagedAgentsAlwaysAskPolicy object`

              Tool calls require user confirmation before execution.

            - `BetaManagedAgentsAutoPolicy object`

              The server decides each tool call individually: it judges, from the tool, its input, and the session content so far, whether the call is safe to execute or high-risk, and evaluates it to allow when judged safe and to deny when judged high-risk. A call the server cannot reach a judgement on evaluates to ask, or for some causes to deny, for example when the organization is out of credits or has reached a spend limit.

        - `BetaManagedAgentsGrepToolConfig object`

          Configuration for the grep tool.

          - `type: "grep"`

          - `enabled: boolean`

          - `name: "grep"`

          - `permission_policy: BetaManagedAgentsAlwaysAllowPolicy or BetaManagedAgentsAlwaysAskPolicy or BetaManagedAgentsAutoPolicy`

            Permission policy for tool execution.

            - `BetaManagedAgentsAlwaysAllowPolicy object`

              Tool calls are automatically approved without user confirmation.

            - `BetaManagedAgentsAlwaysAskPolicy object`

              Tool calls require user confirmation before execution.

            - `BetaManagedAgentsAutoPolicy object`

              The server decides each tool call individually: it judges, from the tool, its input, and the session content so far, whether the call is safe to execute or high-risk, and evaluates it to allow when judged safe and to deny when judged high-risk. A call the server cannot reach a judgement on evaluates to ask, or for some causes to deny, for example when the organization is out of credits or has reached a spend limit.

        - `BetaManagedAgentsWebFetchToolConfig object`

          Configuration for the web_fetch tool.

          - `type: "web_fetch"`

          - `enabled: boolean`

          - `name: "web_fetch"`

          - `permission_policy: BetaManagedAgentsAlwaysAllowPolicy or BetaManagedAgentsAlwaysAskPolicy or BetaManagedAgentsAutoPolicy`

            Permission policy for tool execution.

            - `BetaManagedAgentsAlwaysAllowPolicy object`

              Tool calls are automatically approved without user confirmation.

            - `BetaManagedAgentsAlwaysAskPolicy object`

              Tool calls require user confirmation before execution.

            - `BetaManagedAgentsAutoPolicy object`

              The server decides each tool call individually: it judges, from the tool, its input, and the session content so far, whether the call is safe to execute or high-risk, and evaluates it to allow when judged safe and to deny when judged high-risk. A call the server cannot reach a judgement on evaluates to ask, or for some causes to deny, for example when the organization is out of credits or has reached a spend limit.

          - `url_sources: BetaManagedAgentsWebFetchURLSources or null`

            Which sources contribute URLs the tool may fetch, always in the object form. Null when not set, which allows every source.

            - `client_tool_results: BetaManagedAgentsWebFetchURLSourceToolFilter or null`

              Which custom tools' results contribute URLs that may be fetched. Null when not set, which allows every custom tool's results.

              - `BetaManagedAgentsWebFetchURLSourceAll object`

                Every URL from this source may be fetched. This is the default.

                - `type: "all"`

              - `BetaManagedAgentsWebFetchURLSourceNone object`

                This source contributes no URLs that may be fetched.

                - `type: "none"`

              - `BetaManagedAgentsWebFetchURLSourceOnly object`

                Only the named tools' results contribute URLs that may be fetched.

                - `type: "only"`

                - `tools: array of BetaManagedAgentsWebFetchURLSourceToolReference`

                  The tools whose results contribute. Between 1 and 128 entries, each with a different name. An empty list is rejected; use "none" to allow no tool's results.

                  - `type: "tool_reference"`

                    Must be "tool_reference".

                  - `name: string`

                    Name of the tool. Compared exactly, so upper and lower case letters are different.

                    minLength: 1, maxLength: 128

              - `BetaManagedAgentsWebFetchURLSourceExcept object`

                Every tool's results contribute URLs that may be fetched, except the named tools' results.

                - `type: "except"`

                - `tools: array of BetaManagedAgentsWebFetchURLSourceToolReference`

                  The tools whose results do not contribute. Between 1 and 128 entries, each with a different name. An empty list is rejected; use "all" to leave out no tool's results.

                  - `type: "tool_reference"`

                    Must be "tool_reference".

                  - `name: string`

                    Name of the tool. Compared exactly, so upper and lower case letters are different.

                    minLength: 1, maxLength: 128

            - `server_tool_results: BetaManagedAgentsWebFetchURLSourceToolFilter or null`

              Which of the web_search and web_fetch tools' results contribute URLs that may be fetched. Null when not set, which allows both.

            - `user_input: BetaManagedAgentsWebFetchURLSourceUserInput or null`

              Whether URLs in the text of user messages may be fetched. Null when not set, which allows them.

              - `BetaManagedAgentsWebFetchURLSourceAll object`

                Every URL from this source may be fetched. This is the default.

              - `BetaManagedAgentsWebFetchURLSourceNone object`

                This source contributes no URLs that may be fetched.

          - `allowed_domains: optional array of string`

          - `blocked_domains: optional array of string`

          - `max_content_tokens: optional number or null`

            format: int32

        - `BetaManagedAgentsWebSearchToolConfig object`

          Configuration for the web_search tool.

          - `type: "web_search"`

          - `enabled: boolean`

          - `name: "web_search"`

          - `permission_policy: BetaManagedAgentsAlwaysAllowPolicy or BetaManagedAgentsAlwaysAskPolicy or BetaManagedAgentsAutoPolicy`

            Permission policy for tool execution.

            - `BetaManagedAgentsAlwaysAllowPolicy object`

              Tool calls are automatically approved without user confirmation.

            - `BetaManagedAgentsAlwaysAskPolicy object`

              Tool calls require user confirmation before execution.

            - `BetaManagedAgentsAutoPolicy object`

              The server decides each tool call individually: it judges, from the tool, its input, and the session content so far, whether the call is safe to execute or high-risk, and evaluates it to allow when judged safe and to deny when judged high-risk. A call the server cannot reach a judgement on evaluates to ask, or for some causes to deny, for example when the organization is out of credits or has reached a spend limit.

          - `allowed_domains: optional array of string`

          - `blocked_domains: optional array of string`

          - `user_location: optional BetaManagedAgentsUserLocation or null`

            Approximate user location for search result localization.

            - `type: "approximate"`

              Location precision. Only "approximate" is supported.

            - `city: optional string or null`

              City name.

              minLength: 1, maxLength: 255

            - `country: optional string or null`

              Two-letter ISO 3166-1 country code, uppercase.

              pattern: ^[A-Z]{2}$

            - `region: optional string or null`

              Region or state name.

              minLength: 1, maxLength: 255

            - `timezone: optional string or null`

              IANA timezone identifier, e.g. "America/Los_Angeles".

              minLength: 1, maxLength: 255

      - `default_config: BetaManagedAgentsAgentToolsetDefaultConfig`

        Resolved default configuration for agent tools.

        - `enabled: boolean`

        - `permission_policy: BetaManagedAgentsAlwaysAllowPolicy or BetaManagedAgentsAlwaysAskPolicy or BetaManagedAgentsAutoPolicy`

          Permission policy for tool execution.

          - `BetaManagedAgentsAlwaysAllowPolicy object`

            Tool calls are automatically approved without user confirmation.

          - `BetaManagedAgentsAlwaysAskPolicy object`

            Tool calls require user confirmation before execution.

          - `BetaManagedAgentsAutoPolicy object`

            The server decides each tool call individually: it judges, from the tool, its input, and the session content so far, whether the call is safe to execute or high-risk, and evaluates it to allow when judged safe and to deny when judged high-risk. A call the server cannot reach a judgement on evaluates to ask, or for some causes to deny, for example when the organization is out of credits or has reached a spend limit.

    - `BetaManagedAgentsMCPToolset object`

      - `type: "mcp_toolset"`

      - `configs: array of BetaManagedAgentsMCPToolConfig`

        - `enabled: boolean`

        - `name: string`

        - `permission_policy: BetaManagedAgentsAlwaysAllowPolicy or BetaManagedAgentsAlwaysAskPolicy or BetaManagedAgentsAutoPolicy`

          Permission policy for tool execution.

          - `BetaManagedAgentsAlwaysAllowPolicy object`

            Tool calls are automatically approved without user confirmation.

          - `BetaManagedAgentsAlwaysAskPolicy object`

            Tool calls require user confirmation before execution.

          - `BetaManagedAgentsAutoPolicy object`

            The server decides each tool call individually: it judges, from the tool, its input, and the session content so far, whether the call is safe to execute or high-risk, and evaluates it to allow when judged safe and to deny when judged high-risk. A call the server cannot reach a judgement on evaluates to ask, or for some causes to deny, for example when the organization is out of credits or has reached a spend limit.

      - `default_config: BetaManagedAgentsMCPToolsetDefaultConfig`

        Resolved default configuration for all tools from an MCP server.

        - `enabled: boolean`

        - `permission_policy: BetaManagedAgentsAlwaysAllowPolicy or BetaManagedAgentsAlwaysAskPolicy or BetaManagedAgentsAutoPolicy`

          Permission policy for tool execution.

          - `BetaManagedAgentsAlwaysAllowPolicy object`

            Tool calls are automatically approved without user confirmation.

          - `BetaManagedAgentsAlwaysAskPolicy object`

            Tool calls require user confirmation before execution.

          - `BetaManagedAgentsAutoPolicy object`

            The server decides each tool call individually: it judges, from the tool, its input, and the session content so far, whether the call is safe to execute or high-risk, and evaluates it to allow when judged safe and to deny when judged high-risk. A call the server cannot reach a judgement on evaluates to ask, or for some causes to deny, for example when the organization is out of credits or has reached a spend limit.

      - `mcp_server_name: string`

    - `BetaManagedAgentsCustomTool object`

      A custom tool as returned in API responses.

      - `type: "custom"`

      - `description: string`

      - `input_schema: BetaManagedAgentsCustomToolInputSchema`

        JSON Schema for custom tool input parameters.

        - `type: "object"`

        - `properties: optional map[unknown] or null`

        - `required: optional array of string or null`

      - `name: string`

      - `permission_policy: optional BetaManagedAgentsAlwaysAllowPolicy or BetaManagedAgentsAlwaysAskPolicy or BetaManagedAgentsAutoPolicy`

        Permission policy for this tool. Can be absent when none was set, which means always_allow.

        - `BetaManagedAgentsAlwaysAllowPolicy object`

          Tool calls are automatically approved without user confirmation.

        - `BetaManagedAgentsAlwaysAskPolicy object`

          Tool calls require user confirmation before execution.

        - `BetaManagedAgentsAutoPolicy object`

          The server decides each tool call individually: it judges, from the tool, its input, and the session content so far, whether the call is safe to execute or high-risk, and evaluates it to allow when judged safe and to deny when judged high-risk. A call the server cannot reach a judgement on evaluates to ask, or for some causes to deny, for example when the organization is out of credits or has reached a spend limit.

  - `updated_at: string`

    A timestamp in RFC 3339 format

    format: date-time

  - `version: number`

    The agent's current version. Starts at 1 and increments when the agent is modified.

    format: int32

#### Example

```bash
curl https://api.anthropic.com/v1/agents \
    -H 'Content-Type: application/json' \
    -H 'anthropic-version: 2026-10-21' \
    -H 'anthropic-beta: managed-agents-2026-04-01' \
    -H "Authorization: Bearer $ANTHROPIC_API_KEY" \
    -d '{
          "model": {
            "id": "claude-opus-5-5",
            "effort": "high",
            "speed": "standard"
          },
          "name": "My First Agent",
          "description": "A general-purpose starter agent.",
          "metadata": {
            "foo": "bar"
          },
          "multiagent": {
            "type": "multiagent_20261001",
            "workflows": {
              "type": "enabled"
            }
          },
          "system": "You are a general-purpose agent that can research, write code, run commands, and use connected tools to complete the user'\''s task end to end.",
          "tools": [
            {
              "type": "agent_toolset_20260401"
            }
          ]
        }'
```

##### Response (200)

```json
{
  "id": "agent_011CZkYpogX7uDKUyvBTophP",
  "archived_at": null,
  "created_at": "2026-03-15T10:00:00Z",
  "description": "A general-purpose starter agent.",
  "execution_identity": {
    "type": "service_account"
  },
  "mcp_servers": [
    {
      "name": "example-mcp",
      "type": "url",
      "url": "https://example-server.modelcontextprotocol.io/sse"
    }
  ],
  "metadata": {
    "foo": "bar"
  },
  "model": {
    "id": "claude-opus-5-5",
    "effort": {
      "type": "low"
    },
    "inference_geo": "inference_geo",
    "speed": "standard"
  },
  "multiagent": null,
  "name": "My First Agent",
  "skills": [
    {
      "skill_id": "xlsx",
      "type": "anthropic",
      "version": "1"
    },
    {
      "skill_id": "skill_011CZkZFNu9hAbo3jZPRgTmx",
      "type": "custom",
      "version": "2"
    }
  ],
  "system": "You are a general-purpose agent that can research, write code, run commands, and use connected tools to complete the user's task end to end.",
  "tools": [
    {
      "configs": [],
      "default_config": {
        "enabled": true,
        "permission_policy": {
          "type": "always_ask"
        }
      },
      "type": "agent_toolset_20260401"
    }
  ],
  "type": "agent",
  "updated_at": "2026-03-15T10:00:00Z",
  "version": 1
}
```

#### Example (Claude Platform on AWS)

```bash
curl https://aws-external-anthropic.$AWS_REGION.api.aws/v1/agents \
    -H 'Content-Type: application/json' \
    -H 'anthropic-version: 2026-10-21' \
    -H 'anthropic-beta: managed-agents-2026-04-01' \
    --aws-sigv4 "aws:amz:$AWS_REGION:aws-external-anthropic" \
    --user "$AWS_ACCESS_KEY_ID:$AWS_SECRET_ACCESS_KEY" \
    -H "x-amz-security-token: $AWS_SESSION_TOKEN" \
    -H "anthropic-workspace-id: $ANTHROPIC_AWS_WORKSPACE_ID" \
    -d '{
          "model": {
            "id": "claude-opus-5-5",
            "effort": "high",
            "speed": "standard"
          },
          "name": "My First Agent",
          "description": "A general-purpose starter agent.",
          "metadata": {
            "foo": "bar"
          },
          "multiagent": {
            "type": "multiagent_20261001",
            "workflows": {
              "type": "enabled"
            }
          },
          "system": "You are a general-purpose agent that can research, write code, run commands, and use connected tools to complete the user'\''s task end to end.",
          "tools": [
            {
              "type": "agent_toolset_20260401"
            }
          ]
        }'
```

#### Example (Google Cloud, Anthropic managed)

```bash
curl https://claude.googleapis.com/v1/projects/$ANTHROPIC_GOOGLE_CLOUD_PROJECT/locations/global/workspaces/$ANTHROPIC_GOOGLE_CLOUD_WORKSPACE_ID/invoke/v1/agents \
    -H 'Content-Type: application/json' \
    -H 'anthropic-version: 2026-10-21' \
    -H 'anthropic-beta: managed-agents-2026-04-01' \
    -H "Authorization: Bearer $(gcloud auth application-default print-access-token)" \
    -d '{
          "model": {
            "id": "claude-opus-5-5",
            "effort": "high",
            "speed": "standard"
          },
          "name": "My First Agent",
          "description": "A general-purpose starter agent.",
          "metadata": {
            "foo": "bar"
          },
          "multiagent": {
            "type": "multiagent_20261001",
            "workflows": {
              "type": "enabled"
            }
          },
          "system": "You are a general-purpose agent that can research, write code, run commands, and use connected tools to complete the user'\''s task end to end.",
          "tools": [
            {
              "type": "agent_toolset_20260401"
            }
          ]
        }'
```

### List Agents

**GET** `/v1/agents`

List Agents

#### Query parameters

- `"created_at[gte]": optional string`

  Return agents created at or after this time (inclusive).

  format: date-time

- `"created_at[lte]": optional string`

  Return agents created at or before this time (inclusive).

  format: date-time

- `include_archived: optional boolean`

  Include archived agents in results. Defaults to false.

- `limit: optional number`

  Maximum results per page. Default 20, maximum 100.

  format: int32, maximum: 100

- `page: optional string`

  Opaque pagination cursor from a previous response.

#### Headers

- `"anthropic-version": optional string`

  The version of the Claude API you want to use.

  Read more about versioning and our version history [here](https://platform.claude.com/docs/en/api/versioning?sdk=http).

- `"anthropic-beta": optional array of AnthropicBeta`

  This endpoint is in beta: requests must send `managed-agents-2026-04-01` in this header.

  - `string`

  - `"computer-use-2024-10-22"`

  - `"computer-use-2025-01-24"`

  - `"output-128k-2025-02-19"`

  - `"mcp-client-2025-04-04"`

  - `"mcp-client-2025-11-20"`

  - `"dev-full-thinking-2025-05-14"`

  - `"interleaved-thinking-2025-05-14"`

  - `"code-execution-2025-05-22"`

  - `"context-1m-2025-08-07"`

  - `"context-management-2025-06-27"`

  - `"model-context-window-exceeded-2025-08-26"`

  - `"fast-mode-2026-02-01"`

  - `"output-300k-2026-03-24"`

  - `"user-profiles-2026-03-24"`

  - `"user-profiles-2026-08-18"`

  - `"user-profiles-2026-09-04"`

  - `"advisor-tool-2026-03-01"`

  - `"managed-agents-2026-04-01"`

  - `"dreaming-2026-04-21"`

  - `"thinking-token-count-2026-05-13"`

  - `"server-side-fallback-2026-06-01"`

  - `"server-side-fallback-2026-07-01"`

  - `"fallback-credit-2026-06-01"`

  - `"fallback-credit-2026-07-01"`

  - `"agent-memory-2026-07-22"`

  - `"mid-conversation-tool-changes-2026-07-01"`

  - `"compact-2026-01-12"`

  - `"computer-use-2025-11-24"`

  - `"mcp-tunnels-2026-06-22"`

  - `"structured-outputs-2025-11-13"`

  - `"task-budgets-2026-03-13"`

  - `"thinking-display-updates-2026-08-18"`

  - `"mid-conversation-output-config-2026-07-01"`

  - `"thinking-binding-controls-2026-08-01"`

  - `"mid-conversation-system-clear-at-2026-08-21"`

  - `"compact-2026-09-04"`

  - `"inline-tools-2026-09-15"`

  - `"mcp-client-2026-09-15"`

  - `"ce-plugins-2026-09-01"`

  - `"spend-limit-reads-2026-09-26"`

  - `"telemetry-destinations-2026-08-11"`

  - `"webhooks-2026-10-07"`

  - `"admin-user-sign-out-2026-10-08"`

  - `"message-threads-2026-08-12"`

  - `"analytics-usage-cost-2026-08-24"`

  - `"experimental-claude-tag-2026-10-21"`

  - `"admin-ip-allowlist-2026-10-22"`

  - `"ce-claude-code-managed-settings-2026-10-06"`

  - `"ce-connectors-2026-09-16"`

  - `"ce-project-tags-2026-10-09"`

  - `"efs-2026-10-01"`

  - `"google-managed-data-controls-2026-09-01"`

  - `"mcp-client-2026-11-21"`

  - `"platform-efs-attestation-2026-11-05"`

  - `"resumption-2026-10-08"`

  - `"thinking-display-titles-2026-12-01"`

  - `"user-profiles-billing-2026-10-01"`

- `"anthropic-workspace-id": optional string`

  Optional header to select the Workspace for this request. The value is a Workspace ID (for example, `wrkspc_011CZkZaBF1tNoB5wlCeusgy`).

  Only needed for credentials that can act on more than one Workspace. A credential that belongs to a specific Workspace may omit it; if sent, it must match that Workspace.

#### Returns

- `data: array of BetaManagedAgentsAgent`

  List of agents.

  - `type: "agent"`

  - `id: string`

  - `archived_at: string or null`

    When the agent was archived. Null if not archived.

    format: date-time

  - `created_at: string`

    A timestamp in RFC 3339 format

    format: date-time

  - `description: string or null`

  - `execution_identity: BetaManagedAgentsExecutionIdentity`

    Execution principal for runs of this agent. Always present; `{"type": "service_account"}` when runs carry no customer-named principal.

    - `BetaManagedAgentsAWSRoleExecutionIdentity object`

      An AWS IAM role principal as returned in API responses.

      - `type: "aws_role"`

      - `role_arn: string`

        The IAM role's ARN.

    - `BetaManagedAgentsServiceAccountExecutionIdentity object`

      The Anthropic-managed service account as returned in API responses.

      - `type: "service_account"`

  - `mcp_servers: array of BetaManagedAgentsMCPServerURLDefinition`

    - `type: "url"`

    - `name: string`

    - `url: string`

  - `metadata: map[string]`

  - `model: BetaManagedAgentsModelConfig`

    Model identifier and configuration.

    - `id: BetaManagedAgentsModel`

      The model that will power your agent.

      See [models](https://docs.anthropic.com/en/docs/models-overview) for additional details and options.

      - `"claude-opus-5-6"`

        Powerful intelligence for coding, knowledge work, and long-running agents

      - `"claude-sonnet-5-6"`

        Efficient model for coding and agents

      - `"claude-fable-5-2"`

        Built for the most ambitious work in coding, enterprise workflows, and the sciences

      - `"claude-haiku-5-5"`

        Fastest model for high-volume, real-time tasks

      - `"claude-sonnet-5-5"`

        Efficient model for coding and agents

      - `"claude-opus-5-5"`

        Powerful intelligence for coding, knowledge work, and long-running agents

      - `"claude-fable-5-1"`

        Frontier intelligence for ambitious tasks across coding, scientific discovery, and enterprise workflows

      - `"claude-sonnet-5"`

        Efficient model for coding and agents

      - `"claude-fable-5"`

        Next generation of intelligence for the hardest knowledge work and coding problems

      - `"claude-opus-5"`

        Powerful intelligence for long-running agents and coding

      - `"claude-opus-4-8"`

        Powerful intelligence for long-running agents and coding

      - `"claude-opus-4-7"`

        Powerful intelligence for long-running agents and coding

      - `"claude-opus-4-6"`

        Powerful intelligence for long-running agents and coding

      - `"claude-sonnet-4-6"`

        Best combination of speed and intelligence

      - `"claude-haiku-4-5"`

      - `"claude-haiku-4-5-20251001"`

      - `"claude-opus-4-5"`

        **Deprecated**: Will reach end-of-life on January 22, 2027. Please migrate to claude-opus-5-5. Visit https://docs.anthropic.com/en/docs/resources/model-deprecations for more information.

        Powerful intelligence for long-running agents and coding

      - `"claude-opus-4-5-20251101"`

        **Deprecated**: Will reach end-of-life on January 22, 2027. Please migrate to claude-opus-5-5. Visit https://docs.anthropic.com/en/docs/resources/model-deprecations for more information.

        Powerful intelligence for long-running agents and coding

      - `string`

    - `effort: optional BetaManagedAgentsEffortLow or BetaManagedAgentsEffortMedium or BetaManagedAgentsEffortHigh or 2 more`

      How hard Claude works on each inference call. One of `low`, `medium`, `high`, `xhigh`, `max`. Always present; resolved to the per-model default at save time when not supplied.

      - `BetaManagedAgentsEffortLow object`

        Low effort. Favors latency over reasoning depth.

        - `type: "low"`

      - `BetaManagedAgentsEffortMedium object`

        Medium effort. Balances latency and reasoning depth.

        - `type: "medium"`

      - `BetaManagedAgentsEffortHigh object`

        High effort. Favors reasoning depth.

        - `type: "high"`

      - `BetaManagedAgentsEffortXHigh object`

        Extra-high effort. Not all models accept this level.

        - `type: "xhigh"`

      - `BetaManagedAgentsEffortMax object`

        Maximum effort. Favors reasoning depth over latency.

        - `type: "max"`

    - `inference_geo: optional string`

      Geographic region for model inference. When unset, requests fall through to the workspace's default_inference_geo.

    - `speed: optional "standard" or "fast"`

      Inference speed mode. `fast` provides significantly faster output token generation at premium pricing. Defaults to `standard`. Not all models support `fast`; invalid combinations are rejected at create time.

      - `"standard"`

      - `"fast"`

  - `multiagent: BetaManagedAgentsMultiagent or null`

    Multiagent orchestration configuration. Null when the agent is single-threaded.

    - `BetaManagedAgentsMultiagentCoordinator object`

      Resolved coordinator topology with a concrete agent roster.

      - `type: "coordinator"`

      - `agents: array of BetaManagedAgentsAgentReference or BetaManagedAgentsAdvisor`

        Agents the coordinator may spawn as session threads, each resolved to a specific version.

        - `BetaManagedAgentsAgentReference object`

          A resolved agent reference with a concrete version.

          - `type: "agent"`

          - `id: string`

          - `version: number`

            format: int32

        - `BetaManagedAgentsAdvisor object`

          Platform advisor roster entry: a model the session's primary thread may consult mid-turn.

          - `type: "advisor"`

          - `model: string`

            The advisor model id.

    - `BetaManagedAgentsMultiagent20261001 object`

      Resolved multiagent configuration with three members, each enabled or disabled on its own.

      - `type: "multiagent_20261001"`

      - `advisor: BetaManagedAgentsMultiagentAdvisor`

        Whether the session's primary thread can consult an advisor model.

        - `BetaManagedAgentsMultiagentAdvisorEnabled object`

          The session's primary thread can consult `model` mid-turn.

          - `type: "enabled"`

          - `model: string`

            The advisor model id.

        - `BetaManagedAgentsMultiagentAdvisorDisabled object`

          The agent has no advisor.

          - `type: "disabled"`

      - `subagents: BetaManagedAgentsMultiagentSubagents`

        Whether the agent can spawn session threads.

        - `BetaManagedAgentsMultiagentSubagentsEnabled object`

          The agent can spawn session threads.

          - `type: "enabled"`

          - `inline_agents: BetaManagedAgentsMultiagentInlineAgents`

            Whether the agent can define inline agents, which are not saved, when it spawns session threads.

            - `BetaManagedAgentsMultiagentInlineAgentsEnabled object`

              The agent can define inline agents.

              - `type: "enabled"`

            - `BetaManagedAgentsMultiagentInlineAgentsDisabled object`

              The agent cannot define inline agents.

              - `type: "disabled"`

          - `predefined_agents: array of BetaManagedAgentsAgentReference`

            Predefined agents, which are saved agents that this agent can spawn as session threads, each resolved to a specific version.

            - `type: "agent"`

            - `id: string`

            - `version: number`

              format: int32

        - `BetaManagedAgentsMultiagentSubagentsDisabled object`

          The agent cannot spawn session threads.

          - `type: "disabled"`

      - `workflows: BetaManagedAgentsMultiagentWorkflows`

        Whether the agent can start workflow runs.

        - `BetaManagedAgentsMultiagentWorkflowsEnabled object`

          The agent can start workflow runs.

          - `type: "enabled"`

          - `inline_agents: BetaManagedAgentsMultiagentInlineAgents`

            Whether a run's plan can define inline agents, which are not saved.

          - `predefined_agents: array of BetaManagedAgentsAgentReference`

            Predefined agents, which are saved agents that a run's plan can use, each resolved to a specific version.

            - `type: "agent"`

            - `id: string`

            - `version: number`

              format: int32

        - `BetaManagedAgentsMultiagentWorkflowsDisabled object`

          The agent cannot start workflow runs.

          - `type: "disabled"`

  - `name: string`

  - `skills: array of BetaManagedAgentsAnthropicSkill or BetaManagedAgentsCustomSkill`

    - `BetaManagedAgentsAnthropicSkill object`

      A resolved Anthropic-managed skill.

      - `type: "anthropic"`

      - `skill_id: string`

      - `version: string`

    - `BetaManagedAgentsCustomSkill object`

      A resolved user-created custom skill.

      - `type: "custom"`

      - `skill_id: string`

      - `version: string`

  - `system: string or null`

  - `tools: array of BetaManagedAgentsAgentToolset20260401 or BetaManagedAgentsMCPToolset or BetaManagedAgentsCustomTool`

    - `BetaManagedAgentsAgentToolset20260401 object`

      - `type: "agent_toolset_20260401"`

      - `configs: array of BetaManagedAgentsAgentToolConfig`

        - `BetaManagedAgentsBashToolConfig object`

          Configuration for the bash tool.

          - `type: "bash"`

          - `enabled: boolean`

          - `name: "bash"`

          - `permission_policy: BetaManagedAgentsAlwaysAllowPolicy or BetaManagedAgentsAlwaysAskPolicy or BetaManagedAgentsAutoPolicy`

            Permission policy for tool execution.

            - `BetaManagedAgentsAlwaysAllowPolicy object`

              Tool calls are automatically approved without user confirmation.

              - `type: "always_allow"`

            - `BetaManagedAgentsAlwaysAskPolicy object`

              Tool calls require user confirmation before execution.

              - `type: "always_ask"`

            - `BetaManagedAgentsAutoPolicy object`

              The server decides each tool call individually: it judges, from the tool, its input, and the session content so far, whether the call is safe to execute or high-risk, and evaluates it to allow when judged safe and to deny when judged high-risk. A call the server cannot reach a judgement on evaluates to ask, or for some causes to deny, for example when the organization is out of credits or has reached a spend limit.

              - `type: "auto"`

        - `BetaManagedAgentsEditToolConfig object`

          Configuration for the edit tool.

          - `type: "edit"`

          - `enabled: boolean`

          - `name: "edit"`

          - `permission_policy: BetaManagedAgentsAlwaysAllowPolicy or BetaManagedAgentsAlwaysAskPolicy or BetaManagedAgentsAutoPolicy`

            Permission policy for tool execution.

            - `BetaManagedAgentsAlwaysAllowPolicy object`

              Tool calls are automatically approved without user confirmation.

            - `BetaManagedAgentsAlwaysAskPolicy object`

              Tool calls require user confirmation before execution.

            - `BetaManagedAgentsAutoPolicy object`

              The server decides each tool call individually: it judges, from the tool, its input, and the session content so far, whether the call is safe to execute or high-risk, and evaluates it to allow when judged safe and to deny when judged high-risk. A call the server cannot reach a judgement on evaluates to ask, or for some causes to deny, for example when the organization is out of credits or has reached a spend limit.

        - `BetaManagedAgentsReadToolConfig object`

          Configuration for the read tool.

          - `type: "read"`

          - `enabled: boolean`

          - `name: "read"`

          - `permission_policy: BetaManagedAgentsAlwaysAllowPolicy or BetaManagedAgentsAlwaysAskPolicy or BetaManagedAgentsAutoPolicy`

            Permission policy for tool execution.

            - `BetaManagedAgentsAlwaysAllowPolicy object`

              Tool calls are automatically approved without user confirmation.

            - `BetaManagedAgentsAlwaysAskPolicy object`

              Tool calls require user confirmation before execution.

            - `BetaManagedAgentsAutoPolicy object`

              The server decides each tool call individually: it judges, from the tool, its input, and the session content so far, whether the call is safe to execute or high-risk, and evaluates it to allow when judged safe and to deny when judged high-risk. A call the server cannot reach a judgement on evaluates to ask, or for some causes to deny, for example when the organization is out of credits or has reached a spend limit.

        - `BetaManagedAgentsWriteToolConfig object`

          Configuration for the write tool.

          - `type: "write"`

          - `enabled: boolean`

          - `name: "write"`

          - `permission_policy: BetaManagedAgentsAlwaysAllowPolicy or BetaManagedAgentsAlwaysAskPolicy or BetaManagedAgentsAutoPolicy`

            Permission policy for tool execution.

            - `BetaManagedAgentsAlwaysAllowPolicy object`

              Tool calls are automatically approved without user confirmation.

            - `BetaManagedAgentsAlwaysAskPolicy object`

              Tool calls require user confirmation before execution.

            - `BetaManagedAgentsAutoPolicy object`

              The server decides each tool call individually: it judges, from the tool, its input, and the session content so far, whether the call is safe to execute or high-risk, and evaluates it to allow when judged safe and to deny when judged high-risk. A call the server cannot reach a judgement on evaluates to ask, or for some causes to deny, for example when the organization is out of credits or has reached a spend limit.

        - `BetaManagedAgentsGlobToolConfig object`

          Configuration for the glob tool.

          - `type: "glob"`

          - `enabled: boolean`

          - `name: "glob"`

          - `permission_policy: BetaManagedAgentsAlwaysAllowPolicy or BetaManagedAgentsAlwaysAskPolicy or BetaManagedAgentsAutoPolicy`

            Permission policy for tool execution.

            - `BetaManagedAgentsAlwaysAllowPolicy object`

              Tool calls are automatically approved without user confirmation.

            - `BetaManagedAgentsAlwaysAskPolicy object`

              Tool calls require user confirmation before execution.

            - `BetaManagedAgentsAutoPolicy object`

              The server decides each tool call individually: it judges, from the tool, its input, and the session content so far, whether the call is safe to execute or high-risk, and evaluates it to allow when judged safe and to deny when judged high-risk. A call the server cannot reach a judgement on evaluates to ask, or for some causes to deny, for example when the organization is out of credits or has reached a spend limit.

        - `BetaManagedAgentsGrepToolConfig object`

          Configuration for the grep tool.

          - `type: "grep"`

          - `enabled: boolean`

          - `name: "grep"`

          - `permission_policy: BetaManagedAgentsAlwaysAllowPolicy or BetaManagedAgentsAlwaysAskPolicy or BetaManagedAgentsAutoPolicy`

            Permission policy for tool execution.

            - `BetaManagedAgentsAlwaysAllowPolicy object`

              Tool calls are automatically approved without user confirmation.

            - `BetaManagedAgentsAlwaysAskPolicy object`

              Tool calls require user confirmation before execution.

            - `BetaManagedAgentsAutoPolicy object`

              The server decides each tool call individually: it judges, from the tool, its input, and the session content so far, whether the call is safe to execute or high-risk, and evaluates it to allow when judged safe and to deny when judged high-risk. A call the server cannot reach a judgement on evaluates to ask, or for some causes to deny, for example when the organization is out of credits or has reached a spend limit.

        - `BetaManagedAgentsWebFetchToolConfig object`

          Configuration for the web_fetch tool.

          - `type: "web_fetch"`

          - `enabled: boolean`

          - `name: "web_fetch"`

          - `permission_policy: BetaManagedAgentsAlwaysAllowPolicy or BetaManagedAgentsAlwaysAskPolicy or BetaManagedAgentsAutoPolicy`

            Permission policy for tool execution.

            - `BetaManagedAgentsAlwaysAllowPolicy object`

              Tool calls are automatically approved without user confirmation.

            - `BetaManagedAgentsAlwaysAskPolicy object`

              Tool calls require user confirmation before execution.

            - `BetaManagedAgentsAutoPolicy object`

              The server decides each tool call individually: it judges, from the tool, its input, and the session content so far, whether the call is safe to execute or high-risk, and evaluates it to allow when judged safe and to deny when judged high-risk. A call the server cannot reach a judgement on evaluates to ask, or for some causes to deny, for example when the organization is out of credits or has reached a spend limit.

          - `url_sources: BetaManagedAgentsWebFetchURLSources or null`

            Which sources contribute URLs the tool may fetch, always in the object form. Null when not set, which allows every source.

            - `client_tool_results: BetaManagedAgentsWebFetchURLSourceToolFilter or null`

              Which custom tools' results contribute URLs that may be fetched. Null when not set, which allows every custom tool's results.

              - `BetaManagedAgentsWebFetchURLSourceAll object`

                Every URL from this source may be fetched. This is the default.

                - `type: "all"`

              - `BetaManagedAgentsWebFetchURLSourceNone object`

                This source contributes no URLs that may be fetched.

                - `type: "none"`

              - `BetaManagedAgentsWebFetchURLSourceOnly object`

                Only the named tools' results contribute URLs that may be fetched.

                - `type: "only"`

                - `tools: array of BetaManagedAgentsWebFetchURLSourceToolReference`

                  The tools whose results contribute. Between 1 and 128 entries, each with a different name. An empty list is rejected; use "none" to allow no tool's results.

                  - `type: "tool_reference"`

                    Must be "tool_reference".

                  - `name: string`

                    Name of the tool. Compared exactly, so upper and lower case letters are different.

                    minLength: 1, maxLength: 128

              - `BetaManagedAgentsWebFetchURLSourceExcept object`

                Every tool's results contribute URLs that may be fetched, except the named tools' results.

                - `type: "except"`

                - `tools: array of BetaManagedAgentsWebFetchURLSourceToolReference`

                  The tools whose results do not contribute. Between 1 and 128 entries, each with a different name. An empty list is rejected; use "all" to leave out no tool's results.

                  - `type: "tool_reference"`

                    Must be "tool_reference".

                  - `name: string`

                    Name of the tool. Compared exactly, so upper and lower case letters are different.

                    minLength: 1, maxLength: 128

            - `server_tool_results: BetaManagedAgentsWebFetchURLSourceToolFilter or null`

              Which of the web_search and web_fetch tools' results contribute URLs that may be fetched. Null when not set, which allows both.

            - `user_input: BetaManagedAgentsWebFetchURLSourceUserInput or null`

              Whether URLs in the text of user messages may be fetched. Null when not set, which allows them.

              - `BetaManagedAgentsWebFetchURLSourceAll object`

                Every URL from this source may be fetched. This is the default.

              - `BetaManagedAgentsWebFetchURLSourceNone object`

                This source contributes no URLs that may be fetched.

          - `allowed_domains: optional array of string`

          - `blocked_domains: optional array of string`

          - `max_content_tokens: optional number or null`

            format: int32

        - `BetaManagedAgentsWebSearchToolConfig object`

          Configuration for the web_search tool.

          - `type: "web_search"`

          - `enabled: boolean`

          - `name: "web_search"`

          - `permission_policy: BetaManagedAgentsAlwaysAllowPolicy or BetaManagedAgentsAlwaysAskPolicy or BetaManagedAgentsAutoPolicy`

            Permission policy for tool execution.

            - `BetaManagedAgentsAlwaysAllowPolicy object`

              Tool calls are automatically approved without user confirmation.

            - `BetaManagedAgentsAlwaysAskPolicy object`

              Tool calls require user confirmation before execution.

            - `BetaManagedAgentsAutoPolicy object`

              The server decides each tool call individually: it judges, from the tool, its input, and the session content so far, whether the call is safe to execute or high-risk, and evaluates it to allow when judged safe and to deny when judged high-risk. A call the server cannot reach a judgement on evaluates to ask, or for some causes to deny, for example when the organization is out of credits or has reached a spend limit.

          - `allowed_domains: optional array of string`

          - `blocked_domains: optional array of string`

          - `user_location: optional BetaManagedAgentsUserLocation or null`

            Approximate user location for search result localization.

            - `type: "approximate"`

              Location precision. Only "approximate" is supported.

            - `city: optional string or null`

              City name.

              minLength: 1, maxLength: 255

            - `country: optional string or null`

              Two-letter ISO 3166-1 country code, uppercase.

              pattern: ^[A-Z]{2}$

            - `region: optional string or null`

              Region or state name.

              minLength: 1, maxLength: 255

            - `timezone: optional string or null`

              IANA timezone identifier, e.g. "America/Los_Angeles".

              minLength: 1, maxLength: 255

      - `default_config: BetaManagedAgentsAgentToolsetDefaultConfig`

        Resolved default configuration for agent tools.

        - `enabled: boolean`

        - `permission_policy: BetaManagedAgentsAlwaysAllowPolicy or BetaManagedAgentsAlwaysAskPolicy or BetaManagedAgentsAutoPolicy`

          Permission policy for tool execution.

          - `BetaManagedAgentsAlwaysAllowPolicy object`

            Tool calls are automatically approved without user confirmation.

          - `BetaManagedAgentsAlwaysAskPolicy object`

            Tool calls require user confirmation before execution.

          - `BetaManagedAgentsAutoPolicy object`

            The server decides each tool call individually: it judges, from the tool, its input, and the session content so far, whether the call is safe to execute or high-risk, and evaluates it to allow when judged safe and to deny when judged high-risk. A call the server cannot reach a judgement on evaluates to ask, or for some causes to deny, for example when the organization is out of credits or has reached a spend limit.

    - `BetaManagedAgentsMCPToolset object`

      - `type: "mcp_toolset"`

      - `configs: array of BetaManagedAgentsMCPToolConfig`

        - `enabled: boolean`

        - `name: string`

        - `permission_policy: BetaManagedAgentsAlwaysAllowPolicy or BetaManagedAgentsAlwaysAskPolicy or BetaManagedAgentsAutoPolicy`

          Permission policy for tool execution.

          - `BetaManagedAgentsAlwaysAllowPolicy object`

            Tool calls are automatically approved without user confirmation.

          - `BetaManagedAgentsAlwaysAskPolicy object`

            Tool calls require user confirmation before execution.

          - `BetaManagedAgentsAutoPolicy object`

            The server decides each tool call individually: it judges, from the tool, its input, and the session content so far, whether the call is safe to execute or high-risk, and evaluates it to allow when judged safe and to deny when judged high-risk. A call the server cannot reach a judgement on evaluates to ask, or for some causes to deny, for example when the organization is out of credits or has reached a spend limit.

      - `default_config: BetaManagedAgentsMCPToolsetDefaultConfig`

        Resolved default configuration for all tools from an MCP server.

        - `enabled: boolean`

        - `permission_policy: BetaManagedAgentsAlwaysAllowPolicy or BetaManagedAgentsAlwaysAskPolicy or BetaManagedAgentsAutoPolicy`

          Permission policy for tool execution.

          - `BetaManagedAgentsAlwaysAllowPolicy object`

            Tool calls are automatically approved without user confirmation.

          - `BetaManagedAgentsAlwaysAskPolicy object`

            Tool calls require user confirmation before execution.

          - `BetaManagedAgentsAutoPolicy object`

            The server decides each tool call individually: it judges, from the tool, its input, and the session content so far, whether the call is safe to execute or high-risk, and evaluates it to allow when judged safe and to deny when judged high-risk. A call the server cannot reach a judgement on evaluates to ask, or for some causes to deny, for example when the organization is out of credits or has reached a spend limit.

      - `mcp_server_name: string`

    - `BetaManagedAgentsCustomTool object`

      A custom tool as returned in API responses.

      - `type: "custom"`

      - `description: string`

      - `input_schema: BetaManagedAgentsCustomToolInputSchema`

        JSON Schema for custom tool input parameters.

        - `type: "object"`

        - `properties: optional map[unknown] or null`

        - `required: optional array of string or null`

      - `name: string`

      - `permission_policy: optional BetaManagedAgentsAlwaysAllowPolicy or BetaManagedAgentsAlwaysAskPolicy or BetaManagedAgentsAutoPolicy`

        Permission policy for this tool. Can be absent when none was set, which means always_allow.

        - `BetaManagedAgentsAlwaysAllowPolicy object`

          Tool calls are automatically approved without user confirmation.

        - `BetaManagedAgentsAlwaysAskPolicy object`

          Tool calls require user confirmation before execution.

        - `BetaManagedAgentsAutoPolicy object`

          The server decides each tool call individually: it judges, from the tool, its input, and the session content so far, whether the call is safe to execute or high-risk, and evaluates it to allow when judged safe and to deny when judged high-risk. A call the server cannot reach a judgement on evaluates to ask, or for some causes to deny, for example when the organization is out of credits or has reached a spend limit.

  - `updated_at: string`

    A timestamp in RFC 3339 format

    format: date-time

  - `version: number`

    The agent's current version. Starts at 1 and increments when the agent is modified.

    format: int32

- `next_page: optional string or null`

  Opaque cursor for the next page. Null when no more results.

#### Example

```bash
curl https://api.anthropic.com/v1/agents \
    -H 'anthropic-version: 2026-10-21' \
    -H 'anthropic-beta: managed-agents-2026-04-01' \
    -H "Authorization: Bearer $ANTHROPIC_API_KEY"
```

##### Response (200)

```json
{
  "data": [
    {
      "id": "agent_011CZkYpogX7uDKUyvBTophP",
      "archived_at": null,
      "created_at": "2026-03-15T10:00:00Z",
      "description": "A general-purpose starter agent.",
      "execution_identity": {
        "type": "service_account"
      },
      "mcp_servers": [
        {
          "name": "example-mcp",
          "type": "url",
          "url": "https://example-server.modelcontextprotocol.io/sse"
        }
      ],
      "metadata": {
        "foo": "bar"
      },
      "model": {
        "id": "claude-opus-5-5",
        "effort": {
          "type": "low"
        },
        "inference_geo": "inference_geo",
        "speed": "standard"
      },
      "multiagent": null,
      "name": "My First Agent",
      "skills": [
        {
          "skill_id": "xlsx",
          "type": "anthropic",
          "version": "1"
        },
        {
          "skill_id": "skill_011CZkZFNu9hAbo3jZPRgTmx",
          "type": "custom",
          "version": "2"
        }
      ],
      "system": "You are a general-purpose agent that can research, write code, run commands, and use connected tools to complete the user's task end to end.",
      "tools": [
        {
          "configs": [],
          "default_config": {
            "enabled": true,
            "permission_policy": {
              "type": "always_ask"
            }
          },
          "type": "agent_toolset_20260401"
        }
      ],
      "type": "agent",
      "updated_at": "2026-03-15T10:00:00Z",
      "version": 1
    }
  ],
  "next_page": "next_page"
}
```

#### Example (Claude Platform on AWS)

```bash
curl https://aws-external-anthropic.$AWS_REGION.api.aws/v1/agents \
    -H 'anthropic-version: 2026-10-21' \
    -H 'anthropic-beta: managed-agents-2026-04-01' \
    --aws-sigv4 "aws:amz:$AWS_REGION:aws-external-anthropic" \
    --user "$AWS_ACCESS_KEY_ID:$AWS_SECRET_ACCESS_KEY" \
    -H "x-amz-security-token: $AWS_SESSION_TOKEN" \
    -H "anthropic-workspace-id: $ANTHROPIC_AWS_WORKSPACE_ID"
```

#### Example (Google Cloud, Anthropic managed)

```bash
curl https://claude.googleapis.com/v1/projects/$ANTHROPIC_GOOGLE_CLOUD_PROJECT/locations/global/workspaces/$ANTHROPIC_GOOGLE_CLOUD_WORKSPACE_ID/invoke/v1/agents \
    -H 'anthropic-version: 2026-10-21' \
    -H 'anthropic-beta: managed-agents-2026-04-01' \
    -H "Authorization: Bearer $(gcloud auth application-default print-access-token)"
```

### Get Agent

**GET** `/v1/agents/{agent_id}`

Get Agent

#### Path parameters

- `agent_id: string`

  Unique identifier of the agent to retrieve.

#### Query parameters

- `version: optional number`

  Agent version. Omit for the most recent version. Must be at least 1 if specified.

  format: int32

#### Headers

- `"anthropic-version": optional string`

  The version of the Claude API you want to use.

  Read more about versioning and our version history [here](https://platform.claude.com/docs/en/api/versioning?sdk=http).

- `"anthropic-beta": optional array of AnthropicBeta`

  This endpoint is in beta: requests must send `managed-agents-2026-04-01` in this header.

  - `string`

  - `"computer-use-2024-10-22"`

  - `"computer-use-2025-01-24"`

  - `"output-128k-2025-02-19"`

  - `"mcp-client-2025-04-04"`

  - `"mcp-client-2025-11-20"`

  - `"dev-full-thinking-2025-05-14"`

  - `"interleaved-thinking-2025-05-14"`

  - `"code-execution-2025-05-22"`

  - `"context-1m-2025-08-07"`

  - `"context-management-2025-06-27"`

  - `"model-context-window-exceeded-2025-08-26"`

  - `"fast-mode-2026-02-01"`

  - `"output-300k-2026-03-24"`

  - `"user-profiles-2026-03-24"`

  - `"user-profiles-2026-08-18"`

  - `"user-profiles-2026-09-04"`

  - `"advisor-tool-2026-03-01"`

  - `"managed-agents-2026-04-01"`

  - `"dreaming-2026-04-21"`

  - `"thinking-token-count-2026-05-13"`

  - `"server-side-fallback-2026-06-01"`

  - `"server-side-fallback-2026-07-01"`

  - `"fallback-credit-2026-06-01"`

  - `"fallback-credit-2026-07-01"`

  - `"agent-memory-2026-07-22"`

  - `"mid-conversation-tool-changes-2026-07-01"`

  - `"compact-2026-01-12"`

  - `"computer-use-2025-11-24"`

  - `"mcp-tunnels-2026-06-22"`

  - `"structured-outputs-2025-11-13"`

  - `"task-budgets-2026-03-13"`

  - `"thinking-display-updates-2026-08-18"`

  - `"mid-conversation-output-config-2026-07-01"`

  - `"thinking-binding-controls-2026-08-01"`

  - `"mid-conversation-system-clear-at-2026-08-21"`

  - `"compact-2026-09-04"`

  - `"inline-tools-2026-09-15"`

  - `"mcp-client-2026-09-15"`

  - `"ce-plugins-2026-09-01"`

  - `"spend-limit-reads-2026-09-26"`

  - `"telemetry-destinations-2026-08-11"`

  - `"webhooks-2026-10-07"`

  - `"admin-user-sign-out-2026-10-08"`

  - `"message-threads-2026-08-12"`

  - `"analytics-usage-cost-2026-08-24"`

  - `"experimental-claude-tag-2026-10-21"`

  - `"admin-ip-allowlist-2026-10-22"`

  - `"ce-claude-code-managed-settings-2026-10-06"`

  - `"ce-connectors-2026-09-16"`

  - `"ce-project-tags-2026-10-09"`

  - `"efs-2026-10-01"`

  - `"google-managed-data-controls-2026-09-01"`

  - `"mcp-client-2026-11-21"`

  - `"platform-efs-attestation-2026-11-05"`

  - `"resumption-2026-10-08"`

  - `"thinking-display-titles-2026-12-01"`

  - `"user-profiles-billing-2026-10-01"`

- `"anthropic-workspace-id": optional string`

  Optional header to select the Workspace for this request. The value is a Workspace ID (for example, `wrkspc_011CZkZaBF1tNoB5wlCeusgy`).

  Only needed for credentials that can act on more than one Workspace. A credential that belongs to a specific Workspace may omit it; if sent, it must match that Workspace.

#### Returns

- `BetaManagedAgentsAgent object`

  A Managed Agents `agent`.

  - `type: "agent"`

  - `id: string`

  - `archived_at: string or null`

    When the agent was archived. Null if not archived.

    format: date-time

  - `created_at: string`

    A timestamp in RFC 3339 format

    format: date-time

  - `description: string or null`

  - `execution_identity: BetaManagedAgentsExecutionIdentity`

    Execution principal for runs of this agent. Always present; `{"type": "service_account"}` when runs carry no customer-named principal.

    - `BetaManagedAgentsAWSRoleExecutionIdentity object`

      An AWS IAM role principal as returned in API responses.

      - `type: "aws_role"`

      - `role_arn: string`

        The IAM role's ARN.

    - `BetaManagedAgentsServiceAccountExecutionIdentity object`

      The Anthropic-managed service account as returned in API responses.

      - `type: "service_account"`

  - `mcp_servers: array of BetaManagedAgentsMCPServerURLDefinition`

    - `type: "url"`

    - `name: string`

    - `url: string`

  - `metadata: map[string]`

  - `model: BetaManagedAgentsModelConfig`

    Model identifier and configuration.

    - `id: BetaManagedAgentsModel`

      The model that will power your agent.

      See [models](https://docs.anthropic.com/en/docs/models-overview) for additional details and options.

      - `"claude-opus-5-6"`

        Powerful intelligence for coding, knowledge work, and long-running agents

      - `"claude-sonnet-5-6"`

        Efficient model for coding and agents

      - `"claude-fable-5-2"`

        Built for the most ambitious work in coding, enterprise workflows, and the sciences

      - `"claude-haiku-5-5"`

        Fastest model for high-volume, real-time tasks

      - `"claude-sonnet-5-5"`

        Efficient model for coding and agents

      - `"claude-opus-5-5"`

        Powerful intelligence for coding, knowledge work, and long-running agents

      - `"claude-fable-5-1"`

        Frontier intelligence for ambitious tasks across coding, scientific discovery, and enterprise workflows

      - `"claude-sonnet-5"`

        Efficient model for coding and agents

      - `"claude-fable-5"`

        Next generation of intelligence for the hardest knowledge work and coding problems

      - `"claude-opus-5"`

        Powerful intelligence for long-running agents and coding

      - `"claude-opus-4-8"`

        Powerful intelligence for long-running agents and coding

      - `"claude-opus-4-7"`

        Powerful intelligence for long-running agents and coding

      - `"claude-opus-4-6"`

        Powerful intelligence for long-running agents and coding

      - `"claude-sonnet-4-6"`

        Best combination of speed and intelligence

      - `"claude-haiku-4-5"`

      - `"claude-haiku-4-5-20251001"`

      - `"claude-opus-4-5"`

        **Deprecated**: Will reach end-of-life on January 22, 2027. Please migrate to claude-opus-5-5. Visit https://docs.anthropic.com/en/docs/resources/model-deprecations for more information.

        Powerful intelligence for long-running agents and coding

      - `"claude-opus-4-5-20251101"`

        **Deprecated**: Will reach end-of-life on January 22, 2027. Please migrate to claude-opus-5-5. Visit https://docs.anthropic.com/en/docs/resources/model-deprecations for more information.

        Powerful intelligence for long-running agents and coding

      - `string`

    - `effort: optional BetaManagedAgentsEffortLow or BetaManagedAgentsEffortMedium or BetaManagedAgentsEffortHigh or 2 more`

      How hard Claude works on each inference call. One of `low`, `medium`, `high`, `xhigh`, `max`. Always present; resolved to the per-model default at save time when not supplied.

      - `BetaManagedAgentsEffortLow object`

        Low effort. Favors latency over reasoning depth.

        - `type: "low"`

      - `BetaManagedAgentsEffortMedium object`

        Medium effort. Balances latency and reasoning depth.

        - `type: "medium"`

      - `BetaManagedAgentsEffortHigh object`

        High effort. Favors reasoning depth.

        - `type: "high"`

      - `BetaManagedAgentsEffortXHigh object`

        Extra-high effort. Not all models accept this level.

        - `type: "xhigh"`

      - `BetaManagedAgentsEffortMax object`

        Maximum effort. Favors reasoning depth over latency.

        - `type: "max"`

    - `inference_geo: optional string`

      Geographic region for model inference. When unset, requests fall through to the workspace's default_inference_geo.

    - `speed: optional "standard" or "fast"`

      Inference speed mode. `fast` provides significantly faster output token generation at premium pricing. Defaults to `standard`. Not all models support `fast`; invalid combinations are rejected at create time.

      - `"standard"`

      - `"fast"`

  - `multiagent: BetaManagedAgentsMultiagent or null`

    Multiagent orchestration configuration. Null when the agent is single-threaded.

    - `BetaManagedAgentsMultiagentCoordinator object`

      Resolved coordinator topology with a concrete agent roster.

      - `type: "coordinator"`

      - `agents: array of BetaManagedAgentsAgentReference or BetaManagedAgentsAdvisor`

        Agents the coordinator may spawn as session threads, each resolved to a specific version.

        - `BetaManagedAgentsAgentReference object`

          A resolved agent reference with a concrete version.

          - `type: "agent"`

          - `id: string`

          - `version: number`

            format: int32

        - `BetaManagedAgentsAdvisor object`

          Platform advisor roster entry: a model the session's primary thread may consult mid-turn.

          - `type: "advisor"`

          - `model: string`

            The advisor model id.

    - `BetaManagedAgentsMultiagent20261001 object`

      Resolved multiagent configuration with three members, each enabled or disabled on its own.

      - `type: "multiagent_20261001"`

      - `advisor: BetaManagedAgentsMultiagentAdvisor`

        Whether the session's primary thread can consult an advisor model.

        - `BetaManagedAgentsMultiagentAdvisorEnabled object`

          The session's primary thread can consult `model` mid-turn.

          - `type: "enabled"`

          - `model: string`

            The advisor model id.

        - `BetaManagedAgentsMultiagentAdvisorDisabled object`

          The agent has no advisor.

          - `type: "disabled"`

      - `subagents: BetaManagedAgentsMultiagentSubagents`

        Whether the agent can spawn session threads.

        - `BetaManagedAgentsMultiagentSubagentsEnabled object`

          The agent can spawn session threads.

          - `type: "enabled"`

          - `inline_agents: BetaManagedAgentsMultiagentInlineAgents`

            Whether the agent can define inline agents, which are not saved, when it spawns session threads.

            - `BetaManagedAgentsMultiagentInlineAgentsEnabled object`

              The agent can define inline agents.

              - `type: "enabled"`

            - `BetaManagedAgentsMultiagentInlineAgentsDisabled object`

              The agent cannot define inline agents.

              - `type: "disabled"`

          - `predefined_agents: array of BetaManagedAgentsAgentReference`

            Predefined agents, which are saved agents that this agent can spawn as session threads, each resolved to a specific version.

            - `type: "agent"`

            - `id: string`

            - `version: number`

              format: int32

        - `BetaManagedAgentsMultiagentSubagentsDisabled object`

          The agent cannot spawn session threads.

          - `type: "disabled"`

      - `workflows: BetaManagedAgentsMultiagentWorkflows`

        Whether the agent can start workflow runs.

        - `BetaManagedAgentsMultiagentWorkflowsEnabled object`

          The agent can start workflow runs.

          - `type: "enabled"`

          - `inline_agents: BetaManagedAgentsMultiagentInlineAgents`

            Whether a run's plan can define inline agents, which are not saved.

          - `predefined_agents: array of BetaManagedAgentsAgentReference`

            Predefined agents, which are saved agents that a run's plan can use, each resolved to a specific version.

            - `type: "agent"`

            - `id: string`

            - `version: number`

              format: int32

        - `BetaManagedAgentsMultiagentWorkflowsDisabled object`

          The agent cannot start workflow runs.

          - `type: "disabled"`

  - `name: string`

  - `skills: array of BetaManagedAgentsAnthropicSkill or BetaManagedAgentsCustomSkill`

    - `BetaManagedAgentsAnthropicSkill object`

      A resolved Anthropic-managed skill.

      - `type: "anthropic"`

      - `skill_id: string`

      - `version: string`

    - `BetaManagedAgentsCustomSkill object`

      A resolved user-created custom skill.

      - `type: "custom"`

      - `skill_id: string`

      - `version: string`

  - `system: string or null`

  - `tools: array of BetaManagedAgentsAgentToolset20260401 or BetaManagedAgentsMCPToolset or BetaManagedAgentsCustomTool`

    - `BetaManagedAgentsAgentToolset20260401 object`

      - `type: "agent_toolset_20260401"`

      - `configs: array of BetaManagedAgentsAgentToolConfig`

        - `BetaManagedAgentsBashToolConfig object`

          Configuration for the bash tool.

          - `type: "bash"`

          - `enabled: boolean`

          - `name: "bash"`

          - `permission_policy: BetaManagedAgentsAlwaysAllowPolicy or BetaManagedAgentsAlwaysAskPolicy or BetaManagedAgentsAutoPolicy`

            Permission policy for tool execution.

            - `BetaManagedAgentsAlwaysAllowPolicy object`

              Tool calls are automatically approved without user confirmation.

              - `type: "always_allow"`

            - `BetaManagedAgentsAlwaysAskPolicy object`

              Tool calls require user confirmation before execution.

              - `type: "always_ask"`

            - `BetaManagedAgentsAutoPolicy object`

              The server decides each tool call individually: it judges, from the tool, its input, and the session content so far, whether the call is safe to execute or high-risk, and evaluates it to allow when judged safe and to deny when judged high-risk. A call the server cannot reach a judgement on evaluates to ask, or for some causes to deny, for example when the organization is out of credits or has reached a spend limit.

              - `type: "auto"`

        - `BetaManagedAgentsEditToolConfig object`

          Configuration for the edit tool.

          - `type: "edit"`

          - `enabled: boolean`

          - `name: "edit"`

          - `permission_policy: BetaManagedAgentsAlwaysAllowPolicy or BetaManagedAgentsAlwaysAskPolicy or BetaManagedAgentsAutoPolicy`

            Permission policy for tool execution.

            - `BetaManagedAgentsAlwaysAllowPolicy object`

              Tool calls are automatically approved without user confirmation.

            - `BetaManagedAgentsAlwaysAskPolicy object`

              Tool calls require user confirmation before execution.

            - `BetaManagedAgentsAutoPolicy object`

              The server decides each tool call individually: it judges, from the tool, its input, and the session content so far, whether the call is safe to execute or high-risk, and evaluates it to allow when judged safe and to deny when judged high-risk. A call the server cannot reach a judgement on evaluates to ask, or for some causes to deny, for example when the organization is out of credits or has reached a spend limit.

        - `BetaManagedAgentsReadToolConfig object`

          Configuration for the read tool.

          - `type: "read"`

          - `enabled: boolean`

          - `name: "read"`

          - `permission_policy: BetaManagedAgentsAlwaysAllowPolicy or BetaManagedAgentsAlwaysAskPolicy or BetaManagedAgentsAutoPolicy`

            Permission policy for tool execution.

            - `BetaManagedAgentsAlwaysAllowPolicy object`

              Tool calls are automatically approved without user confirmation.

            - `BetaManagedAgentsAlwaysAskPolicy object`

              Tool calls require user confirmation before execution.

            - `BetaManagedAgentsAutoPolicy object`

              The server decides each tool call individually: it judges, from the tool, its input, and the session content so far, whether the call is safe to execute or high-risk, and evaluates it to allow when judged safe and to deny when judged high-risk. A call the server cannot reach a judgement on evaluates to ask, or for some causes to deny, for example when the organization is out of credits or has reached a spend limit.

        - `BetaManagedAgentsWriteToolConfig object`

          Configuration for the write tool.

          - `type: "write"`

          - `enabled: boolean`

          - `name: "write"`

          - `permission_policy: BetaManagedAgentsAlwaysAllowPolicy or BetaManagedAgentsAlwaysAskPolicy or BetaManagedAgentsAutoPolicy`

            Permission policy for tool execution.

            - `BetaManagedAgentsAlwaysAllowPolicy object`

              Tool calls are automatically approved without user confirmation.

            - `BetaManagedAgentsAlwaysAskPolicy object`

              Tool calls require user confirmation before execution.

            - `BetaManagedAgentsAutoPolicy object`

              The server decides each tool call individually: it judges, from the tool, its input, and the session content so far, whether the call is safe to execute or high-risk, and evaluates it to allow when judged safe and to deny when judged high-risk. A call the server cannot reach a judgement on evaluates to ask, or for some causes to deny, for example when the organization is out of credits or has reached a spend limit.

        - `BetaManagedAgentsGlobToolConfig object`

          Configuration for the glob tool.

          - `type: "glob"`

          - `enabled: boolean`

          - `name: "glob"`

          - `permission_policy: BetaManagedAgentsAlwaysAllowPolicy or BetaManagedAgentsAlwaysAskPolicy or BetaManagedAgentsAutoPolicy`

            Permission policy for tool execution.

            - `BetaManagedAgentsAlwaysAllowPolicy object`

              Tool calls are automatically approved without user confirmation.

            - `BetaManagedAgentsAlwaysAskPolicy object`

              Tool calls require user confirmation before execution.

            - `BetaManagedAgentsAutoPolicy object`

              The server decides each tool call individually: it judges, from the tool, its input, and the session content so far, whether the call is safe to execute or high-risk, and evaluates it to allow when judged safe and to deny when judged high-risk. A call the server cannot reach a judgement on evaluates to ask, or for some causes to deny, for example when the organization is out of credits or has reached a spend limit.

        - `BetaManagedAgentsGrepToolConfig object`

          Configuration for the grep tool.

          - `type: "grep"`

          - `enabled: boolean`

          - `name: "grep"`

          - `permission_policy: BetaManagedAgentsAlwaysAllowPolicy or BetaManagedAgentsAlwaysAskPolicy or BetaManagedAgentsAutoPolicy`

            Permission policy for tool execution.

            - `BetaManagedAgentsAlwaysAllowPolicy object`

              Tool calls are automatically approved without user confirmation.

            - `BetaManagedAgentsAlwaysAskPolicy object`

              Tool calls require user confirmation before execution.

            - `BetaManagedAgentsAutoPolicy object`

              The server decides each tool call individually: it judges, from the tool, its input, and the session content so far, whether the call is safe to execute or high-risk, and evaluates it to allow when judged safe and to deny when judged high-risk. A call the server cannot reach a judgement on evaluates to ask, or for some causes to deny, for example when the organization is out of credits or has reached a spend limit.

        - `BetaManagedAgentsWebFetchToolConfig object`

          Configuration for the web_fetch tool.

          - `type: "web_fetch"`

          - `enabled: boolean`

          - `name: "web_fetch"`

          - `permission_policy: BetaManagedAgentsAlwaysAllowPolicy or BetaManagedAgentsAlwaysAskPolicy or BetaManagedAgentsAutoPolicy`

            Permission policy for tool execution.

            - `BetaManagedAgentsAlwaysAllowPolicy object`

              Tool calls are automatically approved without user confirmation.

            - `BetaManagedAgentsAlwaysAskPolicy object`

              Tool calls require user confirmation before execution.

            - `BetaManagedAgentsAutoPolicy object`

              The server decides each tool call individually: it judges, from the tool, its input, and the session content so far, whether the call is safe to execute or high-risk, and evaluates it to allow when judged safe and to deny when judged high-risk. A call the server cannot reach a judgement on evaluates to ask, or for some causes to deny, for example when the organization is out of credits or has reached a spend limit.

          - `url_sources: BetaManagedAgentsWebFetchURLSources or null`

            Which sources contribute URLs the tool may fetch, always in the object form. Null when not set, which allows every source.

            - `client_tool_results: BetaManagedAgentsWebFetchURLSourceToolFilter or null`

              Which custom tools' results contribute URLs that may be fetched. Null when not set, which allows every custom tool's results.

              - `BetaManagedAgentsWebFetchURLSourceAll object`

                Every URL from this source may be fetched. This is the default.

                - `type: "all"`

              - `BetaManagedAgentsWebFetchURLSourceNone object`

                This source contributes no URLs that may be fetched.

                - `type: "none"`

              - `BetaManagedAgentsWebFetchURLSourceOnly object`

                Only the named tools' results contribute URLs that may be fetched.

                - `type: "only"`

                - `tools: array of BetaManagedAgentsWebFetchURLSourceToolReference`

                  The tools whose results contribute. Between 1 and 128 entries, each with a different name. An empty list is rejected; use "none" to allow no tool's results.

                  - `type: "tool_reference"`

                    Must be "tool_reference".

                  - `name: string`

                    Name of the tool. Compared exactly, so upper and lower case letters are different.

                    minLength: 1, maxLength: 128

              - `BetaManagedAgentsWebFetchURLSourceExcept object`

                Every tool's results contribute URLs that may be fetched, except the named tools' results.

                - `type: "except"`

                - `tools: array of BetaManagedAgentsWebFetchURLSourceToolReference`

                  The tools whose results do not contribute. Between 1 and 128 entries, each with a different name. An empty list is rejected; use "all" to leave out no tool's results.

                  - `type: "tool_reference"`

                    Must be "tool_reference".

                  - `name: string`

                    Name of the tool. Compared exactly, so upper and lower case letters are different.

                    minLength: 1, maxLength: 128

            - `server_tool_results: BetaManagedAgentsWebFetchURLSourceToolFilter or null`

              Which of the web_search and web_fetch tools' results contribute URLs that may be fetched. Null when not set, which allows both.

            - `user_input: BetaManagedAgentsWebFetchURLSourceUserInput or null`

              Whether URLs in the text of user messages may be fetched. Null when not set, which allows them.

              - `BetaManagedAgentsWebFetchURLSourceAll object`

                Every URL from this source may be fetched. This is the default.

              - `BetaManagedAgentsWebFetchURLSourceNone object`

                This source contributes no URLs that may be fetched.

          - `allowed_domains: optional array of string`

          - `blocked_domains: optional array of string`

          - `max_content_tokens: optional number or null`

            format: int32

        - `BetaManagedAgentsWebSearchToolConfig object`

          Configuration for the web_search tool.

          - `type: "web_search"`

          - `enabled: boolean`

          - `name: "web_search"`

          - `permission_policy: BetaManagedAgentsAlwaysAllowPolicy or BetaManagedAgentsAlwaysAskPolicy or BetaManagedAgentsAutoPolicy`

            Permission policy for tool execution.

            - `BetaManagedAgentsAlwaysAllowPolicy object`

              Tool calls are automatically approved without user confirmation.

            - `BetaManagedAgentsAlwaysAskPolicy object`

              Tool calls require user confirmation before execution.

            - `BetaManagedAgentsAutoPolicy object`

              The server decides each tool call individually: it judges, from the tool, its input, and the session content so far, whether the call is safe to execute or high-risk, and evaluates it to allow when judged safe and to deny when judged high-risk. A call the server cannot reach a judgement on evaluates to ask, or for some causes to deny, for example when the organization is out of credits or has reached a spend limit.

          - `allowed_domains: optional array of string`

          - `blocked_domains: optional array of string`

          - `user_location: optional BetaManagedAgentsUserLocation or null`

            Approximate user location for search result localization.

            - `type: "approximate"`

              Location precision. Only "approximate" is supported.

            - `city: optional string or null`

              City name.

              minLength: 1, maxLength: 255

            - `country: optional string or null`

              Two-letter ISO 3166-1 country code, uppercase.

              pattern: ^[A-Z]{2}$

            - `region: optional string or null`

              Region or state name.

              minLength: 1, maxLength: 255

            - `timezone: optional string or null`

              IANA timezone identifier, e.g. "America/Los_Angeles".

              minLength: 1, maxLength: 255

      - `default_config: BetaManagedAgentsAgentToolsetDefaultConfig`

        Resolved default configuration for agent tools.

        - `enabled: boolean`

        - `permission_policy: BetaManagedAgentsAlwaysAllowPolicy or BetaManagedAgentsAlwaysAskPolicy or BetaManagedAgentsAutoPolicy`

          Permission policy for tool execution.

          - `BetaManagedAgentsAlwaysAllowPolicy object`

            Tool calls are automatically approved without user confirmation.

          - `BetaManagedAgentsAlwaysAskPolicy object`

            Tool calls require user confirmation before execution.

          - `BetaManagedAgentsAutoPolicy object`

            The server decides each tool call individually: it judges, from the tool, its input, and the session content so far, whether the call is safe to execute or high-risk, and evaluates it to allow when judged safe and to deny when judged high-risk. A call the server cannot reach a judgement on evaluates to ask, or for some causes to deny, for example when the organization is out of credits or has reached a spend limit.

    - `BetaManagedAgentsMCPToolset object`

      - `type: "mcp_toolset"`

      - `configs: array of BetaManagedAgentsMCPToolConfig`

        - `enabled: boolean`

        - `name: string`

        - `permission_policy: BetaManagedAgentsAlwaysAllowPolicy or BetaManagedAgentsAlwaysAskPolicy or BetaManagedAgentsAutoPolicy`

          Permission policy for tool execution.

          - `BetaManagedAgentsAlwaysAllowPolicy object`

            Tool calls are automatically approved without user confirmation.

          - `BetaManagedAgentsAlwaysAskPolicy object`

            Tool calls require user confirmation before execution.

          - `BetaManagedAgentsAutoPolicy object`

            The server decides each tool call individually: it judges, from the tool, its input, and the session content so far, whether the call is safe to execute or high-risk, and evaluates it to allow when judged safe and to deny when judged high-risk. A call the server cannot reach a judgement on evaluates to ask, or for some causes to deny, for example when the organization is out of credits or has reached a spend limit.

      - `default_config: BetaManagedAgentsMCPToolsetDefaultConfig`

        Resolved default configuration for all tools from an MCP server.

        - `enabled: boolean`

        - `permission_policy: BetaManagedAgentsAlwaysAllowPolicy or BetaManagedAgentsAlwaysAskPolicy or BetaManagedAgentsAutoPolicy`

          Permission policy for tool execution.

          - `BetaManagedAgentsAlwaysAllowPolicy object`

            Tool calls are automatically approved without user confirmation.

          - `BetaManagedAgentsAlwaysAskPolicy object`

            Tool calls require user confirmation before execution.

          - `BetaManagedAgentsAutoPolicy object`

            The server decides each tool call individually: it judges, from the tool, its input, and the session content so far, whether the call is safe to execute or high-risk, and evaluates it to allow when judged safe and to deny when judged high-risk. A call the server cannot reach a judgement on evaluates to ask, or for some causes to deny, for example when the organization is out of credits or has reached a spend limit.

      - `mcp_server_name: string`

    - `BetaManagedAgentsCustomTool object`

      A custom tool as returned in API responses.

      - `type: "custom"`

      - `description: string`

      - `input_schema: BetaManagedAgentsCustomToolInputSchema`

        JSON Schema for custom tool input parameters.

        - `type: "object"`

        - `properties: optional map[unknown] or null`

        - `required: optional array of string or null`

      - `name: string`

      - `permission_policy: optional BetaManagedAgentsAlwaysAllowPolicy or BetaManagedAgentsAlwaysAskPolicy or BetaManagedAgentsAutoPolicy`

        Permission policy for this tool. Can be absent when none was set, which means always_allow.

        - `BetaManagedAgentsAlwaysAllowPolicy object`

          Tool calls are automatically approved without user confirmation.

        - `BetaManagedAgentsAlwaysAskPolicy object`

          Tool calls require user confirmation before execution.

        - `BetaManagedAgentsAutoPolicy object`

          The server decides each tool call individually: it judges, from the tool, its input, and the session content so far, whether the call is safe to execute or high-risk, and evaluates it to allow when judged safe and to deny when judged high-risk. A call the server cannot reach a judgement on evaluates to ask, or for some causes to deny, for example when the organization is out of credits or has reached a spend limit.

  - `updated_at: string`

    A timestamp in RFC 3339 format

    format: date-time

  - `version: number`

    The agent's current version. Starts at 1 and increments when the agent is modified.

    format: int32

#### Example

```bash
curl https://api.anthropic.com/v1/agents/$AGENT_ID \
    -H 'anthropic-version: 2026-10-21' \
    -H 'anthropic-beta: managed-agents-2026-04-01' \
    -H "Authorization: Bearer $ANTHROPIC_API_KEY"
```

##### Response (200)

```json
{
  "id": "agent_011CZkYpogX7uDKUyvBTophP",
  "archived_at": null,
  "created_at": "2026-03-15T10:00:00Z",
  "description": "A general-purpose starter agent.",
  "execution_identity": {
    "type": "service_account"
  },
  "mcp_servers": [
    {
      "name": "example-mcp",
      "type": "url",
      "url": "https://example-server.modelcontextprotocol.io/sse"
    }
  ],
  "metadata": {
    "foo": "bar"
  },
  "model": {
    "id": "claude-opus-5-5",
    "effort": {
      "type": "low"
    },
    "inference_geo": "inference_geo",
    "speed": "standard"
  },
  "multiagent": null,
  "name": "My First Agent",
  "skills": [
    {
      "skill_id": "xlsx",
      "type": "anthropic",
      "version": "1"
    },
    {
      "skill_id": "skill_011CZkZFNu9hAbo3jZPRgTmx",
      "type": "custom",
      "version": "2"
    }
  ],
  "system": "You are a general-purpose agent that can research, write code, run commands, and use connected tools to complete the user's task end to end.",
  "tools": [
    {
      "configs": [],
      "default_config": {
        "enabled": true,
        "permission_policy": {
          "type": "always_ask"
        }
      },
      "type": "agent_toolset_20260401"
    }
  ],
  "type": "agent",
  "updated_at": "2026-03-15T10:00:00Z",
  "version": 1
}
```

#### Example (Claude Platform on AWS)

```bash
curl https://aws-external-anthropic.$AWS_REGION.api.aws/v1/agents/$AGENT_ID \
    -H 'anthropic-version: 2026-10-21' \
    -H 'anthropic-beta: managed-agents-2026-04-01' \
    --aws-sigv4 "aws:amz:$AWS_REGION:aws-external-anthropic" \
    --user "$AWS_ACCESS_KEY_ID:$AWS_SECRET_ACCESS_KEY" \
    -H "x-amz-security-token: $AWS_SESSION_TOKEN" \
    -H "anthropic-workspace-id: $ANTHROPIC_AWS_WORKSPACE_ID"
```

#### Example (Google Cloud, Anthropic managed)

```bash
curl https://claude.googleapis.com/v1/projects/$ANTHROPIC_GOOGLE_CLOUD_PROJECT/locations/global/workspaces/$ANTHROPIC_GOOGLE_CLOUD_WORKSPACE_ID/invoke/v1/agents/$AGENT_ID \
    -H 'anthropic-version: 2026-10-21' \
    -H 'anthropic-beta: managed-agents-2026-04-01' \
    -H "Authorization: Bearer $(gcloud auth application-default print-access-token)"
```

### Update Agent

**POST** `/v1/agents/{agent_id}`

Update Agent

#### Path parameters

- `agent_id: string`

  Unique identifier of the agent to update.

#### Headers

- `"anthropic-version": optional string`

  The version of the Claude API you want to use.

  Read more about versioning and our version history [here](https://platform.claude.com/docs/en/api/versioning?sdk=http).

- `"anthropic-beta": optional array of AnthropicBeta`

  This endpoint is in beta: requests must send `managed-agents-2026-04-01` in this header.

  - `string`

  - `"computer-use-2024-10-22"`

  - `"computer-use-2025-01-24"`

  - `"output-128k-2025-02-19"`

  - `"mcp-client-2025-04-04"`

  - `"mcp-client-2025-11-20"`

  - `"dev-full-thinking-2025-05-14"`

  - `"interleaved-thinking-2025-05-14"`

  - `"code-execution-2025-05-22"`

  - `"context-1m-2025-08-07"`

  - `"context-management-2025-06-27"`

  - `"model-context-window-exceeded-2025-08-26"`

  - `"fast-mode-2026-02-01"`

  - `"output-300k-2026-03-24"`

  - `"user-profiles-2026-03-24"`

  - `"user-profiles-2026-08-18"`

  - `"user-profiles-2026-09-04"`

  - `"advisor-tool-2026-03-01"`

  - `"managed-agents-2026-04-01"`

  - `"dreaming-2026-04-21"`

  - `"thinking-token-count-2026-05-13"`

  - `"server-side-fallback-2026-06-01"`

  - `"server-side-fallback-2026-07-01"`

  - `"fallback-credit-2026-06-01"`

  - `"fallback-credit-2026-07-01"`

  - `"agent-memory-2026-07-22"`

  - `"mid-conversation-tool-changes-2026-07-01"`

  - `"compact-2026-01-12"`

  - `"computer-use-2025-11-24"`

  - `"mcp-tunnels-2026-06-22"`

  - `"structured-outputs-2025-11-13"`

  - `"task-budgets-2026-03-13"`

  - `"thinking-display-updates-2026-08-18"`

  - `"mid-conversation-output-config-2026-07-01"`

  - `"thinking-binding-controls-2026-08-01"`

  - `"mid-conversation-system-clear-at-2026-08-21"`

  - `"compact-2026-09-04"`

  - `"inline-tools-2026-09-15"`

  - `"mcp-client-2026-09-15"`

  - `"ce-plugins-2026-09-01"`

  - `"spend-limit-reads-2026-09-26"`

  - `"telemetry-destinations-2026-08-11"`

  - `"webhooks-2026-10-07"`

  - `"admin-user-sign-out-2026-10-08"`

  - `"message-threads-2026-08-12"`

  - `"analytics-usage-cost-2026-08-24"`

  - `"experimental-claude-tag-2026-10-21"`

  - `"admin-ip-allowlist-2026-10-22"`

  - `"ce-claude-code-managed-settings-2026-10-06"`

  - `"ce-connectors-2026-09-16"`

  - `"ce-project-tags-2026-10-09"`

  - `"efs-2026-10-01"`

  - `"google-managed-data-controls-2026-09-01"`

  - `"mcp-client-2026-11-21"`

  - `"platform-efs-attestation-2026-11-05"`

  - `"resumption-2026-10-08"`

  - `"thinking-display-titles-2026-12-01"`

  - `"user-profiles-billing-2026-10-01"`

- `"anthropic-workspace-id": optional string`

  Optional header to select the Workspace for this request. The value is a Workspace ID (for example, `wrkspc_011CZkZaBF1tNoB5wlCeusgy`).

  Only needed for credentials that can act on more than one Workspace. A credential that belongs to a specific Workspace may omit it; if sent, it must match that Workspace.

#### Body parameters

- `description: optional string or null`

  Description. Omit to preserve; send empty string or null to clear.

  maxLength: 2048

- `execution_identity: optional BetaManagedAgentsExecutionIdentityParams or null`

  Execution principal for runs of this agent. Full replacement. Omit to preserve; send null or `{"type": "service_account"}` to restore the default.

  - `BetaManagedAgentsAWSRoleExecutionIdentityParams object`

    An AWS IAM role principal.

    - `type: "aws_role"`

    - `role_arn: string`

      The IAM role's ARN, e.g. "arn:aws:iam::123456789012:role/my-agent-runner". Maximum 2048 characters.

      maxLength: 2048, pattern: ^arn:aws(-[a-z]+)*:iam::[0-9]{12}:role/[\w+=,.@/-]+$

  - `BetaManagedAgentsServiceAccountExecutionIdentityParams object`

    The Anthropic-managed service account — the default execution principal. Carries no identifier.

    - `type: "service_account"`

- `mcp_servers: optional array of BetaManagedAgentsURLMCPServerParams or null`

  MCP servers. Full replacement. Omit to preserve; send empty array or `null` to clear. Names must be unique. Maximum 20. Every server must be referenced by an `mcp_toolset` in the agent's resulting `tools`; unreferenced servers are rejected. See the [MCP connector guide](https://platform.claude.com/docs/en/managed-agents/mcp-connector?sdk=http).

  - `type: "url"`

  - `name: string`

    Unique name for this server, referenced by mcp_toolset configurations. 1-255 characters.

    minLength: 1, maxLength: 255

  - `url: string`

    Endpoint URL for the MCP server.

    maxLength: 2048

- `metadata: optional map[string] or null`

  Metadata patch. Set a key to a string to upsert it, or to null to delete it. Omit the field to preserve. The stored bag is limited to 16 keys (up to 64 chars each) with values up to 512 chars.

- `model: optional BetaManagedAgentsModel or BetaManagedAgentsModelConfigParams`

  Model identifier. Accepts the [model string](https://platform.claude.com/docs/en/about-claude/models/overview?sdk=http#latest-models-comparison), e.g. `claude-opus-5-5`, or a `model_config` object for additional configuration control. Omit to preserve. Cannot be cleared.

  - `BetaManagedAgentsModel = "claude-opus-5-6" or "claude-sonnet-5-6" or "claude-fable-5-2" or 15 more or string`

    The model that will power your agent.

    See [models](https://docs.anthropic.com/en/docs/models-overview) for additional details and options.

    - `"claude-opus-5-6"`

      Powerful intelligence for coding, knowledge work, and long-running agents

    - `"claude-sonnet-5-6"`

      Efficient model for coding and agents

    - `"claude-fable-5-2"`

      Built for the most ambitious work in coding, enterprise workflows, and the sciences

    - `"claude-haiku-5-5"`

      Fastest model for high-volume, real-time tasks

    - `"claude-sonnet-5-5"`

      Efficient model for coding and agents

    - `"claude-opus-5-5"`

      Powerful intelligence for coding, knowledge work, and long-running agents

    - `"claude-fable-5-1"`

      Frontier intelligence for ambitious tasks across coding, scientific discovery, and enterprise workflows

    - `"claude-sonnet-5"`

      Efficient model for coding and agents

    - `"claude-fable-5"`

      Next generation of intelligence for the hardest knowledge work and coding problems

    - `"claude-opus-5"`

      Powerful intelligence for long-running agents and coding

    - `"claude-opus-4-8"`

      Powerful intelligence for long-running agents and coding

    - `"claude-opus-4-7"`

      Powerful intelligence for long-running agents and coding

    - `"claude-opus-4-6"`

      Powerful intelligence for long-running agents and coding

    - `"claude-sonnet-4-6"`

      Best combination of speed and intelligence

    - `"claude-haiku-4-5"`

    - `"claude-haiku-4-5-20251001"`

    - `"claude-opus-4-5"`

      **Deprecated**: Will reach end-of-life on January 22, 2027. Please migrate to claude-opus-5-5. Visit https://docs.anthropic.com/en/docs/resources/model-deprecations for more information.

      Powerful intelligence for long-running agents and coding

    - `"claude-opus-4-5-20251101"`

      **Deprecated**: Will reach end-of-life on January 22, 2027. Please migrate to claude-opus-5-5. Visit https://docs.anthropic.com/en/docs/resources/model-deprecations for more information.

      Powerful intelligence for long-running agents and coding

    - `string`

  - `BetaManagedAgentsModelConfigParams object`

    An object that defines additional configuration control over model use

    - `id: BetaManagedAgentsModel`

      The model that will power your agent.

      See [models](https://docs.anthropic.com/en/docs/models-overview) for additional details and options.

    - `effort: optional "low" or "medium" or "high" or 2 more or BetaManagedAgentsEffortLow or BetaManagedAgentsEffortMedium or 3 more or null`

      How hard Claude works on each inference call. Accepts a bare level string (`"high"`) or `{"type": "high"}`. On create, omitting it resolves the per-model default; on update, omitting it leaves the stored value unchanged.

      - `"low"`

        Low effort. Favors latency over reasoning depth.

      - `"medium"`

        Medium effort. Balances latency and reasoning depth.

      - `"high"`

        High effort. Favors reasoning depth.

      - `"xhigh"`

        Extra-high effort. Not all models accept this level.

      - `"max"`

        Maximum effort. Favors reasoning depth over latency.

      - `BetaManagedAgentsEffortLow object`

        Low effort. Favors latency over reasoning depth.

        - `type: "low"`

      - `BetaManagedAgentsEffortMedium object`

        Medium effort. Balances latency and reasoning depth.

        - `type: "medium"`

      - `BetaManagedAgentsEffortHigh object`

        High effort. Favors reasoning depth.

        - `type: "high"`

      - `BetaManagedAgentsEffortXHigh object`

        Extra-high effort. Not all models accept this level.

        - `type: "xhigh"`

      - `BetaManagedAgentsEffortMax object`

        Maximum effort. Favors reasoning depth over latency.

        - `type: "max"`

    - `inference_geo: optional string or null`

      Geographic region for model inference. When unset, requests fall through to the workspace's default_inference_geo. On update, `model` is whole-object replacement — omitting inference_geo clears it.

    - `speed: optional "standard" or "fast" or null`

      Inference speed mode. `fast` provides significantly faster output token generation at premium pricing. Defaults to `standard`. Not all models support `fast`; invalid combinations are rejected at create time.

      - `"standard"`

      - `"fast"`

- `multiagent: optional BetaManagedAgentsMultiagentParams or null`

  Multiagent orchestration configuration. Full replacement. Omit to preserve; send null to clear.

  - `BetaManagedAgentsMultiagentCoordinatorParams object`

    Recommendation: use `multiagent_20261001` instead of `coordinator`. A coordinator topology: the session's primary thread orchestrates work by spawning session threads, each running an agent drawn from the `agents` roster.

    - `type: "coordinator"`

    - `agents: array of BetaManagedAgentsMultiagentRosterEntryParams`

      Agents the coordinator may spawn as session threads. 1–20 entries. Each entry is an agent ID string, a versioned `{"type":"agent","id","version"}` reference, or `{"type":"self"}` to allow recursive self-invocation. Entries must reference distinct agents (after resolving `self` and string forms); at most one `self`. Referenced agents must exist, must not be archived, and must not themselves have `multiagent` set (depth limit 1).

      - `string`

      - `BetaManagedAgentsAgentParams object`

        Specification for an Agent. Provide a specific `version` or use the short-form `agent="agent_id"` for the most recent version

        - `type: "agent"`

        - `id: string`

          The `agent` ID.

          minLength: 1, maxLength: 128

        - `version: optional number`

          The specific `agent` version to use. Omit to use the latest version. Must be at least 1 if specified.

          format: int32

      - `BetaManagedAgentsMultiagentSelfParams object`

        Sentinel roster entry meaning "the agent that owns this configuration". Resolved server-side to a concrete agent reference.

        - `type: "self"`

      - `BetaManagedAgentsAdvisorParams object`

        Platform advisor roster entry: a model the session's primary thread may consult mid-turn. At most one per roster; the entry occupies the roster name `anthropic.advisor`.

        - `type: "advisor"`

        - `model: string`

          A Claude model id. The model must be permitted as an advisor for this agent's model.

          minLength: 1, maxLength: 256

  - `BetaManagedAgentsMultiagent20261001Params object`

    Multiagent configuration with three members, each enabled or disabled on its own. On an update, if the agent's stored `multiagent` also has type `multiagent_20261001`, this configuration is merged into the stored one, level by level, instead of replacing it. A key that the update omits keeps its stored value. A key sent as null takes its default, on create as well, so `"workflows": null` enables workflows. An object sent with a `type` other than the stored one replaces the stored object, and the keys that it omits take their defaults. A `predefined_agents` list that is sent replaces the stored list. Every object that is sent needs its `type`, and an enabled `advisor` needs its `model`. Other validation applies to the merged result.

    - `type: "multiagent_20261001"`

    - `advisor: optional BetaManagedAgentsMultiagentAdvisorParams or null`

      Whether the session's primary thread can consult an advisor model. Defaults to disabled.

      - `BetaManagedAgentsMultiagentAdvisorEnabledParams object`

        The session's primary thread can consult `model` mid-turn.

        - `type: "enabled"`

        - `model: string`

          A Claude model id. The model must be permitted as an advisor for this agent's model.

          minLength: 1, maxLength: 256

      - `BetaManagedAgentsMultiagentAdvisorDisabledParams object`

        The agent has no advisor.

        - `type: "disabled"`

    - `subagents: optional BetaManagedAgentsMultiagentSubagentsParams or null`

      Whether the agent can spawn session threads. Defaults to enabled.

      - `BetaManagedAgentsMultiagentSubagentsEnabledParams object`

        The agent can spawn session threads. Each thread runs a predefined agent, which is a saved agent in `predefined_agents`, or an inline agent, which the agent defines when it spawns the thread and which is not saved. If `inline_agents` is disabled, `predefined_agents` must name at least one agent.

        - `type: "enabled"`

        - `inline_agents: optional BetaManagedAgentsMultiagentInlineAgentsParams or null`

          Whether the agent can define inline agents when it spawns session threads. Defaults to enabled.

          - `BetaManagedAgentsMultiagentInlineAgentsEnabledParams object`

            The agent can define inline agents.

            - `type: "enabled"`

          - `BetaManagedAgentsMultiagentInlineAgentsDisabledParams object`

            The agent cannot define inline agents.

            - `type: "disabled"`

        - `predefined_agents: optional array of BetaManagedAgentsMultiagentPredefinedAgentParams or null`

          Predefined agents that this agent can spawn as session threads. At most 20. Defaults to null. Null and an empty list both mean no predefined agents. This list is separate from `workflows.predefined_agents`, and an agent in one list is not added to the other.

          - `string`

          - `BetaManagedAgentsAgentParams object`

            Specification for an Agent. Provide a specific `version` or use the short-form `agent="agent_id"` for the most recent version

          - `BetaManagedAgentsMultiagentSelfParams object`

            Sentinel roster entry meaning "the agent that owns this configuration". Resolved server-side to a concrete agent reference.

      - `BetaManagedAgentsMultiagentSubagentsDisabledParams object`

        The agent cannot spawn session threads.

        - `type: "disabled"`

    - `workflows: optional BetaManagedAgentsMultiagentWorkflowsParams or null`

      Whether the agent can start workflow runs. Defaults to enabled.

      - `BetaManagedAgentsMultiagentWorkflowsEnabledParams object`

        The agent can start workflow runs. Each run follows a plan, a program that the agent writes. A plan can use predefined agents, which are the saved agents in `predefined_agents`, and inline agents, which it defines itself and which are not saved. If `inline_agents` is disabled, `predefined_agents` must name at least one agent.

        - `type: "enabled"`

        - `inline_agents: optional BetaManagedAgentsMultiagentInlineAgentsParams or null`

          Whether a run's plan can define inline agents. Defaults to enabled.

        - `predefined_agents: optional array of BetaManagedAgentsMultiagentPredefinedAgentParams or null`

          Predefined agents that a run's plan can use. At most 20. Defaults to null. Null and an empty list both mean no predefined agents. This list is separate from `subagents.predefined_agents`, and an agent in one list is not added to the other.

          - `string`

          - `BetaManagedAgentsAgentParams object`

            Specification for an Agent. Provide a specific `version` or use the short-form `agent="agent_id"` for the most recent version

          - `BetaManagedAgentsMultiagentSelfParams object`

            Sentinel roster entry meaning "the agent that owns this configuration". Resolved server-side to a concrete agent reference.

      - `BetaManagedAgentsMultiagentWorkflowsDisabledParams object`

        The agent cannot start workflow runs.

        - `type: "disabled"`

- `name: optional string`

  Human-readable name. Must be non-empty. Omit to preserve. Cannot be cleared.

  maxLength: 256

- `skills: optional array of BetaManagedAgentsSkillParams or null`

  Skills. Full replacement. Omit to preserve; send empty array or null to clear.

  - `BetaManagedAgentsAnthropicSkillParams object`

    An Anthropic-managed skill.

    - `type: "anthropic"`

    - `skill_id: string`

      Identifier of the Anthropic skill (e.g., "xlsx").

      minLength: 1, maxLength: 64

    - `version: optional string or null`

      Version to pin. Defaults to latest if omitted.

      minLength: 1, maxLength: 64

  - `BetaManagedAgentsCustomSkillParams object`

    A user-created custom skill.

    - `type: "custom"`

    - `skill_id: string`

      Tagged ID of the custom skill (e.g., "skill_01XJ5...").

      minLength: 1, maxLength: 64

    - `version: optional string or null`

      Version to pin. Defaults to latest if omitted.

      minLength: 1, maxLength: 64

- `system: optional string or null`

  System prompt. Up to 400,000 bytes of UTF-8 text. Omit to preserve; send empty string or null to clear.

- `tools: optional array of BetaManagedAgentsAgentToolset20260401Params or BetaManagedAgentsMCPToolsetParams or BetaManagedAgentsCustomToolParams or null`

  Tool configurations available to the agent. Full replacement. Omit to preserve; send empty array or null to clear. Maximum of 256 tools across all toolsets allowed.

  - `BetaManagedAgentsAgentToolset20260401Params object`

    Configuration for built-in agent tools. Use this to enable or disable groups of tools available to the agent.

    - `type: "agent_toolset_20260401"`

    - `configs: optional array of BetaManagedAgentsAgentToolConfigParams`

      Per-tool configuration overrides.

      - `BetaManagedAgentsBashToolConfigParams object`

        Configuration override for the bash tool.

        - `type: optional "bash"`

        - `name: "bash"`

          Must be "bash".

        - `enabled: optional boolean or null`

          Whether this tool is enabled and available to Claude. Overrides the default_config setting.

        - `permission_policy: optional BetaManagedAgentsAlwaysAllowPolicy or BetaManagedAgentsAlwaysAskPolicy or BetaManagedAgentsAutoPolicy or null`

          Permission policy for this tool. Controls whether tool calls are auto-approved or require confirmation.

          - `BetaManagedAgentsAlwaysAllowPolicy object`

            Tool calls are automatically approved without user confirmation.

            - `type: "always_allow"`

          - `BetaManagedAgentsAlwaysAskPolicy object`

            Tool calls require user confirmation before execution.

            - `type: "always_ask"`

          - `BetaManagedAgentsAutoPolicy object`

            The server decides each tool call individually: it judges, from the tool, its input, and the session content so far, whether the call is safe to execute or high-risk, and evaluates it to allow when judged safe and to deny when judged high-risk. A call the server cannot reach a judgement on evaluates to ask, or for some causes to deny, for example when the organization is out of credits or has reached a spend limit.

            - `type: "auto"`

      - `BetaManagedAgentsEditToolConfigParams object`

        Configuration override for the edit tool.

        - `type: optional "edit"`

        - `name: "edit"`

          Must be "edit".

        - `enabled: optional boolean or null`

          Whether this tool is enabled and available to Claude. Overrides the default_config setting.

        - `permission_policy: optional BetaManagedAgentsAlwaysAllowPolicy or BetaManagedAgentsAlwaysAskPolicy or BetaManagedAgentsAutoPolicy or null`

          Permission policy for this tool. Controls whether tool calls are auto-approved or require confirmation.

          - `BetaManagedAgentsAlwaysAllowPolicy object`

            Tool calls are automatically approved without user confirmation.

          - `BetaManagedAgentsAlwaysAskPolicy object`

            Tool calls require user confirmation before execution.

          - `BetaManagedAgentsAutoPolicy object`

            The server decides each tool call individually: it judges, from the tool, its input, and the session content so far, whether the call is safe to execute or high-risk, and evaluates it to allow when judged safe and to deny when judged high-risk. A call the server cannot reach a judgement on evaluates to ask, or for some causes to deny, for example when the organization is out of credits or has reached a spend limit.

      - `BetaManagedAgentsReadToolConfigParams object`

        Configuration override for the read tool.

        - `type: optional "read"`

        - `name: "read"`

          Must be "read".

        - `enabled: optional boolean or null`

          Whether this tool is enabled and available to Claude. Overrides the default_config setting.

        - `permission_policy: optional BetaManagedAgentsAlwaysAllowPolicy or BetaManagedAgentsAlwaysAskPolicy or BetaManagedAgentsAutoPolicy or null`

          Permission policy for this tool. Controls whether tool calls are auto-approved or require confirmation.

          - `BetaManagedAgentsAlwaysAllowPolicy object`

            Tool calls are automatically approved without user confirmation.

          - `BetaManagedAgentsAlwaysAskPolicy object`

            Tool calls require user confirmation before execution.

          - `BetaManagedAgentsAutoPolicy object`

            The server decides each tool call individually: it judges, from the tool, its input, and the session content so far, whether the call is safe to execute or high-risk, and evaluates it to allow when judged safe and to deny when judged high-risk. A call the server cannot reach a judgement on evaluates to ask, or for some causes to deny, for example when the organization is out of credits or has reached a spend limit.

      - `BetaManagedAgentsWriteToolConfigParams object`

        Configuration override for the write tool.

        - `type: optional "write"`

        - `name: "write"`

          Must be "write".

        - `enabled: optional boolean or null`

          Whether this tool is enabled and available to Claude. Overrides the default_config setting.

        - `permission_policy: optional BetaManagedAgentsAlwaysAllowPolicy or BetaManagedAgentsAlwaysAskPolicy or BetaManagedAgentsAutoPolicy or null`

          Permission policy for this tool. Controls whether tool calls are auto-approved or require confirmation.

          - `BetaManagedAgentsAlwaysAllowPolicy object`

            Tool calls are automatically approved without user confirmation.

          - `BetaManagedAgentsAlwaysAskPolicy object`

            Tool calls require user confirmation before execution.

          - `BetaManagedAgentsAutoPolicy object`

            The server decides each tool call individually: it judges, from the tool, its input, and the session content so far, whether the call is safe to execute or high-risk, and evaluates it to allow when judged safe and to deny when judged high-risk. A call the server cannot reach a judgement on evaluates to ask, or for some causes to deny, for example when the organization is out of credits or has reached a spend limit.

      - `BetaManagedAgentsGlobToolConfigParams object`

        Configuration override for the glob tool.

        - `type: optional "glob"`

        - `name: "glob"`

          Must be "glob".

        - `enabled: optional boolean or null`

          Whether this tool is enabled and available to Claude. Overrides the default_config setting.

        - `permission_policy: optional BetaManagedAgentsAlwaysAllowPolicy or BetaManagedAgentsAlwaysAskPolicy or BetaManagedAgentsAutoPolicy or null`

          Permission policy for this tool. Controls whether tool calls are auto-approved or require confirmation.

          - `BetaManagedAgentsAlwaysAllowPolicy object`

            Tool calls are automatically approved without user confirmation.

          - `BetaManagedAgentsAlwaysAskPolicy object`

            Tool calls require user confirmation before execution.

          - `BetaManagedAgentsAutoPolicy object`

            The server decides each tool call individually: it judges, from the tool, its input, and the session content so far, whether the call is safe to execute or high-risk, and evaluates it to allow when judged safe and to deny when judged high-risk. A call the server cannot reach a judgement on evaluates to ask, or for some causes to deny, for example when the organization is out of credits or has reached a spend limit.

      - `BetaManagedAgentsGrepToolConfigParams object`

        Configuration override for the grep tool.

        - `type: optional "grep"`

        - `name: "grep"`

          Must be "grep".

        - `enabled: optional boolean or null`

          Whether this tool is enabled and available to Claude. Overrides the default_config setting.

        - `permission_policy: optional BetaManagedAgentsAlwaysAllowPolicy or BetaManagedAgentsAlwaysAskPolicy or BetaManagedAgentsAutoPolicy or null`

          Permission policy for this tool. Controls whether tool calls are auto-approved or require confirmation.

          - `BetaManagedAgentsAlwaysAllowPolicy object`

            Tool calls are automatically approved without user confirmation.

          - `BetaManagedAgentsAlwaysAskPolicy object`

            Tool calls require user confirmation before execution.

          - `BetaManagedAgentsAutoPolicy object`

            The server decides each tool call individually: it judges, from the tool, its input, and the session content so far, whether the call is safe to execute or high-risk, and evaluates it to allow when judged safe and to deny when judged high-risk. A call the server cannot reach a judgement on evaluates to ask, or for some causes to deny, for example when the organization is out of credits or has reached a spend limit.

      - `BetaManagedAgentsWebFetchToolConfigParams object`

        Configuration override for the web_fetch tool.

        - `type: optional "web_fetch"`

        - `name: "web_fetch"`

          Must be "web_fetch".

        - `allowed_domains: optional array of string`

          Only fetch URLs whose host is one of these domains or a subdomain of one. Each entry is a plain hostname like "docs.example.com" (no scheme, port, or path). At most 64 entries; an empty list is rejected (omit the field instead). Cannot be combined with blocked_domains.

        - `blocked_domains: optional array of string`

          Never fetch URLs whose host is one of these domains or a subdomain of one. Each entry is a plain hostname like "ads.example.com" (no scheme, port, or path). At most 64 entries; an empty list is rejected (omit the field instead). Cannot be combined with allowed_domains.

        - `enabled: optional boolean or null`

          Whether this tool is enabled and available to Claude. Overrides the default_config setting.

        - `max_content_tokens: optional number or null`

          Maximum number of tokens of fetched text content to include in context per call. Does not apply to binary content such as PDFs.

          format: int32

        - `permission_policy: optional BetaManagedAgentsAlwaysAllowPolicy or BetaManagedAgentsAlwaysAskPolicy or BetaManagedAgentsAutoPolicy or null`

          Permission policy for this tool. Controls whether tool calls are auto-approved or require confirmation.

          - `BetaManagedAgentsAlwaysAllowPolicy object`

            Tool calls are automatically approved without user confirmation.

          - `BetaManagedAgentsAlwaysAskPolicy object`

            Tool calls require user confirmation before execution.

          - `BetaManagedAgentsAutoPolicy object`

            The server decides each tool call individually: it judges, from the tool, its input, and the session content so far, whether the call is safe to execute or high-risk, and evaluates it to allow when judged safe and to deny when judged high-risk. A call the server cannot reach a judgement on evaluates to ask, or for some causes to deny, for example when the organization is out of credits or has reached a spend limit.

        - `url_sources: optional BetaManagedAgentsWebFetchURLSourcesParams or null`

          Which sources contribute URLs the tool may fetch. Omit to allow every source.

          - `client_tool_results: optional BetaManagedAgentsWebFetchURLSourceToolFilterParams or null`

            Which custom tools' results contribute URLs that may be fetched: "all" (the default), "none", or an only or except list. Each name in a list must be a custom tool in the same tools array.

            - `BetaManagedAgentsWebFetchURLSourceShorthand = "all" or "none"`

              String form of a url_sources value that has no field other than its type: "all" means {"type": "all"} and "none" means {"type": "none"}.

              - `"all"`

              - `"none"`

            - `BetaManagedAgentsWebFetchURLSourceToolFilter = BetaManagedAgentsWebFetchURLSourceAll or BetaManagedAgentsWebFetchURLSourceNone or BetaManagedAgentsWebFetchURLSourceOnly or BetaManagedAgentsWebFetchURLSourceExcept`

              Which tools' results contribute URLs that may be fetched.

              - `BetaManagedAgentsWebFetchURLSourceAll object`

                Every URL from this source may be fetched. This is the default.

                - `type: "all"`

              - `BetaManagedAgentsWebFetchURLSourceNone object`

                This source contributes no URLs that may be fetched.

                - `type: "none"`

              - `BetaManagedAgentsWebFetchURLSourceOnly object`

                Only the named tools' results contribute URLs that may be fetched.

                - `type: "only"`

                - `tools: array of BetaManagedAgentsWebFetchURLSourceToolReference`

                  The tools whose results contribute. Between 1 and 128 entries, each with a different name. An empty list is rejected; use "none" to allow no tool's results.

                  - `type: "tool_reference"`

                    Must be "tool_reference".

                  - `name: string`

                    Name of the tool. Compared exactly, so upper and lower case letters are different.

                    minLength: 1, maxLength: 128

              - `BetaManagedAgentsWebFetchURLSourceExcept object`

                Every tool's results contribute URLs that may be fetched, except the named tools' results.

                - `type: "except"`

                - `tools: array of BetaManagedAgentsWebFetchURLSourceToolReference`

                  The tools whose results do not contribute. Between 1 and 128 entries, each with a different name. An empty list is rejected; use "all" to leave out no tool's results.

                  - `type: "tool_reference"`

                    Must be "tool_reference".

                  - `name: string`

                    Name of the tool. Compared exactly, so upper and lower case letters are different.

                    minLength: 1, maxLength: 128

          - `server_tool_results: optional BetaManagedAgentsWebFetchURLSourceToolFilterParams or null`

            Which of the web_search and web_fetch tools' results contribute URLs that may be fetched: "all" (the default), "none", or an only or except list. Each name in a list must be "web_search" or "web_fetch".

          - `user_input: optional BetaManagedAgentsWebFetchURLSourceUserInputParams or null`

            Whether URLs in the text of user messages may be fetched: "all" (the default) or "none".

            - `BetaManagedAgentsWebFetchURLSourceShorthand = "all" or "none"`

              String form of a url_sources value that has no field other than its type: "all" means {"type": "all"} and "none" means {"type": "none"}.

            - `BetaManagedAgentsWebFetchURLSourceUserInput = BetaManagedAgentsWebFetchURLSourceAll or BetaManagedAgentsWebFetchURLSourceNone`

              Whether URLs in the text of user messages may be fetched.

              - `BetaManagedAgentsWebFetchURLSourceAll object`

                Every URL from this source may be fetched. This is the default.

              - `BetaManagedAgentsWebFetchURLSourceNone object`

                This source contributes no URLs that may be fetched.

      - `BetaManagedAgentsWebSearchToolConfigParams object`

        Configuration override for the web_search tool.

        - `type: optional "web_search"`

        - `name: "web_search"`

          Must be "web_search".

        - `allowed_domains: optional array of string`

          Only return search results whose host is one of these domains or a subdomain of one. Each entry is a plain hostname like "docs.example.com" (no scheme or port; an optional path suffix is accepted). At most 64 entries; an empty list is rejected (omit the field instead). Cannot be combined with blocked_domains.

        - `blocked_domains: optional array of string`

          Never return search results whose host is one of these domains or a subdomain of one. Each entry is a plain hostname like "ads.example.com" (no scheme or port; an optional path suffix is accepted). At most 64 entries; an empty list is rejected (omit the field instead). Cannot be combined with allowed_domains.

        - `enabled: optional boolean or null`

          Whether this tool is enabled and available to Claude. Overrides the default_config setting.

        - `permission_policy: optional BetaManagedAgentsAlwaysAllowPolicy or BetaManagedAgentsAlwaysAskPolicy or BetaManagedAgentsAutoPolicy or null`

          Permission policy for this tool. Controls whether tool calls are auto-approved or require confirmation.

          - `BetaManagedAgentsAlwaysAllowPolicy object`

            Tool calls are automatically approved without user confirmation.

          - `BetaManagedAgentsAlwaysAskPolicy object`

            Tool calls require user confirmation before execution.

          - `BetaManagedAgentsAutoPolicy object`

            The server decides each tool call individually: it judges, from the tool, its input, and the session content so far, whether the call is safe to execute or high-risk, and evaluates it to allow when judged safe and to deny when judged high-risk. A call the server cannot reach a judgement on evaluates to ask, or for some causes to deny, for example when the organization is out of credits or has reached a spend limit.

        - `user_location: optional BetaManagedAgentsUserLocation or null`

          Approximate user location for search result localization.

          - `type: "approximate"`

            Location precision. Only "approximate" is supported.

          - `city: optional string or null`

            City name.

            minLength: 1, maxLength: 255

          - `country: optional string or null`

            Two-letter ISO 3166-1 country code, uppercase.

            pattern: ^[A-Z]{2}$

          - `region: optional string or null`

            Region or state name.

            minLength: 1, maxLength: 255

          - `timezone: optional string or null`

            IANA timezone identifier, e.g. "America/Los_Angeles".

            minLength: 1, maxLength: 255

    - `default_config: optional BetaManagedAgentsAgentToolsetDefaultConfigParams or null`

      Default configuration applied to all tools in this set.

      - `enabled: optional boolean or null`

        Whether tools are enabled and available to Claude by default. Defaults to true if not specified.

      - `permission_policy: optional BetaManagedAgentsAlwaysAllowPolicy or BetaManagedAgentsAlwaysAskPolicy or BetaManagedAgentsAutoPolicy or null`

        Default permission policy for tools. Controls whether tool calls are auto-approved or require confirmation.

        - `BetaManagedAgentsAlwaysAllowPolicy object`

          Tool calls are automatically approved without user confirmation.

        - `BetaManagedAgentsAlwaysAskPolicy object`

          Tool calls require user confirmation before execution.

        - `BetaManagedAgentsAutoPolicy object`

          The server decides each tool call individually: it judges, from the tool, its input, and the session content so far, whether the call is safe to execute or high-risk, and evaluates it to allow when judged safe and to deny when judged high-risk. A call the server cannot reach a judgement on evaluates to ask, or for some causes to deny, for example when the organization is out of credits or has reached a spend limit.

  - `BetaManagedAgentsMCPToolsetParams object`

    Configuration for tools from an MCP server defined in `mcp_servers`.

    - `type: "mcp_toolset"`

    - `mcp_server_name: string`

      Name of the MCP server. Must match a server name from the mcp_servers array. 1-255 characters.

      minLength: 1, maxLength: 255

    - `configs: optional array of BetaManagedAgentsMCPToolConfigParams`

      Per-tool configuration overrides.

      - `name: string`

        Name of the MCP tool to configure. 1-128 characters.

        minLength: 1, maxLength: 128

      - `enabled: optional boolean or null`

        Whether this tool is enabled. Overrides the `default_config` setting.

      - `permission_policy: optional BetaManagedAgentsAlwaysAllowPolicy or BetaManagedAgentsAlwaysAskPolicy or BetaManagedAgentsAutoPolicy or null`

        Permission policy for this tool. Overrides the `default_config` setting.

        - `BetaManagedAgentsAlwaysAllowPolicy object`

          Tool calls are automatically approved without user confirmation.

        - `BetaManagedAgentsAlwaysAskPolicy object`

          Tool calls require user confirmation before execution.

        - `BetaManagedAgentsAutoPolicy object`

          The server decides each tool call individually: it judges, from the tool, its input, and the session content so far, whether the call is safe to execute or high-risk, and evaluates it to allow when judged safe and to deny when judged high-risk. A call the server cannot reach a judgement on evaluates to ask, or for some causes to deny, for example when the organization is out of credits or has reached a spend limit.

    - `default_config: optional BetaManagedAgentsMCPToolsetDefaultConfigParams or null`

      Default configuration for all tools from this server.

      - `enabled: optional boolean or null`

        Whether tools are enabled by default. Defaults to true if not specified.

      - `permission_policy: optional BetaManagedAgentsAlwaysAllowPolicy or BetaManagedAgentsAlwaysAskPolicy or BetaManagedAgentsAutoPolicy or null`

        Default permission policy for tools from this server.

        - `BetaManagedAgentsAlwaysAllowPolicy object`

          Tool calls are automatically approved without user confirmation.

        - `BetaManagedAgentsAlwaysAskPolicy object`

          Tool calls require user confirmation before execution.

        - `BetaManagedAgentsAutoPolicy object`

          The server decides each tool call individually: it judges, from the tool, its input, and the session content so far, whether the call is safe to execute or high-risk, and evaluates it to allow when judged safe and to deny when judged high-risk. A call the server cannot reach a judgement on evaluates to ask, or for some causes to deny, for example when the organization is out of credits or has reached a spend limit.

  - `BetaManagedAgentsCustomToolParams object`

    A custom tool that the API client runs rather than the agent. Calls reach the client as `agent.custom_tool_use` events, and each event says what the client does next. The tool's `permission_policy` sets how the server decides each call: it allows the call (`always_allow`), asks for a `user.tool_confirmation` first (`always_ask`), or judges each call and can allow it, ask or refuse it (`auto`).

    - `type: "custom"`

    - `description: string`

      Description of what the tool does, shown to the agent to help it decide when to use the tool.

      minLength: 1

    - `input_schema: BetaManagedAgentsCustomToolInputSchema`

      JSON Schema defining the expected input parameters for the tool.

      - `type: "object"`

      - `properties: optional map[unknown] or null`

      - `required: optional array of string or null`

    - `name: string`

      Unique name for the tool. 1-128 characters; letters, digits, underscores, and hyphens.

      minLength: 1, maxLength: 128, pattern: ^[a-zA-Z0-9_-]{1,128}$

    - `permission_policy: optional BetaManagedAgentsAlwaysAllowPolicy or BetaManagedAgentsAlwaysAskPolicy or BetaManagedAgentsAutoPolicy or null`

      Permission policy for this tool, evaluated by the server for each call. The decision is in `evaluated_permission` on the call's `agent.custom_tool_use` event. On allow the client runs the tool and sends `user.custom_tool_result`. On ask the client first answers with `user.tool_confirmation` naming the event id and, if it allowed the call, runs the tool and sends `user.custom_tool_result` for the same id. On deny the client does not run the tool: the server closes the call with an error result itself, any result the client sends for that id has no effect, and the agent continues. Defaults to always_allow.

      - `BetaManagedAgentsAlwaysAllowPolicy object`

        Tool calls are automatically approved without user confirmation.

      - `BetaManagedAgentsAlwaysAskPolicy object`

        Tool calls require user confirmation before execution.

      - `BetaManagedAgentsAutoPolicy object`

        The server decides each tool call individually: it judges, from the tool, its input, and the session content so far, whether the call is safe to execute or high-risk, and evaluates it to allow when judged safe and to deny when judged high-risk. A call the server cannot reach a judgement on evaluates to ask, or for some causes to deny, for example when the organization is out of credits or has reached a spend limit.

- `version: optional number`

  The agent's current version, used to prevent concurrent overwrites. Obtain this value from a create or retrieve response. Must be at least 1 if specified. When supplied, the request fails if it does not match the server's current version; omit to apply the update unconditionally.

  format: int32

#### Returns

- `BetaManagedAgentsAgent object`

  A Managed Agents `agent`.

  - `type: "agent"`

  - `id: string`

  - `archived_at: string or null`

    When the agent was archived. Null if not archived.

    format: date-time

  - `created_at: string`

    A timestamp in RFC 3339 format

    format: date-time

  - `description: string or null`

  - `execution_identity: BetaManagedAgentsExecutionIdentity`

    Execution principal for runs of this agent. Always present; `{"type": "service_account"}` when runs carry no customer-named principal.

    - `BetaManagedAgentsAWSRoleExecutionIdentity object`

      An AWS IAM role principal as returned in API responses.

      - `type: "aws_role"`

      - `role_arn: string`

        The IAM role's ARN.

    - `BetaManagedAgentsServiceAccountExecutionIdentity object`

      The Anthropic-managed service account as returned in API responses.

      - `type: "service_account"`

  - `mcp_servers: array of BetaManagedAgentsMCPServerURLDefinition`

    - `type: "url"`

    - `name: string`

    - `url: string`

  - `metadata: map[string]`

  - `model: BetaManagedAgentsModelConfig`

    Model identifier and configuration.

    - `id: BetaManagedAgentsModel`

      The model that will power your agent.

      See [models](https://docs.anthropic.com/en/docs/models-overview) for additional details and options.

      - `"claude-opus-5-6"`

        Powerful intelligence for coding, knowledge work, and long-running agents

      - `"claude-sonnet-5-6"`

        Efficient model for coding and agents

      - `"claude-fable-5-2"`

        Built for the most ambitious work in coding, enterprise workflows, and the sciences

      - `"claude-haiku-5-5"`

        Fastest model for high-volume, real-time tasks

      - `"claude-sonnet-5-5"`

        Efficient model for coding and agents

      - `"claude-opus-5-5"`

        Powerful intelligence for coding, knowledge work, and long-running agents

      - `"claude-fable-5-1"`

        Frontier intelligence for ambitious tasks across coding, scientific discovery, and enterprise workflows

      - `"claude-sonnet-5"`

        Efficient model for coding and agents

      - `"claude-fable-5"`

        Next generation of intelligence for the hardest knowledge work and coding problems

      - `"claude-opus-5"`

        Powerful intelligence for long-running agents and coding

      - `"claude-opus-4-8"`

        Powerful intelligence for long-running agents and coding

      - `"claude-opus-4-7"`

        Powerful intelligence for long-running agents and coding

      - `"claude-opus-4-6"`

        Powerful intelligence for long-running agents and coding

      - `"claude-sonnet-4-6"`

        Best combination of speed and intelligence

      - `"claude-haiku-4-5"`

      - `"claude-haiku-4-5-20251001"`

      - `"claude-opus-4-5"`

        **Deprecated**: Will reach end-of-life on January 22, 2027. Please migrate to claude-opus-5-5. Visit https://docs.anthropic.com/en/docs/resources/model-deprecations for more information.

        Powerful intelligence for long-running agents and coding

      - `"claude-opus-4-5-20251101"`

        **Deprecated**: Will reach end-of-life on January 22, 2027. Please migrate to claude-opus-5-5. Visit https://docs.anthropic.com/en/docs/resources/model-deprecations for more information.

        Powerful intelligence for long-running agents and coding

      - `string`

    - `effort: optional BetaManagedAgentsEffortLow or BetaManagedAgentsEffortMedium or BetaManagedAgentsEffortHigh or 2 more`

      How hard Claude works on each inference call. One of `low`, `medium`, `high`, `xhigh`, `max`. Always present; resolved to the per-model default at save time when not supplied.

      - `BetaManagedAgentsEffortLow object`

        Low effort. Favors latency over reasoning depth.

        - `type: "low"`

      - `BetaManagedAgentsEffortMedium object`

        Medium effort. Balances latency and reasoning depth.

        - `type: "medium"`

      - `BetaManagedAgentsEffortHigh object`

        High effort. Favors reasoning depth.

        - `type: "high"`

      - `BetaManagedAgentsEffortXHigh object`

        Extra-high effort. Not all models accept this level.

        - `type: "xhigh"`

      - `BetaManagedAgentsEffortMax object`

        Maximum effort. Favors reasoning depth over latency.

        - `type: "max"`

    - `inference_geo: optional string`

      Geographic region for model inference. When unset, requests fall through to the workspace's default_inference_geo.

    - `speed: optional "standard" or "fast"`

      Inference speed mode. `fast` provides significantly faster output token generation at premium pricing. Defaults to `standard`. Not all models support `fast`; invalid combinations are rejected at create time.

      - `"standard"`

      - `"fast"`

  - `multiagent: BetaManagedAgentsMultiagent or null`

    Multiagent orchestration configuration. Null when the agent is single-threaded.

    - `BetaManagedAgentsMultiagentCoordinator object`

      Resolved coordinator topology with a concrete agent roster.

      - `type: "coordinator"`

      - `agents: array of BetaManagedAgentsAgentReference or BetaManagedAgentsAdvisor`

        Agents the coordinator may spawn as session threads, each resolved to a specific version.

        - `BetaManagedAgentsAgentReference object`

          A resolved agent reference with a concrete version.

          - `type: "agent"`

          - `id: string`

          - `version: number`

            format: int32

        - `BetaManagedAgentsAdvisor object`

          Platform advisor roster entry: a model the session's primary thread may consult mid-turn.

          - `type: "advisor"`

          - `model: string`

            The advisor model id.

    - `BetaManagedAgentsMultiagent20261001 object`

      Resolved multiagent configuration with three members, each enabled or disabled on its own.

      - `type: "multiagent_20261001"`

      - `advisor: BetaManagedAgentsMultiagentAdvisor`

        Whether the session's primary thread can consult an advisor model.

        - `BetaManagedAgentsMultiagentAdvisorEnabled object`

          The session's primary thread can consult `model` mid-turn.

          - `type: "enabled"`

          - `model: string`

            The advisor model id.

        - `BetaManagedAgentsMultiagentAdvisorDisabled object`

          The agent has no advisor.

          - `type: "disabled"`

      - `subagents: BetaManagedAgentsMultiagentSubagents`

        Whether the agent can spawn session threads.

        - `BetaManagedAgentsMultiagentSubagentsEnabled object`

          The agent can spawn session threads.

          - `type: "enabled"`

          - `inline_agents: BetaManagedAgentsMultiagentInlineAgents`

            Whether the agent can define inline agents, which are not saved, when it spawns session threads.

            - `BetaManagedAgentsMultiagentInlineAgentsEnabled object`

              The agent can define inline agents.

              - `type: "enabled"`

            - `BetaManagedAgentsMultiagentInlineAgentsDisabled object`

              The agent cannot define inline agents.

              - `type: "disabled"`

          - `predefined_agents: array of BetaManagedAgentsAgentReference`

            Predefined agents, which are saved agents that this agent can spawn as session threads, each resolved to a specific version.

            - `type: "agent"`

            - `id: string`

            - `version: number`

              format: int32

        - `BetaManagedAgentsMultiagentSubagentsDisabled object`

          The agent cannot spawn session threads.

          - `type: "disabled"`

      - `workflows: BetaManagedAgentsMultiagentWorkflows`

        Whether the agent can start workflow runs.

        - `BetaManagedAgentsMultiagentWorkflowsEnabled object`

          The agent can start workflow runs.

          - `type: "enabled"`

          - `inline_agents: BetaManagedAgentsMultiagentInlineAgents`

            Whether a run's plan can define inline agents, which are not saved.

          - `predefined_agents: array of BetaManagedAgentsAgentReference`

            Predefined agents, which are saved agents that a run's plan can use, each resolved to a specific version.

            - `type: "agent"`

            - `id: string`

            - `version: number`

              format: int32

        - `BetaManagedAgentsMultiagentWorkflowsDisabled object`

          The agent cannot start workflow runs.

          - `type: "disabled"`

  - `name: string`

  - `skills: array of BetaManagedAgentsAnthropicSkill or BetaManagedAgentsCustomSkill`

    - `BetaManagedAgentsAnthropicSkill object`

      A resolved Anthropic-managed skill.

      - `type: "anthropic"`

      - `skill_id: string`

      - `version: string`

    - `BetaManagedAgentsCustomSkill object`

      A resolved user-created custom skill.

      - `type: "custom"`

      - `skill_id: string`

      - `version: string`

  - `system: string or null`

  - `tools: array of BetaManagedAgentsAgentToolset20260401 or BetaManagedAgentsMCPToolset or BetaManagedAgentsCustomTool`

    - `BetaManagedAgentsAgentToolset20260401 object`

      - `type: "agent_toolset_20260401"`

      - `configs: array of BetaManagedAgentsAgentToolConfig`

        - `BetaManagedAgentsBashToolConfig object`

          Configuration for the bash tool.

          - `type: "bash"`

          - `enabled: boolean`

          - `name: "bash"`

          - `permission_policy: BetaManagedAgentsAlwaysAllowPolicy or BetaManagedAgentsAlwaysAskPolicy or BetaManagedAgentsAutoPolicy`

            Permission policy for tool execution.

            - `BetaManagedAgentsAlwaysAllowPolicy object`

              Tool calls are automatically approved without user confirmation.

              - `type: "always_allow"`

            - `BetaManagedAgentsAlwaysAskPolicy object`

              Tool calls require user confirmation before execution.

              - `type: "always_ask"`

            - `BetaManagedAgentsAutoPolicy object`

              The server decides each tool call individually: it judges, from the tool, its input, and the session content so far, whether the call is safe to execute or high-risk, and evaluates it to allow when judged safe and to deny when judged high-risk. A call the server cannot reach a judgement on evaluates to ask, or for some causes to deny, for example when the organization is out of credits or has reached a spend limit.

              - `type: "auto"`

        - `BetaManagedAgentsEditToolConfig object`

          Configuration for the edit tool.

          - `type: "edit"`

          - `enabled: boolean`

          - `name: "edit"`

          - `permission_policy: BetaManagedAgentsAlwaysAllowPolicy or BetaManagedAgentsAlwaysAskPolicy or BetaManagedAgentsAutoPolicy`

            Permission policy for tool execution.

            - `BetaManagedAgentsAlwaysAllowPolicy object`

              Tool calls are automatically approved without user confirmation.

            - `BetaManagedAgentsAlwaysAskPolicy object`

              Tool calls require user confirmation before execution.

            - `BetaManagedAgentsAutoPolicy object`

              The server decides each tool call individually: it judges, from the tool, its input, and the session content so far, whether the call is safe to execute or high-risk, and evaluates it to allow when judged safe and to deny when judged high-risk. A call the server cannot reach a judgement on evaluates to ask, or for some causes to deny, for example when the organization is out of credits or has reached a spend limit.

        - `BetaManagedAgentsReadToolConfig object`

          Configuration for the read tool.

          - `type: "read"`

          - `enabled: boolean`

          - `name: "read"`

          - `permission_policy: BetaManagedAgentsAlwaysAllowPolicy or BetaManagedAgentsAlwaysAskPolicy or BetaManagedAgentsAutoPolicy`

            Permission policy for tool execution.

            - `BetaManagedAgentsAlwaysAllowPolicy object`

              Tool calls are automatically approved without user confirmation.

            - `BetaManagedAgentsAlwaysAskPolicy object`

              Tool calls require user confirmation before execution.

            - `BetaManagedAgentsAutoPolicy object`

              The server decides each tool call individually: it judges, from the tool, its input, and the session content so far, whether the call is safe to execute or high-risk, and evaluates it to allow when judged safe and to deny when judged high-risk. A call the server cannot reach a judgement on evaluates to ask, or for some causes to deny, for example when the organization is out of credits or has reached a spend limit.

        - `BetaManagedAgentsWriteToolConfig object`

          Configuration for the write tool.

          - `type: "write"`

          - `enabled: boolean`

          - `name: "write"`

          - `permission_policy: BetaManagedAgentsAlwaysAllowPolicy or BetaManagedAgentsAlwaysAskPolicy or BetaManagedAgentsAutoPolicy`

            Permission policy for tool execution.

            - `BetaManagedAgentsAlwaysAllowPolicy object`

              Tool calls are automatically approved without user confirmation.

            - `BetaManagedAgentsAlwaysAskPolicy object`

              Tool calls require user confirmation before execution.

            - `BetaManagedAgentsAutoPolicy object`

              The server decides each tool call individually: it judges, from the tool, its input, and the session content so far, whether the call is safe to execute or high-risk, and evaluates it to allow when judged safe and to deny when judged high-risk. A call the server cannot reach a judgement on evaluates to ask, or for some causes to deny, for example when the organization is out of credits or has reached a spend limit.

        - `BetaManagedAgentsGlobToolConfig object`

          Configuration for the glob tool.

          - `type: "glob"`

          - `enabled: boolean`

          - `name: "glob"`

          - `permission_policy: BetaManagedAgentsAlwaysAllowPolicy or BetaManagedAgentsAlwaysAskPolicy or BetaManagedAgentsAutoPolicy`

            Permission policy for tool execution.

            - `BetaManagedAgentsAlwaysAllowPolicy object`

              Tool calls are automatically approved without user confirmation.

            - `BetaManagedAgentsAlwaysAskPolicy object`

              Tool calls require user confirmation before execution.

            - `BetaManagedAgentsAutoPolicy object`

              The server decides each tool call individually: it judges, from the tool, its input, and the session content so far, whether the call is safe to execute or high-risk, and evaluates it to allow when judged safe and to deny when judged high-risk. A call the server cannot reach a judgement on evaluates to ask, or for some causes to deny, for example when the organization is out of credits or has reached a spend limit.

        - `BetaManagedAgentsGrepToolConfig object`

          Configuration for the grep tool.

          - `type: "grep"`

          - `enabled: boolean`

          - `name: "grep"`

          - `permission_policy: BetaManagedAgentsAlwaysAllowPolicy or BetaManagedAgentsAlwaysAskPolicy or BetaManagedAgentsAutoPolicy`

            Permission policy for tool execution.

            - `BetaManagedAgentsAlwaysAllowPolicy object`

              Tool calls are automatically approved without user confirmation.

            - `BetaManagedAgentsAlwaysAskPolicy object`

              Tool calls require user confirmation before execution.

            - `BetaManagedAgentsAutoPolicy object`

              The server decides each tool call individually: it judges, from the tool, its input, and the session content so far, whether the call is safe to execute or high-risk, and evaluates it to allow when judged safe and to deny when judged high-risk. A call the server cannot reach a judgement on evaluates to ask, or for some causes to deny, for example when the organization is out of credits or has reached a spend limit.

        - `BetaManagedAgentsWebFetchToolConfig object`

          Configuration for the web_fetch tool.

          - `type: "web_fetch"`

          - `enabled: boolean`

          - `name: "web_fetch"`

          - `permission_policy: BetaManagedAgentsAlwaysAllowPolicy or BetaManagedAgentsAlwaysAskPolicy or BetaManagedAgentsAutoPolicy`

            Permission policy for tool execution.

            - `BetaManagedAgentsAlwaysAllowPolicy object`

              Tool calls are automatically approved without user confirmation.

            - `BetaManagedAgentsAlwaysAskPolicy object`

              Tool calls require user confirmation before execution.

            - `BetaManagedAgentsAutoPolicy object`

              The server decides each tool call individually: it judges, from the tool, its input, and the session content so far, whether the call is safe to execute or high-risk, and evaluates it to allow when judged safe and to deny when judged high-risk. A call the server cannot reach a judgement on evaluates to ask, or for some causes to deny, for example when the organization is out of credits or has reached a spend limit.

          - `url_sources: BetaManagedAgentsWebFetchURLSources or null`

            Which sources contribute URLs the tool may fetch, always in the object form. Null when not set, which allows every source.

            - `client_tool_results: BetaManagedAgentsWebFetchURLSourceToolFilter or null`

              Which custom tools' results contribute URLs that may be fetched. Null when not set, which allows every custom tool's results.

              - `BetaManagedAgentsWebFetchURLSourceAll object`

                Every URL from this source may be fetched. This is the default.

                - `type: "all"`

              - `BetaManagedAgentsWebFetchURLSourceNone object`

                This source contributes no URLs that may be fetched.

                - `type: "none"`

              - `BetaManagedAgentsWebFetchURLSourceOnly object`

                Only the named tools' results contribute URLs that may be fetched.

                - `type: "only"`

                - `tools: array of BetaManagedAgentsWebFetchURLSourceToolReference`

                  The tools whose results contribute. Between 1 and 128 entries, each with a different name. An empty list is rejected; use "none" to allow no tool's results.

                  - `type: "tool_reference"`

                    Must be "tool_reference".

                  - `name: string`

                    Name of the tool. Compared exactly, so upper and lower case letters are different.

                    minLength: 1, maxLength: 128

              - `BetaManagedAgentsWebFetchURLSourceExcept object`

                Every tool's results contribute URLs that may be fetched, except the named tools' results.

                - `type: "except"`

                - `tools: array of BetaManagedAgentsWebFetchURLSourceToolReference`

                  The tools whose results do not contribute. Between 1 and 128 entries, each with a different name. An empty list is rejected; use "all" to leave out no tool's results.

                  - `type: "tool_reference"`

                    Must be "tool_reference".

                  - `name: string`

                    Name of the tool. Compared exactly, so upper and lower case letters are different.

                    minLength: 1, maxLength: 128

            - `server_tool_results: BetaManagedAgentsWebFetchURLSourceToolFilter or null`

              Which of the web_search and web_fetch tools' results contribute URLs that may be fetched. Null when not set, which allows both.

            - `user_input: BetaManagedAgentsWebFetchURLSourceUserInput or null`

              Whether URLs in the text of user messages may be fetched. Null when not set, which allows them.

              - `BetaManagedAgentsWebFetchURLSourceAll object`

                Every URL from this source may be fetched. This is the default.

              - `BetaManagedAgentsWebFetchURLSourceNone object`

                This source contributes no URLs that may be fetched.

          - `allowed_domains: optional array of string`

          - `blocked_domains: optional array of string`

          - `max_content_tokens: optional number or null`

            format: int32

        - `BetaManagedAgentsWebSearchToolConfig object`

          Configuration for the web_search tool.

          - `type: "web_search"`

          - `enabled: boolean`

          - `name: "web_search"`

          - `permission_policy: BetaManagedAgentsAlwaysAllowPolicy or BetaManagedAgentsAlwaysAskPolicy or BetaManagedAgentsAutoPolicy`

            Permission policy for tool execution.

            - `BetaManagedAgentsAlwaysAllowPolicy object`

              Tool calls are automatically approved without user confirmation.

            - `BetaManagedAgentsAlwaysAskPolicy object`

              Tool calls require user confirmation before execution.

            - `BetaManagedAgentsAutoPolicy object`

              The server decides each tool call individually: it judges, from the tool, its input, and the session content so far, whether the call is safe to execute or high-risk, and evaluates it to allow when judged safe and to deny when judged high-risk. A call the server cannot reach a judgement on evaluates to ask, or for some causes to deny, for example when the organization is out of credits or has reached a spend limit.

          - `allowed_domains: optional array of string`

          - `blocked_domains: optional array of string`

          - `user_location: optional BetaManagedAgentsUserLocation or null`

            Approximate user location for search result localization.

            - `type: "approximate"`

              Location precision. Only "approximate" is supported.

            - `city: optional string or null`

              City name.

              minLength: 1, maxLength: 255

            - `country: optional string or null`

              Two-letter ISO 3166-1 country code, uppercase.

              pattern: ^[A-Z]{2}$

            - `region: optional string or null`

              Region or state name.

              minLength: 1, maxLength: 255

            - `timezone: optional string or null`

              IANA timezone identifier, e.g. "America/Los_Angeles".

              minLength: 1, maxLength: 255

      - `default_config: BetaManagedAgentsAgentToolsetDefaultConfig`

        Resolved default configuration for agent tools.

        - `enabled: boolean`

        - `permission_policy: BetaManagedAgentsAlwaysAllowPolicy or BetaManagedAgentsAlwaysAskPolicy or BetaManagedAgentsAutoPolicy`

          Permission policy for tool execution.

          - `BetaManagedAgentsAlwaysAllowPolicy object`

            Tool calls are automatically approved without user confirmation.

          - `BetaManagedAgentsAlwaysAskPolicy object`

            Tool calls require user confirmation before execution.

          - `BetaManagedAgentsAutoPolicy object`

            The server decides each tool call individually: it judges, from the tool, its input, and the session content so far, whether the call is safe to execute or high-risk, and evaluates it to allow when judged safe and to deny when judged high-risk. A call the server cannot reach a judgement on evaluates to ask, or for some causes to deny, for example when the organization is out of credits or has reached a spend limit.

    - `BetaManagedAgentsMCPToolset object`

      - `type: "mcp_toolset"`

      - `configs: array of BetaManagedAgentsMCPToolConfig`

        - `enabled: boolean`

        - `name: string`

        - `permission_policy: BetaManagedAgentsAlwaysAllowPolicy or BetaManagedAgentsAlwaysAskPolicy or BetaManagedAgentsAutoPolicy`

          Permission policy for tool execution.

          - `BetaManagedAgentsAlwaysAllowPolicy object`

            Tool calls are automatically approved without user confirmation.

          - `BetaManagedAgentsAlwaysAskPolicy object`

            Tool calls require user confirmation before execution.

          - `BetaManagedAgentsAutoPolicy object`

            The server decides each tool call individually: it judges, from the tool, its input, and the session content so far, whether the call is safe to execute or high-risk, and evaluates it to allow when judged safe and to deny when judged high-risk. A call the server cannot reach a judgement on evaluates to ask, or for some causes to deny, for example when the organization is out of credits or has reached a spend limit.

      - `default_config: BetaManagedAgentsMCPToolsetDefaultConfig`

        Resolved default configuration for all tools from an MCP server.

        - `enabled: boolean`

        - `permission_policy: BetaManagedAgentsAlwaysAllowPolicy or BetaManagedAgentsAlwaysAskPolicy or BetaManagedAgentsAutoPolicy`

          Permission policy for tool execution.

          - `BetaManagedAgentsAlwaysAllowPolicy object`

            Tool calls are automatically approved without user confirmation.

          - `BetaManagedAgentsAlwaysAskPolicy object`

            Tool calls require user confirmation before execution.

          - `BetaManagedAgentsAutoPolicy object`

            The server decides each tool call individually: it judges, from the tool, its input, and the session content so far, whether the call is safe to execute or high-risk, and evaluates it to allow when judged safe and to deny when judged high-risk. A call the server cannot reach a judgement on evaluates to ask, or for some causes to deny, for example when the organization is out of credits or has reached a spend limit.

      - `mcp_server_name: string`

    - `BetaManagedAgentsCustomTool object`

      A custom tool as returned in API responses.

      - `type: "custom"`

      - `description: string`

      - `input_schema: BetaManagedAgentsCustomToolInputSchema`

        JSON Schema for custom tool input parameters.

        - `type: "object"`

        - `properties: optional map[unknown] or null`

        - `required: optional array of string or null`

      - `name: string`

      - `permission_policy: optional BetaManagedAgentsAlwaysAllowPolicy or BetaManagedAgentsAlwaysAskPolicy or BetaManagedAgentsAutoPolicy`

        Permission policy for this tool. Can be absent when none was set, which means always_allow.

        - `BetaManagedAgentsAlwaysAllowPolicy object`

          Tool calls are automatically approved without user confirmation.

        - `BetaManagedAgentsAlwaysAskPolicy object`

          Tool calls require user confirmation before execution.

        - `BetaManagedAgentsAutoPolicy object`

          The server decides each tool call individually: it judges, from the tool, its input, and the session content so far, whether the call is safe to execute or high-risk, and evaluates it to allow when judged safe and to deny when judged high-risk. A call the server cannot reach a judgement on evaluates to ask, or for some causes to deny, for example when the organization is out of credits or has reached a spend limit.

  - `updated_at: string`

    A timestamp in RFC 3339 format

    format: date-time

  - `version: number`

    The agent's current version. Starts at 1 and increments when the agent is modified.

    format: int32

#### Example

```bash
curl https://api.anthropic.com/v1/agents/$AGENT_ID \
    -H 'Content-Type: application/json' \
    -H 'anthropic-version: 2026-10-21' \
    -H 'anthropic-beta: managed-agents-2026-04-01' \
    -H "Authorization: Bearer $ANTHROPIC_API_KEY" \
    -d '{
          "description": "updated",
          "system": "You are a general-purpose agent that can research, write code, run commands, and use connected tools to complete the user'\''s task end to end.",
          "version": 1
        }'
```

##### Response (200)

```json
{
  "id": "agent_011CZkYpogX7uDKUyvBTophP",
  "archived_at": null,
  "created_at": "2026-03-15T10:00:00Z",
  "description": "A general-purpose starter agent.",
  "execution_identity": {
    "type": "service_account"
  },
  "mcp_servers": [
    {
      "name": "example-mcp",
      "type": "url",
      "url": "https://example-server.modelcontextprotocol.io/sse"
    }
  ],
  "metadata": {
    "foo": "bar"
  },
  "model": {
    "id": "claude-opus-5-5",
    "effort": {
      "type": "low"
    },
    "inference_geo": "inference_geo",
    "speed": "standard"
  },
  "multiagent": null,
  "name": "My First Agent",
  "skills": [
    {
      "skill_id": "xlsx",
      "type": "anthropic",
      "version": "1"
    },
    {
      "skill_id": "skill_011CZkZFNu9hAbo3jZPRgTmx",
      "type": "custom",
      "version": "2"
    }
  ],
  "system": "You are a general-purpose agent that can research, write code, run commands, and use connected tools to complete the user's task end to end.",
  "tools": [
    {
      "configs": [],
      "default_config": {
        "enabled": true,
        "permission_policy": {
          "type": "always_ask"
        }
      },
      "type": "agent_toolset_20260401"
    }
  ],
  "type": "agent",
  "updated_at": "2026-03-15T10:00:00Z",
  "version": 1
}
```

#### Example (Claude Platform on AWS)

```bash
curl https://aws-external-anthropic.$AWS_REGION.api.aws/v1/agents/$AGENT_ID \
    -H 'Content-Type: application/json' \
    -H 'anthropic-version: 2026-10-21' \
    -H 'anthropic-beta: managed-agents-2026-04-01' \
    --aws-sigv4 "aws:amz:$AWS_REGION:aws-external-anthropic" \
    --user "$AWS_ACCESS_KEY_ID:$AWS_SECRET_ACCESS_KEY" \
    -H "x-amz-security-token: $AWS_SESSION_TOKEN" \
    -H "anthropic-workspace-id: $ANTHROPIC_AWS_WORKSPACE_ID" \
    -d '{
          "description": "updated",
          "system": "You are a general-purpose agent that can research, write code, run commands, and use connected tools to complete the user'\''s task end to end.",
          "version": 1
        }'
```

#### Example (Google Cloud, Anthropic managed)

```bash
curl https://claude.googleapis.com/v1/projects/$ANTHROPIC_GOOGLE_CLOUD_PROJECT/locations/global/workspaces/$ANTHROPIC_GOOGLE_CLOUD_WORKSPACE_ID/invoke/v1/agents/$AGENT_ID \
    -H 'Content-Type: application/json' \
    -H 'anthropic-version: 2026-10-21' \
    -H 'anthropic-beta: managed-agents-2026-04-01' \
    -H "Authorization: Bearer $(gcloud auth application-default print-access-token)" \
    -d '{
          "description": "updated",
          "system": "You are a general-purpose agent that can research, write code, run commands, and use connected tools to complete the user'\''s task end to end.",
          "version": 1
        }'
```

### Archive Agent

**POST** `/v1/agents/{agent_id}/archive`

Archive Agent

#### Path parameters

- `agent_id: string`

  Unique identifier of the agent to archive.

#### Headers

- `"anthropic-version": optional string`

  The version of the Claude API you want to use.

  Read more about versioning and our version history [here](https://platform.claude.com/docs/en/api/versioning?sdk=http).

- `"anthropic-beta": optional array of AnthropicBeta`

  This endpoint is in beta: requests must send `managed-agents-2026-04-01` in this header.

  - `string`

  - `"computer-use-2024-10-22"`

  - `"computer-use-2025-01-24"`

  - `"output-128k-2025-02-19"`

  - `"mcp-client-2025-04-04"`

  - `"mcp-client-2025-11-20"`

  - `"dev-full-thinking-2025-05-14"`

  - `"interleaved-thinking-2025-05-14"`

  - `"code-execution-2025-05-22"`

  - `"context-1m-2025-08-07"`

  - `"context-management-2025-06-27"`

  - `"model-context-window-exceeded-2025-08-26"`

  - `"fast-mode-2026-02-01"`

  - `"output-300k-2026-03-24"`

  - `"user-profiles-2026-03-24"`

  - `"user-profiles-2026-08-18"`

  - `"user-profiles-2026-09-04"`

  - `"advisor-tool-2026-03-01"`

  - `"managed-agents-2026-04-01"`

  - `"dreaming-2026-04-21"`

  - `"thinking-token-count-2026-05-13"`

  - `"server-side-fallback-2026-06-01"`

  - `"server-side-fallback-2026-07-01"`

  - `"fallback-credit-2026-06-01"`

  - `"fallback-credit-2026-07-01"`

  - `"agent-memory-2026-07-22"`

  - `"mid-conversation-tool-changes-2026-07-01"`

  - `"compact-2026-01-12"`

  - `"computer-use-2025-11-24"`

  - `"mcp-tunnels-2026-06-22"`

  - `"structured-outputs-2025-11-13"`

  - `"task-budgets-2026-03-13"`

  - `"thinking-display-updates-2026-08-18"`

  - `"mid-conversation-output-config-2026-07-01"`

  - `"thinking-binding-controls-2026-08-01"`

  - `"mid-conversation-system-clear-at-2026-08-21"`

  - `"compact-2026-09-04"`

  - `"inline-tools-2026-09-15"`

  - `"mcp-client-2026-09-15"`

  - `"ce-plugins-2026-09-01"`

  - `"spend-limit-reads-2026-09-26"`

  - `"telemetry-destinations-2026-08-11"`

  - `"webhooks-2026-10-07"`

  - `"admin-user-sign-out-2026-10-08"`

  - `"message-threads-2026-08-12"`

  - `"analytics-usage-cost-2026-08-24"`

  - `"experimental-claude-tag-2026-10-21"`

  - `"admin-ip-allowlist-2026-10-22"`

  - `"ce-claude-code-managed-settings-2026-10-06"`

  - `"ce-connectors-2026-09-16"`

  - `"ce-project-tags-2026-10-09"`

  - `"efs-2026-10-01"`

  - `"google-managed-data-controls-2026-09-01"`

  - `"mcp-client-2026-11-21"`

  - `"platform-efs-attestation-2026-11-05"`

  - `"resumption-2026-10-08"`

  - `"thinking-display-titles-2026-12-01"`

  - `"user-profiles-billing-2026-10-01"`

- `"anthropic-workspace-id": optional string`

  Optional header to select the Workspace for this request. The value is a Workspace ID (for example, `wrkspc_011CZkZaBF1tNoB5wlCeusgy`).

  Only needed for credentials that can act on more than one Workspace. A credential that belongs to a specific Workspace may omit it; if sent, it must match that Workspace.

#### Returns

- `BetaManagedAgentsAgent object`

  A Managed Agents `agent`.

  - `type: "agent"`

  - `id: string`

  - `archived_at: string or null`

    When the agent was archived. Null if not archived.

    format: date-time

  - `created_at: string`

    A timestamp in RFC 3339 format

    format: date-time

  - `description: string or null`

  - `execution_identity: BetaManagedAgentsExecutionIdentity`

    Execution principal for runs of this agent. Always present; `{"type": "service_account"}` when runs carry no customer-named principal.

    - `BetaManagedAgentsAWSRoleExecutionIdentity object`

      An AWS IAM role principal as returned in API responses.

      - `type: "aws_role"`

      - `role_arn: string`

        The IAM role's ARN.

    - `BetaManagedAgentsServiceAccountExecutionIdentity object`

      The Anthropic-managed service account as returned in API responses.

      - `type: "service_account"`

  - `mcp_servers: array of BetaManagedAgentsMCPServerURLDefinition`

    - `type: "url"`

    - `name: string`

    - `url: string`

  - `metadata: map[string]`

  - `model: BetaManagedAgentsModelConfig`

    Model identifier and configuration.

    - `id: BetaManagedAgentsModel`

      The model that will power your agent.

      See [models](https://docs.anthropic.com/en/docs/models-overview) for additional details and options.

      - `"claude-opus-5-6"`

        Powerful intelligence for coding, knowledge work, and long-running agents

      - `"claude-sonnet-5-6"`

        Efficient model for coding and agents

      - `"claude-fable-5-2"`

        Built for the most ambitious work in coding, enterprise workflows, and the sciences

      - `"claude-haiku-5-5"`

        Fastest model for high-volume, real-time tasks

      - `"claude-sonnet-5-5"`

        Efficient model for coding and agents

      - `"claude-opus-5-5"`

        Powerful intelligence for coding, knowledge work, and long-running agents

      - `"claude-fable-5-1"`

        Frontier intelligence for ambitious tasks across coding, scientific discovery, and enterprise workflows

      - `"claude-sonnet-5"`

        Efficient model for coding and agents

      - `"claude-fable-5"`

        Next generation of intelligence for the hardest knowledge work and coding problems

      - `"claude-opus-5"`

        Powerful intelligence for long-running agents and coding

      - `"claude-opus-4-8"`

        Powerful intelligence for long-running agents and coding

      - `"claude-opus-4-7"`

        Powerful intelligence for long-running agents and coding

      - `"claude-opus-4-6"`

        Powerful intelligence for long-running agents and coding

      - `"claude-sonnet-4-6"`

        Best combination of speed and intelligence

      - `"claude-haiku-4-5"`

      - `"claude-haiku-4-5-20251001"`

      - `"claude-opus-4-5"`

        **Deprecated**: Will reach end-of-life on January 22, 2027. Please migrate to claude-opus-5-5. Visit https://docs.anthropic.com/en/docs/resources/model-deprecations for more information.

        Powerful intelligence for long-running agents and coding

      - `"claude-opus-4-5-20251101"`

        **Deprecated**: Will reach end-of-life on January 22, 2027. Please migrate to claude-opus-5-5. Visit https://docs.anthropic.com/en/docs/resources/model-deprecations for more information.

        Powerful intelligence for long-running agents and coding

      - `string`

    - `effort: optional BetaManagedAgentsEffortLow or BetaManagedAgentsEffortMedium or BetaManagedAgentsEffortHigh or 2 more`

      How hard Claude works on each inference call. One of `low`, `medium`, `high`, `xhigh`, `max`. Always present; resolved to the per-model default at save time when not supplied.

      - `BetaManagedAgentsEffortLow object`

        Low effort. Favors latency over reasoning depth.

        - `type: "low"`

      - `BetaManagedAgentsEffortMedium object`

        Medium effort. Balances latency and reasoning depth.

        - `type: "medium"`

      - `BetaManagedAgentsEffortHigh object`

        High effort. Favors reasoning depth.

        - `type: "high"`

      - `BetaManagedAgentsEffortXHigh object`

        Extra-high effort. Not all models accept this level.

        - `type: "xhigh"`

      - `BetaManagedAgentsEffortMax object`

        Maximum effort. Favors reasoning depth over latency.

        - `type: "max"`

    - `inference_geo: optional string`

      Geographic region for model inference. When unset, requests fall through to the workspace's default_inference_geo.

    - `speed: optional "standard" or "fast"`

      Inference speed mode. `fast` provides significantly faster output token generation at premium pricing. Defaults to `standard`. Not all models support `fast`; invalid combinations are rejected at create time.

      - `"standard"`

      - `"fast"`

  - `multiagent: BetaManagedAgentsMultiagent or null`

    Multiagent orchestration configuration. Null when the agent is single-threaded.

    - `BetaManagedAgentsMultiagentCoordinator object`

      Resolved coordinator topology with a concrete agent roster.

      - `type: "coordinator"`

      - `agents: array of BetaManagedAgentsAgentReference or BetaManagedAgentsAdvisor`

        Agents the coordinator may spawn as session threads, each resolved to a specific version.

        - `BetaManagedAgentsAgentReference object`

          A resolved agent reference with a concrete version.

          - `type: "agent"`

          - `id: string`

          - `version: number`

            format: int32

        - `BetaManagedAgentsAdvisor object`

          Platform advisor roster entry: a model the session's primary thread may consult mid-turn.

          - `type: "advisor"`

          - `model: string`

            The advisor model id.

    - `BetaManagedAgentsMultiagent20261001 object`

      Resolved multiagent configuration with three members, each enabled or disabled on its own.

      - `type: "multiagent_20261001"`

      - `advisor: BetaManagedAgentsMultiagentAdvisor`

        Whether the session's primary thread can consult an advisor model.

        - `BetaManagedAgentsMultiagentAdvisorEnabled object`

          The session's primary thread can consult `model` mid-turn.

          - `type: "enabled"`

          - `model: string`

            The advisor model id.

        - `BetaManagedAgentsMultiagentAdvisorDisabled object`

          The agent has no advisor.

          - `type: "disabled"`

      - `subagents: BetaManagedAgentsMultiagentSubagents`

        Whether the agent can spawn session threads.

        - `BetaManagedAgentsMultiagentSubagentsEnabled object`

          The agent can spawn session threads.

          - `type: "enabled"`

          - `inline_agents: BetaManagedAgentsMultiagentInlineAgents`

            Whether the agent can define inline agents, which are not saved, when it spawns session threads.

            - `BetaManagedAgentsMultiagentInlineAgentsEnabled object`

              The agent can define inline agents.

              - `type: "enabled"`

            - `BetaManagedAgentsMultiagentInlineAgentsDisabled object`

              The agent cannot define inline agents.

              - `type: "disabled"`

          - `predefined_agents: array of BetaManagedAgentsAgentReference`

            Predefined agents, which are saved agents that this agent can spawn as session threads, each resolved to a specific version.

            - `type: "agent"`

            - `id: string`

            - `version: number`

              format: int32

        - `BetaManagedAgentsMultiagentSubagentsDisabled object`

          The agent cannot spawn session threads.

          - `type: "disabled"`

      - `workflows: BetaManagedAgentsMultiagentWorkflows`

        Whether the agent can start workflow runs.

        - `BetaManagedAgentsMultiagentWorkflowsEnabled object`

          The agent can start workflow runs.

          - `type: "enabled"`

          - `inline_agents: BetaManagedAgentsMultiagentInlineAgents`

            Whether a run's plan can define inline agents, which are not saved.

          - `predefined_agents: array of BetaManagedAgentsAgentReference`

            Predefined agents, which are saved agents that a run's plan can use, each resolved to a specific version.

            - `type: "agent"`

            - `id: string`

            - `version: number`

              format: int32

        - `BetaManagedAgentsMultiagentWorkflowsDisabled object`

          The agent cannot start workflow runs.

          - `type: "disabled"`

  - `name: string`

  - `skills: array of BetaManagedAgentsAnthropicSkill or BetaManagedAgentsCustomSkill`

    - `BetaManagedAgentsAnthropicSkill object`

      A resolved Anthropic-managed skill.

      - `type: "anthropic"`

      - `skill_id: string`

      - `version: string`

    - `BetaManagedAgentsCustomSkill object`

      A resolved user-created custom skill.

      - `type: "custom"`

      - `skill_id: string`

      - `version: string`

  - `system: string or null`

  - `tools: array of BetaManagedAgentsAgentToolset20260401 or BetaManagedAgentsMCPToolset or BetaManagedAgentsCustomTool`

    - `BetaManagedAgentsAgentToolset20260401 object`

      - `type: "agent_toolset_20260401"`

      - `configs: array of BetaManagedAgentsAgentToolConfig`

        - `BetaManagedAgentsBashToolConfig object`

          Configuration for the bash tool.

          - `type: "bash"`

          - `enabled: boolean`

          - `name: "bash"`

          - `permission_policy: BetaManagedAgentsAlwaysAllowPolicy or BetaManagedAgentsAlwaysAskPolicy or BetaManagedAgentsAutoPolicy`

            Permission policy for tool execution.

            - `BetaManagedAgentsAlwaysAllowPolicy object`

              Tool calls are automatically approved without user confirmation.

              - `type: "always_allow"`

            - `BetaManagedAgentsAlwaysAskPolicy object`

              Tool calls require user confirmation before execution.

              - `type: "always_ask"`

            - `BetaManagedAgentsAutoPolicy object`

              The server decides each tool call individually: it judges, from the tool, its input, and the session content so far, whether the call is safe to execute or high-risk, and evaluates it to allow when judged safe and to deny when judged high-risk. A call the server cannot reach a judgement on evaluates to ask, or for some causes to deny, for example when the organization is out of credits or has reached a spend limit.

              - `type: "auto"`

        - `BetaManagedAgentsEditToolConfig object`

          Configuration for the edit tool.

          - `type: "edit"`

          - `enabled: boolean`

          - `name: "edit"`

          - `permission_policy: BetaManagedAgentsAlwaysAllowPolicy or BetaManagedAgentsAlwaysAskPolicy or BetaManagedAgentsAutoPolicy`

            Permission policy for tool execution.

            - `BetaManagedAgentsAlwaysAllowPolicy object`

              Tool calls are automatically approved without user confirmation.

            - `BetaManagedAgentsAlwaysAskPolicy object`

              Tool calls require user confirmation before execution.

            - `BetaManagedAgentsAutoPolicy object`

              The server decides each tool call individually: it judges, from the tool, its input, and the session content so far, whether the call is safe to execute or high-risk, and evaluates it to allow when judged safe and to deny when judged high-risk. A call the server cannot reach a judgement on evaluates to ask, or for some causes to deny, for example when the organization is out of credits or has reached a spend limit.

        - `BetaManagedAgentsReadToolConfig object`

          Configuration for the read tool.

          - `type: "read"`

          - `enabled: boolean`

          - `name: "read"`

          - `permission_policy: BetaManagedAgentsAlwaysAllowPolicy or BetaManagedAgentsAlwaysAskPolicy or BetaManagedAgentsAutoPolicy`

            Permission policy for tool execution.

            - `BetaManagedAgentsAlwaysAllowPolicy object`

              Tool calls are automatically approved without user confirmation.

            - `BetaManagedAgentsAlwaysAskPolicy object`

              Tool calls require user confirmation before execution.

            - `BetaManagedAgentsAutoPolicy object`

              The server decides each tool call individually: it judges, from the tool, its input, and the session content so far, whether the call is safe to execute or high-risk, and evaluates it to allow when judged safe and to deny when judged high-risk. A call the server cannot reach a judgement on evaluates to ask, or for some causes to deny, for example when the organization is out of credits or has reached a spend limit.

        - `BetaManagedAgentsWriteToolConfig object`

          Configuration for the write tool.

          - `type: "write"`

          - `enabled: boolean`

          - `name: "write"`

          - `permission_policy: BetaManagedAgentsAlwaysAllowPolicy or BetaManagedAgentsAlwaysAskPolicy or BetaManagedAgentsAutoPolicy`

            Permission policy for tool execution.

            - `BetaManagedAgentsAlwaysAllowPolicy object`

              Tool calls are automatically approved without user confirmation.

            - `BetaManagedAgentsAlwaysAskPolicy object`

              Tool calls require user confirmation before execution.

            - `BetaManagedAgentsAutoPolicy object`

              The server decides each tool call individually: it judges, from the tool, its input, and the session content so far, whether the call is safe to execute or high-risk, and evaluates it to allow when judged safe and to deny when judged high-risk. A call the server cannot reach a judgement on evaluates to ask, or for some causes to deny, for example when the organization is out of credits or has reached a spend limit.

        - `BetaManagedAgentsGlobToolConfig object`

          Configuration for the glob tool.

          - `type: "glob"`

          - `enabled: boolean`

          - `name: "glob"`

          - `permission_policy: BetaManagedAgentsAlwaysAllowPolicy or BetaManagedAgentsAlwaysAskPolicy or BetaManagedAgentsAutoPolicy`

            Permission policy for tool execution.

            - `BetaManagedAgentsAlwaysAllowPolicy object`

              Tool calls are automatically approved without user confirmation.

            - `BetaManagedAgentsAlwaysAskPolicy object`

              Tool calls require user confirmation before execution.

            - `BetaManagedAgentsAutoPolicy object`

              The server decides each tool call individually: it judges, from the tool, its input, and the session content so far, whether the call is safe to execute or high-risk, and evaluates it to allow when judged safe and to deny when judged high-risk. A call the server cannot reach a judgement on evaluates to ask, or for some causes to deny, for example when the organization is out of credits or has reached a spend limit.

        - `BetaManagedAgentsGrepToolConfig object`

          Configuration for the grep tool.

          - `type: "grep"`

          - `enabled: boolean`

          - `name: "grep"`

          - `permission_policy: BetaManagedAgentsAlwaysAllowPolicy or BetaManagedAgentsAlwaysAskPolicy or BetaManagedAgentsAutoPolicy`

            Permission policy for tool execution.

            - `BetaManagedAgentsAlwaysAllowPolicy object`

              Tool calls are automatically approved without user confirmation.

            - `BetaManagedAgentsAlwaysAskPolicy object`

              Tool calls require user confirmation before execution.

            - `BetaManagedAgentsAutoPolicy object`

              The server decides each tool call individually: it judges, from the tool, its input, and the session content so far, whether the call is safe to execute or high-risk, and evaluates it to allow when judged safe and to deny when judged high-risk. A call the server cannot reach a judgement on evaluates to ask, or for some causes to deny, for example when the organization is out of credits or has reached a spend limit.

        - `BetaManagedAgentsWebFetchToolConfig object`

          Configuration for the web_fetch tool.

          - `type: "web_fetch"`

          - `enabled: boolean`

          - `name: "web_fetch"`

          - `permission_policy: BetaManagedAgentsAlwaysAllowPolicy or BetaManagedAgentsAlwaysAskPolicy or BetaManagedAgentsAutoPolicy`

            Permission policy for tool execution.

            - `BetaManagedAgentsAlwaysAllowPolicy object`

              Tool calls are automatically approved without user confirmation.

            - `BetaManagedAgentsAlwaysAskPolicy object`

              Tool calls require user confirmation before execution.

            - `BetaManagedAgentsAutoPolicy object`

              The server decides each tool call individually: it judges, from the tool, its input, and the session content so far, whether the call is safe to execute or high-risk, and evaluates it to allow when judged safe and to deny when judged high-risk. A call the server cannot reach a judgement on evaluates to ask, or for some causes to deny, for example when the organization is out of credits or has reached a spend limit.

          - `url_sources: BetaManagedAgentsWebFetchURLSources or null`

            Which sources contribute URLs the tool may fetch, always in the object form. Null when not set, which allows every source.

            - `client_tool_results: BetaManagedAgentsWebFetchURLSourceToolFilter or null`

              Which custom tools' results contribute URLs that may be fetched. Null when not set, which allows every custom tool's results.

              - `BetaManagedAgentsWebFetchURLSourceAll object`

                Every URL from this source may be fetched. This is the default.

                - `type: "all"`

              - `BetaManagedAgentsWebFetchURLSourceNone object`

                This source contributes no URLs that may be fetched.

                - `type: "none"`

              - `BetaManagedAgentsWebFetchURLSourceOnly object`

                Only the named tools' results contribute URLs that may be fetched.

                - `type: "only"`

                - `tools: array of BetaManagedAgentsWebFetchURLSourceToolReference`

                  The tools whose results contribute. Between 1 and 128 entries, each with a different name. An empty list is rejected; use "none" to allow no tool's results.

                  - `type: "tool_reference"`

                    Must be "tool_reference".

                  - `name: string`

                    Name of the tool. Compared exactly, so upper and lower case letters are different.

                    minLength: 1, maxLength: 128

              - `BetaManagedAgentsWebFetchURLSourceExcept object`

                Every tool's results contribute URLs that may be fetched, except the named tools' results.

                - `type: "except"`

                - `tools: array of BetaManagedAgentsWebFetchURLSourceToolReference`

                  The tools whose results do not contribute. Between 1 and 128 entries, each with a different name. An empty list is rejected; use "all" to leave out no tool's results.

                  - `type: "tool_reference"`

                    Must be "tool_reference".

                  - `name: string`

                    Name of the tool. Compared exactly, so upper and lower case letters are different.

                    minLength: 1, maxLength: 128

            - `server_tool_results: BetaManagedAgentsWebFetchURLSourceToolFilter or null`

              Which of the web_search and web_fetch tools' results contribute URLs that may be fetched. Null when not set, which allows both.

            - `user_input: BetaManagedAgentsWebFetchURLSourceUserInput or null`

              Whether URLs in the text of user messages may be fetched. Null when not set, which allows them.

              - `BetaManagedAgentsWebFetchURLSourceAll object`

                Every URL from this source may be fetched. This is the default.

              - `BetaManagedAgentsWebFetchURLSourceNone object`

                This source contributes no URLs that may be fetched.

          - `allowed_domains: optional array of string`

          - `blocked_domains: optional array of string`

          - `max_content_tokens: optional number or null`

            format: int32

        - `BetaManagedAgentsWebSearchToolConfig object`

          Configuration for the web_search tool.

          - `type: "web_search"`

          - `enabled: boolean`

          - `name: "web_search"`

          - `permission_policy: BetaManagedAgentsAlwaysAllowPolicy or BetaManagedAgentsAlwaysAskPolicy or BetaManagedAgentsAutoPolicy`

            Permission policy for tool execution.

            - `BetaManagedAgentsAlwaysAllowPolicy object`

              Tool calls are automatically approved without user confirmation.

            - `BetaManagedAgentsAlwaysAskPolicy object`

              Tool calls require user confirmation before execution.

            - `BetaManagedAgentsAutoPolicy object`

              The server decides each tool call individually: it judges, from the tool, its input, and the session content so far, whether the call is safe to execute or high-risk, and evaluates it to allow when judged safe and to deny when judged high-risk. A call the server cannot reach a judgement on evaluates to ask, or for some causes to deny, for example when the organization is out of credits or has reached a spend limit.

          - `allowed_domains: optional array of string`

          - `blocked_domains: optional array of string`

          - `user_location: optional BetaManagedAgentsUserLocation or null`

            Approximate user location for search result localization.

            - `type: "approximate"`

              Location precision. Only "approximate" is supported.

            - `city: optional string or null`

              City name.

              minLength: 1, maxLength: 255

            - `country: optional string or null`

              Two-letter ISO 3166-1 country code, uppercase.

              pattern: ^[A-Z]{2}$

            - `region: optional string or null`

              Region or state name.

              minLength: 1, maxLength: 255

            - `timezone: optional string or null`

              IANA timezone identifier, e.g. "America/Los_Angeles".

              minLength: 1, maxLength: 255

      - `default_config: BetaManagedAgentsAgentToolsetDefaultConfig`

        Resolved default configuration for agent tools.

        - `enabled: boolean`

        - `permission_policy: BetaManagedAgentsAlwaysAllowPolicy or BetaManagedAgentsAlwaysAskPolicy or BetaManagedAgentsAutoPolicy`

          Permission policy for tool execution.

          - `BetaManagedAgentsAlwaysAllowPolicy object`

            Tool calls are automatically approved without user confirmation.

          - `BetaManagedAgentsAlwaysAskPolicy object`

            Tool calls require user confirmation before execution.

          - `BetaManagedAgentsAutoPolicy object`

            The server decides each tool call individually: it judges, from the tool, its input, and the session content so far, whether the call is safe to execute or high-risk, and evaluates it to allow when judged safe and to deny when judged high-risk. A call the server cannot reach a judgement on evaluates to ask, or for some causes to deny, for example when the organization is out of credits or has reached a spend limit.

    - `BetaManagedAgentsMCPToolset object`

      - `type: "mcp_toolset"`

      - `configs: array of BetaManagedAgentsMCPToolConfig`

        - `enabled: boolean`

        - `name: string`

        - `permission_policy: BetaManagedAgentsAlwaysAllowPolicy or BetaManagedAgentsAlwaysAskPolicy or BetaManagedAgentsAutoPolicy`

          Permission policy for tool execution.

          - `BetaManagedAgentsAlwaysAllowPolicy object`

            Tool calls are automatically approved without user confirmation.

          - `BetaManagedAgentsAlwaysAskPolicy object`

            Tool calls require user confirmation before execution.

          - `BetaManagedAgentsAutoPolicy object`

            The server decides each tool call individually: it judges, from the tool, its input, and the session content so far, whether the call is safe to execute or high-risk, and evaluates it to allow when judged safe and to deny when judged high-risk. A call the server cannot reach a judgement on evaluates to ask, or for some causes to deny, for example when the organization is out of credits or has reached a spend limit.

      - `default_config: BetaManagedAgentsMCPToolsetDefaultConfig`

        Resolved default configuration for all tools from an MCP server.

        - `enabled: boolean`

        - `permission_policy: BetaManagedAgentsAlwaysAllowPolicy or BetaManagedAgentsAlwaysAskPolicy or BetaManagedAgentsAutoPolicy`

          Permission policy for tool execution.

          - `BetaManagedAgentsAlwaysAllowPolicy object`

            Tool calls are automatically approved without user confirmation.

          - `BetaManagedAgentsAlwaysAskPolicy object`

            Tool calls require user confirmation before execution.

          - `BetaManagedAgentsAutoPolicy object`

            The server decides each tool call individually: it judges, from the tool, its input, and the session content so far, whether the call is safe to execute or high-risk, and evaluates it to allow when judged safe and to deny when judged high-risk. A call the server cannot reach a judgement on evaluates to ask, or for some causes to deny, for example when the organization is out of credits or has reached a spend limit.

      - `mcp_server_name: string`

    - `BetaManagedAgentsCustomTool object`

      A custom tool as returned in API responses.

      - `type: "custom"`

      - `description: string`

      - `input_schema: BetaManagedAgentsCustomToolInputSchema`

        JSON Schema for custom tool input parameters.

        - `type: "object"`

        - `properties: optional map[unknown] or null`

        - `required: optional array of string or null`

      - `name: string`

      - `permission_policy: optional BetaManagedAgentsAlwaysAllowPolicy or BetaManagedAgentsAlwaysAskPolicy or BetaManagedAgentsAutoPolicy`

        Permission policy for this tool. Can be absent when none was set, which means always_allow.

        - `BetaManagedAgentsAlwaysAllowPolicy object`

          Tool calls are automatically approved without user confirmation.

        - `BetaManagedAgentsAlwaysAskPolicy object`

          Tool calls require user confirmation before execution.

        - `BetaManagedAgentsAutoPolicy object`

          The server decides each tool call individually: it judges, from the tool, its input, and the session content so far, whether the call is safe to execute or high-risk, and evaluates it to allow when judged safe and to deny when judged high-risk. A call the server cannot reach a judgement on evaluates to ask, or for some causes to deny, for example when the organization is out of credits or has reached a spend limit.

  - `updated_at: string`

    A timestamp in RFC 3339 format

    format: date-time

  - `version: number`

    The agent's current version. Starts at 1 and increments when the agent is modified.

    format: int32

#### Example

```bash
curl https://api.anthropic.com/v1/agents/$AGENT_ID/archive \
    -X POST \
    -H 'Content-Length: 0' \
    -H 'anthropic-version: 2026-10-21' \
    -H 'anthropic-beta: managed-agents-2026-04-01' \
    -H "Authorization: Bearer $ANTHROPIC_API_KEY"
```

##### Response (200)

```json
{
  "id": "agent_011CZkYpogX7uDKUyvBTophP",
  "archived_at": null,
  "created_at": "2026-03-15T10:00:00Z",
  "description": "A general-purpose starter agent.",
  "execution_identity": {
    "type": "service_account"
  },
  "mcp_servers": [
    {
      "name": "example-mcp",
      "type": "url",
      "url": "https://example-server.modelcontextprotocol.io/sse"
    }
  ],
  "metadata": {
    "foo": "bar"
  },
  "model": {
    "id": "claude-opus-5-5",
    "effort": {
      "type": "low"
    },
    "inference_geo": "inference_geo",
    "speed": "standard"
  },
  "multiagent": null,
  "name": "My First Agent",
  "skills": [
    {
      "skill_id": "xlsx",
      "type": "anthropic",
      "version": "1"
    },
    {
      "skill_id": "skill_011CZkZFNu9hAbo3jZPRgTmx",
      "type": "custom",
      "version": "2"
    }
  ],
  "system": "You are a general-purpose agent that can research, write code, run commands, and use connected tools to complete the user's task end to end.",
  "tools": [
    {
      "configs": [],
      "default_config": {
        "enabled": true,
        "permission_policy": {
          "type": "always_ask"
        }
      },
      "type": "agent_toolset_20260401"
    }
  ],
  "type": "agent",
  "updated_at": "2026-03-15T10:00:00Z",
  "version": 1
}
```

#### Example (Claude Platform on AWS)

```bash
curl https://aws-external-anthropic.$AWS_REGION.api.aws/v1/agents/$AGENT_ID/archive \
    -X POST \
    -H 'anthropic-version: 2026-10-21' \
    -H 'anthropic-beta: managed-agents-2026-04-01' \
    --aws-sigv4 "aws:amz:$AWS_REGION:aws-external-anthropic" \
    --user "$AWS_ACCESS_KEY_ID:$AWS_SECRET_ACCESS_KEY" \
    -H "x-amz-security-token: $AWS_SESSION_TOKEN" \
    -H "anthropic-workspace-id: $ANTHROPIC_AWS_WORKSPACE_ID"
```

#### Example (Google Cloud, Anthropic managed)

```bash
curl https://claude.googleapis.com/v1/projects/$ANTHROPIC_GOOGLE_CLOUD_PROJECT/locations/global/workspaces/$ANTHROPIC_GOOGLE_CLOUD_WORKSPACE_ID/invoke/v1/agents/$AGENT_ID/archive \
    -X POST \
    -H 'Content-Length: 0' \
    -H 'anthropic-version: 2026-10-21' \
    -H 'anthropic-beta: managed-agents-2026-04-01' \
    -H "Authorization: Bearer $(gcloud auth application-default print-access-token)"
```

## Beta › Agents › Versions

### List Agent Versions

**GET** `/v1/agents/{agent_id}/versions`

List Agent Versions

#### Path parameters

- `agent_id: string`

  Agent ID to list versions for.

#### Query parameters

- `limit: optional number`

  Maximum results per page. Default 20, maximum 100.

  format: int32, maximum: 100

- `page: optional string`

  Opaque pagination cursor.

#### Headers

- `"anthropic-version": optional string`

  The version of the Claude API you want to use.

  Read more about versioning and our version history [here](https://platform.claude.com/docs/en/api/versioning?sdk=http).

- `"anthropic-beta": optional array of AnthropicBeta`

  This endpoint is in beta: requests must send `managed-agents-2026-04-01` in this header.

  - `string`

  - `"computer-use-2024-10-22"`

  - `"computer-use-2025-01-24"`

  - `"output-128k-2025-02-19"`

  - `"mcp-client-2025-04-04"`

  - `"mcp-client-2025-11-20"`

  - `"dev-full-thinking-2025-05-14"`

  - `"interleaved-thinking-2025-05-14"`

  - `"code-execution-2025-05-22"`

  - `"context-1m-2025-08-07"`

  - `"context-management-2025-06-27"`

  - `"model-context-window-exceeded-2025-08-26"`

  - `"fast-mode-2026-02-01"`

  - `"output-300k-2026-03-24"`

  - `"user-profiles-2026-03-24"`

  - `"user-profiles-2026-08-18"`

  - `"user-profiles-2026-09-04"`

  - `"advisor-tool-2026-03-01"`

  - `"managed-agents-2026-04-01"`

  - `"dreaming-2026-04-21"`

  - `"thinking-token-count-2026-05-13"`

  - `"server-side-fallback-2026-06-01"`

  - `"server-side-fallback-2026-07-01"`

  - `"fallback-credit-2026-06-01"`

  - `"fallback-credit-2026-07-01"`

  - `"agent-memory-2026-07-22"`

  - `"mid-conversation-tool-changes-2026-07-01"`

  - `"compact-2026-01-12"`

  - `"computer-use-2025-11-24"`

  - `"mcp-tunnels-2026-06-22"`

  - `"structured-outputs-2025-11-13"`

  - `"task-budgets-2026-03-13"`

  - `"thinking-display-updates-2026-08-18"`

  - `"mid-conversation-output-config-2026-07-01"`

  - `"thinking-binding-controls-2026-08-01"`

  - `"mid-conversation-system-clear-at-2026-08-21"`

  - `"compact-2026-09-04"`

  - `"inline-tools-2026-09-15"`

  - `"mcp-client-2026-09-15"`

  - `"ce-plugins-2026-09-01"`

  - `"spend-limit-reads-2026-09-26"`

  - `"telemetry-destinations-2026-08-11"`

  - `"webhooks-2026-10-07"`

  - `"admin-user-sign-out-2026-10-08"`

  - `"message-threads-2026-08-12"`

  - `"analytics-usage-cost-2026-08-24"`

  - `"experimental-claude-tag-2026-10-21"`

  - `"admin-ip-allowlist-2026-10-22"`

  - `"ce-claude-code-managed-settings-2026-10-06"`

  - `"ce-connectors-2026-09-16"`

  - `"ce-project-tags-2026-10-09"`

  - `"efs-2026-10-01"`

  - `"google-managed-data-controls-2026-09-01"`

  - `"mcp-client-2026-11-21"`

  - `"platform-efs-attestation-2026-11-05"`

  - `"resumption-2026-10-08"`

  - `"thinking-display-titles-2026-12-01"`

  - `"user-profiles-billing-2026-10-01"`

- `"anthropic-workspace-id": optional string`

  Optional header to select the Workspace for this request. The value is a Workspace ID (for example, `wrkspc_011CZkZaBF1tNoB5wlCeusgy`).

  Only needed for credentials that can act on more than one Workspace. A credential that belongs to a specific Workspace may omit it; if sent, it must match that Workspace.

#### Returns

- `data: array of BetaManagedAgentsAgent`

  Agent versions.

  - `type: "agent"`

  - `id: string`

  - `archived_at: string or null`

    When the agent was archived. Null if not archived.

    format: date-time

  - `created_at: string`

    A timestamp in RFC 3339 format

    format: date-time

  - `description: string or null`

  - `execution_identity: BetaManagedAgentsExecutionIdentity`

    Execution principal for runs of this agent. Always present; `{"type": "service_account"}` when runs carry no customer-named principal.

    - `BetaManagedAgentsAWSRoleExecutionIdentity object`

      An AWS IAM role principal as returned in API responses.

      - `type: "aws_role"`

      - `role_arn: string`

        The IAM role's ARN.

    - `BetaManagedAgentsServiceAccountExecutionIdentity object`

      The Anthropic-managed service account as returned in API responses.

      - `type: "service_account"`

  - `mcp_servers: array of BetaManagedAgentsMCPServerURLDefinition`

    - `type: "url"`

    - `name: string`

    - `url: string`

  - `metadata: map[string]`

  - `model: BetaManagedAgentsModelConfig`

    Model identifier and configuration.

    - `id: BetaManagedAgentsModel`

      The model that will power your agent.

      See [models](https://docs.anthropic.com/en/docs/models-overview) for additional details and options.

      - `"claude-opus-5-6"`

        Powerful intelligence for coding, knowledge work, and long-running agents

      - `"claude-sonnet-5-6"`

        Efficient model for coding and agents

      - `"claude-fable-5-2"`

        Built for the most ambitious work in coding, enterprise workflows, and the sciences

      - `"claude-haiku-5-5"`

        Fastest model for high-volume, real-time tasks

      - `"claude-sonnet-5-5"`

        Efficient model for coding and agents

      - `"claude-opus-5-5"`

        Powerful intelligence for coding, knowledge work, and long-running agents

      - `"claude-fable-5-1"`

        Frontier intelligence for ambitious tasks across coding, scientific discovery, and enterprise workflows

      - `"claude-sonnet-5"`

        Efficient model for coding and agents

      - `"claude-fable-5"`

        Next generation of intelligence for the hardest knowledge work and coding problems

      - `"claude-opus-5"`

        Powerful intelligence for long-running agents and coding

      - `"claude-opus-4-8"`

        Powerful intelligence for long-running agents and coding

      - `"claude-opus-4-7"`

        Powerful intelligence for long-running agents and coding

      - `"claude-opus-4-6"`

        Powerful intelligence for long-running agents and coding

      - `"claude-sonnet-4-6"`

        Best combination of speed and intelligence

      - `"claude-haiku-4-5"`

      - `"claude-haiku-4-5-20251001"`

      - `"claude-opus-4-5"`

        **Deprecated**: Will reach end-of-life on January 22, 2027. Please migrate to claude-opus-5-5. Visit https://docs.anthropic.com/en/docs/resources/model-deprecations for more information.

        Powerful intelligence for long-running agents and coding

      - `"claude-opus-4-5-20251101"`

        **Deprecated**: Will reach end-of-life on January 22, 2027. Please migrate to claude-opus-5-5. Visit https://docs.anthropic.com/en/docs/resources/model-deprecations for more information.

        Powerful intelligence for long-running agents and coding

      - `string`

    - `effort: optional BetaManagedAgentsEffortLow or BetaManagedAgentsEffortMedium or BetaManagedAgentsEffortHigh or 2 more`

      How hard Claude works on each inference call. One of `low`, `medium`, `high`, `xhigh`, `max`. Always present; resolved to the per-model default at save time when not supplied.

      - `BetaManagedAgentsEffortLow object`

        Low effort. Favors latency over reasoning depth.

        - `type: "low"`

      - `BetaManagedAgentsEffortMedium object`

        Medium effort. Balances latency and reasoning depth.

        - `type: "medium"`

      - `BetaManagedAgentsEffortHigh object`

        High effort. Favors reasoning depth.

        - `type: "high"`

      - `BetaManagedAgentsEffortXHigh object`

        Extra-high effort. Not all models accept this level.

        - `type: "xhigh"`

      - `BetaManagedAgentsEffortMax object`

        Maximum effort. Favors reasoning depth over latency.

        - `type: "max"`

    - `inference_geo: optional string`

      Geographic region for model inference. When unset, requests fall through to the workspace's default_inference_geo.

    - `speed: optional "standard" or "fast"`

      Inference speed mode. `fast` provides significantly faster output token generation at premium pricing. Defaults to `standard`. Not all models support `fast`; invalid combinations are rejected at create time.

      - `"standard"`

      - `"fast"`

  - `multiagent: BetaManagedAgentsMultiagent or null`

    Multiagent orchestration configuration. Null when the agent is single-threaded.

    - `BetaManagedAgentsMultiagentCoordinator object`

      Resolved coordinator topology with a concrete agent roster.

      - `type: "coordinator"`

      - `agents: array of BetaManagedAgentsAgentReference or BetaManagedAgentsAdvisor`

        Agents the coordinator may spawn as session threads, each resolved to a specific version.

        - `BetaManagedAgentsAgentReference object`

          A resolved agent reference with a concrete version.

          - `type: "agent"`

          - `id: string`

          - `version: number`

            format: int32

        - `BetaManagedAgentsAdvisor object`

          Platform advisor roster entry: a model the session's primary thread may consult mid-turn.

          - `type: "advisor"`

          - `model: string`

            The advisor model id.

    - `BetaManagedAgentsMultiagent20261001 object`

      Resolved multiagent configuration with three members, each enabled or disabled on its own.

      - `type: "multiagent_20261001"`

      - `advisor: BetaManagedAgentsMultiagentAdvisor`

        Whether the session's primary thread can consult an advisor model.

        - `BetaManagedAgentsMultiagentAdvisorEnabled object`

          The session's primary thread can consult `model` mid-turn.

          - `type: "enabled"`

          - `model: string`

            The advisor model id.

        - `BetaManagedAgentsMultiagentAdvisorDisabled object`

          The agent has no advisor.

          - `type: "disabled"`

      - `subagents: BetaManagedAgentsMultiagentSubagents`

        Whether the agent can spawn session threads.

        - `BetaManagedAgentsMultiagentSubagentsEnabled object`

          The agent can spawn session threads.

          - `type: "enabled"`

          - `inline_agents: BetaManagedAgentsMultiagentInlineAgents`

            Whether the agent can define inline agents, which are not saved, when it spawns session threads.

            - `BetaManagedAgentsMultiagentInlineAgentsEnabled object`

              The agent can define inline agents.

              - `type: "enabled"`

            - `BetaManagedAgentsMultiagentInlineAgentsDisabled object`

              The agent cannot define inline agents.

              - `type: "disabled"`

          - `predefined_agents: array of BetaManagedAgentsAgentReference`

            Predefined agents, which are saved agents that this agent can spawn as session threads, each resolved to a specific version.

            - `type: "agent"`

            - `id: string`

            - `version: number`

              format: int32

        - `BetaManagedAgentsMultiagentSubagentsDisabled object`

          The agent cannot spawn session threads.

          - `type: "disabled"`

      - `workflows: BetaManagedAgentsMultiagentWorkflows`

        Whether the agent can start workflow runs.

        - `BetaManagedAgentsMultiagentWorkflowsEnabled object`

          The agent can start workflow runs.

          - `type: "enabled"`

          - `inline_agents: BetaManagedAgentsMultiagentInlineAgents`

            Whether a run's plan can define inline agents, which are not saved.

          - `predefined_agents: array of BetaManagedAgentsAgentReference`

            Predefined agents, which are saved agents that a run's plan can use, each resolved to a specific version.

            - `type: "agent"`

            - `id: string`

            - `version: number`

              format: int32

        - `BetaManagedAgentsMultiagentWorkflowsDisabled object`

          The agent cannot start workflow runs.

          - `type: "disabled"`

  - `name: string`

  - `skills: array of BetaManagedAgentsAnthropicSkill or BetaManagedAgentsCustomSkill`

    - `BetaManagedAgentsAnthropicSkill object`

      A resolved Anthropic-managed skill.

      - `type: "anthropic"`

      - `skill_id: string`

      - `version: string`

    - `BetaManagedAgentsCustomSkill object`

      A resolved user-created custom skill.

      - `type: "custom"`

      - `skill_id: string`

      - `version: string`

  - `system: string or null`

  - `tools: array of BetaManagedAgentsAgentToolset20260401 or BetaManagedAgentsMCPToolset or BetaManagedAgentsCustomTool`

    - `BetaManagedAgentsAgentToolset20260401 object`

      - `type: "agent_toolset_20260401"`

      - `configs: array of BetaManagedAgentsAgentToolConfig`

        - `BetaManagedAgentsBashToolConfig object`

          Configuration for the bash tool.

          - `type: "bash"`

          - `enabled: boolean`

          - `name: "bash"`

          - `permission_policy: BetaManagedAgentsAlwaysAllowPolicy or BetaManagedAgentsAlwaysAskPolicy or BetaManagedAgentsAutoPolicy`

            Permission policy for tool execution.

            - `BetaManagedAgentsAlwaysAllowPolicy object`

              Tool calls are automatically approved without user confirmation.

              - `type: "always_allow"`

            - `BetaManagedAgentsAlwaysAskPolicy object`

              Tool calls require user confirmation before execution.

              - `type: "always_ask"`

            - `BetaManagedAgentsAutoPolicy object`

              The server decides each tool call individually: it judges, from the tool, its input, and the session content so far, whether the call is safe to execute or high-risk, and evaluates it to allow when judged safe and to deny when judged high-risk. A call the server cannot reach a judgement on evaluates to ask, or for some causes to deny, for example when the organization is out of credits or has reached a spend limit.

              - `type: "auto"`

        - `BetaManagedAgentsEditToolConfig object`

          Configuration for the edit tool.

          - `type: "edit"`

          - `enabled: boolean`

          - `name: "edit"`

          - `permission_policy: BetaManagedAgentsAlwaysAllowPolicy or BetaManagedAgentsAlwaysAskPolicy or BetaManagedAgentsAutoPolicy`

            Permission policy for tool execution.

            - `BetaManagedAgentsAlwaysAllowPolicy object`

              Tool calls are automatically approved without user confirmation.

            - `BetaManagedAgentsAlwaysAskPolicy object`

              Tool calls require user confirmation before execution.

            - `BetaManagedAgentsAutoPolicy object`

              The server decides each tool call individually: it judges, from the tool, its input, and the session content so far, whether the call is safe to execute or high-risk, and evaluates it to allow when judged safe and to deny when judged high-risk. A call the server cannot reach a judgement on evaluates to ask, or for some causes to deny, for example when the organization is out of credits or has reached a spend limit.

        - `BetaManagedAgentsReadToolConfig object`

          Configuration for the read tool.

          - `type: "read"`

          - `enabled: boolean`

          - `name: "read"`

          - `permission_policy: BetaManagedAgentsAlwaysAllowPolicy or BetaManagedAgentsAlwaysAskPolicy or BetaManagedAgentsAutoPolicy`

            Permission policy for tool execution.

            - `BetaManagedAgentsAlwaysAllowPolicy object`

              Tool calls are automatically approved without user confirmation.

            - `BetaManagedAgentsAlwaysAskPolicy object`

              Tool calls require user confirmation before execution.

            - `BetaManagedAgentsAutoPolicy object`

              The server decides each tool call individually: it judges, from the tool, its input, and the session content so far, whether the call is safe to execute or high-risk, and evaluates it to allow when judged safe and to deny when judged high-risk. A call the server cannot reach a judgement on evaluates to ask, or for some causes to deny, for example when the organization is out of credits or has reached a spend limit.

        - `BetaManagedAgentsWriteToolConfig object`

          Configuration for the write tool.

          - `type: "write"`

          - `enabled: boolean`

          - `name: "write"`

          - `permission_policy: BetaManagedAgentsAlwaysAllowPolicy or BetaManagedAgentsAlwaysAskPolicy or BetaManagedAgentsAutoPolicy`

            Permission policy for tool execution.

            - `BetaManagedAgentsAlwaysAllowPolicy object`

              Tool calls are automatically approved without user confirmation.

            - `BetaManagedAgentsAlwaysAskPolicy object`

              Tool calls require user confirmation before execution.

            - `BetaManagedAgentsAutoPolicy object`

              The server decides each tool call individually: it judges, from the tool, its input, and the session content so far, whether the call is safe to execute or high-risk, and evaluates it to allow when judged safe and to deny when judged high-risk. A call the server cannot reach a judgement on evaluates to ask, or for some causes to deny, for example when the organization is out of credits or has reached a spend limit.

        - `BetaManagedAgentsGlobToolConfig object`

          Configuration for the glob tool.

          - `type: "glob"`

          - `enabled: boolean`

          - `name: "glob"`

          - `permission_policy: BetaManagedAgentsAlwaysAllowPolicy or BetaManagedAgentsAlwaysAskPolicy or BetaManagedAgentsAutoPolicy`

            Permission policy for tool execution.

            - `BetaManagedAgentsAlwaysAllowPolicy object`

              Tool calls are automatically approved without user confirmation.

            - `BetaManagedAgentsAlwaysAskPolicy object`

              Tool calls require user confirmation before execution.

            - `BetaManagedAgentsAutoPolicy object`

              The server decides each tool call individually: it judges, from the tool, its input, and the session content so far, whether the call is safe to execute or high-risk, and evaluates it to allow when judged safe and to deny when judged high-risk. A call the server cannot reach a judgement on evaluates to ask, or for some causes to deny, for example when the organization is out of credits or has reached a spend limit.

        - `BetaManagedAgentsGrepToolConfig object`

          Configuration for the grep tool.

          - `type: "grep"`

          - `enabled: boolean`

          - `name: "grep"`

          - `permission_policy: BetaManagedAgentsAlwaysAllowPolicy or BetaManagedAgentsAlwaysAskPolicy or BetaManagedAgentsAutoPolicy`

            Permission policy for tool execution.

            - `BetaManagedAgentsAlwaysAllowPolicy object`

              Tool calls are automatically approved without user confirmation.

            - `BetaManagedAgentsAlwaysAskPolicy object`

              Tool calls require user confirmation before execution.

            - `BetaManagedAgentsAutoPolicy object`

              The server decides each tool call individually: it judges, from the tool, its input, and the session content so far, whether the call is safe to execute or high-risk, and evaluates it to allow when judged safe and to deny when judged high-risk. A call the server cannot reach a judgement on evaluates to ask, or for some causes to deny, for example when the organization is out of credits or has reached a spend limit.

        - `BetaManagedAgentsWebFetchToolConfig object`

          Configuration for the web_fetch tool.

          - `type: "web_fetch"`

          - `enabled: boolean`

          - `name: "web_fetch"`

          - `permission_policy: BetaManagedAgentsAlwaysAllowPolicy or BetaManagedAgentsAlwaysAskPolicy or BetaManagedAgentsAutoPolicy`

            Permission policy for tool execution.

            - `BetaManagedAgentsAlwaysAllowPolicy object`

              Tool calls are automatically approved without user confirmation.

            - `BetaManagedAgentsAlwaysAskPolicy object`

              Tool calls require user confirmation before execution.

            - `BetaManagedAgentsAutoPolicy object`

              The server decides each tool call individually: it judges, from the tool, its input, and the session content so far, whether the call is safe to execute or high-risk, and evaluates it to allow when judged safe and to deny when judged high-risk. A call the server cannot reach a judgement on evaluates to ask, or for some causes to deny, for example when the organization is out of credits or has reached a spend limit.

          - `url_sources: BetaManagedAgentsWebFetchURLSources or null`

            Which sources contribute URLs the tool may fetch, always in the object form. Null when not set, which allows every source.

            - `client_tool_results: BetaManagedAgentsWebFetchURLSourceToolFilter or null`

              Which custom tools' results contribute URLs that may be fetched. Null when not set, which allows every custom tool's results.

              - `BetaManagedAgentsWebFetchURLSourceAll object`

                Every URL from this source may be fetched. This is the default.

                - `type: "all"`

              - `BetaManagedAgentsWebFetchURLSourceNone object`

                This source contributes no URLs that may be fetched.

                - `type: "none"`

              - `BetaManagedAgentsWebFetchURLSourceOnly object`

                Only the named tools' results contribute URLs that may be fetched.

                - `type: "only"`

                - `tools: array of BetaManagedAgentsWebFetchURLSourceToolReference`

                  The tools whose results contribute. Between 1 and 128 entries, each with a different name. An empty list is rejected; use "none" to allow no tool's results.

                  - `type: "tool_reference"`

                    Must be "tool_reference".

                  - `name: string`

                    Name of the tool. Compared exactly, so upper and lower case letters are different.

                    minLength: 1, maxLength: 128

              - `BetaManagedAgentsWebFetchURLSourceExcept object`

                Every tool's results contribute URLs that may be fetched, except the named tools' results.

                - `type: "except"`

                - `tools: array of BetaManagedAgentsWebFetchURLSourceToolReference`

                  The tools whose results do not contribute. Between 1 and 128 entries, each with a different name. An empty list is rejected; use "all" to leave out no tool's results.

                  - `type: "tool_reference"`

                    Must be "tool_reference".

                  - `name: string`

                    Name of the tool. Compared exactly, so upper and lower case letters are different.

                    minLength: 1, maxLength: 128

            - `server_tool_results: BetaManagedAgentsWebFetchURLSourceToolFilter or null`

              Which of the web_search and web_fetch tools' results contribute URLs that may be fetched. Null when not set, which allows both.

            - `user_input: BetaManagedAgentsWebFetchURLSourceUserInput or null`

              Whether URLs in the text of user messages may be fetched. Null when not set, which allows them.

              - `BetaManagedAgentsWebFetchURLSourceAll object`

                Every URL from this source may be fetched. This is the default.

              - `BetaManagedAgentsWebFetchURLSourceNone object`

                This source contributes no URLs that may be fetched.

          - `allowed_domains: optional array of string`

          - `blocked_domains: optional array of string`

          - `max_content_tokens: optional number or null`

            format: int32

        - `BetaManagedAgentsWebSearchToolConfig object`

          Configuration for the web_search tool.

          - `type: "web_search"`

          - `enabled: boolean`

          - `name: "web_search"`

          - `permission_policy: BetaManagedAgentsAlwaysAllowPolicy or BetaManagedAgentsAlwaysAskPolicy or BetaManagedAgentsAutoPolicy`

            Permission policy for tool execution.

            - `BetaManagedAgentsAlwaysAllowPolicy object`

              Tool calls are automatically approved without user confirmation.

            - `BetaManagedAgentsAlwaysAskPolicy object`

              Tool calls require user confirmation before execution.

            - `BetaManagedAgentsAutoPolicy object`

              The server decides each tool call individually: it judges, from the tool, its input, and the session content so far, whether the call is safe to execute or high-risk, and evaluates it to allow when judged safe and to deny when judged high-risk. A call the server cannot reach a judgement on evaluates to ask, or for some causes to deny, for example when the organization is out of credits or has reached a spend limit.

          - `allowed_domains: optional array of string`

          - `blocked_domains: optional array of string`

          - `user_location: optional BetaManagedAgentsUserLocation or null`

            Approximate user location for search result localization.

            - `type: "approximate"`

              Location precision. Only "approximate" is supported.

            - `city: optional string or null`

              City name.

              minLength: 1, maxLength: 255

            - `country: optional string or null`

              Two-letter ISO 3166-1 country code, uppercase.

              pattern: ^[A-Z]{2}$

            - `region: optional string or null`

              Region or state name.

              minLength: 1, maxLength: 255

            - `timezone: optional string or null`

              IANA timezone identifier, e.g. "America/Los_Angeles".

              minLength: 1, maxLength: 255

      - `default_config: BetaManagedAgentsAgentToolsetDefaultConfig`

        Resolved default configuration for agent tools.

        - `enabled: boolean`

        - `permission_policy: BetaManagedAgentsAlwaysAllowPolicy or BetaManagedAgentsAlwaysAskPolicy or BetaManagedAgentsAutoPolicy`

          Permission policy for tool execution.

          - `BetaManagedAgentsAlwaysAllowPolicy object`

            Tool calls are automatically approved without user confirmation.

          - `BetaManagedAgentsAlwaysAskPolicy object`

            Tool calls require user confirmation before execution.

          - `BetaManagedAgentsAutoPolicy object`

            The server decides each tool call individually: it judges, from the tool, its input, and the session content so far, whether the call is safe to execute or high-risk, and evaluates it to allow when judged safe and to deny when judged high-risk. A call the server cannot reach a judgement on evaluates to ask, or for some causes to deny, for example when the organization is out of credits or has reached a spend limit.

    - `BetaManagedAgentsMCPToolset object`

      - `type: "mcp_toolset"`

      - `configs: array of BetaManagedAgentsMCPToolConfig`

        - `enabled: boolean`

        - `name: string`

        - `permission_policy: BetaManagedAgentsAlwaysAllowPolicy or BetaManagedAgentsAlwaysAskPolicy or BetaManagedAgentsAutoPolicy`

          Permission policy for tool execution.

          - `BetaManagedAgentsAlwaysAllowPolicy object`

            Tool calls are automatically approved without user confirmation.

          - `BetaManagedAgentsAlwaysAskPolicy object`

            Tool calls require user confirmation before execution.

          - `BetaManagedAgentsAutoPolicy object`

            The server decides each tool call individually: it judges, from the tool, its input, and the session content so far, whether the call is safe to execute or high-risk, and evaluates it to allow when judged safe and to deny when judged high-risk. A call the server cannot reach a judgement on evaluates to ask, or for some causes to deny, for example when the organization is out of credits or has reached a spend limit.

      - `default_config: BetaManagedAgentsMCPToolsetDefaultConfig`

        Resolved default configuration for all tools from an MCP server.

        - `enabled: boolean`

        - `permission_policy: BetaManagedAgentsAlwaysAllowPolicy or BetaManagedAgentsAlwaysAskPolicy or BetaManagedAgentsAutoPolicy`

          Permission policy for tool execution.

          - `BetaManagedAgentsAlwaysAllowPolicy object`

            Tool calls are automatically approved without user confirmation.

          - `BetaManagedAgentsAlwaysAskPolicy object`

            Tool calls require user confirmation before execution.

          - `BetaManagedAgentsAutoPolicy object`

            The server decides each tool call individually: it judges, from the tool, its input, and the session content so far, whether the call is safe to execute or high-risk, and evaluates it to allow when judged safe and to deny when judged high-risk. A call the server cannot reach a judgement on evaluates to ask, or for some causes to deny, for example when the organization is out of credits or has reached a spend limit.

      - `mcp_server_name: string`

    - `BetaManagedAgentsCustomTool object`

      A custom tool as returned in API responses.

      - `type: "custom"`

      - `description: string`

      - `input_schema: BetaManagedAgentsCustomToolInputSchema`

        JSON Schema for custom tool input parameters.

        - `type: "object"`

        - `properties: optional map[unknown] or null`

        - `required: optional array of string or null`

      - `name: string`

      - `permission_policy: optional BetaManagedAgentsAlwaysAllowPolicy or BetaManagedAgentsAlwaysAskPolicy or BetaManagedAgentsAutoPolicy`

        Permission policy for this tool. Can be absent when none was set, which means always_allow.

        - `BetaManagedAgentsAlwaysAllowPolicy object`

          Tool calls are automatically approved without user confirmation.

        - `BetaManagedAgentsAlwaysAskPolicy object`

          Tool calls require user confirmation before execution.

        - `BetaManagedAgentsAutoPolicy object`

          The server decides each tool call individually: it judges, from the tool, its input, and the session content so far, whether the call is safe to execute or high-risk, and evaluates it to allow when judged safe and to deny when judged high-risk. A call the server cannot reach a judgement on evaluates to ask, or for some causes to deny, for example when the organization is out of credits or has reached a spend limit.

  - `updated_at: string`

    A timestamp in RFC 3339 format

    format: date-time

  - `version: number`

    The agent's current version. Starts at 1 and increments when the agent is modified.

    format: int32

- `next_page: optional string or null`

  Opaque cursor for the next page. Null when no more results.

#### Example

```bash
curl https://api.anthropic.com/v1/agents/$AGENT_ID/versions \
    -H 'anthropic-version: 2026-10-21' \
    -H 'anthropic-beta: managed-agents-2026-04-01' \
    -H "Authorization: Bearer $ANTHROPIC_API_KEY"
```

##### Response (200)

```json
{
  "data": [
    {
      "id": "agent_011CZkYpogX7uDKUyvBTophP",
      "archived_at": null,
      "created_at": "2026-03-15T10:00:00Z",
      "description": "A general-purpose starter agent.",
      "execution_identity": {
        "type": "service_account"
      },
      "mcp_servers": [
        {
          "name": "example-mcp",
          "type": "url",
          "url": "https://example-server.modelcontextprotocol.io/sse"
        }
      ],
      "metadata": {
        "foo": "bar"
      },
      "model": {
        "id": "claude-opus-5-5",
        "effort": {
          "type": "low"
        },
        "inference_geo": "inference_geo",
        "speed": "standard"
      },
      "multiagent": null,
      "name": "My First Agent",
      "skills": [
        {
          "skill_id": "xlsx",
          "type": "anthropic",
          "version": "1"
        },
        {
          "skill_id": "skill_011CZkZFNu9hAbo3jZPRgTmx",
          "type": "custom",
          "version": "2"
        }
      ],
      "system": "You are a general-purpose agent that can research, write code, run commands, and use connected tools to complete the user's task end to end.",
      "tools": [
        {
          "configs": [],
          "default_config": {
            "enabled": true,
            "permission_policy": {
              "type": "always_ask"
            }
          },
          "type": "agent_toolset_20260401"
        }
      ],
      "type": "agent",
      "updated_at": "2026-03-15T10:00:00Z",
      "version": 1
    }
  ],
  "next_page": "next_page"
}
```

#### Example (Claude Platform on AWS)

```bash
curl https://aws-external-anthropic.$AWS_REGION.api.aws/v1/agents/$AGENT_ID/versions \
    -H 'anthropic-version: 2026-10-21' \
    -H 'anthropic-beta: managed-agents-2026-04-01' \
    --aws-sigv4 "aws:amz:$AWS_REGION:aws-external-anthropic" \
    --user "$AWS_ACCESS_KEY_ID:$AWS_SECRET_ACCESS_KEY" \
    -H "x-amz-security-token: $AWS_SESSION_TOKEN" \
    -H "anthropic-workspace-id: $ANTHROPIC_AWS_WORKSPACE_ID"
```

#### Example (Google Cloud, Anthropic managed)

```bash
curl https://claude.googleapis.com/v1/projects/$ANTHROPIC_GOOGLE_CLOUD_PROJECT/locations/global/workspaces/$ANTHROPIC_GOOGLE_CLOUD_WORKSPACE_ID/invoke/v1/agents/$AGENT_ID/versions \
    -H 'anthropic-version: 2026-10-21' \
    -H 'anthropic-beta: managed-agents-2026-04-01' \
    -H "Authorization: Bearer $(gcloud auth application-default print-access-token)"
```

## Beta › Environments

### Create Environment

**POST** `/v1/environments`

Create a new environment with the specified configuration.

#### Headers

- `"anthropic-version": optional string`

  The version of the Claude API you want to use.

  Read more about versioning and our version history [here](https://platform.claude.com/docs/en/api/versioning?sdk=http).

- `"anthropic-beta": optional array of AnthropicBeta`

  Optional header to specify the beta version(s) you want to use.

  - `string`

  - `"computer-use-2024-10-22"`

  - `"computer-use-2025-01-24"`

  - `"output-128k-2025-02-19"`

  - `"mcp-client-2025-04-04"`

  - `"mcp-client-2025-11-20"`

  - `"dev-full-thinking-2025-05-14"`

  - `"interleaved-thinking-2025-05-14"`

  - `"code-execution-2025-05-22"`

  - `"context-1m-2025-08-07"`

  - `"context-management-2025-06-27"`

  - `"model-context-window-exceeded-2025-08-26"`

  - `"fast-mode-2026-02-01"`

  - `"output-300k-2026-03-24"`

  - `"user-profiles-2026-03-24"`

  - `"user-profiles-2026-08-18"`

  - `"user-profiles-2026-09-04"`

  - `"advisor-tool-2026-03-01"`

  - `"managed-agents-2026-04-01"`

  - `"dreaming-2026-04-21"`

  - `"thinking-token-count-2026-05-13"`

  - `"server-side-fallback-2026-06-01"`

  - `"server-side-fallback-2026-07-01"`

  - `"fallback-credit-2026-06-01"`

  - `"fallback-credit-2026-07-01"`

  - `"agent-memory-2026-07-22"`

  - `"mid-conversation-tool-changes-2026-07-01"`

  - `"compact-2026-01-12"`

  - `"computer-use-2025-11-24"`

  - `"mcp-tunnels-2026-06-22"`

  - `"structured-outputs-2025-11-13"`

  - `"task-budgets-2026-03-13"`

  - `"thinking-display-updates-2026-08-18"`

  - `"mid-conversation-output-config-2026-07-01"`

  - `"thinking-binding-controls-2026-08-01"`

  - `"mid-conversation-system-clear-at-2026-08-21"`

  - `"compact-2026-09-04"`

  - `"inline-tools-2026-09-15"`

  - `"mcp-client-2026-09-15"`

  - `"ce-plugins-2026-09-01"`

  - `"spend-limit-reads-2026-09-26"`

  - `"telemetry-destinations-2026-08-11"`

  - `"webhooks-2026-10-07"`

  - `"admin-user-sign-out-2026-10-08"`

  - `"message-threads-2026-08-12"`

  - `"analytics-usage-cost-2026-08-24"`

  - `"experimental-claude-tag-2026-10-21"`

  - `"admin-ip-allowlist-2026-10-22"`

  - `"ce-claude-code-managed-settings-2026-10-06"`

  - `"ce-connectors-2026-09-16"`

  - `"ce-project-tags-2026-10-09"`

  - `"efs-2026-10-01"`

  - `"google-managed-data-controls-2026-09-01"`

  - `"mcp-client-2026-11-21"`

  - `"platform-efs-attestation-2026-11-05"`

  - `"resumption-2026-10-08"`

  - `"thinking-display-titles-2026-12-01"`

  - `"user-profiles-billing-2026-10-01"`

- `"anthropic-workspace-id": optional string`

  Optional header to select the Workspace for this request. The value is a Workspace ID (for example, `wrkspc_011CZkZaBF1tNoB5wlCeusgy`).

  Only needed for credentials that can act on more than one Workspace. A credential that belongs to a specific Workspace may omit it; if sent, it must match that Workspace.

#### Body parameters

- `name: string`

  Human-readable name for the environment

  minLength: 1, maxLength: 256

- `config: optional BetaCloudConfigParams or BetaSelfHostedConfigParams or null`

  Environment configuration

  - `BetaCloudConfigParams object`

    Request params for `cloud` environment configuration.

    Fields default to null; on update, omitted fields preserve the
    existing value.

    - `type: "cloud"`

      Environment type

    - `networking: optional BetaUnrestrictedNetwork or BetaLimitedNetworkParams or null`

      Network configuration policy. Omit on update to preserve the existing value.

      - `BetaUnrestrictedNetwork object`

        Unrestricted network access.

        - `type: "unrestricted"`

          Network policy type

      - `BetaLimitedNetworkParams object`

        Limited network request params.

        Fields default to null; on update, omitted fields preserve the
        existing value.

        - `type: "limited"`

          Network policy type

        - `allow_mcp_servers: optional boolean or null`

          Permits outbound access to MCP server endpoints configured on the agent, beyond those listed in the `allowed_hosts` array. Defaults to `false`.

        - `allow_package_managers: optional boolean or null`

          Permits outbound access to public package registries (PyPI, npm, etc.) beyond those listed in the `allowed_hosts` array. Defaults to `false` on creation. Must be `true` when `packages` are specified.

        - `allowed_hosts: optional array of string or null`

          Specifies domains the container can reach.

    - `packages: optional BetaPackagesParams or null`

      Package manager configuration. Under `limited` networking, requires `networking.allow_package_managers` to be `true`. Omit on update to preserve the existing value.

      - `type: optional "packages"`

        Package configuration type

        default: packages

      - `apt: optional array of string or null`

        Ubuntu/Debian packages to install

      - `cargo: optional array of string or null`

        Rust packages to install

      - `gem: optional array of string or null`

        Ruby packages to install

      - `go: optional array of string or null`

        Go packages to install

      - `npm: optional array of string or null`

        Node.js packages to install

      - `pip: optional array of string or null`

        Python packages to install

  - `BetaSelfHostedConfigParams object`

    Request params for `self_hosted` environment configuration.

    - `type: "self_hosted"`

      Environment type

- `description: optional string or null`

  Optional description of the environment

  maxLength: 1024

- `metadata: optional map[string]`

  User-provided metadata key-value pairs

- `scope: optional "organization" or "account" or null`

  The visibility scope for this environment. 'organization' makes the environment visible to all accounts. 'account' restricts visibility to the owning account only. API organizations support only 'organization'; 'account' is rejected. If not specified, defaults based on organization type.

  - `"organization"`

  - `"account"`

#### Returns

- `BetaEnvironment object`

  Unified Environment resource for both cloud and self-hosted environments.

  - `type: "environment"`

    The type of object (always 'environment')

    default: environment

  - `id: string`

    Environment identifier (e.g., 'env_...')

  - `archived_at: string or null`

    RFC 3339 timestamp when environment was archived, or null if not archived

  - `config: BetaCloudConfig or BetaSelfHostedConfig`

    Environment configuration (either Anthropic Cloud or self-hosted)

    - `BetaCloudConfig object`

      `cloud` environment configuration.

      - `type: "cloud"`

        Environment type

      - `networking: BetaUnrestrictedNetwork or BetaLimitedNetwork`

        Network configuration policy.

        - `BetaUnrestrictedNetwork object`

          Unrestricted network access.

          - `type: "unrestricted"`

            Network policy type

        - `BetaLimitedNetwork object`

          Limited network access.

          - `type: "limited"`

            Network policy type

          - `allow_mcp_servers: boolean`

            Permits outbound access to MCP server endpoints configured on the agent, beyond those listed in the `allowed_hosts` array.

          - `allow_package_managers: boolean`

            Permits outbound access to public package registries (PyPI, npm, etc.) beyond those listed in the `allowed_hosts` array.

          - `allowed_hosts: array of string`

            Specifies domains the container can reach.

      - `packages: BetaPackages`

        Package manager configuration.

        - `type: optional "packages"`

          Package configuration type

          default: packages

        - `apt: array of string`

          Ubuntu/Debian packages to install

        - `cargo: array of string`

          Rust packages to install

        - `gem: array of string`

          Ruby packages to install

        - `go: array of string`

          Go packages to install

        - `npm: array of string`

          Node.js packages to install

        - `pip: array of string`

          Python packages to install

    - `BetaSelfHostedConfig object`

      Configuration for self-hosted environments.

      - `type: "self_hosted"`

        Environment type

  - `created_at: string`

    RFC 3339 timestamp when environment was created

  - `description: string or null`

    User-provided description for the environment; null when unset

  - `metadata: map[string]`

    User-provided metadata key-value pairs

  - `name: string`

    Human-readable name for the environment

  - `updated_at: string`

    RFC 3339 timestamp when environment was last updated

  - `scope: optional "organization" or "account"`

    The visibility scope for this environment. 'organization' means visible to all accounts. 'account' means visible only to the owning account.

    - `"organization"`

    - `"account"`

#### Errors

Any method can also return the general [HTTP errors](https://platform.claude.com/docs/en/api/errors?sdk=http).

Each code below is the value of `error.details.error_code` in the response body.

- `claude_code_key_creator_not_member` (HTTP status 400)

  The API key belongs to the Claude Code workspace, and the user who created it is no longer a member of the organization or of that workspace.

- `organization_on_hold` (HTTP status 400)

  Anthropic has disabled the organization for trust and safety reasons. An organization disabled for any other reason, such as billing, does not get this code. `appeal_url`, when present, is where the organization can appeal.

- `environment_create_disabled` (HTTP status 403)

  Anthropic has turned off creating environments for this organization. Existing environments still work.

#### Example

```bash
curl https://api.anthropic.com/v1/environments \
    -H 'Content-Type: application/json' \
    -H 'anthropic-version: 2026-10-21' \
    -H 'anthropic-beta: managed-agents-2026-04-01' \
    -H "Authorization: Bearer $ANTHROPIC_API_KEY" \
    -d '{
          "name": "python-data-analysis",
          "config": {
            "type": "cloud",
            "networking": {
              "type": "limited",
              "allow_package_managers": true,
              "allowed_hosts": [
                "api.example.com"
              ]
            },
            "packages": {
              "pip": [
                "pandas",
                "numpy"
              ]
            }
          },
          "description": "Python environment with data-analysis packages."
        }'
```

##### Response (200)

```json
{
  "id": "env_011CZkZ9X2dpNyB7HsEFoRfW",
  "archived_at": null,
  "config": {
    "networking": {
      "allow_mcp_servers": false,
      "allow_package_managers": true,
      "allowed_hosts": [
        "api.example.com"
      ],
      "type": "limited"
    },
    "packages": {
      "apt": [],
      "cargo": [],
      "gem": [],
      "go": [],
      "npm": [],
      "pip": [
        "pandas",
        "numpy"
      ],
      "type": "packages"
    },
    "type": "cloud"
  },
  "created_at": "2026-03-15T10:00:00Z",
  "description": "Python environment with data-analysis packages.",
  "metadata": {},
  "name": "python-data-analysis",
  "type": "environment",
  "updated_at": "2026-03-15T10:00:00Z",
  "scope": "organization"
}
```

#### Example (Claude Platform on AWS)

```bash
curl https://aws-external-anthropic.$AWS_REGION.api.aws/v1/environments \
    -H 'Content-Type: application/json' \
    -H 'anthropic-version: 2026-10-21' \
    -H 'anthropic-beta: managed-agents-2026-04-01' \
    --aws-sigv4 "aws:amz:$AWS_REGION:aws-external-anthropic" \
    --user "$AWS_ACCESS_KEY_ID:$AWS_SECRET_ACCESS_KEY" \
    -H "x-amz-security-token: $AWS_SESSION_TOKEN" \
    -H "anthropic-workspace-id: $ANTHROPIC_AWS_WORKSPACE_ID" \
    -d '{
          "name": "python-data-analysis",
          "config": {
            "type": "cloud",
            "networking": {
              "type": "limited",
              "allow_package_managers": true,
              "allowed_hosts": [
                "api.example.com"
              ]
            },
            "packages": {
              "pip": [
                "pandas",
                "numpy"
              ]
            }
          },
          "description": "Python environment with data-analysis packages."
        }'
```

#### Example (Google Cloud, Anthropic managed)

```bash
curl https://claude.googleapis.com/v1/projects/$ANTHROPIC_GOOGLE_CLOUD_PROJECT/locations/global/workspaces/$ANTHROPIC_GOOGLE_CLOUD_WORKSPACE_ID/invoke/v1/environments \
    -H 'Content-Type: application/json' \
    -H 'anthropic-version: 2026-10-21' \
    -H 'anthropic-beta: managed-agents-2026-04-01' \
    -H "Authorization: Bearer $(gcloud auth application-default print-access-token)" \
    -d '{
          "name": "python-data-analysis",
          "config": {
            "type": "cloud",
            "networking": {
              "type": "limited",
              "allow_package_managers": true,
              "allowed_hosts": [
                "api.example.com"
              ]
            },
            "packages": {
              "pip": [
                "pandas",
                "numpy"
              ]
            }
          },
          "description": "Python environment with data-analysis packages."
        }'
```

### List Environments

**GET** `/v1/environments`

List environments with pagination support.

#### Query parameters

- `include_archived: optional boolean`

  Include archived environments in the response

  default: false

- `limit: optional number`

  Maximum number of environments to return

  default: 20, minimum: 1, maximum: 1000

- `page: optional string`

  Opaque cursor from previous response for pagination. Pass the `next_page` value from the previous response.

#### Headers

- `"anthropic-version": optional string`

  The version of the Claude API you want to use.

  Read more about versioning and our version history [here](https://platform.claude.com/docs/en/api/versioning?sdk=http).

- `"anthropic-beta": optional array of AnthropicBeta`

  Optional header to specify the beta version(s) you want to use.

  - `string`

  - `"computer-use-2024-10-22"`

  - `"computer-use-2025-01-24"`

  - `"output-128k-2025-02-19"`

  - `"mcp-client-2025-04-04"`

  - `"mcp-client-2025-11-20"`

  - `"dev-full-thinking-2025-05-14"`

  - `"interleaved-thinking-2025-05-14"`

  - `"code-execution-2025-05-22"`

  - `"context-1m-2025-08-07"`

  - `"context-management-2025-06-27"`

  - `"model-context-window-exceeded-2025-08-26"`

  - `"fast-mode-2026-02-01"`

  - `"output-300k-2026-03-24"`

  - `"user-profiles-2026-03-24"`

  - `"user-profiles-2026-08-18"`

  - `"user-profiles-2026-09-04"`

  - `"advisor-tool-2026-03-01"`

  - `"managed-agents-2026-04-01"`

  - `"dreaming-2026-04-21"`

  - `"thinking-token-count-2026-05-13"`

  - `"server-side-fallback-2026-06-01"`

  - `"server-side-fallback-2026-07-01"`

  - `"fallback-credit-2026-06-01"`

  - `"fallback-credit-2026-07-01"`

  - `"agent-memory-2026-07-22"`

  - `"mid-conversation-tool-changes-2026-07-01"`

  - `"compact-2026-01-12"`

  - `"computer-use-2025-11-24"`

  - `"mcp-tunnels-2026-06-22"`

  - `"structured-outputs-2025-11-13"`

  - `"task-budgets-2026-03-13"`

  - `"thinking-display-updates-2026-08-18"`

  - `"mid-conversation-output-config-2026-07-01"`

  - `"thinking-binding-controls-2026-08-01"`

  - `"mid-conversation-system-clear-at-2026-08-21"`

  - `"compact-2026-09-04"`

  - `"inline-tools-2026-09-15"`

  - `"mcp-client-2026-09-15"`

  - `"ce-plugins-2026-09-01"`

  - `"spend-limit-reads-2026-09-26"`

  - `"telemetry-destinations-2026-08-11"`

  - `"webhooks-2026-10-07"`

  - `"admin-user-sign-out-2026-10-08"`

  - `"message-threads-2026-08-12"`

  - `"analytics-usage-cost-2026-08-24"`

  - `"experimental-claude-tag-2026-10-21"`

  - `"admin-ip-allowlist-2026-10-22"`

  - `"ce-claude-code-managed-settings-2026-10-06"`

  - `"ce-connectors-2026-09-16"`

  - `"ce-project-tags-2026-10-09"`

  - `"efs-2026-10-01"`

  - `"google-managed-data-controls-2026-09-01"`

  - `"mcp-client-2026-11-21"`

  - `"platform-efs-attestation-2026-11-05"`

  - `"resumption-2026-10-08"`

  - `"thinking-display-titles-2026-12-01"`

  - `"user-profiles-billing-2026-10-01"`

- `"anthropic-workspace-id": optional string`

  Optional header to select the Workspace for this request. The value is a Workspace ID (for example, `wrkspc_011CZkZaBF1tNoB5wlCeusgy`).

  Only needed for credentials that can act on more than one Workspace. A credential that belongs to a specific Workspace may omit it; if sent, it must match that Workspace.

#### Returns

- `data: array of BetaEnvironment`

  List of environments.

  - `type: "environment"`

    The type of object (always 'environment')

    default: environment

  - `id: string`

    Environment identifier (e.g., 'env_...')

  - `archived_at: string or null`

    RFC 3339 timestamp when environment was archived, or null if not archived

  - `config: BetaCloudConfig or BetaSelfHostedConfig`

    Environment configuration (either Anthropic Cloud or self-hosted)

    - `BetaCloudConfig object`

      `cloud` environment configuration.

      - `type: "cloud"`

        Environment type

      - `networking: BetaUnrestrictedNetwork or BetaLimitedNetwork`

        Network configuration policy.

        - `BetaUnrestrictedNetwork object`

          Unrestricted network access.

          - `type: "unrestricted"`

            Network policy type

        - `BetaLimitedNetwork object`

          Limited network access.

          - `type: "limited"`

            Network policy type

          - `allow_mcp_servers: boolean`

            Permits outbound access to MCP server endpoints configured on the agent, beyond those listed in the `allowed_hosts` array.

          - `allow_package_managers: boolean`

            Permits outbound access to public package registries (PyPI, npm, etc.) beyond those listed in the `allowed_hosts` array.

          - `allowed_hosts: array of string`

            Specifies domains the container can reach.

      - `packages: BetaPackages`

        Package manager configuration.

        - `type: optional "packages"`

          Package configuration type

          default: packages

        - `apt: array of string`

          Ubuntu/Debian packages to install

        - `cargo: array of string`

          Rust packages to install

        - `gem: array of string`

          Ruby packages to install

        - `go: array of string`

          Go packages to install

        - `npm: array of string`

          Node.js packages to install

        - `pip: array of string`

          Python packages to install

    - `BetaSelfHostedConfig object`

      Configuration for self-hosted environments.

      - `type: "self_hosted"`

        Environment type

  - `created_at: string`

    RFC 3339 timestamp when environment was created

  - `description: string or null`

    User-provided description for the environment; null when unset

  - `metadata: map[string]`

    User-provided metadata key-value pairs

  - `name: string`

    Human-readable name for the environment

  - `updated_at: string`

    RFC 3339 timestamp when environment was last updated

  - `scope: optional "organization" or "account"`

    The visibility scope for this environment. 'organization' means visible to all accounts. 'account' means visible only to the owning account.

    - `"organization"`

    - `"account"`

- `next_page: string or null`

  Token for fetching the next page of results. If `null`, there are no more results available. Pass this value to the `page` parameter in the next request.

#### Errors

Any method can also return the general [HTTP errors](https://platform.claude.com/docs/en/api/errors?sdk=http).

Each code below is the value of `error.details.error_code` in the response body.

- `claude_code_key_creator_not_member` (HTTP status 400)

  The API key belongs to the Claude Code workspace, and the user who created it is no longer a member of the organization or of that workspace.

- `organization_on_hold` (HTTP status 400)

  Anthropic has disabled the organization for trust and safety reasons. An organization disabled for any other reason, such as billing, does not get this code. `appeal_url`, when present, is where the organization can appeal.

#### Example

```bash
curl https://api.anthropic.com/v1/environments \
    -H 'anthropic-version: 2026-10-21' \
    -H 'anthropic-beta: managed-agents-2026-04-01' \
    -H "Authorization: Bearer $ANTHROPIC_API_KEY"
```

##### Response (200)

```json
{
  "data": [
    {
      "id": "env_011CZkZ9X2dpNyB7HsEFoRfW",
      "archived_at": null,
      "config": {
        "networking": {
          "allow_mcp_servers": false,
          "allow_package_managers": true,
          "allowed_hosts": [
            "api.example.com"
          ],
          "type": "limited"
        },
        "packages": {
          "apt": [],
          "cargo": [],
          "gem": [],
          "go": [],
          "npm": [],
          "pip": [
            "pandas",
            "numpy"
          ],
          "type": "packages"
        },
        "type": "cloud"
      },
      "created_at": "2026-03-15T10:00:00Z",
      "description": "Python environment with data-analysis packages.",
      "metadata": {},
      "name": "python-data-analysis",
      "type": "environment",
      "updated_at": "2026-03-15T10:00:00Z",
      "scope": "organization"
    }
  ],
  "next_page": "page_MjAyNS0wNS0xNFQwMDowMDowMFo="
}
```

#### Example (Claude Platform on AWS)

```bash
curl https://aws-external-anthropic.$AWS_REGION.api.aws/v1/environments \
    -H 'anthropic-version: 2026-10-21' \
    -H 'anthropic-beta: managed-agents-2026-04-01' \
    --aws-sigv4 "aws:amz:$AWS_REGION:aws-external-anthropic" \
    --user "$AWS_ACCESS_KEY_ID:$AWS_SECRET_ACCESS_KEY" \
    -H "x-amz-security-token: $AWS_SESSION_TOKEN" \
    -H "anthropic-workspace-id: $ANTHROPIC_AWS_WORKSPACE_ID"
```

#### Example (Google Cloud, Anthropic managed)

```bash
curl https://claude.googleapis.com/v1/projects/$ANTHROPIC_GOOGLE_CLOUD_PROJECT/locations/global/workspaces/$ANTHROPIC_GOOGLE_CLOUD_WORKSPACE_ID/invoke/v1/environments \
    -H 'anthropic-version: 2026-10-21' \
    -H 'anthropic-beta: managed-agents-2026-04-01' \
    -H "Authorization: Bearer $(gcloud auth application-default print-access-token)"
```

### Get Environment

**GET** `/v1/environments/{environment_id}`

Retrieve a specific environment by ID.

#### Path parameters

- `environment_id: string`

#### Headers

- `"anthropic-version": optional string`

  The version of the Claude API you want to use.

  Read more about versioning and our version history [here](https://platform.claude.com/docs/en/api/versioning?sdk=http).

- `"anthropic-beta": optional array of AnthropicBeta`

  Optional header to specify the beta version(s) you want to use.

  - `string`

  - `"computer-use-2024-10-22"`

  - `"computer-use-2025-01-24"`

  - `"output-128k-2025-02-19"`

  - `"mcp-client-2025-04-04"`

  - `"mcp-client-2025-11-20"`

  - `"dev-full-thinking-2025-05-14"`

  - `"interleaved-thinking-2025-05-14"`

  - `"code-execution-2025-05-22"`

  - `"context-1m-2025-08-07"`

  - `"context-management-2025-06-27"`

  - `"model-context-window-exceeded-2025-08-26"`

  - `"fast-mode-2026-02-01"`

  - `"output-300k-2026-03-24"`

  - `"user-profiles-2026-03-24"`

  - `"user-profiles-2026-08-18"`

  - `"user-profiles-2026-09-04"`

  - `"advisor-tool-2026-03-01"`

  - `"managed-agents-2026-04-01"`

  - `"dreaming-2026-04-21"`

  - `"thinking-token-count-2026-05-13"`

  - `"server-side-fallback-2026-06-01"`

  - `"server-side-fallback-2026-07-01"`

  - `"fallback-credit-2026-06-01"`

  - `"fallback-credit-2026-07-01"`

  - `"agent-memory-2026-07-22"`

  - `"mid-conversation-tool-changes-2026-07-01"`

  - `"compact-2026-01-12"`

  - `"computer-use-2025-11-24"`

  - `"mcp-tunnels-2026-06-22"`

  - `"structured-outputs-2025-11-13"`

  - `"task-budgets-2026-03-13"`

  - `"thinking-display-updates-2026-08-18"`

  - `"mid-conversation-output-config-2026-07-01"`

  - `"thinking-binding-controls-2026-08-01"`

  - `"mid-conversation-system-clear-at-2026-08-21"`

  - `"compact-2026-09-04"`

  - `"inline-tools-2026-09-15"`

  - `"mcp-client-2026-09-15"`

  - `"ce-plugins-2026-09-01"`

  - `"spend-limit-reads-2026-09-26"`

  - `"telemetry-destinations-2026-08-11"`

  - `"webhooks-2026-10-07"`

  - `"admin-user-sign-out-2026-10-08"`

  - `"message-threads-2026-08-12"`

  - `"analytics-usage-cost-2026-08-24"`

  - `"experimental-claude-tag-2026-10-21"`

  - `"admin-ip-allowlist-2026-10-22"`

  - `"ce-claude-code-managed-settings-2026-10-06"`

  - `"ce-connectors-2026-09-16"`

  - `"ce-project-tags-2026-10-09"`

  - `"efs-2026-10-01"`

  - `"google-managed-data-controls-2026-09-01"`

  - `"mcp-client-2026-11-21"`

  - `"platform-efs-attestation-2026-11-05"`

  - `"resumption-2026-10-08"`

  - `"thinking-display-titles-2026-12-01"`

  - `"user-profiles-billing-2026-10-01"`

- `"anthropic-workspace-id": optional string`

  Optional header to select the Workspace for this request. The value is a Workspace ID (for example, `wrkspc_011CZkZaBF1tNoB5wlCeusgy`).

  Only needed for credentials that can act on more than one Workspace. A credential that belongs to a specific Workspace may omit it; if sent, it must match that Workspace.

#### Returns

- `BetaEnvironment object`

  Unified Environment resource for both cloud and self-hosted environments.

  - `type: "environment"`

    The type of object (always 'environment')

    default: environment

  - `id: string`

    Environment identifier (e.g., 'env_...')

  - `archived_at: string or null`

    RFC 3339 timestamp when environment was archived, or null if not archived

  - `config: BetaCloudConfig or BetaSelfHostedConfig`

    Environment configuration (either Anthropic Cloud or self-hosted)

    - `BetaCloudConfig object`

      `cloud` environment configuration.

      - `type: "cloud"`

        Environment type

      - `networking: BetaUnrestrictedNetwork or BetaLimitedNetwork`

        Network configuration policy.

        - `BetaUnrestrictedNetwork object`

          Unrestricted network access.

          - `type: "unrestricted"`

            Network policy type

        - `BetaLimitedNetwork object`

          Limited network access.

          - `type: "limited"`

            Network policy type

          - `allow_mcp_servers: boolean`

            Permits outbound access to MCP server endpoints configured on the agent, beyond those listed in the `allowed_hosts` array.

          - `allow_package_managers: boolean`

            Permits outbound access to public package registries (PyPI, npm, etc.) beyond those listed in the `allowed_hosts` array.

          - `allowed_hosts: array of string`

            Specifies domains the container can reach.

      - `packages: BetaPackages`

        Package manager configuration.

        - `type: optional "packages"`

          Package configuration type

          default: packages

        - `apt: array of string`

          Ubuntu/Debian packages to install

        - `cargo: array of string`

          Rust packages to install

        - `gem: array of string`

          Ruby packages to install

        - `go: array of string`

          Go packages to install

        - `npm: array of string`

          Node.js packages to install

        - `pip: array of string`

          Python packages to install

    - `BetaSelfHostedConfig object`

      Configuration for self-hosted environments.

      - `type: "self_hosted"`

        Environment type

  - `created_at: string`

    RFC 3339 timestamp when environment was created

  - `description: string or null`

    User-provided description for the environment; null when unset

  - `metadata: map[string]`

    User-provided metadata key-value pairs

  - `name: string`

    Human-readable name for the environment

  - `updated_at: string`

    RFC 3339 timestamp when environment was last updated

  - `scope: optional "organization" or "account"`

    The visibility scope for this environment. 'organization' means visible to all accounts. 'account' means visible only to the owning account.

    - `"organization"`

    - `"account"`

#### Errors

Any method can also return the general [HTTP errors](https://platform.claude.com/docs/en/api/errors?sdk=http).

Each code below is the value of `error.details.error_code` in the response body.

- `claude_code_key_creator_not_member` (HTTP status 400)

  The API key belongs to the Claude Code workspace, and the user who created it is no longer a member of the organization or of that workspace.

- `organization_on_hold` (HTTP status 400)

  Anthropic has disabled the organization for trust and safety reasons. An organization disabled for any other reason, such as billing, does not get this code. `appeal_url`, when present, is where the organization can appeal.

#### Example

```bash
curl https://api.anthropic.com/v1/environments/$ENVIRONMENT_ID \
    -H 'anthropic-version: 2026-10-21' \
    -H 'anthropic-beta: managed-agents-2026-04-01' \
    -H "Authorization: Bearer $ANTHROPIC_API_KEY"
```

##### Response (200)

```json
{
  "id": "env_011CZkZ9X2dpNyB7HsEFoRfW",
  "archived_at": null,
  "config": {
    "networking": {
      "allow_mcp_servers": false,
      "allow_package_managers": true,
      "allowed_hosts": [
        "api.example.com"
      ],
      "type": "limited"
    },
    "packages": {
      "apt": [],
      "cargo": [],
      "gem": [],
      "go": [],
      "npm": [],
      "pip": [
        "pandas",
        "numpy"
      ],
      "type": "packages"
    },
    "type": "cloud"
  },
  "created_at": "2026-03-15T10:00:00Z",
  "description": "Python environment with data-analysis packages.",
  "metadata": {},
  "name": "python-data-analysis",
  "type": "environment",
  "updated_at": "2026-03-15T10:00:00Z",
  "scope": "organization"
}
```

#### Example (Claude Platform on AWS)

```bash
curl https://aws-external-anthropic.$AWS_REGION.api.aws/v1/environments/$ENVIRONMENT_ID \
    -H 'anthropic-version: 2026-10-21' \
    -H 'anthropic-beta: managed-agents-2026-04-01' \
    --aws-sigv4 "aws:amz:$AWS_REGION:aws-external-anthropic" \
    --user "$AWS_ACCESS_KEY_ID:$AWS_SECRET_ACCESS_KEY" \
    -H "x-amz-security-token: $AWS_SESSION_TOKEN" \
    -H "anthropic-workspace-id: $ANTHROPIC_AWS_WORKSPACE_ID"
```

#### Example (Google Cloud, Anthropic managed)

```bash
curl https://claude.googleapis.com/v1/projects/$ANTHROPIC_GOOGLE_CLOUD_PROJECT/locations/global/workspaces/$ANTHROPIC_GOOGLE_CLOUD_WORKSPACE_ID/invoke/v1/environments/$ENVIRONMENT_ID \
    -H 'anthropic-version: 2026-10-21' \
    -H 'anthropic-beta: managed-agents-2026-04-01' \
    -H "Authorization: Bearer $(gcloud auth application-default print-access-token)"
```

### Update Environment

**POST** `/v1/environments/{environment_id}`

Update an existing environment's configuration.

#### Path parameters

- `environment_id: string`

#### Headers

- `"anthropic-version": optional string`

  The version of the Claude API you want to use.

  Read more about versioning and our version history [here](https://platform.claude.com/docs/en/api/versioning?sdk=http).

- `"anthropic-beta": optional array of AnthropicBeta`

  Optional header to specify the beta version(s) you want to use.

  - `string`

  - `"computer-use-2024-10-22"`

  - `"computer-use-2025-01-24"`

  - `"output-128k-2025-02-19"`

  - `"mcp-client-2025-04-04"`

  - `"mcp-client-2025-11-20"`

  - `"dev-full-thinking-2025-05-14"`

  - `"interleaved-thinking-2025-05-14"`

  - `"code-execution-2025-05-22"`

  - `"context-1m-2025-08-07"`

  - `"context-management-2025-06-27"`

  - `"model-context-window-exceeded-2025-08-26"`

  - `"fast-mode-2026-02-01"`

  - `"output-300k-2026-03-24"`

  - `"user-profiles-2026-03-24"`

  - `"user-profiles-2026-08-18"`

  - `"user-profiles-2026-09-04"`

  - `"advisor-tool-2026-03-01"`

  - `"managed-agents-2026-04-01"`

  - `"dreaming-2026-04-21"`

  - `"thinking-token-count-2026-05-13"`

  - `"server-side-fallback-2026-06-01"`

  - `"server-side-fallback-2026-07-01"`

  - `"fallback-credit-2026-06-01"`

  - `"fallback-credit-2026-07-01"`

  - `"agent-memory-2026-07-22"`

  - `"mid-conversation-tool-changes-2026-07-01"`

  - `"compact-2026-01-12"`

  - `"computer-use-2025-11-24"`

  - `"mcp-tunnels-2026-06-22"`

  - `"structured-outputs-2025-11-13"`

  - `"task-budgets-2026-03-13"`

  - `"thinking-display-updates-2026-08-18"`

  - `"mid-conversation-output-config-2026-07-01"`

  - `"thinking-binding-controls-2026-08-01"`

  - `"mid-conversation-system-clear-at-2026-08-21"`

  - `"compact-2026-09-04"`

  - `"inline-tools-2026-09-15"`

  - `"mcp-client-2026-09-15"`

  - `"ce-plugins-2026-09-01"`

  - `"spend-limit-reads-2026-09-26"`

  - `"telemetry-destinations-2026-08-11"`

  - `"webhooks-2026-10-07"`

  - `"admin-user-sign-out-2026-10-08"`

  - `"message-threads-2026-08-12"`

  - `"analytics-usage-cost-2026-08-24"`

  - `"experimental-claude-tag-2026-10-21"`

  - `"admin-ip-allowlist-2026-10-22"`

  - `"ce-claude-code-managed-settings-2026-10-06"`

  - `"ce-connectors-2026-09-16"`

  - `"ce-project-tags-2026-10-09"`

  - `"efs-2026-10-01"`

  - `"google-managed-data-controls-2026-09-01"`

  - `"mcp-client-2026-11-21"`

  - `"platform-efs-attestation-2026-11-05"`

  - `"resumption-2026-10-08"`

  - `"thinking-display-titles-2026-12-01"`

  - `"user-profiles-billing-2026-10-01"`

- `"anthropic-workspace-id": optional string`

  Optional header to select the Workspace for this request. The value is a Workspace ID (for example, `wrkspc_011CZkZaBF1tNoB5wlCeusgy`).

  Only needed for credentials that can act on more than one Workspace. A credential that belongs to a specific Workspace may omit it; if sent, it must match that Workspace.

#### Body parameters

- `config: optional BetaCloudConfigParams or BetaSelfHostedConfigParams or null`

  Updated environment configuration

  - `BetaCloudConfigParams object`

    Request params for `cloud` environment configuration.

    Fields default to null; on update, omitted fields preserve the
    existing value.

    - `type: "cloud"`

      Environment type

    - `networking: optional BetaUnrestrictedNetwork or BetaLimitedNetworkParams or null`

      Network configuration policy. Omit on update to preserve the existing value.

      - `BetaUnrestrictedNetwork object`

        Unrestricted network access.

        - `type: "unrestricted"`

          Network policy type

      - `BetaLimitedNetworkParams object`

        Limited network request params.

        Fields default to null; on update, omitted fields preserve the
        existing value.

        - `type: "limited"`

          Network policy type

        - `allow_mcp_servers: optional boolean or null`

          Permits outbound access to MCP server endpoints configured on the agent, beyond those listed in the `allowed_hosts` array. Defaults to `false`.

        - `allow_package_managers: optional boolean or null`

          Permits outbound access to public package registries (PyPI, npm, etc.) beyond those listed in the `allowed_hosts` array. Defaults to `false` on creation. Must be `true` when `packages` are specified.

        - `allowed_hosts: optional array of string or null`

          Specifies domains the container can reach.

    - `packages: optional BetaPackagesParams or null`

      Package manager configuration. Under `limited` networking, requires `networking.allow_package_managers` to be `true`. Omit on update to preserve the existing value.

      - `type: optional "packages"`

        Package configuration type

        default: packages

      - `apt: optional array of string or null`

        Ubuntu/Debian packages to install

      - `cargo: optional array of string or null`

        Rust packages to install

      - `gem: optional array of string or null`

        Ruby packages to install

      - `go: optional array of string or null`

        Go packages to install

      - `npm: optional array of string or null`

        Node.js packages to install

      - `pip: optional array of string or null`

        Python packages to install

  - `BetaSelfHostedConfigParams object`

    Request params for `self_hosted` environment configuration.

    - `type: "self_hosted"`

      Environment type

- `description: optional string or null`

  Updated description of the environment. Omit to preserve; null clears to null; an empty string is stored as an empty string.

  maxLength: 1024

- `metadata: optional map[string]`

  User-provided metadata key-value pairs. Set a value to null or empty string to delete the key.

- `name: optional string or null`

  Updated name for the environment

  minLength: 1, maxLength: 256

- `scope: optional "organization" or "account" or null`

  The visibility scope for this environment. 'organization' makes the environment visible to all accounts. 'account' restricts visibility to the owning account only.

  - `"organization"`

  - `"account"`

#### Returns

- `BetaEnvironment object`

  Unified Environment resource for both cloud and self-hosted environments.

  - `type: "environment"`

    The type of object (always 'environment')

    default: environment

  - `id: string`

    Environment identifier (e.g., 'env_...')

  - `archived_at: string or null`

    RFC 3339 timestamp when environment was archived, or null if not archived

  - `config: BetaCloudConfig or BetaSelfHostedConfig`

    Environment configuration (either Anthropic Cloud or self-hosted)

    - `BetaCloudConfig object`

      `cloud` environment configuration.

      - `type: "cloud"`

        Environment type

      - `networking: BetaUnrestrictedNetwork or BetaLimitedNetwork`

        Network configuration policy.

        - `BetaUnrestrictedNetwork object`

          Unrestricted network access.

          - `type: "unrestricted"`

            Network policy type

        - `BetaLimitedNetwork object`

          Limited network access.

          - `type: "limited"`

            Network policy type

          - `allow_mcp_servers: boolean`

            Permits outbound access to MCP server endpoints configured on the agent, beyond those listed in the `allowed_hosts` array.

          - `allow_package_managers: boolean`

            Permits outbound access to public package registries (PyPI, npm, etc.) beyond those listed in the `allowed_hosts` array.

          - `allowed_hosts: array of string`

            Specifies domains the container can reach.

      - `packages: BetaPackages`

        Package manager configuration.

        - `type: optional "packages"`

          Package configuration type

          default: packages

        - `apt: array of string`

          Ubuntu/Debian packages to install

        - `cargo: array of string`

          Rust packages to install

        - `gem: array of string`

          Ruby packages to install

        - `go: array of string`

          Go packages to install

        - `npm: array of string`

          Node.js packages to install

        - `pip: array of string`

          Python packages to install

    - `BetaSelfHostedConfig object`

      Configuration for self-hosted environments.

      - `type: "self_hosted"`

        Environment type

  - `created_at: string`

    RFC 3339 timestamp when environment was created

  - `description: string or null`

    User-provided description for the environment; null when unset

  - `metadata: map[string]`

    User-provided metadata key-value pairs

  - `name: string`

    Human-readable name for the environment

  - `updated_at: string`

    RFC 3339 timestamp when environment was last updated

  - `scope: optional "organization" or "account"`

    The visibility scope for this environment. 'organization' means visible to all accounts. 'account' means visible only to the owning account.

    - `"organization"`

    - `"account"`

#### Errors

Any method can also return the general [HTTP errors](https://platform.claude.com/docs/en/api/errors?sdk=http).

Each code below is the value of `error.details.error_code` in the response body.

- `claude_code_key_creator_not_member` (HTTP status 400)

  The API key belongs to the Claude Code workspace, and the user who created it is no longer a member of the organization or of that workspace.

- `environment_archived` (HTTP status 400)

  The environment is archived, so it cannot be updated.

- `invalid_config_type_change` (HTTP status 400)

  `config.type` differs from the environment's stored type, which cannot change after creation.

- `organization_on_hold` (HTTP status 400)

  Anthropic has disabled the organization for trust and safety reasons. An organization disabled for any other reason, such as billing, does not get this code. `appeal_url`, when present, is where the organization can appeal.

- `environment_update_disabled` (HTTP status 403)

  Anthropic has turned off updating environments for this organization. Existing environments still work as they are.

#### Example

```bash
curl https://api.anthropic.com/v1/environments/$ENVIRONMENT_ID \
    -H 'Content-Type: application/json' \
    -H 'anthropic-version: 2026-10-21' \
    -H 'anthropic-beta: managed-agents-2026-04-01' \
    -H "Authorization: Bearer $ANTHROPIC_API_KEY" \
    -d '{
          "description": "Python environment with data-analysis packages."
        }'
```

##### Response (200)

```json
{
  "id": "env_011CZkZ9X2dpNyB7HsEFoRfW",
  "archived_at": null,
  "config": {
    "networking": {
      "allow_mcp_servers": false,
      "allow_package_managers": true,
      "allowed_hosts": [
        "api.example.com"
      ],
      "type": "limited"
    },
    "packages": {
      "apt": [],
      "cargo": [],
      "gem": [],
      "go": [],
      "npm": [],
      "pip": [
        "pandas",
        "numpy"
      ],
      "type": "packages"
    },
    "type": "cloud"
  },
  "created_at": "2026-03-15T10:00:00Z",
  "description": "Python environment with data-analysis packages.",
  "metadata": {},
  "name": "python-data-analysis",
  "type": "environment",
  "updated_at": "2026-03-15T10:00:00Z",
  "scope": "organization"
}
```

#### Example (Claude Platform on AWS)

```bash
curl https://aws-external-anthropic.$AWS_REGION.api.aws/v1/environments/$ENVIRONMENT_ID \
    -H 'Content-Type: application/json' \
    -H 'anthropic-version: 2026-10-21' \
    -H 'anthropic-beta: managed-agents-2026-04-01' \
    --aws-sigv4 "aws:amz:$AWS_REGION:aws-external-anthropic" \
    --user "$AWS_ACCESS_KEY_ID:$AWS_SECRET_ACCESS_KEY" \
    -H "x-amz-security-token: $AWS_SESSION_TOKEN" \
    -H "anthropic-workspace-id: $ANTHROPIC_AWS_WORKSPACE_ID" \
    -d '{
          "description": "Python environment with data-analysis packages."
        }'
```

#### Example (Google Cloud, Anthropic managed)

```bash
curl https://claude.googleapis.com/v1/projects/$ANTHROPIC_GOOGLE_CLOUD_PROJECT/locations/global/workspaces/$ANTHROPIC_GOOGLE_CLOUD_WORKSPACE_ID/invoke/v1/environments/$ENVIRONMENT_ID \
    -H 'Content-Type: application/json' \
    -H 'anthropic-version: 2026-10-21' \
    -H 'anthropic-beta: managed-agents-2026-04-01' \
    -H "Authorization: Bearer $(gcloud auth application-default print-access-token)" \
    -d '{
          "description": "Python environment with data-analysis packages."
        }'
```

### Delete Environment

**DELETE** `/v1/environments/{environment_id}`

Delete an environment by ID. Returns a confirmation of the deletion.

#### Path parameters

- `environment_id: string`

#### Headers

- `"anthropic-version": optional string`

  The version of the Claude API you want to use.

  Read more about versioning and our version history [here](https://platform.claude.com/docs/en/api/versioning?sdk=http).

- `"anthropic-beta": optional array of AnthropicBeta`

  Optional header to specify the beta version(s) you want to use.

  - `string`

  - `"computer-use-2024-10-22"`

  - `"computer-use-2025-01-24"`

  - `"output-128k-2025-02-19"`

  - `"mcp-client-2025-04-04"`

  - `"mcp-client-2025-11-20"`

  - `"dev-full-thinking-2025-05-14"`

  - `"interleaved-thinking-2025-05-14"`

  - `"code-execution-2025-05-22"`

  - `"context-1m-2025-08-07"`

  - `"context-management-2025-06-27"`

  - `"model-context-window-exceeded-2025-08-26"`

  - `"fast-mode-2026-02-01"`

  - `"output-300k-2026-03-24"`

  - `"user-profiles-2026-03-24"`

  - `"user-profiles-2026-08-18"`

  - `"user-profiles-2026-09-04"`

  - `"advisor-tool-2026-03-01"`

  - `"managed-agents-2026-04-01"`

  - `"dreaming-2026-04-21"`

  - `"thinking-token-count-2026-05-13"`

  - `"server-side-fallback-2026-06-01"`

  - `"server-side-fallback-2026-07-01"`

  - `"fallback-credit-2026-06-01"`

  - `"fallback-credit-2026-07-01"`

  - `"agent-memory-2026-07-22"`

  - `"mid-conversation-tool-changes-2026-07-01"`

  - `"compact-2026-01-12"`

  - `"computer-use-2025-11-24"`

  - `"mcp-tunnels-2026-06-22"`

  - `"structured-outputs-2025-11-13"`

  - `"task-budgets-2026-03-13"`

  - `"thinking-display-updates-2026-08-18"`

  - `"mid-conversation-output-config-2026-07-01"`

  - `"thinking-binding-controls-2026-08-01"`

  - `"mid-conversation-system-clear-at-2026-08-21"`

  - `"compact-2026-09-04"`

  - `"inline-tools-2026-09-15"`

  - `"mcp-client-2026-09-15"`

  - `"ce-plugins-2026-09-01"`

  - `"spend-limit-reads-2026-09-26"`

  - `"telemetry-destinations-2026-08-11"`

  - `"webhooks-2026-10-07"`

  - `"admin-user-sign-out-2026-10-08"`

  - `"message-threads-2026-08-12"`

  - `"analytics-usage-cost-2026-08-24"`

  - `"experimental-claude-tag-2026-10-21"`

  - `"admin-ip-allowlist-2026-10-22"`

  - `"ce-claude-code-managed-settings-2026-10-06"`

  - `"ce-connectors-2026-09-16"`

  - `"ce-project-tags-2026-10-09"`

  - `"efs-2026-10-01"`

  - `"google-managed-data-controls-2026-09-01"`

  - `"mcp-client-2026-11-21"`

  - `"platform-efs-attestation-2026-11-05"`

  - `"resumption-2026-10-08"`

  - `"thinking-display-titles-2026-12-01"`

  - `"user-profiles-billing-2026-10-01"`

- `"anthropic-workspace-id": optional string`

  Optional header to select the Workspace for this request. The value is a Workspace ID (for example, `wrkspc_011CZkZaBF1tNoB5wlCeusgy`).

  Only needed for credentials that can act on more than one Workspace. A credential that belongs to a specific Workspace may omit it; if sent, it must match that Workspace.

#### Returns

- `BetaEnvironmentDeleteResponse object`

  Response after deleting an environment.

  - `type: "environment_deleted"`

    The type of response

    default: environment_deleted

  - `environment_id: string`

    Environment identifier

  - `id: string`

    **Deprecated**: Use `environment_id` instead; `id` always has the same value.

    Environment identifier

#### Errors

Any method can also return the general [HTTP errors](https://platform.claude.com/docs/en/api/errors?sdk=http).

Each code below is the value of `error.details.error_code` in the response body.

- `claude_code_key_creator_not_member` (HTTP status 400)

  The API key belongs to the Claude Code workspace, and the user who created it is no longer a member of the organization or of that workspace.

- `organization_on_hold` (HTTP status 400)

  Anthropic has disabled the organization for trust and safety reasons. An organization disabled for any other reason, such as billing, does not get this code. `appeal_url`, when present, is where the organization can appeal.

#### Example

```bash
curl https://api.anthropic.com/v1/environments/$ENVIRONMENT_ID \
    -X DELETE \
    -H 'anthropic-version: 2026-10-21' \
    -H 'anthropic-beta: managed-agents-2026-04-01' \
    -H "Authorization: Bearer $ANTHROPIC_API_KEY"
```

##### Response (200)

```json
{
  "id": "env_011CZkZ9X2dpNyB7HsEFoRfW",
  "environment_id": "env_011CZkZ9X2dpNyB7HsEFoRfW",
  "type": "environment_deleted"
}
```

#### Example (Claude Platform on AWS)

```bash
curl https://aws-external-anthropic.$AWS_REGION.api.aws/v1/environments/$ENVIRONMENT_ID \
    -X DELETE \
    -H 'anthropic-version: 2026-10-21' \
    -H 'anthropic-beta: managed-agents-2026-04-01' \
    --aws-sigv4 "aws:amz:$AWS_REGION:aws-external-anthropic" \
    --user "$AWS_ACCESS_KEY_ID:$AWS_SECRET_ACCESS_KEY" \
    -H "x-amz-security-token: $AWS_SESSION_TOKEN" \
    -H "anthropic-workspace-id: $ANTHROPIC_AWS_WORKSPACE_ID"
```

#### Example (Google Cloud, Anthropic managed)

```bash
curl https://claude.googleapis.com/v1/projects/$ANTHROPIC_GOOGLE_CLOUD_PROJECT/locations/global/workspaces/$ANTHROPIC_GOOGLE_CLOUD_WORKSPACE_ID/invoke/v1/environments/$ENVIRONMENT_ID \
    -X DELETE \
    -H 'anthropic-version: 2026-10-21' \
    -H 'anthropic-beta: managed-agents-2026-04-01' \
    -H "Authorization: Bearer $(gcloud auth application-default print-access-token)"
```

### Archive Environment

**POST** `/v1/environments/{environment_id}/archive`

Archive an environment by ID. Archived environments cannot be used to create new sessions.

#### Path parameters

- `environment_id: string`

#### Headers

- `"anthropic-version": optional string`

  The version of the Claude API you want to use.

  Read more about versioning and our version history [here](https://platform.claude.com/docs/en/api/versioning?sdk=http).

- `"anthropic-beta": optional array of AnthropicBeta`

  Optional header to specify the beta version(s) you want to use.

  - `string`

  - `"computer-use-2024-10-22"`

  - `"computer-use-2025-01-24"`

  - `"output-128k-2025-02-19"`

  - `"mcp-client-2025-04-04"`

  - `"mcp-client-2025-11-20"`

  - `"dev-full-thinking-2025-05-14"`

  - `"interleaved-thinking-2025-05-14"`

  - `"code-execution-2025-05-22"`

  - `"context-1m-2025-08-07"`

  - `"context-management-2025-06-27"`

  - `"model-context-window-exceeded-2025-08-26"`

  - `"fast-mode-2026-02-01"`

  - `"output-300k-2026-03-24"`

  - `"user-profiles-2026-03-24"`

  - `"user-profiles-2026-08-18"`

  - `"user-profiles-2026-09-04"`

  - `"advisor-tool-2026-03-01"`

  - `"managed-agents-2026-04-01"`

  - `"dreaming-2026-04-21"`

  - `"thinking-token-count-2026-05-13"`

  - `"server-side-fallback-2026-06-01"`

  - `"server-side-fallback-2026-07-01"`

  - `"fallback-credit-2026-06-01"`

  - `"fallback-credit-2026-07-01"`

  - `"agent-memory-2026-07-22"`

  - `"mid-conversation-tool-changes-2026-07-01"`

  - `"compact-2026-01-12"`

  - `"computer-use-2025-11-24"`

  - `"mcp-tunnels-2026-06-22"`

  - `"structured-outputs-2025-11-13"`

  - `"task-budgets-2026-03-13"`

  - `"thinking-display-updates-2026-08-18"`

  - `"mid-conversation-output-config-2026-07-01"`

  - `"thinking-binding-controls-2026-08-01"`

  - `"mid-conversation-system-clear-at-2026-08-21"`

  - `"compact-2026-09-04"`

  - `"inline-tools-2026-09-15"`

  - `"mcp-client-2026-09-15"`

  - `"ce-plugins-2026-09-01"`

  - `"spend-limit-reads-2026-09-26"`

  - `"telemetry-destinations-2026-08-11"`

  - `"webhooks-2026-10-07"`

  - `"admin-user-sign-out-2026-10-08"`

  - `"message-threads-2026-08-12"`

  - `"analytics-usage-cost-2026-08-24"`

  - `"experimental-claude-tag-2026-10-21"`

  - `"admin-ip-allowlist-2026-10-22"`

  - `"ce-claude-code-managed-settings-2026-10-06"`

  - `"ce-connectors-2026-09-16"`

  - `"ce-project-tags-2026-10-09"`

  - `"efs-2026-10-01"`

  - `"google-managed-data-controls-2026-09-01"`

  - `"mcp-client-2026-11-21"`

  - `"platform-efs-attestation-2026-11-05"`

  - `"resumption-2026-10-08"`

  - `"thinking-display-titles-2026-12-01"`

  - `"user-profiles-billing-2026-10-01"`

- `"anthropic-workspace-id": optional string`

  Optional header to select the Workspace for this request. The value is a Workspace ID (for example, `wrkspc_011CZkZaBF1tNoB5wlCeusgy`).

  Only needed for credentials that can act on more than one Workspace. A credential that belongs to a specific Workspace may omit it; if sent, it must match that Workspace.

#### Returns

- `BetaEnvironment object`

  Unified Environment resource for both cloud and self-hosted environments.

  - `type: "environment"`

    The type of object (always 'environment')

    default: environment

  - `id: string`

    Environment identifier (e.g., 'env_...')

  - `archived_at: string or null`

    RFC 3339 timestamp when environment was archived, or null if not archived

  - `config: BetaCloudConfig or BetaSelfHostedConfig`

    Environment configuration (either Anthropic Cloud or self-hosted)

    - `BetaCloudConfig object`

      `cloud` environment configuration.

      - `type: "cloud"`

        Environment type

      - `networking: BetaUnrestrictedNetwork or BetaLimitedNetwork`

        Network configuration policy.

        - `BetaUnrestrictedNetwork object`

          Unrestricted network access.

          - `type: "unrestricted"`

            Network policy type

        - `BetaLimitedNetwork object`

          Limited network access.

          - `type: "limited"`

            Network policy type

          - `allow_mcp_servers: boolean`

            Permits outbound access to MCP server endpoints configured on the agent, beyond those listed in the `allowed_hosts` array.

          - `allow_package_managers: boolean`

            Permits outbound access to public package registries (PyPI, npm, etc.) beyond those listed in the `allowed_hosts` array.

          - `allowed_hosts: array of string`

            Specifies domains the container can reach.

      - `packages: BetaPackages`

        Package manager configuration.

        - `type: optional "packages"`

          Package configuration type

          default: packages

        - `apt: array of string`

          Ubuntu/Debian packages to install

        - `cargo: array of string`

          Rust packages to install

        - `gem: array of string`

          Ruby packages to install

        - `go: array of string`

          Go packages to install

        - `npm: array of string`

          Node.js packages to install

        - `pip: array of string`

          Python packages to install

    - `BetaSelfHostedConfig object`

      Configuration for self-hosted environments.

      - `type: "self_hosted"`

        Environment type

  - `created_at: string`

    RFC 3339 timestamp when environment was created

  - `description: string or null`

    User-provided description for the environment; null when unset

  - `metadata: map[string]`

    User-provided metadata key-value pairs

  - `name: string`

    Human-readable name for the environment

  - `updated_at: string`

    RFC 3339 timestamp when environment was last updated

  - `scope: optional "organization" or "account"`

    The visibility scope for this environment. 'organization' means visible to all accounts. 'account' means visible only to the owning account.

    - `"organization"`

    - `"account"`

#### Errors

Any method can also return the general [HTTP errors](https://platform.claude.com/docs/en/api/errors?sdk=http).

Each code below is the value of `error.details.error_code` in the response body.

- `claude_code_key_creator_not_member` (HTTP status 400)

  The API key belongs to the Claude Code workspace, and the user who created it is no longer a member of the organization or of that workspace.

- `organization_on_hold` (HTTP status 400)

  Anthropic has disabled the organization for trust and safety reasons. An organization disabled for any other reason, such as billing, does not get this code. `appeal_url`, when present, is where the organization can appeal.

#### Example

```bash
curl https://api.anthropic.com/v1/environments/$ENVIRONMENT_ID/archive \
    -X POST \
    -H 'Content-Length: 0' \
    -H 'anthropic-version: 2026-10-21' \
    -H 'anthropic-beta: managed-agents-2026-04-01' \
    -H "Authorization: Bearer $ANTHROPIC_API_KEY"
```

##### Response (200)

```json
{
  "id": "env_011CZkZ9X2dpNyB7HsEFoRfW",
  "archived_at": null,
  "config": {
    "networking": {
      "allow_mcp_servers": false,
      "allow_package_managers": true,
      "allowed_hosts": [
        "api.example.com"
      ],
      "type": "limited"
    },
    "packages": {
      "apt": [],
      "cargo": [],
      "gem": [],
      "go": [],
      "npm": [],
      "pip": [
        "pandas",
        "numpy"
      ],
      "type": "packages"
    },
    "type": "cloud"
  },
  "created_at": "2026-03-15T10:00:00Z",
  "description": "Python environment with data-analysis packages.",
  "metadata": {},
  "name": "python-data-analysis",
  "type": "environment",
  "updated_at": "2026-03-15T10:00:00Z",
  "scope": "organization"
}
```

#### Example (Claude Platform on AWS)

```bash
curl https://aws-external-anthropic.$AWS_REGION.api.aws/v1/environments/$ENVIRONMENT_ID/archive \
    -X POST \
    -H 'anthropic-version: 2026-10-21' \
    -H 'anthropic-beta: managed-agents-2026-04-01' \
    --aws-sigv4 "aws:amz:$AWS_REGION:aws-external-anthropic" \
    --user "$AWS_ACCESS_KEY_ID:$AWS_SECRET_ACCESS_KEY" \
    -H "x-amz-security-token: $AWS_SESSION_TOKEN" \
    -H "anthropic-workspace-id: $ANTHROPIC_AWS_WORKSPACE_ID"
```

#### Example (Google Cloud, Anthropic managed)

```bash
curl https://claude.googleapis.com/v1/projects/$ANTHROPIC_GOOGLE_CLOUD_PROJECT/locations/global/workspaces/$ANTHROPIC_GOOGLE_CLOUD_WORKSPACE_ID/invoke/v1/environments/$ENVIRONMENT_ID/archive \
    -X POST \
    -H 'Content-Length: 0' \
    -H 'anthropic-version: 2026-10-21' \
    -H 'anthropic-beta: managed-agents-2026-04-01' \
    -H "Authorization: Bearer $(gcloud auth application-default print-access-token)"
```

## Beta › Environments › Work

### Get Work Item

**GET** `/v1/environments/{environment_id}/work/{work_id}`

Retrieve detailed information about a specific work item.

This endpoint accepts a Claude API key. It rejects the environment key and the work item's `secret`. On [Claude Platform on AWS](https://platform.claude.com/docs/en/build-with-claude/claude-platform-on-aws?sdk=http) or [Claude Models on Google Cloud (Anthropic managed)](https://platform.claude.com/docs/en/build-with-claude/claude-models-on-google-cloud/anthropic-managed?sdk=http), use that platform's credentials instead.

#### Path parameters

- `environment_id: string`

- `work_id: string`

#### Headers

- `"anthropic-version": optional string`

  The version of the Claude API you want to use.

  Read more about versioning and our version history [here](https://platform.claude.com/docs/en/api/versioning?sdk=http).

- `"anthropic-beta": optional array of AnthropicBeta`

  Optional header to specify the beta version(s) you want to use.

  - `string`

  - `"computer-use-2024-10-22"`

  - `"computer-use-2025-01-24"`

  - `"output-128k-2025-02-19"`

  - `"mcp-client-2025-04-04"`

  - `"mcp-client-2025-11-20"`

  - `"dev-full-thinking-2025-05-14"`

  - `"interleaved-thinking-2025-05-14"`

  - `"code-execution-2025-05-22"`

  - `"context-1m-2025-08-07"`

  - `"context-management-2025-06-27"`

  - `"model-context-window-exceeded-2025-08-26"`

  - `"fast-mode-2026-02-01"`

  - `"output-300k-2026-03-24"`

  - `"user-profiles-2026-03-24"`

  - `"user-profiles-2026-08-18"`

  - `"user-profiles-2026-09-04"`

  - `"advisor-tool-2026-03-01"`

  - `"managed-agents-2026-04-01"`

  - `"dreaming-2026-04-21"`

  - `"thinking-token-count-2026-05-13"`

  - `"server-side-fallback-2026-06-01"`

  - `"server-side-fallback-2026-07-01"`

  - `"fallback-credit-2026-06-01"`

  - `"fallback-credit-2026-07-01"`

  - `"agent-memory-2026-07-22"`

  - `"mid-conversation-tool-changes-2026-07-01"`

  - `"compact-2026-01-12"`

  - `"computer-use-2025-11-24"`

  - `"mcp-tunnels-2026-06-22"`

  - `"structured-outputs-2025-11-13"`

  - `"task-budgets-2026-03-13"`

  - `"thinking-display-updates-2026-08-18"`

  - `"mid-conversation-output-config-2026-07-01"`

  - `"thinking-binding-controls-2026-08-01"`

  - `"mid-conversation-system-clear-at-2026-08-21"`

  - `"compact-2026-09-04"`

  - `"inline-tools-2026-09-15"`

  - `"mcp-client-2026-09-15"`

  - `"ce-plugins-2026-09-01"`

  - `"spend-limit-reads-2026-09-26"`

  - `"telemetry-destinations-2026-08-11"`

  - `"webhooks-2026-10-07"`

  - `"admin-user-sign-out-2026-10-08"`

  - `"message-threads-2026-08-12"`

  - `"analytics-usage-cost-2026-08-24"`

  - `"experimental-claude-tag-2026-10-21"`

  - `"admin-ip-allowlist-2026-10-22"`

  - `"ce-claude-code-managed-settings-2026-10-06"`

  - `"ce-connectors-2026-09-16"`

  - `"ce-project-tags-2026-10-09"`

  - `"efs-2026-10-01"`

  - `"google-managed-data-controls-2026-09-01"`

  - `"mcp-client-2026-11-21"`

  - `"platform-efs-attestation-2026-11-05"`

  - `"resumption-2026-10-08"`

  - `"thinking-display-titles-2026-12-01"`

  - `"user-profiles-billing-2026-10-01"`

- `"anthropic-workspace-id": optional string`

  Optional header to select the Workspace for this request. The value is a Workspace ID (for example, `wrkspc_011CZkZaBF1tNoB5wlCeusgy`).

  Only needed for credentials that can act on more than one Workspace. A credential that belongs to a specific Workspace may omit it; if sent, it must match that Workspace.

#### Returns

- `BetaSelfHostedWork object`

  Work resource representing a unit of work in a self-hosted environment.

  Work items are queued when sessions are created or when long-dormant sessions
  receive new messages. The environment worker polls for work to execute in a
  self-hosted sandbox.

  - `type: "work"`

    The type of object (always 'work')

    default: work

  - `id: string`

    Work identifier (e.g., 'work_...')

  - `acknowledged_at: string or null`

    RFC 3339 timestamp when the work item was acknowledged and assigned to a self-hosted sandbox

  - `created_at: string`

    RFC 3339 timestamp when work was created

  - `data: BetaSessionWorkData`

    The actual work to be performed

    - `type: "session"`

      Type of work data

    - `id: string`

      Session identifier (e.g., 'session_...')

  - `environment_id: string`

    Environment identifier this work belongs to (e.g., `env_...`)

  - `latest_heartbeat_at: string or null`

    RFC 3339 timestamp of the most recent heartbeat

  - `metadata: map[string]`

    User-provided metadata key-value pairs associated with this work item

  - `secret: string or null`

    Credential payload used by the environment worker to execute this work item. May be populated when polling for work; null on all other retrieval paths.

  - `started_at: string or null`

    RFC 3339 timestamp when work execution started

  - `state: "queued" or "starting" or "active" or 2 more`

    Current state of the work item

    - `"queued"`

    - `"starting"`

    - `"active"`

    - `"stopping"`

    - `"stopped"`

  - `stop_requested_at: string or null`

    RFC 3339 timestamp when stop was requested

  - `stopped_at: string or null`

    RFC 3339 timestamp when work execution stopped

#### Errors

Any method can also return the general [HTTP errors](https://platform.claude.com/docs/en/api/errors?sdk=http).

Each code below is the value of `error.details.error_code` in the response body.

- `claude_code_key_creator_not_member` (HTTP status 400)

  The API key belongs to the Claude Code workspace, and the user who created it is no longer a member of the organization or of that workspace.

- `organization_on_hold` (HTTP status 400)

  Anthropic has disabled the organization for trust and safety reasons. An organization disabled for any other reason, such as billing, does not get this code. `appeal_url`, when present, is where the organization can appeal.

#### Example

```bash
curl https://api.anthropic.com/v1/environments/$ENVIRONMENT_ID/work/$WORK_ID \
    -H 'anthropic-version: 2026-10-21' \
    -H 'anthropic-beta: managed-agents-2026-04-01' \
    -H "Authorization: Bearer $ANTHROPIC_API_KEY"
```

##### Response (200)

```json
{
  "id": "id",
  "acknowledged_at": "acknowledged_at",
  "created_at": "created_at",
  "data": {
    "id": "id",
    "type": "session"
  },
  "environment_id": "environment_id",
  "latest_heartbeat_at": "latest_heartbeat_at",
  "metadata": {
    "foo": "string"
  },
  "secret": "secret",
  "started_at": "started_at",
  "state": "queued",
  "stop_requested_at": "stop_requested_at",
  "stopped_at": "stopped_at",
  "type": "work"
}
```

#### Example (Claude Platform on AWS)

```bash
curl https://aws-external-anthropic.$AWS_REGION.api.aws/v1/environments/$ENVIRONMENT_ID/work/$WORK_ID \
    -H 'anthropic-version: 2026-10-21' \
    -H 'anthropic-beta: managed-agents-2026-04-01' \
    --aws-sigv4 "aws:amz:$AWS_REGION:aws-external-anthropic" \
    --user "$AWS_ACCESS_KEY_ID:$AWS_SECRET_ACCESS_KEY" \
    -H "x-amz-security-token: $AWS_SESSION_TOKEN" \
    -H "anthropic-workspace-id: $ANTHROPIC_AWS_WORKSPACE_ID"
```

#### Example (Google Cloud, Anthropic managed)

```bash
curl https://claude.googleapis.com/v1/projects/$ANTHROPIC_GOOGLE_CLOUD_PROJECT/locations/global/workspaces/$ANTHROPIC_GOOGLE_CLOUD_WORKSPACE_ID/invoke/v1/environments/$ENVIRONMENT_ID/work/$WORK_ID \
    -H 'anthropic-version: 2026-10-21' \
    -H 'anthropic-beta: managed-agents-2026-04-01' \
    -H "Authorization: Bearer $(gcloud auth application-default print-access-token)"
```

### Poll for Work

**GET** `/v1/environments/{environment_id}/work/poll`

Note: these endpoints are called automatically by the pre-built environment worker provided in the SDKs and CLI, for orchestrating sessions with self-hosted sandbox environments. They are included here as a reference; you do not need to invoke them directly.

Long poll for work items in the queue.

#### Path parameters

- `environment_id: string`

#### Query parameters

- `block_ms: optional number`

  How long to wait for work to arrive before returning. Must be 1-999 in milliseconds. Defaults to non-blocking (returns immediately if no work is available).

  minimum: 1

- `reclaim_older_than_ms: optional number`

  Reclaim unacknowledged work items older than this many milliseconds. If omitted, uses the default (5000ms).

  minimum: 1

#### Headers

- `"anthropic-version": optional string`

  The version of the Claude API you want to use.

  Read more about versioning and our version history [here](https://platform.claude.com/docs/en/api/versioning?sdk=http).

- `"anthropic-beta": optional array of AnthropicBeta`

  Optional header to specify the beta version(s) you want to use.

  - `string`

  - `"computer-use-2024-10-22"`

  - `"computer-use-2025-01-24"`

  - `"output-128k-2025-02-19"`

  - `"mcp-client-2025-04-04"`

  - `"mcp-client-2025-11-20"`

  - `"dev-full-thinking-2025-05-14"`

  - `"interleaved-thinking-2025-05-14"`

  - `"code-execution-2025-05-22"`

  - `"context-1m-2025-08-07"`

  - `"context-management-2025-06-27"`

  - `"model-context-window-exceeded-2025-08-26"`

  - `"fast-mode-2026-02-01"`

  - `"output-300k-2026-03-24"`

  - `"user-profiles-2026-03-24"`

  - `"user-profiles-2026-08-18"`

  - `"user-profiles-2026-09-04"`

  - `"advisor-tool-2026-03-01"`

  - `"managed-agents-2026-04-01"`

  - `"dreaming-2026-04-21"`

  - `"thinking-token-count-2026-05-13"`

  - `"server-side-fallback-2026-06-01"`

  - `"server-side-fallback-2026-07-01"`

  - `"fallback-credit-2026-06-01"`

  - `"fallback-credit-2026-07-01"`

  - `"agent-memory-2026-07-22"`

  - `"mid-conversation-tool-changes-2026-07-01"`

  - `"compact-2026-01-12"`

  - `"computer-use-2025-11-24"`

  - `"mcp-tunnels-2026-06-22"`

  - `"structured-outputs-2025-11-13"`

  - `"task-budgets-2026-03-13"`

  - `"thinking-display-updates-2026-08-18"`

  - `"mid-conversation-output-config-2026-07-01"`

  - `"thinking-binding-controls-2026-08-01"`

  - `"mid-conversation-system-clear-at-2026-08-21"`

  - `"compact-2026-09-04"`

  - `"inline-tools-2026-09-15"`

  - `"mcp-client-2026-09-15"`

  - `"ce-plugins-2026-09-01"`

  - `"spend-limit-reads-2026-09-26"`

  - `"telemetry-destinations-2026-08-11"`

  - `"webhooks-2026-10-07"`

  - `"admin-user-sign-out-2026-10-08"`

  - `"message-threads-2026-08-12"`

  - `"analytics-usage-cost-2026-08-24"`

  - `"experimental-claude-tag-2026-10-21"`

  - `"admin-ip-allowlist-2026-10-22"`

  - `"ce-claude-code-managed-settings-2026-10-06"`

  - `"ce-connectors-2026-09-16"`

  - `"ce-project-tags-2026-10-09"`

  - `"efs-2026-10-01"`

  - `"google-managed-data-controls-2026-09-01"`

  - `"mcp-client-2026-11-21"`

  - `"platform-efs-attestation-2026-11-05"`

  - `"resumption-2026-10-08"`

  - `"thinking-display-titles-2026-12-01"`

  - `"user-profiles-billing-2026-10-01"`

- `"Anthropic-Worker-ID": optional string`

  Unique identifier for the specific worker polling, used to track aggregated environment-level work metrics in Console

#### Returns

- `BetaSelfHostedWork object`

  Work resource representing a unit of work in a self-hosted environment.

  Work items are queued when sessions are created or when long-dormant sessions
  receive new messages. The environment worker polls for work to execute in a
  self-hosted sandbox.

  - `type: "work"`

    The type of object (always 'work')

    default: work

  - `id: string`

    Work identifier (e.g., 'work_...')

  - `acknowledged_at: string or null`

    RFC 3339 timestamp when the work item was acknowledged and assigned to a self-hosted sandbox

  - `created_at: string`

    RFC 3339 timestamp when work was created

  - `data: BetaSessionWorkData`

    The actual work to be performed

    - `type: "session"`

      Type of work data

    - `id: string`

      Session identifier (e.g., 'session_...')

  - `environment_id: string`

    Environment identifier this work belongs to (e.g., `env_...`)

  - `latest_heartbeat_at: string or null`

    RFC 3339 timestamp of the most recent heartbeat

  - `metadata: map[string]`

    User-provided metadata key-value pairs associated with this work item

  - `secret: string or null`

    Credential payload used by the environment worker to execute this work item. May be populated when polling for work; null on all other retrieval paths.

  - `started_at: string or null`

    RFC 3339 timestamp when work execution started

  - `state: "queued" or "starting" or "active" or 2 more`

    Current state of the work item

    - `"queued"`

    - `"starting"`

    - `"active"`

    - `"stopping"`

    - `"stopped"`

  - `stop_requested_at: string or null`

    RFC 3339 timestamp when stop was requested

  - `stopped_at: string or null`

    RFC 3339 timestamp when work execution stopped

#### Example

```bash
curl https://api.anthropic.com/v1/environments/$ENVIRONMENT_ID/work/poll \
    -H 'anthropic-version: 2026-10-21' \
    -H 'anthropic-beta: managed-agents-2026-04-01' \
    -H "Authorization: Bearer $ANTHROPIC_API_KEY"
```

##### Response (200)

```json
{
  "id": "id",
  "acknowledged_at": "acknowledged_at",
  "created_at": "created_at",
  "data": {
    "id": "id",
    "type": "session"
  },
  "environment_id": "environment_id",
  "latest_heartbeat_at": "latest_heartbeat_at",
  "metadata": {
    "foo": "string"
  },
  "secret": "secret",
  "started_at": "started_at",
  "state": "queued",
  "stop_requested_at": "stop_requested_at",
  "stopped_at": "stopped_at",
  "type": "work"
}
```

#### Example (Claude Platform on AWS)

```bash
curl https://aws-external-anthropic.$AWS_REGION.api.aws/v1/environments/$ENVIRONMENT_ID/work/poll \
    -H 'anthropic-version: 2026-10-21' \
    -H 'anthropic-beta: managed-agents-2026-04-01' \
    --aws-sigv4 "aws:amz:$AWS_REGION:aws-external-anthropic" \
    --user "$AWS_ACCESS_KEY_ID:$AWS_SECRET_ACCESS_KEY" \
    -H "x-amz-security-token: $AWS_SESSION_TOKEN" \
    -H "anthropic-workspace-id: $ANTHROPIC_AWS_WORKSPACE_ID"
```

#### Example (Google Cloud, Anthropic managed)

```bash
curl https://claude.googleapis.com/v1/projects/$ANTHROPIC_GOOGLE_CLOUD_PROJECT/locations/global/workspaces/$ANTHROPIC_GOOGLE_CLOUD_WORKSPACE_ID/invoke/v1/environments/$ENVIRONMENT_ID/work/poll \
    -H 'anthropic-version: 2026-10-21' \
    -H 'anthropic-beta: managed-agents-2026-04-01' \
    -H "Authorization: Bearer $(gcloud auth application-default print-access-token)"
```

### Acknowledge Work

**POST** `/v1/environments/{environment_id}/work/{work_id}/ack`

Note: these endpoints are called automatically by the pre-built environment worker provided in the SDKs and CLI, for orchestrating sessions with self-hosted sandbox environments. They are included here as a reference; you do not need to invoke them directly.

Acknowledge receipt of a work item, transitioning it from 'queued' to 'starting' and removing it from the queue.

#### Path parameters

- `environment_id: string`

- `work_id: string`

#### Headers

- `"anthropic-version": optional string`

  The version of the Claude API you want to use.

  Read more about versioning and our version history [here](https://platform.claude.com/docs/en/api/versioning?sdk=http).

- `"anthropic-beta": optional array of AnthropicBeta`

  Optional header to specify the beta version(s) you want to use.

  - `string`

  - `"computer-use-2024-10-22"`

  - `"computer-use-2025-01-24"`

  - `"output-128k-2025-02-19"`

  - `"mcp-client-2025-04-04"`

  - `"mcp-client-2025-11-20"`

  - `"dev-full-thinking-2025-05-14"`

  - `"interleaved-thinking-2025-05-14"`

  - `"code-execution-2025-05-22"`

  - `"context-1m-2025-08-07"`

  - `"context-management-2025-06-27"`

  - `"model-context-window-exceeded-2025-08-26"`

  - `"fast-mode-2026-02-01"`

  - `"output-300k-2026-03-24"`

  - `"user-profiles-2026-03-24"`

  - `"user-profiles-2026-08-18"`

  - `"user-profiles-2026-09-04"`

  - `"advisor-tool-2026-03-01"`

  - `"managed-agents-2026-04-01"`

  - `"dreaming-2026-04-21"`

  - `"thinking-token-count-2026-05-13"`

  - `"server-side-fallback-2026-06-01"`

  - `"server-side-fallback-2026-07-01"`

  - `"fallback-credit-2026-06-01"`

  - `"fallback-credit-2026-07-01"`

  - `"agent-memory-2026-07-22"`

  - `"mid-conversation-tool-changes-2026-07-01"`

  - `"compact-2026-01-12"`

  - `"computer-use-2025-11-24"`

  - `"mcp-tunnels-2026-06-22"`

  - `"structured-outputs-2025-11-13"`

  - `"task-budgets-2026-03-13"`

  - `"thinking-display-updates-2026-08-18"`

  - `"mid-conversation-output-config-2026-07-01"`

  - `"thinking-binding-controls-2026-08-01"`

  - `"mid-conversation-system-clear-at-2026-08-21"`

  - `"compact-2026-09-04"`

  - `"inline-tools-2026-09-15"`

  - `"mcp-client-2026-09-15"`

  - `"ce-plugins-2026-09-01"`

  - `"spend-limit-reads-2026-09-26"`

  - `"telemetry-destinations-2026-08-11"`

  - `"webhooks-2026-10-07"`

  - `"admin-user-sign-out-2026-10-08"`

  - `"message-threads-2026-08-12"`

  - `"analytics-usage-cost-2026-08-24"`

  - `"experimental-claude-tag-2026-10-21"`

  - `"admin-ip-allowlist-2026-10-22"`

  - `"ce-claude-code-managed-settings-2026-10-06"`

  - `"ce-connectors-2026-09-16"`

  - `"ce-project-tags-2026-10-09"`

  - `"efs-2026-10-01"`

  - `"google-managed-data-controls-2026-09-01"`

  - `"mcp-client-2026-11-21"`

  - `"platform-efs-attestation-2026-11-05"`

  - `"resumption-2026-10-08"`

  - `"thinking-display-titles-2026-12-01"`

  - `"user-profiles-billing-2026-10-01"`

#### Returns

- `BetaSelfHostedWork object`

  Work resource representing a unit of work in a self-hosted environment.

  Work items are queued when sessions are created or when long-dormant sessions
  receive new messages. The environment worker polls for work to execute in a
  self-hosted sandbox.

  - `type: "work"`

    The type of object (always 'work')

    default: work

  - `id: string`

    Work identifier (e.g., 'work_...')

  - `acknowledged_at: string or null`

    RFC 3339 timestamp when the work item was acknowledged and assigned to a self-hosted sandbox

  - `created_at: string`

    RFC 3339 timestamp when work was created

  - `data: BetaSessionWorkData`

    The actual work to be performed

    - `type: "session"`

      Type of work data

    - `id: string`

      Session identifier (e.g., 'session_...')

  - `environment_id: string`

    Environment identifier this work belongs to (e.g., `env_...`)

  - `latest_heartbeat_at: string or null`

    RFC 3339 timestamp of the most recent heartbeat

  - `metadata: map[string]`

    User-provided metadata key-value pairs associated with this work item

  - `secret: string or null`

    Credential payload used by the environment worker to execute this work item. May be populated when polling for work; null on all other retrieval paths.

  - `started_at: string or null`

    RFC 3339 timestamp when work execution started

  - `state: "queued" or "starting" or "active" or 2 more`

    Current state of the work item

    - `"queued"`

    - `"starting"`

    - `"active"`

    - `"stopping"`

    - `"stopped"`

  - `stop_requested_at: string or null`

    RFC 3339 timestamp when stop was requested

  - `stopped_at: string or null`

    RFC 3339 timestamp when work execution stopped

#### Example

```bash
curl https://api.anthropic.com/v1/environments/$ENVIRONMENT_ID/work/$WORK_ID/ack \
    -X POST \
    -H 'Content-Length: 0' \
    -H 'anthropic-version: 2026-10-21' \
    -H 'anthropic-beta: managed-agents-2026-04-01' \
    -H "Authorization: Bearer $ANTHROPIC_API_KEY"
```

##### Response (200)

```json
{
  "id": "id",
  "acknowledged_at": "acknowledged_at",
  "created_at": "created_at",
  "data": {
    "id": "id",
    "type": "session"
  },
  "environment_id": "environment_id",
  "latest_heartbeat_at": "latest_heartbeat_at",
  "metadata": {
    "foo": "string"
  },
  "secret": "secret",
  "started_at": "started_at",
  "state": "queued",
  "stop_requested_at": "stop_requested_at",
  "stopped_at": "stopped_at",
  "type": "work"
}
```

#### Example (Claude Platform on AWS)

```bash
curl https://aws-external-anthropic.$AWS_REGION.api.aws/v1/environments/$ENVIRONMENT_ID/work/$WORK_ID/ack \
    -X POST \
    -H 'anthropic-version: 2026-10-21' \
    -H 'anthropic-beta: managed-agents-2026-04-01' \
    --aws-sigv4 "aws:amz:$AWS_REGION:aws-external-anthropic" \
    --user "$AWS_ACCESS_KEY_ID:$AWS_SECRET_ACCESS_KEY" \
    -H "x-amz-security-token: $AWS_SESSION_TOKEN" \
    -H "anthropic-workspace-id: $ANTHROPIC_AWS_WORKSPACE_ID"
```

#### Example (Google Cloud, Anthropic managed)

```bash
curl https://claude.googleapis.com/v1/projects/$ANTHROPIC_GOOGLE_CLOUD_PROJECT/locations/global/workspaces/$ANTHROPIC_GOOGLE_CLOUD_WORKSPACE_ID/invoke/v1/environments/$ENVIRONMENT_ID/work/$WORK_ID/ack \
    -X POST \
    -H 'Content-Length: 0' \
    -H 'anthropic-version: 2026-10-21' \
    -H 'anthropic-beta: managed-agents-2026-04-01' \
    -H "Authorization: Bearer $(gcloud auth application-default print-access-token)"
```

### Record Heartbeat

**POST** `/v1/environments/{environment_id}/work/{work_id}/heartbeat`

Note: these endpoints are called automatically by the pre-built environment worker provided in the SDKs and CLI, for orchestrating sessions with self-hosted sandbox environments. They are included here as a reference; you do not need to invoke them directly.

Record a heartbeat for a work item to maintain the lease.

#### Path parameters

- `environment_id: string`

- `work_id: string`

#### Query parameters

- `desired_ttl_seconds: optional number`

  Desired TTL in seconds

- `expected_last_heartbeat: optional string`

  Expected last_heartbeat for conditional update (optimistic concurrency). Use literal 'NO_HEARTBEAT' to claim an unclaimed lease (first heartbeat). For subsequent heartbeats, echo the server's previous last_heartbeat value exactly. Returns 412 Precondition Failed if the actual value doesn't match. The server does not compare the value when the work item is 'stopping' or 'stopped'.

#### Headers

- `"anthropic-version": optional string`

  The version of the Claude API you want to use.

  Read more about versioning and our version history [here](https://platform.claude.com/docs/en/api/versioning?sdk=http).

- `"anthropic-beta": optional array of AnthropicBeta`

  Optional header to specify the beta version(s) you want to use.

  - `string`

  - `"computer-use-2024-10-22"`

  - `"computer-use-2025-01-24"`

  - `"output-128k-2025-02-19"`

  - `"mcp-client-2025-04-04"`

  - `"mcp-client-2025-11-20"`

  - `"dev-full-thinking-2025-05-14"`

  - `"interleaved-thinking-2025-05-14"`

  - `"code-execution-2025-05-22"`

  - `"context-1m-2025-08-07"`

  - `"context-management-2025-06-27"`

  - `"model-context-window-exceeded-2025-08-26"`

  - `"fast-mode-2026-02-01"`

  - `"output-300k-2026-03-24"`

  - `"user-profiles-2026-03-24"`

  - `"user-profiles-2026-08-18"`

  - `"user-profiles-2026-09-04"`

  - `"advisor-tool-2026-03-01"`

  - `"managed-agents-2026-04-01"`

  - `"dreaming-2026-04-21"`

  - `"thinking-token-count-2026-05-13"`

  - `"server-side-fallback-2026-06-01"`

  - `"server-side-fallback-2026-07-01"`

  - `"fallback-credit-2026-06-01"`

  - `"fallback-credit-2026-07-01"`

  - `"agent-memory-2026-07-22"`

  - `"mid-conversation-tool-changes-2026-07-01"`

  - `"compact-2026-01-12"`

  - `"computer-use-2025-11-24"`

  - `"mcp-tunnels-2026-06-22"`

  - `"structured-outputs-2025-11-13"`

  - `"task-budgets-2026-03-13"`

  - `"thinking-display-updates-2026-08-18"`

  - `"mid-conversation-output-config-2026-07-01"`

  - `"thinking-binding-controls-2026-08-01"`

  - `"mid-conversation-system-clear-at-2026-08-21"`

  - `"compact-2026-09-04"`

  - `"inline-tools-2026-09-15"`

  - `"mcp-client-2026-09-15"`

  - `"ce-plugins-2026-09-01"`

  - `"spend-limit-reads-2026-09-26"`

  - `"telemetry-destinations-2026-08-11"`

  - `"webhooks-2026-10-07"`

  - `"admin-user-sign-out-2026-10-08"`

  - `"message-threads-2026-08-12"`

  - `"analytics-usage-cost-2026-08-24"`

  - `"experimental-claude-tag-2026-10-21"`

  - `"admin-ip-allowlist-2026-10-22"`

  - `"ce-claude-code-managed-settings-2026-10-06"`

  - `"ce-connectors-2026-09-16"`

  - `"ce-project-tags-2026-10-09"`

  - `"efs-2026-10-01"`

  - `"google-managed-data-controls-2026-09-01"`

  - `"mcp-client-2026-11-21"`

  - `"platform-efs-attestation-2026-11-05"`

  - `"resumption-2026-10-08"`

  - `"thinking-display-titles-2026-12-01"`

  - `"user-profiles-billing-2026-10-01"`

#### Returns

- `BetaSelfHostedWorkHeartbeatResponse object`

  Response after recording a heartbeat for a work item.

  - `type: "work_heartbeat"`

    The type of response

    default: work_heartbeat

  - `last_heartbeat: string`

    RFC 3339 timestamp of the most recent heartbeat recorded for this work item, or an empty string if none has been recorded

  - `lease_extended: boolean`

    Whether the heartbeat succeeded in extending the lease

  - `state: "queued" or "starting" or "active" or 2 more`

    Current state of the work item (active/stopping/stopped)

    - `"queued"`

    - `"starting"`

    - `"active"`

    - `"stopping"`

    - `"stopped"`

  - `ttl_seconds: number`

    Effective TTL applied to the lease

#### Errors

Any method can also return the general [HTTP errors](https://platform.claude.com/docs/en/api/errors?sdk=http).

Each code below is the value of `error.details.error_code` in the response body.

- `heartbeat_precondition_failed` (HTTP status 412)

  `expected_last_heartbeat` does not match the stored heartbeat, so another worker may hold the lease.

#### Example

```bash
curl https://api.anthropic.com/v1/environments/$ENVIRONMENT_ID/work/$WORK_ID/heartbeat \
    -X POST \
    -H 'Content-Length: 0' \
    -H 'anthropic-version: 2026-10-21' \
    -H 'anthropic-beta: managed-agents-2026-04-01' \
    -H "Authorization: Bearer $ANTHROPIC_API_KEY"
```

##### Response (200)

```json
{
  "last_heartbeat": "last_heartbeat",
  "lease_extended": true,
  "state": "queued",
  "ttl_seconds": 0,
  "type": "work_heartbeat"
}
```

#### Example (Claude Platform on AWS)

```bash
curl https://aws-external-anthropic.$AWS_REGION.api.aws/v1/environments/$ENVIRONMENT_ID/work/$WORK_ID/heartbeat \
    -X POST \
    -H 'anthropic-version: 2026-10-21' \
    -H 'anthropic-beta: managed-agents-2026-04-01' \
    --aws-sigv4 "aws:amz:$AWS_REGION:aws-external-anthropic" \
    --user "$AWS_ACCESS_KEY_ID:$AWS_SECRET_ACCESS_KEY" \
    -H "x-amz-security-token: $AWS_SESSION_TOKEN" \
    -H "anthropic-workspace-id: $ANTHROPIC_AWS_WORKSPACE_ID"
```

#### Example (Google Cloud, Anthropic managed)

```bash
curl https://claude.googleapis.com/v1/projects/$ANTHROPIC_GOOGLE_CLOUD_PROJECT/locations/global/workspaces/$ANTHROPIC_GOOGLE_CLOUD_WORKSPACE_ID/invoke/v1/environments/$ENVIRONMENT_ID/work/$WORK_ID/heartbeat \
    -X POST \
    -H 'Content-Length: 0' \
    -H 'anthropic-version: 2026-10-21' \
    -H 'anthropic-beta: managed-agents-2026-04-01' \
    -H "Authorization: Bearer $(gcloud auth application-default print-access-token)"
```

### Stop Work

**POST** `/v1/environments/{environment_id}/work/{work_id}/stop`

Stop a work item, initiating graceful or forced shutdown.

#### Path parameters

- `environment_id: string`

- `work_id: string`

#### Headers

- `"anthropic-version": optional string`

  The version of the Claude API you want to use.

  Read more about versioning and our version history [here](https://platform.claude.com/docs/en/api/versioning?sdk=http).

- `"anthropic-beta": optional array of AnthropicBeta`

  Optional header to specify the beta version(s) you want to use.

  - `string`

  - `"computer-use-2024-10-22"`

  - `"computer-use-2025-01-24"`

  - `"output-128k-2025-02-19"`

  - `"mcp-client-2025-04-04"`

  - `"mcp-client-2025-11-20"`

  - `"dev-full-thinking-2025-05-14"`

  - `"interleaved-thinking-2025-05-14"`

  - `"code-execution-2025-05-22"`

  - `"context-1m-2025-08-07"`

  - `"context-management-2025-06-27"`

  - `"model-context-window-exceeded-2025-08-26"`

  - `"fast-mode-2026-02-01"`

  - `"output-300k-2026-03-24"`

  - `"user-profiles-2026-03-24"`

  - `"user-profiles-2026-08-18"`

  - `"user-profiles-2026-09-04"`

  - `"advisor-tool-2026-03-01"`

  - `"managed-agents-2026-04-01"`

  - `"dreaming-2026-04-21"`

  - `"thinking-token-count-2026-05-13"`

  - `"server-side-fallback-2026-06-01"`

  - `"server-side-fallback-2026-07-01"`

  - `"fallback-credit-2026-06-01"`

  - `"fallback-credit-2026-07-01"`

  - `"agent-memory-2026-07-22"`

  - `"mid-conversation-tool-changes-2026-07-01"`

  - `"compact-2026-01-12"`

  - `"computer-use-2025-11-24"`

  - `"mcp-tunnels-2026-06-22"`

  - `"structured-outputs-2025-11-13"`

  - `"task-budgets-2026-03-13"`

  - `"thinking-display-updates-2026-08-18"`

  - `"mid-conversation-output-config-2026-07-01"`

  - `"thinking-binding-controls-2026-08-01"`

  - `"mid-conversation-system-clear-at-2026-08-21"`

  - `"compact-2026-09-04"`

  - `"inline-tools-2026-09-15"`

  - `"mcp-client-2026-09-15"`

  - `"ce-plugins-2026-09-01"`

  - `"spend-limit-reads-2026-09-26"`

  - `"telemetry-destinations-2026-08-11"`

  - `"webhooks-2026-10-07"`

  - `"admin-user-sign-out-2026-10-08"`

  - `"message-threads-2026-08-12"`

  - `"analytics-usage-cost-2026-08-24"`

  - `"experimental-claude-tag-2026-10-21"`

  - `"admin-ip-allowlist-2026-10-22"`

  - `"ce-claude-code-managed-settings-2026-10-06"`

  - `"ce-connectors-2026-09-16"`

  - `"ce-project-tags-2026-10-09"`

  - `"efs-2026-10-01"`

  - `"google-managed-data-controls-2026-09-01"`

  - `"mcp-client-2026-11-21"`

  - `"platform-efs-attestation-2026-11-05"`

  - `"resumption-2026-10-08"`

  - `"thinking-display-titles-2026-12-01"`

  - `"user-profiles-billing-2026-10-01"`

- `"anthropic-workspace-id": optional string`

  Optional header to select the Workspace for this request. The value is a Workspace ID (for example, `wrkspc_011CZkZaBF1tNoB5wlCeusgy`).

  Only needed for credentials that can act on more than one Workspace. A credential that belongs to a specific Workspace may omit it; if sent, it must match that Workspace.

#### Body parameters

- `force: optional boolean`

  If true, immediately stop work without graceful shutdown

  default: false

#### Returns

- `BetaSelfHostedWork object`

  Work resource representing a unit of work in a self-hosted environment.

  Work items are queued when sessions are created or when long-dormant sessions
  receive new messages. The environment worker polls for work to execute in a
  self-hosted sandbox.

  - `type: "work"`

    The type of object (always 'work')

    default: work

  - `id: string`

    Work identifier (e.g., 'work_...')

  - `acknowledged_at: string or null`

    RFC 3339 timestamp when the work item was acknowledged and assigned to a self-hosted sandbox

  - `created_at: string`

    RFC 3339 timestamp when work was created

  - `data: BetaSessionWorkData`

    The actual work to be performed

    - `type: "session"`

      Type of work data

    - `id: string`

      Session identifier (e.g., 'session_...')

  - `environment_id: string`

    Environment identifier this work belongs to (e.g., `env_...`)

  - `latest_heartbeat_at: string or null`

    RFC 3339 timestamp of the most recent heartbeat

  - `metadata: map[string]`

    User-provided metadata key-value pairs associated with this work item

  - `secret: string or null`

    Credential payload used by the environment worker to execute this work item. May be populated when polling for work; null on all other retrieval paths.

  - `started_at: string or null`

    RFC 3339 timestamp when work execution started

  - `state: "queued" or "starting" or "active" or 2 more`

    Current state of the work item

    - `"queued"`

    - `"starting"`

    - `"active"`

    - `"stopping"`

    - `"stopped"`

  - `stop_requested_at: string or null`

    RFC 3339 timestamp when stop was requested

  - `stopped_at: string or null`

    RFC 3339 timestamp when work execution stopped

#### Errors

Any method can also return the general [HTTP errors](https://platform.claude.com/docs/en/api/errors?sdk=http).

Each code below is the value of `error.details.error_code` in the response body.

- `claude_code_key_creator_not_member` (HTTP status 400)

  The API key belongs to the Claude Code workspace, and the user who created it is no longer a member of the organization or of that workspace.

- `organization_on_hold` (HTTP status 400)

  Anthropic has disabled the organization for trust and safety reasons. An organization disabled for any other reason, such as billing, does not get this code. `appeal_url`, when present, is where the organization can appeal.

#### Example

```bash
curl https://api.anthropic.com/v1/environments/$ENVIRONMENT_ID/work/$WORK_ID/stop \
    -H 'Content-Type: application/json' \
    -H 'anthropic-version: 2026-10-21' \
    -H 'anthropic-beta: managed-agents-2026-04-01' \
    -H "Authorization: Bearer $ANTHROPIC_API_KEY" \
    -d '{}'
```

##### Response (200)

```json
{
  "id": "id",
  "acknowledged_at": "acknowledged_at",
  "created_at": "created_at",
  "data": {
    "id": "id",
    "type": "session"
  },
  "environment_id": "environment_id",
  "latest_heartbeat_at": "latest_heartbeat_at",
  "metadata": {
    "foo": "string"
  },
  "secret": "secret",
  "started_at": "started_at",
  "state": "queued",
  "stop_requested_at": "stop_requested_at",
  "stopped_at": "stopped_at",
  "type": "work"
}
```

#### Example (Claude Platform on AWS)

```bash
curl https://aws-external-anthropic.$AWS_REGION.api.aws/v1/environments/$ENVIRONMENT_ID/work/$WORK_ID/stop \
    -H 'Content-Type: application/json' \
    -H 'anthropic-version: 2026-10-21' \
    -H 'anthropic-beta: managed-agents-2026-04-01' \
    --aws-sigv4 "aws:amz:$AWS_REGION:aws-external-anthropic" \
    --user "$AWS_ACCESS_KEY_ID:$AWS_SECRET_ACCESS_KEY" \
    -H "x-amz-security-token: $AWS_SESSION_TOKEN" \
    -H "anthropic-workspace-id: $ANTHROPIC_AWS_WORKSPACE_ID" \
    -d '{}'
```

#### Example (Google Cloud, Anthropic managed)

```bash
curl https://claude.googleapis.com/v1/projects/$ANTHROPIC_GOOGLE_CLOUD_PROJECT/locations/global/workspaces/$ANTHROPIC_GOOGLE_CLOUD_WORKSPACE_ID/invoke/v1/environments/$ENVIRONMENT_ID/work/$WORK_ID/stop \
    -H 'Content-Type: application/json' \
    -H 'anthropic-version: 2026-10-21' \
    -H 'anthropic-beta: managed-agents-2026-04-01' \
    -H "Authorization: Bearer $(gcloud auth application-default print-access-token)" \
    -d '{}'
```

### List Work Items

**GET** `/v1/environments/{environment_id}/work`

List work items in an environment.

This endpoint accepts the environment key as a bearer token. It rejects a Claude API key. On [Claude Platform on AWS](https://platform.claude.com/docs/en/build-with-claude/claude-platform-on-aws?sdk=http) or [Claude Models on Google Cloud (Anthropic managed)](https://platform.claude.com/docs/en/build-with-claude/claude-models-on-google-cloud/anthropic-managed?sdk=http), use that platform's credentials instead.

#### Path parameters

- `environment_id: string`

#### Query parameters

- `limit: optional number`

  Maximum number of work items to return

  default: 20, minimum: 1, maximum: 1000

- `page: optional string`

  Opaque cursor from previous response for pagination

#### Headers

- `"anthropic-version": optional string`

  The version of the Claude API you want to use.

  Read more about versioning and our version history [here](https://platform.claude.com/docs/en/api/versioning?sdk=http).

- `"anthropic-beta": optional array of AnthropicBeta`

  Optional header to specify the beta version(s) you want to use.

  - `string`

  - `"computer-use-2024-10-22"`

  - `"computer-use-2025-01-24"`

  - `"output-128k-2025-02-19"`

  - `"mcp-client-2025-04-04"`

  - `"mcp-client-2025-11-20"`

  - `"dev-full-thinking-2025-05-14"`

  - `"interleaved-thinking-2025-05-14"`

  - `"code-execution-2025-05-22"`

  - `"context-1m-2025-08-07"`

  - `"context-management-2025-06-27"`

  - `"model-context-window-exceeded-2025-08-26"`

  - `"fast-mode-2026-02-01"`

  - `"output-300k-2026-03-24"`

  - `"user-profiles-2026-03-24"`

  - `"user-profiles-2026-08-18"`

  - `"user-profiles-2026-09-04"`

  - `"advisor-tool-2026-03-01"`

  - `"managed-agents-2026-04-01"`

  - `"dreaming-2026-04-21"`

  - `"thinking-token-count-2026-05-13"`

  - `"server-side-fallback-2026-06-01"`

  - `"server-side-fallback-2026-07-01"`

  - `"fallback-credit-2026-06-01"`

  - `"fallback-credit-2026-07-01"`

  - `"agent-memory-2026-07-22"`

  - `"mid-conversation-tool-changes-2026-07-01"`

  - `"compact-2026-01-12"`

  - `"computer-use-2025-11-24"`

  - `"mcp-tunnels-2026-06-22"`

  - `"structured-outputs-2025-11-13"`

  - `"task-budgets-2026-03-13"`

  - `"thinking-display-updates-2026-08-18"`

  - `"mid-conversation-output-config-2026-07-01"`

  - `"thinking-binding-controls-2026-08-01"`

  - `"mid-conversation-system-clear-at-2026-08-21"`

  - `"compact-2026-09-04"`

  - `"inline-tools-2026-09-15"`

  - `"mcp-client-2026-09-15"`

  - `"ce-plugins-2026-09-01"`

  - `"spend-limit-reads-2026-09-26"`

  - `"telemetry-destinations-2026-08-11"`

  - `"webhooks-2026-10-07"`

  - `"admin-user-sign-out-2026-10-08"`

  - `"message-threads-2026-08-12"`

  - `"analytics-usage-cost-2026-08-24"`

  - `"experimental-claude-tag-2026-10-21"`

  - `"admin-ip-allowlist-2026-10-22"`

  - `"ce-claude-code-managed-settings-2026-10-06"`

  - `"ce-connectors-2026-09-16"`

  - `"ce-project-tags-2026-10-09"`

  - `"efs-2026-10-01"`

  - `"google-managed-data-controls-2026-09-01"`

  - `"mcp-client-2026-11-21"`

  - `"platform-efs-attestation-2026-11-05"`

  - `"resumption-2026-10-08"`

  - `"thinking-display-titles-2026-12-01"`

  - `"user-profiles-billing-2026-10-01"`

#### Returns

- `BetaSelfHostedWorkListResponse object`

  Response when listing work items with cursor-based pagination.

  - `data: array of BetaSelfHostedWork`

    List of work items

    - `type: "work"`

      The type of object (always 'work')

      default: work

    - `id: string`

      Work identifier (e.g., 'work_...')

    - `acknowledged_at: string or null`

      RFC 3339 timestamp when the work item was acknowledged and assigned to a self-hosted sandbox

    - `created_at: string`

      RFC 3339 timestamp when work was created

    - `data: BetaSessionWorkData`

      The actual work to be performed

      - `type: "session"`

        Type of work data

      - `id: string`

        Session identifier (e.g., 'session_...')

    - `environment_id: string`

      Environment identifier this work belongs to (e.g., `env_...`)

    - `latest_heartbeat_at: string or null`

      RFC 3339 timestamp of the most recent heartbeat

    - `metadata: map[string]`

      User-provided metadata key-value pairs associated with this work item

    - `secret: string or null`

      Credential payload used by the environment worker to execute this work item. May be populated when polling for work; null on all other retrieval paths.

    - `started_at: string or null`

      RFC 3339 timestamp when work execution started

    - `state: "queued" or "starting" or "active" or 2 more`

      Current state of the work item

      - `"queued"`

      - `"starting"`

      - `"active"`

      - `"stopping"`

      - `"stopped"`

    - `stop_requested_at: string or null`

      RFC 3339 timestamp when stop was requested

    - `stopped_at: string or null`

      RFC 3339 timestamp when work execution stopped

  - `next_page: string or null`

    Opaque cursor for fetching the next page of results

#### Example

```bash
curl https://api.anthropic.com/v1/environments/$ENVIRONMENT_ID/work \
    -H 'anthropic-version: 2026-10-21' \
    -H 'anthropic-beta: managed-agents-2026-04-01' \
    -H "Authorization: Bearer $ANTHROPIC_API_KEY"
```

##### Response (200)

```json
{
  "data": [
    {
      "id": "id",
      "acknowledged_at": "acknowledged_at",
      "created_at": "created_at",
      "data": {
        "id": "id",
        "type": "session"
      },
      "environment_id": "environment_id",
      "latest_heartbeat_at": "latest_heartbeat_at",
      "metadata": {
        "foo": "string"
      },
      "secret": "secret",
      "started_at": "started_at",
      "state": "queued",
      "stop_requested_at": "stop_requested_at",
      "stopped_at": "stopped_at",
      "type": "work"
    }
  ],
  "next_page": "next_page"
}
```

#### Example (Claude Platform on AWS)

```bash
curl https://aws-external-anthropic.$AWS_REGION.api.aws/v1/environments/$ENVIRONMENT_ID/work \
    -H 'anthropic-version: 2026-10-21' \
    -H 'anthropic-beta: managed-agents-2026-04-01' \
    --aws-sigv4 "aws:amz:$AWS_REGION:aws-external-anthropic" \
    --user "$AWS_ACCESS_KEY_ID:$AWS_SECRET_ACCESS_KEY" \
    -H "x-amz-security-token: $AWS_SESSION_TOKEN" \
    -H "anthropic-workspace-id: $ANTHROPIC_AWS_WORKSPACE_ID"
```

#### Example (Google Cloud, Anthropic managed)

```bash
curl https://claude.googleapis.com/v1/projects/$ANTHROPIC_GOOGLE_CLOUD_PROJECT/locations/global/workspaces/$ANTHROPIC_GOOGLE_CLOUD_WORKSPACE_ID/invoke/v1/environments/$ENVIRONMENT_ID/work \
    -H 'anthropic-version: 2026-10-21' \
    -H 'anthropic-beta: managed-agents-2026-04-01' \
    -H "Authorization: Bearer $(gcloud auth application-default print-access-token)"
```

### Update Work Item

**POST** `/v1/environments/{environment_id}/work/{work_id}`

Update work item metadata with merge semantics.

This endpoint accepts a Claude API key. It rejects the environment key and the work item's `secret`. On [Claude Platform on AWS](https://platform.claude.com/docs/en/build-with-claude/claude-platform-on-aws?sdk=http) or [Claude Models on Google Cloud (Anthropic managed)](https://platform.claude.com/docs/en/build-with-claude/claude-models-on-google-cloud/anthropic-managed?sdk=http), use that platform's credentials instead.

#### Path parameters

- `environment_id: string`

- `work_id: string`

#### Headers

- `"anthropic-version": optional string`

  The version of the Claude API you want to use.

  Read more about versioning and our version history [here](https://platform.claude.com/docs/en/api/versioning?sdk=http).

- `"anthropic-beta": optional array of AnthropicBeta`

  Optional header to specify the beta version(s) you want to use.

  - `string`

  - `"computer-use-2024-10-22"`

  - `"computer-use-2025-01-24"`

  - `"output-128k-2025-02-19"`

  - `"mcp-client-2025-04-04"`

  - `"mcp-client-2025-11-20"`

  - `"dev-full-thinking-2025-05-14"`

  - `"interleaved-thinking-2025-05-14"`

  - `"code-execution-2025-05-22"`

  - `"context-1m-2025-08-07"`

  - `"context-management-2025-06-27"`

  - `"model-context-window-exceeded-2025-08-26"`

  - `"fast-mode-2026-02-01"`

  - `"output-300k-2026-03-24"`

  - `"user-profiles-2026-03-24"`

  - `"user-profiles-2026-08-18"`

  - `"user-profiles-2026-09-04"`

  - `"advisor-tool-2026-03-01"`

  - `"managed-agents-2026-04-01"`

  - `"dreaming-2026-04-21"`

  - `"thinking-token-count-2026-05-13"`

  - `"server-side-fallback-2026-06-01"`

  - `"server-side-fallback-2026-07-01"`

  - `"fallback-credit-2026-06-01"`

  - `"fallback-credit-2026-07-01"`

  - `"agent-memory-2026-07-22"`

  - `"mid-conversation-tool-changes-2026-07-01"`

  - `"compact-2026-01-12"`

  - `"computer-use-2025-11-24"`

  - `"mcp-tunnels-2026-06-22"`

  - `"structured-outputs-2025-11-13"`

  - `"task-budgets-2026-03-13"`

  - `"thinking-display-updates-2026-08-18"`

  - `"mid-conversation-output-config-2026-07-01"`

  - `"thinking-binding-controls-2026-08-01"`

  - `"mid-conversation-system-clear-at-2026-08-21"`

  - `"compact-2026-09-04"`

  - `"inline-tools-2026-09-15"`

  - `"mcp-client-2026-09-15"`

  - `"ce-plugins-2026-09-01"`

  - `"spend-limit-reads-2026-09-26"`

  - `"telemetry-destinations-2026-08-11"`

  - `"webhooks-2026-10-07"`

  - `"admin-user-sign-out-2026-10-08"`

  - `"message-threads-2026-08-12"`

  - `"analytics-usage-cost-2026-08-24"`

  - `"experimental-claude-tag-2026-10-21"`

  - `"admin-ip-allowlist-2026-10-22"`

  - `"ce-claude-code-managed-settings-2026-10-06"`

  - `"ce-connectors-2026-09-16"`

  - `"ce-project-tags-2026-10-09"`

  - `"efs-2026-10-01"`

  - `"google-managed-data-controls-2026-09-01"`

  - `"mcp-client-2026-11-21"`

  - `"platform-efs-attestation-2026-11-05"`

  - `"resumption-2026-10-08"`

  - `"thinking-display-titles-2026-12-01"`

  - `"user-profiles-billing-2026-10-01"`

- `"anthropic-workspace-id": optional string`

  Optional header to select the Workspace for this request. The value is a Workspace ID (for example, `wrkspc_011CZkZaBF1tNoB5wlCeusgy`).

  Only needed for credentials that can act on more than one Workspace. A credential that belongs to a specific Workspace may omit it; if sent, it must match that Workspace.

#### Body parameters

- `metadata: map[string]`

  Metadata patch. Set a key to a string to upsert it, or to null to delete it. Omit the field to preserve existing metadata.

#### Returns

- `BetaSelfHostedWork object`

  Work resource representing a unit of work in a self-hosted environment.

  Work items are queued when sessions are created or when long-dormant sessions
  receive new messages. The environment worker polls for work to execute in a
  self-hosted sandbox.

  - `type: "work"`

    The type of object (always 'work')

    default: work

  - `id: string`

    Work identifier (e.g., 'work_...')

  - `acknowledged_at: string or null`

    RFC 3339 timestamp when the work item was acknowledged and assigned to a self-hosted sandbox

  - `created_at: string`

    RFC 3339 timestamp when work was created

  - `data: BetaSessionWorkData`

    The actual work to be performed

    - `type: "session"`

      Type of work data

    - `id: string`

      Session identifier (e.g., 'session_...')

  - `environment_id: string`

    Environment identifier this work belongs to (e.g., `env_...`)

  - `latest_heartbeat_at: string or null`

    RFC 3339 timestamp of the most recent heartbeat

  - `metadata: map[string]`

    User-provided metadata key-value pairs associated with this work item

  - `secret: string or null`

    Credential payload used by the environment worker to execute this work item. May be populated when polling for work; null on all other retrieval paths.

  - `started_at: string or null`

    RFC 3339 timestamp when work execution started

  - `state: "queued" or "starting" or "active" or 2 more`

    Current state of the work item

    - `"queued"`

    - `"starting"`

    - `"active"`

    - `"stopping"`

    - `"stopped"`

  - `stop_requested_at: string or null`

    RFC 3339 timestamp when stop was requested

  - `stopped_at: string or null`

    RFC 3339 timestamp when work execution stopped

#### Errors

Any method can also return the general [HTTP errors](https://platform.claude.com/docs/en/api/errors?sdk=http).

Each code below is the value of `error.details.error_code` in the response body.

- `claude_code_key_creator_not_member` (HTTP status 400)

  The API key belongs to the Claude Code workspace, and the user who created it is no longer a member of the organization or of that workspace.

- `invalid_metadata` (HTTP status 400)

  `metadata` has too many keys, a key or value that is too long, or a reserved key. The message names each problem.

- `organization_on_hold` (HTTP status 400)

  Anthropic has disabled the organization for trust and safety reasons. An organization disabled for any other reason, such as billing, does not get this code. `appeal_url`, when present, is where the organization can appeal.

#### Example

```bash
curl https://api.anthropic.com/v1/environments/$ENVIRONMENT_ID/work/$WORK_ID \
    -H 'Content-Type: application/json' \
    -H 'anthropic-version: 2026-10-21' \
    -H 'anthropic-beta: managed-agents-2026-04-01' \
    -H "Authorization: Bearer $ANTHROPIC_API_KEY" \
    -d '{
          "metadata": {
            "foo": "string"
          }
        }'
```

##### Response (200)

```json
{
  "id": "id",
  "acknowledged_at": "acknowledged_at",
  "created_at": "created_at",
  "data": {
    "id": "id",
    "type": "session"
  },
  "environment_id": "environment_id",
  "latest_heartbeat_at": "latest_heartbeat_at",
  "metadata": {
    "foo": "string"
  },
  "secret": "secret",
  "started_at": "started_at",
  "state": "queued",
  "stop_requested_at": "stop_requested_at",
  "stopped_at": "stopped_at",
  "type": "work"
}
```

#### Example (Claude Platform on AWS)

```bash
curl https://aws-external-anthropic.$AWS_REGION.api.aws/v1/environments/$ENVIRONMENT_ID/work/$WORK_ID \
    -H 'Content-Type: application/json' \
    -H 'anthropic-version: 2026-10-21' \
    -H 'anthropic-beta: managed-agents-2026-04-01' \
    --aws-sigv4 "aws:amz:$AWS_REGION:aws-external-anthropic" \
    --user "$AWS_ACCESS_KEY_ID:$AWS_SECRET_ACCESS_KEY" \
    -H "x-amz-security-token: $AWS_SESSION_TOKEN" \
    -H "anthropic-workspace-id: $ANTHROPIC_AWS_WORKSPACE_ID" \
    -d '{
          "metadata": {
            "foo": "string"
          }
        }'
```

#### Example (Google Cloud, Anthropic managed)

```bash
curl https://claude.googleapis.com/v1/projects/$ANTHROPIC_GOOGLE_CLOUD_PROJECT/locations/global/workspaces/$ANTHROPIC_GOOGLE_CLOUD_WORKSPACE_ID/invoke/v1/environments/$ENVIRONMENT_ID/work/$WORK_ID \
    -H 'Content-Type: application/json' \
    -H 'anthropic-version: 2026-10-21' \
    -H 'anthropic-beta: managed-agents-2026-04-01' \
    -H "Authorization: Bearer $(gcloud auth application-default print-access-token)" \
    -d '{
          "metadata": {
            "foo": "string"
          }
        }'
```

### Get Queue Statistics

**GET** `/v1/environments/{environment_id}/work/stats`

Get statistics about the work queue for an environment.

#### Path parameters

- `environment_id: string`

#### Headers

- `"anthropic-version": optional string`

  The version of the Claude API you want to use.

  Read more about versioning and our version history [here](https://platform.claude.com/docs/en/api/versioning?sdk=http).

- `"anthropic-beta": optional array of AnthropicBeta`

  Optional header to specify the beta version(s) you want to use.

  - `string`

  - `"computer-use-2024-10-22"`

  - `"computer-use-2025-01-24"`

  - `"output-128k-2025-02-19"`

  - `"mcp-client-2025-04-04"`

  - `"mcp-client-2025-11-20"`

  - `"dev-full-thinking-2025-05-14"`

  - `"interleaved-thinking-2025-05-14"`

  - `"code-execution-2025-05-22"`

  - `"context-1m-2025-08-07"`

  - `"context-management-2025-06-27"`

  - `"model-context-window-exceeded-2025-08-26"`

  - `"fast-mode-2026-02-01"`

  - `"output-300k-2026-03-24"`

  - `"user-profiles-2026-03-24"`

  - `"user-profiles-2026-08-18"`

  - `"user-profiles-2026-09-04"`

  - `"advisor-tool-2026-03-01"`

  - `"managed-agents-2026-04-01"`

  - `"dreaming-2026-04-21"`

  - `"thinking-token-count-2026-05-13"`

  - `"server-side-fallback-2026-06-01"`

  - `"server-side-fallback-2026-07-01"`

  - `"fallback-credit-2026-06-01"`

  - `"fallback-credit-2026-07-01"`

  - `"agent-memory-2026-07-22"`

  - `"mid-conversation-tool-changes-2026-07-01"`

  - `"compact-2026-01-12"`

  - `"computer-use-2025-11-24"`

  - `"mcp-tunnels-2026-06-22"`

  - `"structured-outputs-2025-11-13"`

  - `"task-budgets-2026-03-13"`

  - `"thinking-display-updates-2026-08-18"`

  - `"mid-conversation-output-config-2026-07-01"`

  - `"thinking-binding-controls-2026-08-01"`

  - `"mid-conversation-system-clear-at-2026-08-21"`

  - `"compact-2026-09-04"`

  - `"inline-tools-2026-09-15"`

  - `"mcp-client-2026-09-15"`

  - `"ce-plugins-2026-09-01"`

  - `"spend-limit-reads-2026-09-26"`

  - `"telemetry-destinations-2026-08-11"`

  - `"webhooks-2026-10-07"`

  - `"admin-user-sign-out-2026-10-08"`

  - `"message-threads-2026-08-12"`

  - `"analytics-usage-cost-2026-08-24"`

  - `"experimental-claude-tag-2026-10-21"`

  - `"admin-ip-allowlist-2026-10-22"`

  - `"ce-claude-code-managed-settings-2026-10-06"`

  - `"ce-connectors-2026-09-16"`

  - `"ce-project-tags-2026-10-09"`

  - `"efs-2026-10-01"`

  - `"google-managed-data-controls-2026-09-01"`

  - `"mcp-client-2026-11-21"`

  - `"platform-efs-attestation-2026-11-05"`

  - `"resumption-2026-10-08"`

  - `"thinking-display-titles-2026-12-01"`

  - `"user-profiles-billing-2026-10-01"`

- `"anthropic-workspace-id": optional string`

  Optional header to select the Workspace for this request. The value is a Workspace ID (for example, `wrkspc_011CZkZaBF1tNoB5wlCeusgy`).

  Only needed for credentials that can act on more than one Workspace. A credential that belongs to a specific Workspace may omit it; if sent, it must match that Workspace.

#### Returns

- `BetaSelfHostedWorkQueueStats object`

  Statistics about the work queue for an environment.

  - `type: "work_queue_stats"`

    The type of object

    default: work_queue_stats

  - `depth: number`

    Number of work items waiting to be picked up

  - `oldest_queued_at: string or null`

    RFC 3339 timestamp of oldest item in the work stream (includes both queued and pending items), null if stream empty

  - `pending: number`

    Number of work items being processed (polled but not acknowledged)

    default: 0

  - `workers_polling: number or null`

    Number of workers that have polled for work in the last 30 seconds. Requires worker_id to be sent with poll requests.

#### Errors

Any method can also return the general [HTTP errors](https://platform.claude.com/docs/en/api/errors?sdk=http).

Each code below is the value of `error.details.error_code` in the response body.

- `claude_code_key_creator_not_member` (HTTP status 400)

  The API key belongs to the Claude Code workspace, and the user who created it is no longer a member of the organization or of that workspace.

- `organization_on_hold` (HTTP status 400)

  Anthropic has disabled the organization for trust and safety reasons. An organization disabled for any other reason, such as billing, does not get this code. `appeal_url`, when present, is where the organization can appeal.

#### Example

```bash
curl https://api.anthropic.com/v1/environments/$ENVIRONMENT_ID/work/stats \
    -H 'anthropic-version: 2026-10-21' \
    -H 'anthropic-beta: managed-agents-2026-04-01' \
    -H "Authorization: Bearer $ANTHROPIC_API_KEY"
```

##### Response (200)

```json
{
  "depth": 0,
  "oldest_queued_at": "oldest_queued_at",
  "pending": 0,
  "type": "work_queue_stats",
  "workers_polling": 0
}
```

#### Example (Claude Platform on AWS)

```bash
curl https://aws-external-anthropic.$AWS_REGION.api.aws/v1/environments/$ENVIRONMENT_ID/work/stats \
    -H 'anthropic-version: 2026-10-21' \
    -H 'anthropic-beta: managed-agents-2026-04-01' \
    --aws-sigv4 "aws:amz:$AWS_REGION:aws-external-anthropic" \
    --user "$AWS_ACCESS_KEY_ID:$AWS_SECRET_ACCESS_KEY" \
    -H "x-amz-security-token: $AWS_SESSION_TOKEN" \
    -H "anthropic-workspace-id: $ANTHROPIC_AWS_WORKSPACE_ID"
```

#### Example (Google Cloud, Anthropic managed)

```bash
curl https://claude.googleapis.com/v1/projects/$ANTHROPIC_GOOGLE_CLOUD_PROJECT/locations/global/workspaces/$ANTHROPIC_GOOGLE_CLOUD_WORKSPACE_ID/invoke/v1/environments/$ENVIRONMENT_ID/work/stats \
    -H 'anthropic-version: 2026-10-21' \
    -H 'anthropic-beta: managed-agents-2026-04-01' \
    -H "Authorization: Bearer $(gcloud auth application-default print-access-token)"
```

## Beta › Sessions

### Create Session

**POST** `/v1/sessions`

Create Session

#### Headers

- `"anthropic-version": optional string`

  The version of the Claude API you want to use.

  Read more about versioning and our version history [here](https://platform.claude.com/docs/en/api/versioning?sdk=http).

- `"anthropic-beta": optional array of AnthropicBeta`

  This endpoint is in beta: requests must send `managed-agents-2026-04-01` in this header.

  - `string`

  - `"computer-use-2024-10-22"`

  - `"computer-use-2025-01-24"`

  - `"output-128k-2025-02-19"`

  - `"mcp-client-2025-04-04"`

  - `"mcp-client-2025-11-20"`

  - `"dev-full-thinking-2025-05-14"`

  - `"interleaved-thinking-2025-05-14"`

  - `"code-execution-2025-05-22"`

  - `"context-1m-2025-08-07"`

  - `"context-management-2025-06-27"`

  - `"model-context-window-exceeded-2025-08-26"`

  - `"fast-mode-2026-02-01"`

  - `"output-300k-2026-03-24"`

  - `"user-profiles-2026-03-24"`

  - `"user-profiles-2026-08-18"`

  - `"user-profiles-2026-09-04"`

  - `"advisor-tool-2026-03-01"`

  - `"managed-agents-2026-04-01"`

  - `"dreaming-2026-04-21"`

  - `"thinking-token-count-2026-05-13"`

  - `"server-side-fallback-2026-06-01"`

  - `"server-side-fallback-2026-07-01"`

  - `"fallback-credit-2026-06-01"`

  - `"fallback-credit-2026-07-01"`

  - `"agent-memory-2026-07-22"`

  - `"mid-conversation-tool-changes-2026-07-01"`

  - `"compact-2026-01-12"`

  - `"computer-use-2025-11-24"`

  - `"mcp-tunnels-2026-06-22"`

  - `"structured-outputs-2025-11-13"`

  - `"task-budgets-2026-03-13"`

  - `"thinking-display-updates-2026-08-18"`

  - `"mid-conversation-output-config-2026-07-01"`

  - `"thinking-binding-controls-2026-08-01"`

  - `"mid-conversation-system-clear-at-2026-08-21"`

  - `"compact-2026-09-04"`

  - `"inline-tools-2026-09-15"`

  - `"mcp-client-2026-09-15"`

  - `"ce-plugins-2026-09-01"`

  - `"spend-limit-reads-2026-09-26"`

  - `"telemetry-destinations-2026-08-11"`

  - `"webhooks-2026-10-07"`

  - `"admin-user-sign-out-2026-10-08"`

  - `"message-threads-2026-08-12"`

  - `"analytics-usage-cost-2026-08-24"`

  - `"experimental-claude-tag-2026-10-21"`

  - `"admin-ip-allowlist-2026-10-22"`

  - `"ce-claude-code-managed-settings-2026-10-06"`

  - `"ce-connectors-2026-09-16"`

  - `"ce-project-tags-2026-10-09"`

  - `"efs-2026-10-01"`

  - `"google-managed-data-controls-2026-09-01"`

  - `"mcp-client-2026-11-21"`

  - `"platform-efs-attestation-2026-11-05"`

  - `"resumption-2026-10-08"`

  - `"thinking-display-titles-2026-12-01"`

  - `"user-profiles-billing-2026-10-01"`

- `"anthropic-workspace-id": optional string`

  Optional header to select the Workspace for this request. The value is a Workspace ID (for example, `wrkspc_011CZkZaBF1tNoB5wlCeusgy`).

  Only needed for credentials that can act on more than one Workspace. A credential that belongs to a specific Workspace may omit it; if sent, it must match that Workspace.

#### Body parameters

- `agent: string or BetaManagedAgentsAgentParams or BetaManagedAgentsAgentWithOverridesParams`

  Agent identifier. Accepts the `agent` ID string, which pins the latest version for the session, or an `agent` object with both id and version specified.

  - `string`

  - `BetaManagedAgentsAgentParams object`

    Specification for an Agent. Provide a specific `version` or use the short-form `agent="agent_id"` for the most recent version

    - `type: "agent"`

    - `id: string`

      The `agent` ID.

      minLength: 1, maxLength: 128

    - `version: optional number`

      The specific `agent` version to use. Omit to use the latest version. Must be at least 1 if specified.

      format: int32

  - `BetaManagedAgentsAgentWithOverridesParams object`

    Reference to an `agent` plus optional configuration overrides. Each provided field replaces the agent's value for the caller's use; the agent resource is unchanged.

    - `type: "agent_with_overrides"`

    - `id: string`

      The `agent` ID.

      minLength: 1, maxLength: 128

    - `mcp_servers: optional array of BetaManagedAgentsURLMCPServerParams`

      Replacement MCP server list. Full replacement: the provided array becomes the MCP servers. Send an empty array to clear; omit to preserve the agent's servers.

      - `type: "url"`

      - `name: string`

        Unique name for this server, referenced by mcp_toolset configurations. 1-255 characters.

        minLength: 1, maxLength: 255

      - `url: string`

        Endpoint URL for the MCP server.

        maxLength: 2048

    - `model: optional BetaManagedAgentsModel or BetaManagedAgentsModelConfigParams`

      Replacement model. Accepts the model string, e.g. `claude-opus-5-5`, or a `model_config` object. Omit to use the agent's model.

      - `BetaManagedAgentsModel = "claude-opus-5-6" or "claude-sonnet-5-6" or "claude-fable-5-2" or 15 more or string`

        The model that will power your agent.

        See [models](https://docs.anthropic.com/en/docs/models-overview) for additional details and options.

        - `"claude-opus-5-6"`

          Powerful intelligence for coding, knowledge work, and long-running agents

        - `"claude-sonnet-5-6"`

          Efficient model for coding and agents

        - `"claude-fable-5-2"`

          Built for the most ambitious work in coding, enterprise workflows, and the sciences

        - `"claude-haiku-5-5"`

          Fastest model for high-volume, real-time tasks

        - `"claude-sonnet-5-5"`

          Efficient model for coding and agents

        - `"claude-opus-5-5"`

          Powerful intelligence for coding, knowledge work, and long-running agents

        - `"claude-fable-5-1"`

          Frontier intelligence for ambitious tasks across coding, scientific discovery, and enterprise workflows

        - `"claude-sonnet-5"`

          Efficient model for coding and agents

        - `"claude-fable-5"`

          Next generation of intelligence for the hardest knowledge work and coding problems

        - `"claude-opus-5"`

          Powerful intelligence for long-running agents and coding

        - `"claude-opus-4-8"`

          Powerful intelligence for long-running agents and coding

        - `"claude-opus-4-7"`

          Powerful intelligence for long-running agents and coding

        - `"claude-opus-4-6"`

          Powerful intelligence for long-running agents and coding

        - `"claude-sonnet-4-6"`

          Best combination of speed and intelligence

        - `"claude-haiku-4-5"`

        - `"claude-haiku-4-5-20251001"`

        - `"claude-opus-4-5"`

          **Deprecated**: Will reach end-of-life on January 22, 2027. Please migrate to claude-opus-5-5. Visit https://docs.anthropic.com/en/docs/resources/model-deprecations for more information.

          Powerful intelligence for long-running agents and coding

        - `"claude-opus-4-5-20251101"`

          **Deprecated**: Will reach end-of-life on January 22, 2027. Please migrate to claude-opus-5-5. Visit https://docs.anthropic.com/en/docs/resources/model-deprecations for more information.

          Powerful intelligence for long-running agents and coding

        - `string`

      - `BetaManagedAgentsModelConfigParams object`

        An object that defines additional configuration control over model use

        - `id: BetaManagedAgentsModel`

          The model that will power your agent.

          See [models](https://docs.anthropic.com/en/docs/models-overview) for additional details and options.

        - `effort: optional "low" or "medium" or "high" or 2 more or BetaManagedAgentsEffortLow or BetaManagedAgentsEffortMedium or 3 more or null`

          How hard Claude works on each inference call. Accepts a bare level string (`"high"`) or `{"type": "high"}`. On create, omitting it resolves the per-model default; on update, omitting it leaves the stored value unchanged.

          - `"low"`

            Low effort. Favors latency over reasoning depth.

          - `"medium"`

            Medium effort. Balances latency and reasoning depth.

          - `"high"`

            High effort. Favors reasoning depth.

          - `"xhigh"`

            Extra-high effort. Not all models accept this level.

          - `"max"`

            Maximum effort. Favors reasoning depth over latency.

          - `BetaManagedAgentsEffortLow object`

            Low effort. Favors latency over reasoning depth.

            - `type: "low"`

          - `BetaManagedAgentsEffortMedium object`

            Medium effort. Balances latency and reasoning depth.

            - `type: "medium"`

          - `BetaManagedAgentsEffortHigh object`

            High effort. Favors reasoning depth.

            - `type: "high"`

          - `BetaManagedAgentsEffortXHigh object`

            Extra-high effort. Not all models accept this level.

            - `type: "xhigh"`

          - `BetaManagedAgentsEffortMax object`

            Maximum effort. Favors reasoning depth over latency.

            - `type: "max"`

        - `inference_geo: optional string or null`

          Geographic region for model inference. When unset, requests fall through to the workspace's default_inference_geo. On update, `model` is whole-object replacement — omitting inference_geo clears it.

        - `speed: optional "standard" or "fast" or null`

          Inference speed mode. `fast` provides significantly faster output token generation at premium pricing. Defaults to `standard`. Not all models support `fast`; invalid combinations are rejected at create time.

          - `"standard"`

          - `"fast"`

    - `skills: optional array of BetaManagedAgentsSkillParams`

      Replacement skill list. Full replacement: the provided array becomes the skills. Send an empty array to clear; omit to preserve the agent's skills.

      - `BetaManagedAgentsAnthropicSkillParams object`

        An Anthropic-managed skill.

        - `type: "anthropic"`

        - `skill_id: string`

          Identifier of the Anthropic skill (e.g., "xlsx").

          minLength: 1, maxLength: 64

        - `version: optional string or null`

          Version to pin. Defaults to latest if omitted.

          minLength: 1, maxLength: 64

      - `BetaManagedAgentsCustomSkillParams object`

        A user-created custom skill.

        - `type: "custom"`

        - `skill_id: string`

          Tagged ID of the custom skill (e.g., "skill_01XJ5...").

          minLength: 1, maxLength: 64

        - `version: optional string or null`

          Version to pin. Defaults to latest if omitted.

          minLength: 1, maxLength: 64

    - `system: optional string or null`

      Replacement system prompt. Up to 400,000 bytes of UTF-8 text. Set to null to clear the agent's system prompt; omit to preserve it.

    - `tools: optional array of BetaManagedAgentsAgentToolset20260401Params or BetaManagedAgentsMCPToolsetParams or BetaManagedAgentsCustomToolParams`

      Replacement tool list. Full replacement: the provided array becomes the tool configuration. Send an empty array to clear; omit to preserve the agent's tools.

      - `BetaManagedAgentsAgentToolset20260401Params object`

        Configuration for built-in agent tools. Use this to enable or disable groups of tools available to the agent.

        - `type: "agent_toolset_20260401"`

        - `configs: optional array of BetaManagedAgentsAgentToolConfigParams`

          Per-tool configuration overrides.

          - `BetaManagedAgentsBashToolConfigParams object`

            Configuration override for the bash tool.

            - `type: optional "bash"`

            - `name: "bash"`

              Must be "bash".

            - `enabled: optional boolean or null`

              Whether this tool is enabled and available to Claude. Overrides the default_config setting.

            - `permission_policy: optional BetaManagedAgentsAlwaysAllowPolicy or BetaManagedAgentsAlwaysAskPolicy or BetaManagedAgentsAutoPolicy or null`

              Permission policy for this tool. Controls whether tool calls are auto-approved or require confirmation.

              - `BetaManagedAgentsAlwaysAllowPolicy object`

                Tool calls are automatically approved without user confirmation.

                - `type: "always_allow"`

              - `BetaManagedAgentsAlwaysAskPolicy object`

                Tool calls require user confirmation before execution.

                - `type: "always_ask"`

              - `BetaManagedAgentsAutoPolicy object`

                The server decides each tool call individually: it judges, from the tool, its input, and the session content so far, whether the call is safe to execute or high-risk, and evaluates it to allow when judged safe and to deny when judged high-risk. A call the server cannot reach a judgement on evaluates to ask, or for some causes to deny, for example when the organization is out of credits or has reached a spend limit.

                - `type: "auto"`

          - `BetaManagedAgentsEditToolConfigParams object`

            Configuration override for the edit tool.

            - `type: optional "edit"`

            - `name: "edit"`

              Must be "edit".

            - `enabled: optional boolean or null`

              Whether this tool is enabled and available to Claude. Overrides the default_config setting.

            - `permission_policy: optional BetaManagedAgentsAlwaysAllowPolicy or BetaManagedAgentsAlwaysAskPolicy or BetaManagedAgentsAutoPolicy or null`

              Permission policy for this tool. Controls whether tool calls are auto-approved or require confirmation.

              - `BetaManagedAgentsAlwaysAllowPolicy object`

                Tool calls are automatically approved without user confirmation.

              - `BetaManagedAgentsAlwaysAskPolicy object`

                Tool calls require user confirmation before execution.

              - `BetaManagedAgentsAutoPolicy object`

                The server decides each tool call individually: it judges, from the tool, its input, and the session content so far, whether the call is safe to execute or high-risk, and evaluates it to allow when judged safe and to deny when judged high-risk. A call the server cannot reach a judgement on evaluates to ask, or for some causes to deny, for example when the organization is out of credits or has reached a spend limit.

          - `BetaManagedAgentsReadToolConfigParams object`

            Configuration override for the read tool.

            - `type: optional "read"`

            - `name: "read"`

              Must be "read".

            - `enabled: optional boolean or null`

              Whether this tool is enabled and available to Claude. Overrides the default_config setting.

            - `permission_policy: optional BetaManagedAgentsAlwaysAllowPolicy or BetaManagedAgentsAlwaysAskPolicy or BetaManagedAgentsAutoPolicy or null`

              Permission policy for this tool. Controls whether tool calls are auto-approved or require confirmation.

              - `BetaManagedAgentsAlwaysAllowPolicy object`

                Tool calls are automatically approved without user confirmation.

              - `BetaManagedAgentsAlwaysAskPolicy object`

                Tool calls require user confirmation before execution.

              - `BetaManagedAgentsAutoPolicy object`

                The server decides each tool call individually: it judges, from the tool, its input, and the session content so far, whether the call is safe to execute or high-risk, and evaluates it to allow when judged safe and to deny when judged high-risk. A call the server cannot reach a judgement on evaluates to ask, or for some causes to deny, for example when the organization is out of credits or has reached a spend limit.

          - `BetaManagedAgentsWriteToolConfigParams object`

            Configuration override for the write tool.

            - `type: optional "write"`

            - `name: "write"`

              Must be "write".

            - `enabled: optional boolean or null`

              Whether this tool is enabled and available to Claude. Overrides the default_config setting.

            - `permission_policy: optional BetaManagedAgentsAlwaysAllowPolicy or BetaManagedAgentsAlwaysAskPolicy or BetaManagedAgentsAutoPolicy or null`

              Permission policy for this tool. Controls whether tool calls are auto-approved or require confirmation.

              - `BetaManagedAgentsAlwaysAllowPolicy object`

                Tool calls are automatically approved without user confirmation.

              - `BetaManagedAgentsAlwaysAskPolicy object`

                Tool calls require user confirmation before execution.

              - `BetaManagedAgentsAutoPolicy object`

                The server decides each tool call individually: it judges, from the tool, its input, and the session content so far, whether the call is safe to execute or high-risk, and evaluates it to allow when judged safe and to deny when judged high-risk. A call the server cannot reach a judgement on evaluates to ask, or for some causes to deny, for example when the organization is out of credits or has reached a spend limit.

          - `BetaManagedAgentsGlobToolConfigParams object`

            Configuration override for the glob tool.

            - `type: optional "glob"`

            - `name: "glob"`

              Must be "glob".

            - `enabled: optional boolean or null`

              Whether this tool is enabled and available to Claude. Overrides the default_config setting.

            - `permission_policy: optional BetaManagedAgentsAlwaysAllowPolicy or BetaManagedAgentsAlwaysAskPolicy or BetaManagedAgentsAutoPolicy or null`

              Permission policy for this tool. Controls whether tool calls are auto-approved or require confirmation.

              - `BetaManagedAgentsAlwaysAllowPolicy object`

                Tool calls are automatically approved without user confirmation.

              - `BetaManagedAgentsAlwaysAskPolicy object`

                Tool calls require user confirmation before execution.

              - `BetaManagedAgentsAutoPolicy object`

                The server decides each tool call individually: it judges, from the tool, its input, and the session content so far, whether the call is safe to execute or high-risk, and evaluates it to allow when judged safe and to deny when judged high-risk. A call the server cannot reach a judgement on evaluates to ask, or for some causes to deny, for example when the organization is out of credits or has reached a spend limit.

          - `BetaManagedAgentsGrepToolConfigParams object`

            Configuration override for the grep tool.

            - `type: optional "grep"`

            - `name: "grep"`

              Must be "grep".

            - `enabled: optional boolean or null`

              Whether this tool is enabled and available to Claude. Overrides the default_config setting.

            - `permission_policy: optional BetaManagedAgentsAlwaysAllowPolicy or BetaManagedAgentsAlwaysAskPolicy or BetaManagedAgentsAutoPolicy or null`

              Permission policy for this tool. Controls whether tool calls are auto-approved or require confirmation.

              - `BetaManagedAgentsAlwaysAllowPolicy object`

                Tool calls are automatically approved without user confirmation.

              - `BetaManagedAgentsAlwaysAskPolicy object`

                Tool calls require user confirmation before execution.

              - `BetaManagedAgentsAutoPolicy object`

                The server decides each tool call individually: it judges, from the tool, its input, and the session content so far, whether the call is safe to execute or high-risk, and evaluates it to allow when judged safe and to deny when judged high-risk. A call the server cannot reach a judgement on evaluates to ask, or for some causes to deny, for example when the organization is out of credits or has reached a spend limit.

          - `BetaManagedAgentsWebFetchToolConfigParams object`

            Configuration override for the web_fetch tool.

            - `type: optional "web_fetch"`

            - `name: "web_fetch"`

              Must be "web_fetch".

            - `allowed_domains: optional array of string`

              Only fetch URLs whose host is one of these domains or a subdomain of one. Each entry is a plain hostname like "docs.example.com" (no scheme, port, or path). At most 64 entries; an empty list is rejected (omit the field instead). Cannot be combined with blocked_domains.

            - `blocked_domains: optional array of string`

              Never fetch URLs whose host is one of these domains or a subdomain of one. Each entry is a plain hostname like "ads.example.com" (no scheme, port, or path). At most 64 entries; an empty list is rejected (omit the field instead). Cannot be combined with allowed_domains.

            - `enabled: optional boolean or null`

              Whether this tool is enabled and available to Claude. Overrides the default_config setting.

            - `max_content_tokens: optional number or null`

              Maximum number of tokens of fetched text content to include in context per call. Does not apply to binary content such as PDFs.

              format: int32

            - `permission_policy: optional BetaManagedAgentsAlwaysAllowPolicy or BetaManagedAgentsAlwaysAskPolicy or BetaManagedAgentsAutoPolicy or null`

              Permission policy for this tool. Controls whether tool calls are auto-approved or require confirmation.

              - `BetaManagedAgentsAlwaysAllowPolicy object`

                Tool calls are automatically approved without user confirmation.

              - `BetaManagedAgentsAlwaysAskPolicy object`

                Tool calls require user confirmation before execution.

              - `BetaManagedAgentsAutoPolicy object`

                The server decides each tool call individually: it judges, from the tool, its input, and the session content so far, whether the call is safe to execute or high-risk, and evaluates it to allow when judged safe and to deny when judged high-risk. A call the server cannot reach a judgement on evaluates to ask, or for some causes to deny, for example when the organization is out of credits or has reached a spend limit.

            - `url_sources: optional BetaManagedAgentsWebFetchURLSourcesParams or null`

              Which sources contribute URLs the tool may fetch. Omit to allow every source.

              - `client_tool_results: optional BetaManagedAgentsWebFetchURLSourceToolFilterParams or null`

                Which custom tools' results contribute URLs that may be fetched: "all" (the default), "none", or an only or except list. Each name in a list must be a custom tool in the same tools array.

                - `BetaManagedAgentsWebFetchURLSourceShorthand = "all" or "none"`

                  String form of a url_sources value that has no field other than its type: "all" means {"type": "all"} and "none" means {"type": "none"}.

                  - `"all"`

                  - `"none"`

                - `BetaManagedAgentsWebFetchURLSourceToolFilter = BetaManagedAgentsWebFetchURLSourceAll or BetaManagedAgentsWebFetchURLSourceNone or BetaManagedAgentsWebFetchURLSourceOnly or BetaManagedAgentsWebFetchURLSourceExcept`

                  Which tools' results contribute URLs that may be fetched.

                  - `BetaManagedAgentsWebFetchURLSourceAll object`

                    Every URL from this source may be fetched. This is the default.

                    - `type: "all"`

                  - `BetaManagedAgentsWebFetchURLSourceNone object`

                    This source contributes no URLs that may be fetched.

                    - `type: "none"`

                  - `BetaManagedAgentsWebFetchURLSourceOnly object`

                    Only the named tools' results contribute URLs that may be fetched.

                    - `type: "only"`

                    - `tools: array of BetaManagedAgentsWebFetchURLSourceToolReference`

                      The tools whose results contribute. Between 1 and 128 entries, each with a different name. An empty list is rejected; use "none" to allow no tool's results.

                      - `type: "tool_reference"`

                        Must be "tool_reference".

                      - `name: string`

                        Name of the tool. Compared exactly, so upper and lower case letters are different.

                        minLength: 1, maxLength: 128

                  - `BetaManagedAgentsWebFetchURLSourceExcept object`

                    Every tool's results contribute URLs that may be fetched, except the named tools' results.

                    - `type: "except"`

                    - `tools: array of BetaManagedAgentsWebFetchURLSourceToolReference`

                      The tools whose results do not contribute. Between 1 and 128 entries, each with a different name. An empty list is rejected; use "all" to leave out no tool's results.

                      - `type: "tool_reference"`

                        Must be "tool_reference".

                      - `name: string`

                        Name of the tool. Compared exactly, so upper and lower case letters are different.

                        minLength: 1, maxLength: 128

              - `server_tool_results: optional BetaManagedAgentsWebFetchURLSourceToolFilterParams or null`

                Which of the web_search and web_fetch tools' results contribute URLs that may be fetched: "all" (the default), "none", or an only or except list. Each name in a list must be "web_search" or "web_fetch".

              - `user_input: optional BetaManagedAgentsWebFetchURLSourceUserInputParams or null`

                Whether URLs in the text of user messages may be fetched: "all" (the default) or "none".

                - `BetaManagedAgentsWebFetchURLSourceShorthand = "all" or "none"`

                  String form of a url_sources value that has no field other than its type: "all" means {"type": "all"} and "none" means {"type": "none"}.

                - `BetaManagedAgentsWebFetchURLSourceUserInput = BetaManagedAgentsWebFetchURLSourceAll or BetaManagedAgentsWebFetchURLSourceNone`

                  Whether URLs in the text of user messages may be fetched.

                  - `BetaManagedAgentsWebFetchURLSourceAll object`

                    Every URL from this source may be fetched. This is the default.

                  - `BetaManagedAgentsWebFetchURLSourceNone object`

                    This source contributes no URLs that may be fetched.

          - `BetaManagedAgentsWebSearchToolConfigParams object`

            Configuration override for the web_search tool.

            - `type: optional "web_search"`

            - `name: "web_search"`

              Must be "web_search".

            - `allowed_domains: optional array of string`

              Only return search results whose host is one of these domains or a subdomain of one. Each entry is a plain hostname like "docs.example.com" (no scheme or port; an optional path suffix is accepted). At most 64 entries; an empty list is rejected (omit the field instead). Cannot be combined with blocked_domains.

            - `blocked_domains: optional array of string`

              Never return search results whose host is one of these domains or a subdomain of one. Each entry is a plain hostname like "ads.example.com" (no scheme or port; an optional path suffix is accepted). At most 64 entries; an empty list is rejected (omit the field instead). Cannot be combined with allowed_domains.

            - `enabled: optional boolean or null`

              Whether this tool is enabled and available to Claude. Overrides the default_config setting.

            - `permission_policy: optional BetaManagedAgentsAlwaysAllowPolicy or BetaManagedAgentsAlwaysAskPolicy or BetaManagedAgentsAutoPolicy or null`

              Permission policy for this tool. Controls whether tool calls are auto-approved or require confirmation.

              - `BetaManagedAgentsAlwaysAllowPolicy object`

                Tool calls are automatically approved without user confirmation.

              - `BetaManagedAgentsAlwaysAskPolicy object`

                Tool calls require user confirmation before execution.

              - `BetaManagedAgentsAutoPolicy object`

                The server decides each tool call individually: it judges, from the tool, its input, and the session content so far, whether the call is safe to execute or high-risk, and evaluates it to allow when judged safe and to deny when judged high-risk. A call the server cannot reach a judgement on evaluates to ask, or for some causes to deny, for example when the organization is out of credits or has reached a spend limit.

            - `user_location: optional BetaManagedAgentsUserLocation or null`

              Approximate user location for search result localization.

              - `type: "approximate"`

                Location precision. Only "approximate" is supported.

              - `city: optional string or null`

                City name.

                minLength: 1, maxLength: 255

              - `country: optional string or null`

                Two-letter ISO 3166-1 country code, uppercase.

                pattern: ^[A-Z]{2}$

              - `region: optional string or null`

                Region or state name.

                minLength: 1, maxLength: 255

              - `timezone: optional string or null`

                IANA timezone identifier, e.g. "America/Los_Angeles".

                minLength: 1, maxLength: 255

        - `default_config: optional BetaManagedAgentsAgentToolsetDefaultConfigParams or null`

          Default configuration applied to all tools in this set.

          - `enabled: optional boolean or null`

            Whether tools are enabled and available to Claude by default. Defaults to true if not specified.

          - `permission_policy: optional BetaManagedAgentsAlwaysAllowPolicy or BetaManagedAgentsAlwaysAskPolicy or BetaManagedAgentsAutoPolicy or null`

            Default permission policy for tools. Controls whether tool calls are auto-approved or require confirmation.

            - `BetaManagedAgentsAlwaysAllowPolicy object`

              Tool calls are automatically approved without user confirmation.

            - `BetaManagedAgentsAlwaysAskPolicy object`

              Tool calls require user confirmation before execution.

            - `BetaManagedAgentsAutoPolicy object`

              The server decides each tool call individually: it judges, from the tool, its input, and the session content so far, whether the call is safe to execute or high-risk, and evaluates it to allow when judged safe and to deny when judged high-risk. A call the server cannot reach a judgement on evaluates to ask, or for some causes to deny, for example when the organization is out of credits or has reached a spend limit.

      - `BetaManagedAgentsMCPToolsetParams object`

        Configuration for tools from an MCP server defined in `mcp_servers`.

        - `type: "mcp_toolset"`

        - `mcp_server_name: string`

          Name of the MCP server. Must match a server name from the mcp_servers array. 1-255 characters.

          minLength: 1, maxLength: 255

        - `configs: optional array of BetaManagedAgentsMCPToolConfigParams`

          Per-tool configuration overrides.

          - `name: string`

            Name of the MCP tool to configure. 1-128 characters.

            minLength: 1, maxLength: 128

          - `enabled: optional boolean or null`

            Whether this tool is enabled. Overrides the `default_config` setting.

          - `permission_policy: optional BetaManagedAgentsAlwaysAllowPolicy or BetaManagedAgentsAlwaysAskPolicy or BetaManagedAgentsAutoPolicy or null`

            Permission policy for this tool. Overrides the `default_config` setting.

            - `BetaManagedAgentsAlwaysAllowPolicy object`

              Tool calls are automatically approved without user confirmation.

            - `BetaManagedAgentsAlwaysAskPolicy object`

              Tool calls require user confirmation before execution.

            - `BetaManagedAgentsAutoPolicy object`

              The server decides each tool call individually: it judges, from the tool, its input, and the session content so far, whether the call is safe to execute or high-risk, and evaluates it to allow when judged safe and to deny when judged high-risk. A call the server cannot reach a judgement on evaluates to ask, or for some causes to deny, for example when the organization is out of credits or has reached a spend limit.

        - `default_config: optional BetaManagedAgentsMCPToolsetDefaultConfigParams or null`

          Default configuration for all tools from this server.

          - `enabled: optional boolean or null`

            Whether tools are enabled by default. Defaults to true if not specified.

          - `permission_policy: optional BetaManagedAgentsAlwaysAllowPolicy or BetaManagedAgentsAlwaysAskPolicy or BetaManagedAgentsAutoPolicy or null`

            Default permission policy for tools from this server.

            - `BetaManagedAgentsAlwaysAllowPolicy object`

              Tool calls are automatically approved without user confirmation.

            - `BetaManagedAgentsAlwaysAskPolicy object`

              Tool calls require user confirmation before execution.

            - `BetaManagedAgentsAutoPolicy object`

              The server decides each tool call individually: it judges, from the tool, its input, and the session content so far, whether the call is safe to execute or high-risk, and evaluates it to allow when judged safe and to deny when judged high-risk. A call the server cannot reach a judgement on evaluates to ask, or for some causes to deny, for example when the organization is out of credits or has reached a spend limit.

      - `BetaManagedAgentsCustomToolParams object`

        A custom tool that the API client runs rather than the agent. Calls reach the client as `agent.custom_tool_use` events, and each event says what the client does next. The tool's `permission_policy` sets how the server decides each call: it allows the call (`always_allow`), asks for a `user.tool_confirmation` first (`always_ask`), or judges each call and can allow it, ask or refuse it (`auto`).

        - `type: "custom"`

        - `description: string`

          Description of what the tool does, shown to the agent to help it decide when to use the tool.

          minLength: 1

        - `input_schema: BetaManagedAgentsCustomToolInputSchema`

          JSON Schema defining the expected input parameters for the tool.

          - `type: "object"`

          - `properties: optional map[unknown] or null`

          - `required: optional array of string or null`

        - `name: string`

          Unique name for the tool. 1-128 characters; letters, digits, underscores, and hyphens.

          minLength: 1, maxLength: 128, pattern: ^[a-zA-Z0-9_-]{1,128}$

        - `permission_policy: optional BetaManagedAgentsAlwaysAllowPolicy or BetaManagedAgentsAlwaysAskPolicy or BetaManagedAgentsAutoPolicy or null`

          Permission policy for this tool, evaluated by the server for each call. The decision is in `evaluated_permission` on the call's `agent.custom_tool_use` event. On allow the client runs the tool and sends `user.custom_tool_result`. On ask the client first answers with `user.tool_confirmation` naming the event id and, if it allowed the call, runs the tool and sends `user.custom_tool_result` for the same id. On deny the client does not run the tool: the server closes the call with an error result itself, any result the client sends for that id has no effect, and the agent continues. Defaults to always_allow.

          - `BetaManagedAgentsAlwaysAllowPolicy object`

            Tool calls are automatically approved without user confirmation.

          - `BetaManagedAgentsAlwaysAskPolicy object`

            Tool calls require user confirmation before execution.

          - `BetaManagedAgentsAutoPolicy object`

            The server decides each tool call individually: it judges, from the tool, its input, and the session content so far, whether the call is safe to execute or high-risk, and evaluates it to allow when judged safe and to deny when judged high-risk. A call the server cannot reach a judgement on evaluates to ask, or for some causes to deny, for example when the organization is out of credits or has reached a spend limit.

    - `version: optional number`

      The specific `agent` version to use. Omit to use the latest version.

      format: int32

- `environment_id: string`

  ID of the `environment` defining the container configuration for this session.

  minLength: 1, maxLength: 128

- `async_tools: optional BetaManagedAgentsSessionAsyncToolsParams`

  Whether the agent can keep working and respond to messages while its tool calls run. Defaults to disabled. Supported on select models; with `enabled`, session creation fails with an error if the model does not support async tools.

  - `BetaManagedAgentsSessionAsyncToolsEnabledParams object`

    The agent can keep working while its tool calls run.

    - `type: "enabled"`

  - `BetaManagedAgentsSessionAsyncToolsDisabledParams object`

    The agent waits for the results of its tool calls before resuming work.

    - `type: "disabled"`

- `budget: optional BetaManagedAgentsBudgetLimit`

  Enforced spend ceiling for the session. Omit to create an uncapped session. Every model the session can run — the agent's model and each callable agent's model — must have a public list price, or the request is rejected with reason `model_not_budgetable`.

  - `type: "limit"`

  - `max_list_cost: BetaMonetaryAmount`

    Maximum list cost the session may accrue. List price is used regardless of any negotiated discount, so the cap fires at or before the actual charge.

    - `amount: string`

      Amount in minor units of the currency, as an integer decimal string with no leading zeros: "2500" is $25.00 and "50" is fifty cents. A string rather than a number so no float rounding is ever applied.

      maxLength: 19, pattern: ^(0|[1-9]\d*)$

    - `currency: BetaCurrency`

      Uppercase ISO-4217 currency code. `USD` is the only currency currently supported; the accepted set is closed and grows only when a new currency is priced.

- `initial_events: optional array of BetaManagedAgentsUserMessageEventParams or BetaManagedAgentsUserDefineOutcomeEventParams`

  Initial events to send to the `session` at creation, processed in order. Supports `user.message` and `user.define_outcome` events. Maximum 50 events.

  - `BetaManagedAgentsUserMessageEventParams object`

    Parameters for sending a user message to the session.

    - `type: "user.message"`

    - `content: array of BetaManagedAgentsTextBlock or BetaManagedAgentsImageBlock or BetaManagedAgentsDocumentBlock or BetaManagedAgentsRedactedBlock`

      Array of content blocks for the user message.

      - `BetaManagedAgentsTextBlock object`

        Regular text content.

        - `type: "text"`

        - `text: string`

          The text content.

          minLength: 1

      - `BetaManagedAgentsImageBlock object`

        Image content specified directly as base64 data or as a reference via a URL.

        - `type: "image"`

        - `source: BetaManagedAgentsBase64ImageSource or BetaManagedAgentsURLImageSource or BetaManagedAgentsFileImageSource`

          The source of the image data.

          - `BetaManagedAgentsBase64ImageSource object`

            Base64-encoded image data.

            - `type: "base64"`

            - `data: string`

              Base64-encoded image data.

              minLength: 1

            - `media_type: string`

              MIME type of the image (e.g., "image/png", "image/jpeg", "image/gif", "image/webp").

              minLength: 1

          - `BetaManagedAgentsURLImageSource object`

            Image referenced by URL.

            - `type: "url"`

            - `url: string`

              URL of the image to fetch.

              minLength: 1

          - `BetaManagedAgentsFileImageSource object`

            Image referenced by file ID.

            - `type: "file"`

            - `file_id: string`

              ID of a previously uploaded file.

              minLength: 1

      - `BetaManagedAgentsDocumentBlock object`

        Document content, either specified directly as base64 data, as text, or as a reference via a URL.

        - `type: "document"`

        - `source: BetaManagedAgentsBase64DocumentSource or BetaManagedAgentsPlainTextDocumentSource or BetaManagedAgentsURLDocumentSource or BetaManagedAgentsFileDocumentSource`

          The source of the document data.

          - `BetaManagedAgentsBase64DocumentSource object`

            Base64-encoded document data.

            - `type: "base64"`

            - `data: string`

              Base64-encoded document data.

              minLength: 1

            - `media_type: string`

              MIME type of the document (e.g., "application/pdf").

              minLength: 1

          - `BetaManagedAgentsPlainTextDocumentSource object`

            Plain text document content.

            - `type: "text"`

            - `data: string`

              The plain text content.

              minLength: 1

            - `media_type: "text/plain"`

              MIME type of the text content. Must be "text/plain".

          - `BetaManagedAgentsURLDocumentSource object`

            Document referenced by URL.

            - `type: "url"`

            - `url: string`

              URL of the document to fetch.

              minLength: 1

          - `BetaManagedAgentsFileDocumentSource object`

            Document referenced by file ID.

            - `type: "file"`

            - `file_id: string`

              ID of a previously uploaded file.

              minLength: 1

        - `context: optional string or null`

          Additional context about the document for the model.

        - `title: optional string or null`

          The title of the document.

      - `BetaManagedAgentsRedactedBlock object`

        Placeholder for content withheld by Anthropic model policy.

        - `type: "redacted"`

  - `BetaManagedAgentsUserDefineOutcomeEventParams object`

    Parameters for defining an outcome the agent should work toward. The agent begins work on receipt.

    - `type: "user.define_outcome"`

    - `description: string`

      What the agent should produce. This is the task specification.

    - `rubric: BetaManagedAgentsFileRubricParams or BetaManagedAgentsTextRubricParams`

      How to grade the outcome. Text or file reference.

      - `BetaManagedAgentsFileRubricParams object`

        Rubric referenced by a file uploaded via the Files API.

        - `type: "file"`

        - `file_id: string`

          ID of the rubric file.

      - `BetaManagedAgentsTextRubricParams object`

        Rubric content provided inline as text.

        - `type: "text"`

        - `content: string`

          Rubric content. Plain text or markdown — the grader treats it as freeform text. Maximum 262144 characters.

          maxLength: 262144

    - `max_iterations: optional number or null`

      Eval→revision cycles before giving up. Default 3, max 20.

      format: int32

- `metadata: optional map[string]`

  Arbitrary key-value metadata attached to the session. Maximum 16 pairs, keys up to 64 chars, values up to 512 chars.

- `resources: optional array of BetaManagedAgentsGitHubRepositoryResourceParams or BetaManagedAgentsFileResourceParams or BetaManagedAgentsMemoryStoreResourceParam`

  Resources (e.g. repositories, files) to mount into the session's container.

  - `BetaManagedAgentsGitHubRepositoryResourceParams object`

    Mount a GitHub repository into the session's container.

    - `type: "github_repository"`

    - `url: string`

      Github URL of the repository

      minLength: 1, maxLength: 2048

    - `authorization_token: optional string`

      GitHub authorization token used to clone the repository. Required for private repositories; optional for public ones.

      minLength: 1, maxLength: 4096

    - `checkout: optional BetaManagedAgentsBranchCheckout or BetaManagedAgentsCommitCheckout or null`

      Branch or commit to check out. Defaults to the repository's default branch.

      - `BetaManagedAgentsBranchCheckout object`

        - `type: "branch"`

        - `name: string`

          Branch name to check out.

          minLength: 1, maxLength: 255

      - `BetaManagedAgentsCommitCheckout object`

        - `type: "commit"`

        - `sha: string`

          Full commit SHA to check out.

          minLength: 7, maxLength: 64, pattern: ^[0-9a-fA-F]+$

    - `mount_path: optional string or null`

      Mount path in the container. Defaults to `/workspace/<repo-name>`.

      minLength: 1, maxLength: 4096

  - `BetaManagedAgentsFileResourceParams object`

    Mount a file uploaded via the Files API into the session.

    - `type: "file"`

    - `file_id: string`

      ID of a previously uploaded file.

      minLength: 1, maxLength: 128

    - `mount_path: optional string or null`

      Mount path in the container. Defaults to `/mnt/session/uploads/<file_id>`.

      minLength: 1, maxLength: 4096

  - `BetaManagedAgentsMemoryStoreResourceParam object`

    Parameters for attaching a memory store to an agent session.

    - `type: "memory_store"`

    - `memory_store_id: string`

      The memory store ID (memstore_...). Must belong to the caller's organization and workspace.

      pattern: ^memstore_[a-zA-Z0-9_]+$

    - `access: optional "read_write" or "read_only" or null`

      Access mode for the mounted store. Defaults to read_write. read_only mounts the store as a read-only filesystem.

      - `"read_write"`

      - `"read_only"`

    - `instructions: optional string or null`

      Per-attachment guidance for the agent on how to use this store. Rendered into the memory section of the system prompt. Max 4096 chars.

      maxLength: 4096

- `title: optional string or null`

  Human-readable session title.

  maxLength: 500

- `vault_ids: optional array of string`

  Vault IDs for stored credentials the agent can use during the session.

#### Returns

- `BetaManagedAgentsSession object`

  A Managed Agents `session`.

  - `type: "session"`

  - `id: string`

  - `agent: BetaManagedAgentsSessionAgent`

    Resolved `agent` definition for a `session`. Snapshot of the `agent` at `session` creation time.

    - `type: "agent"`

    - `id: string`

    - `description: string or null`

    - `execution_identity: BetaManagedAgentsExecutionIdentity`

      Execution principal snapshotted from the agent at session creation. Always present; `{"type": "service_account"}` when runs carry no customer-named principal.

      - `BetaManagedAgentsAWSRoleExecutionIdentity object`

        An AWS IAM role principal as returned in API responses.

        - `type: "aws_role"`

        - `role_arn: string`

          The IAM role's ARN.

      - `BetaManagedAgentsServiceAccountExecutionIdentity object`

        The Anthropic-managed service account as returned in API responses.

        - `type: "service_account"`

    - `mcp_servers: array of BetaManagedAgentsMCPServerURLDefinition`

      - `type: "url"`

      - `name: string`

      - `url: string`

    - `model: BetaManagedAgentsModelConfig`

      Model identifier and configuration.

      - `id: BetaManagedAgentsModel`

        The model that will power your agent.

        See [models](https://docs.anthropic.com/en/docs/models-overview) for additional details and options.

        - `"claude-opus-5-6"`

          Powerful intelligence for coding, knowledge work, and long-running agents

        - `"claude-sonnet-5-6"`

          Efficient model for coding and agents

        - `"claude-fable-5-2"`

          Built for the most ambitious work in coding, enterprise workflows, and the sciences

        - `"claude-haiku-5-5"`

          Fastest model for high-volume, real-time tasks

        - `"claude-sonnet-5-5"`

          Efficient model for coding and agents

        - `"claude-opus-5-5"`

          Powerful intelligence for coding, knowledge work, and long-running agents

        - `"claude-fable-5-1"`

          Frontier intelligence for ambitious tasks across coding, scientific discovery, and enterprise workflows

        - `"claude-sonnet-5"`

          Efficient model for coding and agents

        - `"claude-fable-5"`

          Next generation of intelligence for the hardest knowledge work and coding problems

        - `"claude-opus-5"`

          Powerful intelligence for long-running agents and coding

        - `"claude-opus-4-8"`

          Powerful intelligence for long-running agents and coding

        - `"claude-opus-4-7"`

          Powerful intelligence for long-running agents and coding

        - `"claude-opus-4-6"`

          Powerful intelligence for long-running agents and coding

        - `"claude-sonnet-4-6"`

          Best combination of speed and intelligence

        - `"claude-haiku-4-5"`

        - `"claude-haiku-4-5-20251001"`

        - `"claude-opus-4-5"`

          **Deprecated**: Will reach end-of-life on January 22, 2027. Please migrate to claude-opus-5-5. Visit https://docs.anthropic.com/en/docs/resources/model-deprecations for more information.

          Powerful intelligence for long-running agents and coding

        - `"claude-opus-4-5-20251101"`

          **Deprecated**: Will reach end-of-life on January 22, 2027. Please migrate to claude-opus-5-5. Visit https://docs.anthropic.com/en/docs/resources/model-deprecations for more information.

          Powerful intelligence for long-running agents and coding

        - `string`

      - `effort: optional BetaManagedAgentsEffortLow or BetaManagedAgentsEffortMedium or BetaManagedAgentsEffortHigh or 2 more`

        How hard Claude works on each inference call. One of `low`, `medium`, `high`, `xhigh`, `max`. Always present; resolved to the per-model default at save time when not supplied.

        - `BetaManagedAgentsEffortLow object`

          Low effort. Favors latency over reasoning depth.

          - `type: "low"`

        - `BetaManagedAgentsEffortMedium object`

          Medium effort. Balances latency and reasoning depth.

          - `type: "medium"`

        - `BetaManagedAgentsEffortHigh object`

          High effort. Favors reasoning depth.

          - `type: "high"`

        - `BetaManagedAgentsEffortXHigh object`

          Extra-high effort. Not all models accept this level.

          - `type: "xhigh"`

        - `BetaManagedAgentsEffortMax object`

          Maximum effort. Favors reasoning depth over latency.

          - `type: "max"`

      - `inference_geo: optional string`

        Geographic region for model inference. When unset, requests fall through to the workspace's default_inference_geo.

      - `speed: optional "standard" or "fast"`

        Inference speed mode. `fast` provides significantly faster output token generation at premium pricing. Defaults to `standard`. Not all models support `fast`; invalid combinations are rejected at create time.

        - `"standard"`

        - `"fast"`

    - `multiagent: BetaManagedAgentsSessionMultiagent or null`

      Resolved multiagent orchestration configuration. Null when the agent is single-threaded.

      - `BetaManagedAgentsSessionMultiagentCoordinator object`

        Resolved coordinator topology with full agent definitions for each roster member.

        - `type: "coordinator"`

        - `agents: array of BetaManagedAgentsSessionThreadAgent or BetaManagedAgentsAdvisor`

          Full `agent` definitions the coordinator may spawn as session threads.

          - `BetaManagedAgentsSessionThreadAgent object`

            Resolved `agent` definition for a single `session_thread`. Snapshot of the agent at thread creation time. The multiagent roster is not repeated here; read it from `Session.agent`.

            - `type: "agent"`

            - `id: string`

            - `description: string or null`

            - `execution_identity: BetaManagedAgentsExecutionIdentity`

              Execution principal snapshotted from the agent at session creation. Always present; `{"type": "service_account"}` when runs carry no customer-named principal.

            - `mcp_servers: array of BetaManagedAgentsMCPServerURLDefinition`

              - `type: "url"`

              - `name: string`

              - `url: string`

            - `model: BetaManagedAgentsModelConfig`

              Model identifier and configuration.

            - `name: string`

            - `skills: array of BetaManagedAgentsAnthropicSkill or BetaManagedAgentsCustomSkill`

              - `BetaManagedAgentsAnthropicSkill object`

                A resolved Anthropic-managed skill.

                - `type: "anthropic"`

                - `skill_id: string`

                - `version: string`

              - `BetaManagedAgentsCustomSkill object`

                A resolved user-created custom skill.

                - `type: "custom"`

                - `skill_id: string`

                - `version: string`

            - `system: string or null`

            - `tools: array of BetaManagedAgentsAgentToolset20260401 or BetaManagedAgentsMCPToolset or BetaManagedAgentsCustomTool`

              - `BetaManagedAgentsAgentToolset20260401 object`

                - `type: "agent_toolset_20260401"`

                - `configs: array of BetaManagedAgentsAgentToolConfig`

                  - `BetaManagedAgentsBashToolConfig object`

                    Configuration for the bash tool.

                    - `type: "bash"`

                    - `enabled: boolean`

                    - `name: "bash"`

                    - `permission_policy: BetaManagedAgentsAlwaysAllowPolicy or BetaManagedAgentsAlwaysAskPolicy or BetaManagedAgentsAutoPolicy`

                      Permission policy for tool execution.

                      - `BetaManagedAgentsAlwaysAllowPolicy object`

                        Tool calls are automatically approved without user confirmation.

                        - `type: "always_allow"`

                      - `BetaManagedAgentsAlwaysAskPolicy object`

                        Tool calls require user confirmation before execution.

                        - `type: "always_ask"`

                      - `BetaManagedAgentsAutoPolicy object`

                        The server decides each tool call individually: it judges, from the tool, its input, and the session content so far, whether the call is safe to execute or high-risk, and evaluates it to allow when judged safe and to deny when judged high-risk. A call the server cannot reach a judgement on evaluates to ask, or for some causes to deny, for example when the organization is out of credits or has reached a spend limit.

                        - `type: "auto"`

                  - `BetaManagedAgentsEditToolConfig object`

                    Configuration for the edit tool.

                    - `type: "edit"`

                    - `enabled: boolean`

                    - `name: "edit"`

                    - `permission_policy: BetaManagedAgentsAlwaysAllowPolicy or BetaManagedAgentsAlwaysAskPolicy or BetaManagedAgentsAutoPolicy`

                      Permission policy for tool execution.

                      - `BetaManagedAgentsAlwaysAllowPolicy object`

                        Tool calls are automatically approved without user confirmation.

                      - `BetaManagedAgentsAlwaysAskPolicy object`

                        Tool calls require user confirmation before execution.

                      - `BetaManagedAgentsAutoPolicy object`

                        The server decides each tool call individually: it judges, from the tool, its input, and the session content so far, whether the call is safe to execute or high-risk, and evaluates it to allow when judged safe and to deny when judged high-risk. A call the server cannot reach a judgement on evaluates to ask, or for some causes to deny, for example when the organization is out of credits or has reached a spend limit.

                  - `BetaManagedAgentsReadToolConfig object`

                    Configuration for the read tool.

                    - `type: "read"`

                    - `enabled: boolean`

                    - `name: "read"`

                    - `permission_policy: BetaManagedAgentsAlwaysAllowPolicy or BetaManagedAgentsAlwaysAskPolicy or BetaManagedAgentsAutoPolicy`

                      Permission policy for tool execution.

                      - `BetaManagedAgentsAlwaysAllowPolicy object`

                        Tool calls are automatically approved without user confirmation.

                      - `BetaManagedAgentsAlwaysAskPolicy object`

                        Tool calls require user confirmation before execution.

                      - `BetaManagedAgentsAutoPolicy object`

                        The server decides each tool call individually: it judges, from the tool, its input, and the session content so far, whether the call is safe to execute or high-risk, and evaluates it to allow when judged safe and to deny when judged high-risk. A call the server cannot reach a judgement on evaluates to ask, or for some causes to deny, for example when the organization is out of credits or has reached a spend limit.

                  - `BetaManagedAgentsWriteToolConfig object`

                    Configuration for the write tool.

                    - `type: "write"`

                    - `enabled: boolean`

                    - `name: "write"`

                    - `permission_policy: BetaManagedAgentsAlwaysAllowPolicy or BetaManagedAgentsAlwaysAskPolicy or BetaManagedAgentsAutoPolicy`

                      Permission policy for tool execution.

                      - `BetaManagedAgentsAlwaysAllowPolicy object`

                        Tool calls are automatically approved without user confirmation.

                      - `BetaManagedAgentsAlwaysAskPolicy object`

                        Tool calls require user confirmation before execution.

                      - `BetaManagedAgentsAutoPolicy object`

                        The server decides each tool call individually: it judges, from the tool, its input, and the session content so far, whether the call is safe to execute or high-risk, and evaluates it to allow when judged safe and to deny when judged high-risk. A call the server cannot reach a judgement on evaluates to ask, or for some causes to deny, for example when the organization is out of credits or has reached a spend limit.

                  - `BetaManagedAgentsGlobToolConfig object`

                    Configuration for the glob tool.

                    - `type: "glob"`

                    - `enabled: boolean`

                    - `name: "glob"`

                    - `permission_policy: BetaManagedAgentsAlwaysAllowPolicy or BetaManagedAgentsAlwaysAskPolicy or BetaManagedAgentsAutoPolicy`

                      Permission policy for tool execution.

                      - `BetaManagedAgentsAlwaysAllowPolicy object`

                        Tool calls are automatically approved without user confirmation.

                      - `BetaManagedAgentsAlwaysAskPolicy object`

                        Tool calls require user confirmation before execution.

                      - `BetaManagedAgentsAutoPolicy object`

                        The server decides each tool call individually: it judges, from the tool, its input, and the session content so far, whether the call is safe to execute or high-risk, and evaluates it to allow when judged safe and to deny when judged high-risk. A call the server cannot reach a judgement on evaluates to ask, or for some causes to deny, for example when the organization is out of credits or has reached a spend limit.

                  - `BetaManagedAgentsGrepToolConfig object`

                    Configuration for the grep tool.

                    - `type: "grep"`

                    - `enabled: boolean`

                    - `name: "grep"`

                    - `permission_policy: BetaManagedAgentsAlwaysAllowPolicy or BetaManagedAgentsAlwaysAskPolicy or BetaManagedAgentsAutoPolicy`

                      Permission policy for tool execution.

                      - `BetaManagedAgentsAlwaysAllowPolicy object`

                        Tool calls are automatically approved without user confirmation.

                      - `BetaManagedAgentsAlwaysAskPolicy object`

                        Tool calls require user confirmation before execution.

                      - `BetaManagedAgentsAutoPolicy object`

                        The server decides each tool call individually: it judges, from the tool, its input, and the session content so far, whether the call is safe to execute or high-risk, and evaluates it to allow when judged safe and to deny when judged high-risk. A call the server cannot reach a judgement on evaluates to ask, or for some causes to deny, for example when the organization is out of credits or has reached a spend limit.

                  - `BetaManagedAgentsWebFetchToolConfig object`

                    Configuration for the web_fetch tool.

                    - `type: "web_fetch"`

                    - `enabled: boolean`

                    - `name: "web_fetch"`

                    - `permission_policy: BetaManagedAgentsAlwaysAllowPolicy or BetaManagedAgentsAlwaysAskPolicy or BetaManagedAgentsAutoPolicy`

                      Permission policy for tool execution.

                      - `BetaManagedAgentsAlwaysAllowPolicy object`

                        Tool calls are automatically approved without user confirmation.

                      - `BetaManagedAgentsAlwaysAskPolicy object`

                        Tool calls require user confirmation before execution.

                      - `BetaManagedAgentsAutoPolicy object`

                        The server decides each tool call individually: it judges, from the tool, its input, and the session content so far, whether the call is safe to execute or high-risk, and evaluates it to allow when judged safe and to deny when judged high-risk. A call the server cannot reach a judgement on evaluates to ask, or for some causes to deny, for example when the organization is out of credits or has reached a spend limit.

                    - `url_sources: BetaManagedAgentsWebFetchURLSources or null`

                      Which sources contribute URLs the tool may fetch, always in the object form. Null when not set, which allows every source.

                      - `client_tool_results: BetaManagedAgentsWebFetchURLSourceToolFilter or null`

                        Which custom tools' results contribute URLs that may be fetched. Null when not set, which allows every custom tool's results.

                        - `BetaManagedAgentsWebFetchURLSourceAll object`

                          Every URL from this source may be fetched. This is the default.

                          - `type: "all"`

                        - `BetaManagedAgentsWebFetchURLSourceNone object`

                          This source contributes no URLs that may be fetched.

                          - `type: "none"`

                        - `BetaManagedAgentsWebFetchURLSourceOnly object`

                          Only the named tools' results contribute URLs that may be fetched.

                          - `type: "only"`

                          - `tools: array of BetaManagedAgentsWebFetchURLSourceToolReference`

                            The tools whose results contribute. Between 1 and 128 entries, each with a different name. An empty list is rejected; use "none" to allow no tool's results.

                            - `type: "tool_reference"`

                              Must be "tool_reference".

                            - `name: string`

                              Name of the tool. Compared exactly, so upper and lower case letters are different.

                              minLength: 1, maxLength: 128

                        - `BetaManagedAgentsWebFetchURLSourceExcept object`

                          Every tool's results contribute URLs that may be fetched, except the named tools' results.

                          - `type: "except"`

                          - `tools: array of BetaManagedAgentsWebFetchURLSourceToolReference`

                            The tools whose results do not contribute. Between 1 and 128 entries, each with a different name. An empty list is rejected; use "all" to leave out no tool's results.

                            - `type: "tool_reference"`

                              Must be "tool_reference".

                            - `name: string`

                              Name of the tool. Compared exactly, so upper and lower case letters are different.

                              minLength: 1, maxLength: 128

                      - `server_tool_results: BetaManagedAgentsWebFetchURLSourceToolFilter or null`

                        Which of the web_search and web_fetch tools' results contribute URLs that may be fetched. Null when not set, which allows both.

                      - `user_input: BetaManagedAgentsWebFetchURLSourceUserInput or null`

                        Whether URLs in the text of user messages may be fetched. Null when not set, which allows them.

                        - `BetaManagedAgentsWebFetchURLSourceAll object`

                          Every URL from this source may be fetched. This is the default.

                        - `BetaManagedAgentsWebFetchURLSourceNone object`

                          This source contributes no URLs that may be fetched.

                    - `allowed_domains: optional array of string`

                    - `blocked_domains: optional array of string`

                    - `max_content_tokens: optional number or null`

                      format: int32

                  - `BetaManagedAgentsWebSearchToolConfig object`

                    Configuration for the web_search tool.

                    - `type: "web_search"`

                    - `enabled: boolean`

                    - `name: "web_search"`

                    - `permission_policy: BetaManagedAgentsAlwaysAllowPolicy or BetaManagedAgentsAlwaysAskPolicy or BetaManagedAgentsAutoPolicy`

                      Permission policy for tool execution.

                      - `BetaManagedAgentsAlwaysAllowPolicy object`

                        Tool calls are automatically approved without user confirmation.

                      - `BetaManagedAgentsAlwaysAskPolicy object`

                        Tool calls require user confirmation before execution.

                      - `BetaManagedAgentsAutoPolicy object`

                        The server decides each tool call individually: it judges, from the tool, its input, and the session content so far, whether the call is safe to execute or high-risk, and evaluates it to allow when judged safe and to deny when judged high-risk. A call the server cannot reach a judgement on evaluates to ask, or for some causes to deny, for example when the organization is out of credits or has reached a spend limit.

                    - `allowed_domains: optional array of string`

                    - `blocked_domains: optional array of string`

                    - `user_location: optional BetaManagedAgentsUserLocation or null`

                      Approximate user location for search result localization.

                      - `type: "approximate"`

                        Location precision. Only "approximate" is supported.

                      - `city: optional string or null`

                        City name.

                        minLength: 1, maxLength: 255

                      - `country: optional string or null`

                        Two-letter ISO 3166-1 country code, uppercase.

                        pattern: ^[A-Z]{2}$

                      - `region: optional string or null`

                        Region or state name.

                        minLength: 1, maxLength: 255

                      - `timezone: optional string or null`

                        IANA timezone identifier, e.g. "America/Los_Angeles".

                        minLength: 1, maxLength: 255

                - `default_config: BetaManagedAgentsAgentToolsetDefaultConfig`

                  Resolved default configuration for agent tools.

                  - `enabled: boolean`

                  - `permission_policy: BetaManagedAgentsAlwaysAllowPolicy or BetaManagedAgentsAlwaysAskPolicy or BetaManagedAgentsAutoPolicy`

                    Permission policy for tool execution.

                    - `BetaManagedAgentsAlwaysAllowPolicy object`

                      Tool calls are automatically approved without user confirmation.

                    - `BetaManagedAgentsAlwaysAskPolicy object`

                      Tool calls require user confirmation before execution.

                    - `BetaManagedAgentsAutoPolicy object`

                      The server decides each tool call individually: it judges, from the tool, its input, and the session content so far, whether the call is safe to execute or high-risk, and evaluates it to allow when judged safe and to deny when judged high-risk. A call the server cannot reach a judgement on evaluates to ask, or for some causes to deny, for example when the organization is out of credits or has reached a spend limit.

              - `BetaManagedAgentsMCPToolset object`

                - `type: "mcp_toolset"`

                - `configs: array of BetaManagedAgentsMCPToolConfig`

                  - `enabled: boolean`

                  - `name: string`

                  - `permission_policy: BetaManagedAgentsAlwaysAllowPolicy or BetaManagedAgentsAlwaysAskPolicy or BetaManagedAgentsAutoPolicy`

                    Permission policy for tool execution.

                    - `BetaManagedAgentsAlwaysAllowPolicy object`

                      Tool calls are automatically approved without user confirmation.

                    - `BetaManagedAgentsAlwaysAskPolicy object`

                      Tool calls require user confirmation before execution.

                    - `BetaManagedAgentsAutoPolicy object`

                      The server decides each tool call individually: it judges, from the tool, its input, and the session content so far, whether the call is safe to execute or high-risk, and evaluates it to allow when judged safe and to deny when judged high-risk. A call the server cannot reach a judgement on evaluates to ask, or for some causes to deny, for example when the organization is out of credits or has reached a spend limit.

                - `default_config: BetaManagedAgentsMCPToolsetDefaultConfig`

                  Resolved default configuration for all tools from an MCP server.

                  - `enabled: boolean`

                  - `permission_policy: BetaManagedAgentsAlwaysAllowPolicy or BetaManagedAgentsAlwaysAskPolicy or BetaManagedAgentsAutoPolicy`

                    Permission policy for tool execution.

                    - `BetaManagedAgentsAlwaysAllowPolicy object`

                      Tool calls are automatically approved without user confirmation.

                    - `BetaManagedAgentsAlwaysAskPolicy object`

                      Tool calls require user confirmation before execution.

                    - `BetaManagedAgentsAutoPolicy object`

                      The server decides each tool call individually: it judges, from the tool, its input, and the session content so far, whether the call is safe to execute or high-risk, and evaluates it to allow when judged safe and to deny when judged high-risk. A call the server cannot reach a judgement on evaluates to ask, or for some causes to deny, for example when the organization is out of credits or has reached a spend limit.

                - `mcp_server_name: string`

              - `BetaManagedAgentsCustomTool object`

                A custom tool as returned in API responses.

                - `type: "custom"`

                - `description: string`

                - `input_schema: BetaManagedAgentsCustomToolInputSchema`

                  JSON Schema for custom tool input parameters.

                  - `type: "object"`

                  - `properties: optional map[unknown] or null`

                  - `required: optional array of string or null`

                - `name: string`

                - `permission_policy: optional BetaManagedAgentsAlwaysAllowPolicy or BetaManagedAgentsAlwaysAskPolicy or BetaManagedAgentsAutoPolicy`

                  Permission policy for this tool. Can be absent when none was set, which means always_allow.

                  - `BetaManagedAgentsAlwaysAllowPolicy object`

                    Tool calls are automatically approved without user confirmation.

                  - `BetaManagedAgentsAlwaysAskPolicy object`

                    Tool calls require user confirmation before execution.

                  - `BetaManagedAgentsAutoPolicy object`

                    The server decides each tool call individually: it judges, from the tool, its input, and the session content so far, whether the call is safe to execute or high-risk, and evaluates it to allow when judged safe and to deny when judged high-risk. A call the server cannot reach a judgement on evaluates to ask, or for some causes to deny, for example when the organization is out of credits or has reached a spend limit.

            - `version: number`

              format: int32

          - `BetaManagedAgentsAdvisor object`

            Platform advisor roster entry: a model the session's primary thread may consult mid-turn.

            - `type: "advisor"`

            - `model: string`

              The advisor model id.

      - `BetaManagedAgentsSessionMultiagent20261001 object`

        Resolved multiagent configuration with three members, as copied to the `session` at creation.

        - `type: "multiagent_20261001"`

        - `advisor: BetaManagedAgentsMultiagentAdvisor`

          Whether the session's primary thread can consult an advisor model.

          - `BetaManagedAgentsMultiagentAdvisorEnabled object`

            The session's primary thread can consult `model` mid-turn.

            - `type: "enabled"`

            - `model: string`

              The advisor model id.

          - `BetaManagedAgentsMultiagentAdvisorDisabled object`

            The agent has no advisor.

            - `type: "disabled"`

        - `subagents: BetaManagedAgentsSessionMultiagentSubagents`

          Whether the agent can spawn session threads.

          - `BetaManagedAgentsSessionMultiagentSubagentsEnabled object`

            The agent can spawn session threads.

            - `type: "enabled"`

            - `inline_agents: BetaManagedAgentsMultiagentInlineAgents`

              Whether the agent can define inline agents, which are not saved, when it spawns session threads.

              - `BetaManagedAgentsMultiagentInlineAgentsEnabled object`

                The agent can define inline agents.

                - `type: "enabled"`

              - `BetaManagedAgentsMultiagentInlineAgentsDisabled object`

                The agent cannot define inline agents.

                - `type: "disabled"`

            - `predefined_agents: array of BetaManagedAgentsSessionThreadAgent`

              Full `agent` definitions of the predefined agents, which are saved agents that this agent can spawn as session threads.

              - `type: "agent"`

              - `id: string`

              - `description: string or null`

              - `execution_identity: BetaManagedAgentsExecutionIdentity`

                Execution principal snapshotted from the agent at session creation. Always present; `{"type": "service_account"}` when runs carry no customer-named principal.

              - `mcp_servers: array of BetaManagedAgentsMCPServerURLDefinition`

              - `model: BetaManagedAgentsModelConfig`

                Model identifier and configuration.

              - `name: string`

              - `skills: array of BetaManagedAgentsAnthropicSkill or BetaManagedAgentsCustomSkill`

              - `system: string or null`

              - `tools: array of BetaManagedAgentsAgentToolset20260401 or BetaManagedAgentsMCPToolset or BetaManagedAgentsCustomTool`

              - `version: number`

                format: int32

          - `BetaManagedAgentsMultiagentSubagentsDisabled object`

            The agent cannot spawn session threads.

            - `type: "disabled"`

        - `workflows: BetaManagedAgentsSessionMultiagentWorkflows`

          Whether the agent can start workflow runs.

          - `BetaManagedAgentsSessionMultiagentWorkflowsEnabled object`

            The agent can start workflow runs.

            - `type: "enabled"`

            - `inline_agents: BetaManagedAgentsMultiagentInlineAgents`

              Whether a run's plan can define inline agents, which are not saved.

            - `predefined_agents: array of BetaManagedAgentsSessionThreadAgent`

              Full `agent` definitions of the predefined agents, which are saved agents that a run's plan can use.

              - `type: "agent"`

              - `id: string`

              - `description: string or null`

              - `execution_identity: BetaManagedAgentsExecutionIdentity`

                Execution principal snapshotted from the agent at session creation. Always present; `{"type": "service_account"}` when runs carry no customer-named principal.

              - `mcp_servers: array of BetaManagedAgentsMCPServerURLDefinition`

              - `model: BetaManagedAgentsModelConfig`

                Model identifier and configuration.

              - `name: string`

              - `skills: array of BetaManagedAgentsAnthropicSkill or BetaManagedAgentsCustomSkill`

              - `system: string or null`

              - `tools: array of BetaManagedAgentsAgentToolset20260401 or BetaManagedAgentsMCPToolset or BetaManagedAgentsCustomTool`

              - `version: number`

                format: int32

          - `BetaManagedAgentsMultiagentWorkflowsDisabled object`

            The agent cannot start workflow runs.

            - `type: "disabled"`

    - `name: string`

    - `skills: array of BetaManagedAgentsAnthropicSkill or BetaManagedAgentsCustomSkill`

      - `BetaManagedAgentsAnthropicSkill object`

        A resolved Anthropic-managed skill.

      - `BetaManagedAgentsCustomSkill object`

        A resolved user-created custom skill.

    - `system: string or null`

    - `tools: array of BetaManagedAgentsAgentToolset20260401 or BetaManagedAgentsMCPToolset or BetaManagedAgentsCustomTool`

      - `BetaManagedAgentsAgentToolset20260401 object`

      - `BetaManagedAgentsMCPToolset object`

      - `BetaManagedAgentsCustomTool object`

        A custom tool as returned in API responses.

    - `version: number`

      format: int32

  - `archived_at: string or null`

    When the session was archived. Null if not archived.

    format: date-time

  - `async_tools: BetaManagedAgentsSessionAsyncTools`

    Whether the agent can keep working and respond to messages while its tool calls run.

    - `BetaManagedAgentsSessionAsyncToolsEnabled object`

      The agent can keep working while its tool calls run.

      - `type: "enabled"`

    - `BetaManagedAgentsSessionAsyncToolsDisabled object`

      The agent waits for the results of its tool calls before resuming work.

      - `type: "disabled"`

  - `budget: BetaManagedAgentsBudgetLimit or null`

    The session's enforced spend ceiling, or null when no budget is set.

    - `type: "limit"`

    - `max_list_cost: BetaMonetaryAmount`

      Maximum list cost the session may accrue. List price is used regardless of any negotiated discount, so the cap fires at or before the actual charge.

      - `amount: string`

        Amount in minor units of the currency, as an integer decimal string with no leading zeros: "2500" is $25.00 and "50" is fifty cents. A string rather than a number so no float rounding is ever applied.

        maxLength: 19, pattern: ^(0|[1-9]\d*)$

      - `currency: BetaCurrency`

        Uppercase ISO-4217 currency code. `USD` is the only currency currently supported; the accepted set is closed and grows only when a new currency is priced.

  - `created_at: string`

    A timestamp in RFC 3339 format

    format: date-time

  - `environment_id: string`

  - `metadata: map[string]`

  - `outcome_evaluations: array of BetaManagedAgentsOutcomeEvaluationResource`

    Per-outcome evaluation state. One entry per `define_outcome` event sent to the session.

    - `type: "outcome_evaluation"`

    - `completed_at: string or null`

      When the outcome reached a terminal result. Null while `pending`/`running`/`evaluating`.

      format: date-time

    - `description: string`

      What the agent should produce.

    - `explanation: string or null`

      Grader's verdict text from the most recent evaluation. For `satisfied`, explains why criteria are met; for `needs_revision` (intermediate), what's missing; for `failed`, why unrecoverable.

    - `iteration: number`

      0-indexed revision cycle the outcome is currently on.

      format: int32

    - `outcome_id: string`

      Server-generated outc_ ID for this outcome.

    - `result: string`

      Current evaluation state. `pending` before the agent begins work; `running` while producing or revising; `evaluating` while the grader scores; `satisfied`/`max_iterations_reached`/`failed`/`interrupted` are terminal.

  - `resources: array of BetaManagedAgentsSessionResource`

    - `BetaManagedAgentsGitHubRepositoryResource object`

      - `type: "github_repository"`

      - `id: string`

      - `created_at: string`

        A timestamp in RFC 3339 format

        format: date-time

      - `mount_path: string`

      - `updated_at: string`

        A timestamp in RFC 3339 format

        format: date-time

      - `url: string`

      - `checkout: optional BetaManagedAgentsBranchCheckout or BetaManagedAgentsCommitCheckout or null`

        - `BetaManagedAgentsBranchCheckout object`

          - `type: "branch"`

          - `name: string`

            Branch name to check out.

            minLength: 1, maxLength: 255

        - `BetaManagedAgentsCommitCheckout object`

          - `type: "commit"`

          - `sha: string`

            Full commit SHA to check out.

            minLength: 7, maxLength: 64, pattern: ^[0-9a-fA-F]+$

    - `BetaManagedAgentsFileResource object`

      - `type: "file"`

      - `id: string`

      - `created_at: string`

        A timestamp in RFC 3339 format

        format: date-time

      - `file_id: string`

      - `mount_path: string`

      - `updated_at: string`

        A timestamp in RFC 3339 format

        format: date-time

    - `BetaManagedAgentsMemoryStoreResource object`

      A memory store attached to an agent session.

      - `type: "memory_store"`

      - `memory_store_id: string`

        The memory store ID (memstore_...). Must belong to the caller's organization and workspace.

        pattern: ^memstore_[a-zA-Z0-9_]+$

      - `access: optional "read_write" or "read_only" or null`

        Access mode for the mounted store. Defaults to `read_write`. `read_only` mounts the store as a read-only filesystem.

        - `"read_write"`

        - `"read_only"`

      - `description: optional string`

        Description of the memory store, snapshotted at attach time. Rendered into the agent's system prompt. Empty string when the store has no description.

      - `instructions: optional string or null`

        Per-attachment guidance for the agent on how to use this store. Rendered into the memory section of the system prompt. Max 4096 chars.

        maxLength: 4096

      - `mount_path: optional string or null`

        Filesystem path where the store is mounted in the session container, e.g. /mnt/memory/user-preferences. Derived from the store's name. Output-only.

      - `name: optional string or null`

        Display name of the memory store, snapshotted at attach time. Later edits to the store's name do not propagate to this resource.

  - `stats: BetaManagedAgentsSessionStats`

    Timing statistics for the session.

    - `active_seconds: optional number`

      Cumulative time in seconds the session spent in `running` status. Excludes idle time.

      format: double

    - `duration_seconds: optional number`

      Elapsed time since session creation in seconds. For terminated sessions, frozen at the final update.

      format: double

  - `status: "rescheduling" or "running" or "idle" or "terminated"`

    - `"rescheduling"`

      Transient error occurred, retrying automatically.

    - `"running"`

      Agent is actively executing.

    - `"idle"`

      Agent is waiting for input, including user messages or tool confirmations. Sessions start in idle.

    - `"terminated"`

      Session has ended, either due to an error or completion.

  - `title: string or null`

  - `updated_at: string`

    A timestamp in RFC 3339 format

    format: date-time

  - `usage: BetaManagedAgentsSessionUsage`

    Cumulative token usage for the session.

    - `active_seconds: optional number`

      Cumulative time in seconds during which the session had at least one thread in running status. Overlapping activity from concurrent threads is counted once, unlike `stats.active_seconds`, which sums each thread's own active time. This is the duration the session's runtime cost is priced on.

      format: double

    - `cache_creation: optional BetaManagedAgentsCacheCreationUsage`

      Tokens used to create prompt cache entries, broken down by cache TTL.

      - `ephemeral_1h_input_tokens: optional number`

        Tokens used to create 1-hour ephemeral cache entries.

        format: int64

      - `ephemeral_5m_input_tokens: optional number`

        Tokens used to create 5-minute ephemeral cache entries.

        format: int64

    - `cache_read_input_tokens: optional number`

      Total tokens read from prompt cache.

      format: int64

    - `input_tokens: optional number`

      Total input tokens consumed across all turns.

      format: int64

    - `list_cost: optional BetaMonetaryAmount or null`

      Cumulative list cost of the session across all turns, priced at public list rates. Absent until cost tracking is available for the session.

    - `output_tokens: optional number`

      Total output tokens generated across all turns.

      format: int64

    - `server_tool_use: optional BetaManagedAgentsServerToolUsage or null`

      Cumulative server-executed tool usage across all turns. Absent until server-tool tracking is available for the session.

      - `web_fetch_requests: optional number`

        Number of server-executed web fetch requests.

        format: int32

      - `web_search_requests: optional number`

        Number of server-executed web search requests.

        format: int32

  - `vault_ids: array of string`

    Vault IDs attached to the session at creation. Empty when no vaults were supplied.

  - `deployment_id: optional string or null`

    Deployment ID when the session was created from a deployment reference. Null otherwise.

#### Example

```bash
curl https://api.anthropic.com/v1/sessions \
    -H 'Content-Type: application/json' \
    -H 'anthropic-version: 2026-10-21' \
    -H 'anthropic-beta: managed-agents-2026-04-01' \
    -H "Authorization: Bearer $ANTHROPIC_API_KEY" \
    -d '{
          "agent": "agent_011CZkYpogX7uDKUyvBTophP",
          "environment_id": "env_011CZkZ9X2dpNyB7HsEFoRfW",
          "initial_events": [
            {
              "content": [
                {
                  "text": "Where is my order #1234?",
                  "type": "text"
                }
              ],
              "type": "user.message"
            }
          ],
          "title": "Order #1234 inquiry"
        }'
```

##### Response (200)

```json
{
  "id": "sesn_011CZkZAtmR3yMPDzynEDxu7",
  "agent": {
    "id": "agent_011CZkYpogX7uDKUyvBTophP",
    "description": "A general-purpose starter agent.",
    "execution_identity": {
      "type": "service_account"
    },
    "mcp_servers": [
      {
        "name": "example-mcp",
        "type": "url",
        "url": "https://example-server.modelcontextprotocol.io/sse"
      }
    ],
    "model": {
      "id": "claude-opus-5-5",
      "effort": {
        "type": "low"
      },
      "inference_geo": "inference_geo",
      "speed": "standard"
    },
    "multiagent": null,
    "name": "My First Agent",
    "skills": [
      {
        "skill_id": "xlsx",
        "type": "anthropic",
        "version": "1"
      },
      {
        "skill_id": "skill_011CZkZFNu9hAbo3jZPRgTmx",
        "type": "custom",
        "version": "2"
      }
    ],
    "system": "You are a general-purpose agent that can research, write code, run commands, and use connected tools to complete the user's task end to end.",
    "tools": [
      {
        "configs": [],
        "default_config": {
          "enabled": true,
          "permission_policy": {
            "type": "always_ask"
          }
        },
        "type": "agent_toolset_20260401"
      }
    ],
    "type": "agent",
    "version": 1
  },
  "archived_at": null,
  "async_tools": {
    "type": "disabled"
  },
  "budget": null,
  "created_at": "2026-03-15T10:00:00Z",
  "environment_id": "env_011CZkZ9X2dpNyB7HsEFoRfW",
  "metadata": {},
  "outcome_evaluations": [
    {
      "completed_at": "2026-03-15T10:02:31Z",
      "description": "Produce a 2-page summary as summary.md",
      "explanation": "All five sections present with inline citations.",
      "iteration": 0,
      "outcome_id": "outc_011CZkZRSw2kEfs6ncTVmjxP",
      "result": "satisfied",
      "type": "outcome_evaluation"
    }
  ],
  "resources": [
    {
      "id": "sesrsc_011CZkZBJq5dWxk9fVLNcPht",
      "created_at": "2026-03-15T10:00:00Z",
      "file_id": "file_011CNha8iCJcU1wXNR6q4V8w",
      "mount_path": "/uploads/receipt.pdf",
      "type": "file",
      "updated_at": "2026-03-15T10:00:00Z"
    },
    {
      "id": "sesrsc_011CZkZCKr6eXym1gWMPdQiu",
      "created_at": "2026-03-15T10:00:00Z",
      "mount_path": "/workspace/example-repo",
      "type": "github_repository",
      "updated_at": "2026-03-15T10:00:00Z",
      "url": "https://github.com/example-org/example-repo",
      "checkout": {
        "name": "main",
        "type": "branch"
      }
    }
  ],
  "stats": {
    "active_seconds": 0,
    "duration_seconds": 0
  },
  "status": "idle",
  "title": "Order #1234 inquiry",
  "type": "session",
  "updated_at": "2026-03-15T10:00:00Z",
  "usage": {
    "active_seconds": 0,
    "cache_creation": {
      "ephemeral_1h_input_tokens": 0,
      "ephemeral_5m_input_tokens": 0
    },
    "cache_read_input_tokens": 0,
    "input_tokens": 0,
    "list_cost": {
      "amount": "2500",
      "currency": "USD"
    },
    "output_tokens": 0,
    "server_tool_use": {
      "web_fetch_requests": 0,
      "web_search_requests": 3
    }
  },
  "vault_ids": [
    "vlt_011CZkZDLs7fYzm1hXNPeRjv"
  ],
  "deployment_id": "deployment_id"
}
```

#### Example (Claude Platform on AWS)

```bash
curl https://aws-external-anthropic.$AWS_REGION.api.aws/v1/sessions \
    -H 'Content-Type: application/json' \
    -H 'anthropic-version: 2026-10-21' \
    -H 'anthropic-beta: managed-agents-2026-04-01' \
    --aws-sigv4 "aws:amz:$AWS_REGION:aws-external-anthropic" \
    --user "$AWS_ACCESS_KEY_ID:$AWS_SECRET_ACCESS_KEY" \
    -H "x-amz-security-token: $AWS_SESSION_TOKEN" \
    -H "anthropic-workspace-id: $ANTHROPIC_AWS_WORKSPACE_ID" \
    -d '{
          "agent": "agent_011CZkYpogX7uDKUyvBTophP",
          "environment_id": "env_011CZkZ9X2dpNyB7HsEFoRfW",
          "initial_events": [
            {
              "content": [
                {
                  "text": "Where is my order #1234?",
                  "type": "text"
                }
              ],
              "type": "user.message"
            }
          ],
          "title": "Order #1234 inquiry"
        }'
```

#### Example (Google Cloud, Anthropic managed)

```bash
curl https://claude.googleapis.com/v1/projects/$ANTHROPIC_GOOGLE_CLOUD_PROJECT/locations/global/workspaces/$ANTHROPIC_GOOGLE_CLOUD_WORKSPACE_ID/invoke/v1/sessions \
    -H 'Content-Type: application/json' \
    -H 'anthropic-version: 2026-10-21' \
    -H 'anthropic-beta: managed-agents-2026-04-01' \
    -H "Authorization: Bearer $(gcloud auth application-default print-access-token)" \
    -d '{
          "agent": "agent_011CZkYpogX7uDKUyvBTophP",
          "environment_id": "env_011CZkZ9X2dpNyB7HsEFoRfW",
          "initial_events": [
            {
              "content": [
                {
                  "text": "Where is my order #1234?",
                  "type": "text"
                }
              ],
              "type": "user.message"
            }
          ],
          "title": "Order #1234 inquiry"
        }'
```

### List Sessions

**GET** `/v1/sessions`

List Sessions

#### Query parameters

- `agent_id: optional string`

  Filter sessions created with this agent ID.

- `agent_version: optional number`

  Filter by agent version. Only applies when `agent_id` is also set.

  format: int32

- `"created_at[gt]": optional string`

  Return sessions created after this time (exclusive).

  format: date-time

- `"created_at[gte]": optional string`

  Return sessions created at or after this time (inclusive).

  format: date-time

- `"created_at[lt]": optional string`

  Return sessions created before this time (exclusive).

  format: date-time

- `"created_at[lte]": optional string`

  Return sessions created at or before this time (inclusive).

  format: date-time

- `deployment_id: optional string`

  Filter sessions created by this deployment ID.

- `include_archived: optional boolean`

  When true, includes archived sessions. Default: false (exclude archived).

- `limit: optional number`

  Maximum number of results to return.

  format: int32, maximum: 100

- `memory_store_id: optional string`

  Filter sessions whose resources contain a `memory_store` with this memory store ID.

- `order: optional "asc" or "desc"`

  Sort direction for results, ordered by `created_at`. Defaults to `desc` (newest first).

  - `"asc"`

  - `"desc"`

- `page: optional string`

  Opaque pagination cursor from a previous response.

- `"statuses[]": optional array of "rescheduling" or "running" or "idle" or "terminated"`

  Filter by session status. Repeat the parameter to match any of multiple statuses.

  - `"rescheduling"`

    Transient error occurred, retrying automatically.

  - `"running"`

    Agent is actively executing.

  - `"idle"`

    Agent is waiting for input, including user messages or tool confirmations. Sessions start in idle.

  - `"terminated"`

    Session has ended, either due to an error or completion.

#### Headers

- `"anthropic-version": optional string`

  The version of the Claude API you want to use.

  Read more about versioning and our version history [here](https://platform.claude.com/docs/en/api/versioning?sdk=http).

- `"anthropic-beta": optional array of AnthropicBeta`

  This endpoint is in beta: requests must send `managed-agents-2026-04-01` in this header.

  - `string`

  - `"computer-use-2024-10-22"`

  - `"computer-use-2025-01-24"`

  - `"output-128k-2025-02-19"`

  - `"mcp-client-2025-04-04"`

  - `"mcp-client-2025-11-20"`

  - `"dev-full-thinking-2025-05-14"`

  - `"interleaved-thinking-2025-05-14"`

  - `"code-execution-2025-05-22"`

  - `"context-1m-2025-08-07"`

  - `"context-management-2025-06-27"`

  - `"model-context-window-exceeded-2025-08-26"`

  - `"fast-mode-2026-02-01"`

  - `"output-300k-2026-03-24"`

  - `"user-profiles-2026-03-24"`

  - `"user-profiles-2026-08-18"`

  - `"user-profiles-2026-09-04"`

  - `"advisor-tool-2026-03-01"`

  - `"managed-agents-2026-04-01"`

  - `"dreaming-2026-04-21"`

  - `"thinking-token-count-2026-05-13"`

  - `"server-side-fallback-2026-06-01"`

  - `"server-side-fallback-2026-07-01"`

  - `"fallback-credit-2026-06-01"`

  - `"fallback-credit-2026-07-01"`

  - `"agent-memory-2026-07-22"`

  - `"mid-conversation-tool-changes-2026-07-01"`

  - `"compact-2026-01-12"`

  - `"computer-use-2025-11-24"`

  - `"mcp-tunnels-2026-06-22"`

  - `"structured-outputs-2025-11-13"`

  - `"task-budgets-2026-03-13"`

  - `"thinking-display-updates-2026-08-18"`

  - `"mid-conversation-output-config-2026-07-01"`

  - `"thinking-binding-controls-2026-08-01"`

  - `"mid-conversation-system-clear-at-2026-08-21"`

  - `"compact-2026-09-04"`

  - `"inline-tools-2026-09-15"`

  - `"mcp-client-2026-09-15"`

  - `"ce-plugins-2026-09-01"`

  - `"spend-limit-reads-2026-09-26"`

  - `"telemetry-destinations-2026-08-11"`

  - `"webhooks-2026-10-07"`

  - `"admin-user-sign-out-2026-10-08"`

  - `"message-threads-2026-08-12"`

  - `"analytics-usage-cost-2026-08-24"`

  - `"experimental-claude-tag-2026-10-21"`

  - `"admin-ip-allowlist-2026-10-22"`

  - `"ce-claude-code-managed-settings-2026-10-06"`

  - `"ce-connectors-2026-09-16"`

  - `"ce-project-tags-2026-10-09"`

  - `"efs-2026-10-01"`

  - `"google-managed-data-controls-2026-09-01"`

  - `"mcp-client-2026-11-21"`

  - `"platform-efs-attestation-2026-11-05"`

  - `"resumption-2026-10-08"`

  - `"thinking-display-titles-2026-12-01"`

  - `"user-profiles-billing-2026-10-01"`

- `"anthropic-workspace-id": optional string`

  Optional header to select the Workspace for this request. The value is a Workspace ID (for example, `wrkspc_011CZkZaBF1tNoB5wlCeusgy`).

  Only needed for credentials that can act on more than one Workspace. A credential that belongs to a specific Workspace may omit it; if sent, it must match that Workspace.

#### Returns

- `data: optional array of BetaManagedAgentsSession`

  List of sessions.

  - `type: "session"`

  - `id: string`

  - `agent: BetaManagedAgentsSessionAgent`

    Resolved `agent` definition for a `session`. Snapshot of the `agent` at `session` creation time.

    - `type: "agent"`

    - `id: string`

    - `description: string or null`

    - `execution_identity: BetaManagedAgentsExecutionIdentity`

      Execution principal snapshotted from the agent at session creation. Always present; `{"type": "service_account"}` when runs carry no customer-named principal.

      - `BetaManagedAgentsAWSRoleExecutionIdentity object`

        An AWS IAM role principal as returned in API responses.

        - `type: "aws_role"`

        - `role_arn: string`

          The IAM role's ARN.

      - `BetaManagedAgentsServiceAccountExecutionIdentity object`

        The Anthropic-managed service account as returned in API responses.

        - `type: "service_account"`

    - `mcp_servers: array of BetaManagedAgentsMCPServerURLDefinition`

      - `type: "url"`

      - `name: string`

      - `url: string`

    - `model: BetaManagedAgentsModelConfig`

      Model identifier and configuration.

      - `id: BetaManagedAgentsModel`

        The model that will power your agent.

        See [models](https://docs.anthropic.com/en/docs/models-overview) for additional details and options.

        - `"claude-opus-5-6"`

          Powerful intelligence for coding, knowledge work, and long-running agents

        - `"claude-sonnet-5-6"`

          Efficient model for coding and agents

        - `"claude-fable-5-2"`

          Built for the most ambitious work in coding, enterprise workflows, and the sciences

        - `"claude-haiku-5-5"`

          Fastest model for high-volume, real-time tasks

        - `"claude-sonnet-5-5"`

          Efficient model for coding and agents

        - `"claude-opus-5-5"`

          Powerful intelligence for coding, knowledge work, and long-running agents

        - `"claude-fable-5-1"`

          Frontier intelligence for ambitious tasks across coding, scientific discovery, and enterprise workflows

        - `"claude-sonnet-5"`

          Efficient model for coding and agents

        - `"claude-fable-5"`

          Next generation of intelligence for the hardest knowledge work and coding problems

        - `"claude-opus-5"`

          Powerful intelligence for long-running agents and coding

        - `"claude-opus-4-8"`

          Powerful intelligence for long-running agents and coding

        - `"claude-opus-4-7"`

          Powerful intelligence for long-running agents and coding

        - `"claude-opus-4-6"`

          Powerful intelligence for long-running agents and coding

        - `"claude-sonnet-4-6"`

          Best combination of speed and intelligence

        - `"claude-haiku-4-5"`

        - `"claude-haiku-4-5-20251001"`

        - `"claude-opus-4-5"`

          **Deprecated**: Will reach end-of-life on January 22, 2027. Please migrate to claude-opus-5-5. Visit https://docs.anthropic.com/en/docs/resources/model-deprecations for more information.

          Powerful intelligence for long-running agents and coding

        - `"claude-opus-4-5-20251101"`

          **Deprecated**: Will reach end-of-life on January 22, 2027. Please migrate to claude-opus-5-5. Visit https://docs.anthropic.com/en/docs/resources/model-deprecations for more information.

          Powerful intelligence for long-running agents and coding

        - `string`

      - `effort: optional BetaManagedAgentsEffortLow or BetaManagedAgentsEffortMedium or BetaManagedAgentsEffortHigh or 2 more`

        How hard Claude works on each inference call. One of `low`, `medium`, `high`, `xhigh`, `max`. Always present; resolved to the per-model default at save time when not supplied.

        - `BetaManagedAgentsEffortLow object`

          Low effort. Favors latency over reasoning depth.

          - `type: "low"`

        - `BetaManagedAgentsEffortMedium object`

          Medium effort. Balances latency and reasoning depth.

          - `type: "medium"`

        - `BetaManagedAgentsEffortHigh object`

          High effort. Favors reasoning depth.

          - `type: "high"`

        - `BetaManagedAgentsEffortXHigh object`

          Extra-high effort. Not all models accept this level.

          - `type: "xhigh"`

        - `BetaManagedAgentsEffortMax object`

          Maximum effort. Favors reasoning depth over latency.

          - `type: "max"`

      - `inference_geo: optional string`

        Geographic region for model inference. When unset, requests fall through to the workspace's default_inference_geo.

      - `speed: optional "standard" or "fast"`

        Inference speed mode. `fast` provides significantly faster output token generation at premium pricing. Defaults to `standard`. Not all models support `fast`; invalid combinations are rejected at create time.

        - `"standard"`

        - `"fast"`

    - `multiagent: BetaManagedAgentsSessionMultiagent or null`

      Resolved multiagent orchestration configuration. Null when the agent is single-threaded.

      - `BetaManagedAgentsSessionMultiagentCoordinator object`

        Resolved coordinator topology with full agent definitions for each roster member.

        - `type: "coordinator"`

        - `agents: array of BetaManagedAgentsSessionThreadAgent or BetaManagedAgentsAdvisor`

          Full `agent` definitions the coordinator may spawn as session threads.

          - `BetaManagedAgentsSessionThreadAgent object`

            Resolved `agent` definition for a single `session_thread`. Snapshot of the agent at thread creation time. The multiagent roster is not repeated here; read it from `Session.agent`.

            - `type: "agent"`

            - `id: string`

            - `description: string or null`

            - `execution_identity: BetaManagedAgentsExecutionIdentity`

              Execution principal snapshotted from the agent at session creation. Always present; `{"type": "service_account"}` when runs carry no customer-named principal.

            - `mcp_servers: array of BetaManagedAgentsMCPServerURLDefinition`

              - `type: "url"`

              - `name: string`

              - `url: string`

            - `model: BetaManagedAgentsModelConfig`

              Model identifier and configuration.

            - `name: string`

            - `skills: array of BetaManagedAgentsAnthropicSkill or BetaManagedAgentsCustomSkill`

              - `BetaManagedAgentsAnthropicSkill object`

                A resolved Anthropic-managed skill.

                - `type: "anthropic"`

                - `skill_id: string`

                - `version: string`

              - `BetaManagedAgentsCustomSkill object`

                A resolved user-created custom skill.

                - `type: "custom"`

                - `skill_id: string`

                - `version: string`

            - `system: string or null`

            - `tools: array of BetaManagedAgentsAgentToolset20260401 or BetaManagedAgentsMCPToolset or BetaManagedAgentsCustomTool`

              - `BetaManagedAgentsAgentToolset20260401 object`

                - `type: "agent_toolset_20260401"`

                - `configs: array of BetaManagedAgentsAgentToolConfig`

                  - `BetaManagedAgentsBashToolConfig object`

                    Configuration for the bash tool.

                    - `type: "bash"`

                    - `enabled: boolean`

                    - `name: "bash"`

                    - `permission_policy: BetaManagedAgentsAlwaysAllowPolicy or BetaManagedAgentsAlwaysAskPolicy or BetaManagedAgentsAutoPolicy`

                      Permission policy for tool execution.

                      - `BetaManagedAgentsAlwaysAllowPolicy object`

                        Tool calls are automatically approved without user confirmation.

                        - `type: "always_allow"`

                      - `BetaManagedAgentsAlwaysAskPolicy object`

                        Tool calls require user confirmation before execution.

                        - `type: "always_ask"`

                      - `BetaManagedAgentsAutoPolicy object`

                        The server decides each tool call individually: it judges, from the tool, its input, and the session content so far, whether the call is safe to execute or high-risk, and evaluates it to allow when judged safe and to deny when judged high-risk. A call the server cannot reach a judgement on evaluates to ask, or for some causes to deny, for example when the organization is out of credits or has reached a spend limit.

                        - `type: "auto"`

                  - `BetaManagedAgentsEditToolConfig object`

                    Configuration for the edit tool.

                    - `type: "edit"`

                    - `enabled: boolean`

                    - `name: "edit"`

                    - `permission_policy: BetaManagedAgentsAlwaysAllowPolicy or BetaManagedAgentsAlwaysAskPolicy or BetaManagedAgentsAutoPolicy`

                      Permission policy for tool execution.

                      - `BetaManagedAgentsAlwaysAllowPolicy object`

                        Tool calls are automatically approved without user confirmation.

                      - `BetaManagedAgentsAlwaysAskPolicy object`

                        Tool calls require user confirmation before execution.

                      - `BetaManagedAgentsAutoPolicy object`

                        The server decides each tool call individually: it judges, from the tool, its input, and the session content so far, whether the call is safe to execute or high-risk, and evaluates it to allow when judged safe and to deny when judged high-risk. A call the server cannot reach a judgement on evaluates to ask, or for some causes to deny, for example when the organization is out of credits or has reached a spend limit.

                  - `BetaManagedAgentsReadToolConfig object`

                    Configuration for the read tool.

                    - `type: "read"`

                    - `enabled: boolean`

                    - `name: "read"`

                    - `permission_policy: BetaManagedAgentsAlwaysAllowPolicy or BetaManagedAgentsAlwaysAskPolicy or BetaManagedAgentsAutoPolicy`

                      Permission policy for tool execution.

                      - `BetaManagedAgentsAlwaysAllowPolicy object`

                        Tool calls are automatically approved without user confirmation.

                      - `BetaManagedAgentsAlwaysAskPolicy object`

                        Tool calls require user confirmation before execution.

                      - `BetaManagedAgentsAutoPolicy object`

                        The server decides each tool call individually: it judges, from the tool, its input, and the session content so far, whether the call is safe to execute or high-risk, and evaluates it to allow when judged safe and to deny when judged high-risk. A call the server cannot reach a judgement on evaluates to ask, or for some causes to deny, for example when the organization is out of credits or has reached a spend limit.

                  - `BetaManagedAgentsWriteToolConfig object`

                    Configuration for the write tool.

                    - `type: "write"`

                    - `enabled: boolean`

                    - `name: "write"`

                    - `permission_policy: BetaManagedAgentsAlwaysAllowPolicy or BetaManagedAgentsAlwaysAskPolicy or BetaManagedAgentsAutoPolicy`

                      Permission policy for tool execution.

                      - `BetaManagedAgentsAlwaysAllowPolicy object`

                        Tool calls are automatically approved without user confirmation.

                      - `BetaManagedAgentsAlwaysAskPolicy object`

                        Tool calls require user confirmation before execution.

                      - `BetaManagedAgentsAutoPolicy object`

                        The server decides each tool call individually: it judges, from the tool, its input, and the session content so far, whether the call is safe to execute or high-risk, and evaluates it to allow when judged safe and to deny when judged high-risk. A call the server cannot reach a judgement on evaluates to ask, or for some causes to deny, for example when the organization is out of credits or has reached a spend limit.

                  - `BetaManagedAgentsGlobToolConfig object`

                    Configuration for the glob tool.

                    - `type: "glob"`

                    - `enabled: boolean`

                    - `name: "glob"`

                    - `permission_policy: BetaManagedAgentsAlwaysAllowPolicy or BetaManagedAgentsAlwaysAskPolicy or BetaManagedAgentsAutoPolicy`

                      Permission policy for tool execution.

                      - `BetaManagedAgentsAlwaysAllowPolicy object`

                        Tool calls are automatically approved without user confirmation.

                      - `BetaManagedAgentsAlwaysAskPolicy object`

                        Tool calls require user confirmation before execution.

                      - `BetaManagedAgentsAutoPolicy object`

                        The server decides each tool call individually: it judges, from the tool, its input, and the session content so far, whether the call is safe to execute or high-risk, and evaluates it to allow when judged safe and to deny when judged high-risk. A call the server cannot reach a judgement on evaluates to ask, or for some causes to deny, for example when the organization is out of credits or has reached a spend limit.

                  - `BetaManagedAgentsGrepToolConfig object`

                    Configuration for the grep tool.

                    - `type: "grep"`

                    - `enabled: boolean`

                    - `name: "grep"`

                    - `permission_policy: BetaManagedAgentsAlwaysAllowPolicy or BetaManagedAgentsAlwaysAskPolicy or BetaManagedAgentsAutoPolicy`

                      Permission policy for tool execution.

                      - `BetaManagedAgentsAlwaysAllowPolicy object`

                        Tool calls are automatically approved without user confirmation.

                      - `BetaManagedAgentsAlwaysAskPolicy object`

                        Tool calls require user confirmation before execution.

                      - `BetaManagedAgentsAutoPolicy object`

                        The server decides each tool call individually: it judges, from the tool, its input, and the session content so far, whether the call is safe to execute or high-risk, and evaluates it to allow when judged safe and to deny when judged high-risk. A call the server cannot reach a judgement on evaluates to ask, or for some causes to deny, for example when the organization is out of credits or has reached a spend limit.

                  - `BetaManagedAgentsWebFetchToolConfig object`

                    Configuration for the web_fetch tool.

                    - `type: "web_fetch"`

                    - `enabled: boolean`

                    - `name: "web_fetch"`

                    - `permission_policy: BetaManagedAgentsAlwaysAllowPolicy or BetaManagedAgentsAlwaysAskPolicy or BetaManagedAgentsAutoPolicy`

                      Permission policy for tool execution.

                      - `BetaManagedAgentsAlwaysAllowPolicy object`

                        Tool calls are automatically approved without user confirmation.

                      - `BetaManagedAgentsAlwaysAskPolicy object`

                        Tool calls require user confirmation before execution.

                      - `BetaManagedAgentsAutoPolicy object`

                        The server decides each tool call individually: it judges, from the tool, its input, and the session content so far, whether the call is safe to execute or high-risk, and evaluates it to allow when judged safe and to deny when judged high-risk. A call the server cannot reach a judgement on evaluates to ask, or for some causes to deny, for example when the organization is out of credits or has reached a spend limit.

                    - `url_sources: BetaManagedAgentsWebFetchURLSources or null`

                      Which sources contribute URLs the tool may fetch, always in the object form. Null when not set, which allows every source.

                      - `client_tool_results: BetaManagedAgentsWebFetchURLSourceToolFilter or null`

                        Which custom tools' results contribute URLs that may be fetched. Null when not set, which allows every custom tool's results.

                        - `BetaManagedAgentsWebFetchURLSourceAll object`

                          Every URL from this source may be fetched. This is the default.

                          - `type: "all"`

                        - `BetaManagedAgentsWebFetchURLSourceNone object`

                          This source contributes no URLs that may be fetched.

                          - `type: "none"`

                        - `BetaManagedAgentsWebFetchURLSourceOnly object`

                          Only the named tools' results contribute URLs that may be fetched.

                          - `type: "only"`

                          - `tools: array of BetaManagedAgentsWebFetchURLSourceToolReference`

                            The tools whose results contribute. Between 1 and 128 entries, each with a different name. An empty list is rejected; use "none" to allow no tool's results.

                            - `type: "tool_reference"`

                              Must be "tool_reference".

                            - `name: string`

                              Name of the tool. Compared exactly, so upper and lower case letters are different.

                              minLength: 1, maxLength: 128

                        - `BetaManagedAgentsWebFetchURLSourceExcept object`

                          Every tool's results contribute URLs that may be fetched, except the named tools' results.

                          - `type: "except"`

                          - `tools: array of BetaManagedAgentsWebFetchURLSourceToolReference`

                            The tools whose results do not contribute. Between 1 and 128 entries, each with a different name. An empty list is rejected; use "all" to leave out no tool's results.

                            - `type: "tool_reference"`

                              Must be "tool_reference".

                            - `name: string`

                              Name of the tool. Compared exactly, so upper and lower case letters are different.

                              minLength: 1, maxLength: 128

                      - `server_tool_results: BetaManagedAgentsWebFetchURLSourceToolFilter or null`

                        Which of the web_search and web_fetch tools' results contribute URLs that may be fetched. Null when not set, which allows both.

                      - `user_input: BetaManagedAgentsWebFetchURLSourceUserInput or null`

                        Whether URLs in the text of user messages may be fetched. Null when not set, which allows them.

                        - `BetaManagedAgentsWebFetchURLSourceAll object`

                          Every URL from this source may be fetched. This is the default.

                        - `BetaManagedAgentsWebFetchURLSourceNone object`

                          This source contributes no URLs that may be fetched.

                    - `allowed_domains: optional array of string`

                    - `blocked_domains: optional array of string`

                    - `max_content_tokens: optional number or null`

                      format: int32

                  - `BetaManagedAgentsWebSearchToolConfig object`

                    Configuration for the web_search tool.

                    - `type: "web_search"`

                    - `enabled: boolean`

                    - `name: "web_search"`

                    - `permission_policy: BetaManagedAgentsAlwaysAllowPolicy or BetaManagedAgentsAlwaysAskPolicy or BetaManagedAgentsAutoPolicy`

                      Permission policy for tool execution.

                      - `BetaManagedAgentsAlwaysAllowPolicy object`

                        Tool calls are automatically approved without user confirmation.

                      - `BetaManagedAgentsAlwaysAskPolicy object`

                        Tool calls require user confirmation before execution.

                      - `BetaManagedAgentsAutoPolicy object`

                        The server decides each tool call individually: it judges, from the tool, its input, and the session content so far, whether the call is safe to execute or high-risk, and evaluates it to allow when judged safe and to deny when judged high-risk. A call the server cannot reach a judgement on evaluates to ask, or for some causes to deny, for example when the organization is out of credits or has reached a spend limit.

                    - `allowed_domains: optional array of string`

                    - `blocked_domains: optional array of string`

                    - `user_location: optional BetaManagedAgentsUserLocation or null`

                      Approximate user location for search result localization.

                      - `type: "approximate"`

                        Location precision. Only "approximate" is supported.

                      - `city: optional string or null`

                        City name.

                        minLength: 1, maxLength: 255

                      - `country: optional string or null`

                        Two-letter ISO 3166-1 country code, uppercase.

                        pattern: ^[A-Z]{2}$

                      - `region: optional string or null`

                        Region or state name.

                        minLength: 1, maxLength: 255

                      - `timezone: optional string or null`

                        IANA timezone identifier, e.g. "America/Los_Angeles".

                        minLength: 1, maxLength: 255

                - `default_config: BetaManagedAgentsAgentToolsetDefaultConfig`

                  Resolved default configuration for agent tools.

                  - `enabled: boolean`

                  - `permission_policy: BetaManagedAgentsAlwaysAllowPolicy or BetaManagedAgentsAlwaysAskPolicy or BetaManagedAgentsAutoPolicy`

                    Permission policy for tool execution.

                    - `BetaManagedAgentsAlwaysAllowPolicy object`

                      Tool calls are automatically approved without user confirmation.

                    - `BetaManagedAgentsAlwaysAskPolicy object`

                      Tool calls require user confirmation before execution.

                    - `BetaManagedAgentsAutoPolicy object`

                      The server decides each tool call individually: it judges, from the tool, its input, and the session content so far, whether the call is safe to execute or high-risk, and evaluates it to allow when judged safe and to deny when judged high-risk. A call the server cannot reach a judgement on evaluates to ask, or for some causes to deny, for example when the organization is out of credits or has reached a spend limit.

              - `BetaManagedAgentsMCPToolset object`

                - `type: "mcp_toolset"`

                - `configs: array of BetaManagedAgentsMCPToolConfig`

                  - `enabled: boolean`

                  - `name: string`

                  - `permission_policy: BetaManagedAgentsAlwaysAllowPolicy or BetaManagedAgentsAlwaysAskPolicy or BetaManagedAgentsAutoPolicy`

                    Permission policy for tool execution.

                    - `BetaManagedAgentsAlwaysAllowPolicy object`

                      Tool calls are automatically approved without user confirmation.

                    - `BetaManagedAgentsAlwaysAskPolicy object`

                      Tool calls require user confirmation before execution.

                    - `BetaManagedAgentsAutoPolicy object`

                      The server decides each tool call individually: it judges, from the tool, its input, and the session content so far, whether the call is safe to execute or high-risk, and evaluates it to allow when judged safe and to deny when judged high-risk. A call the server cannot reach a judgement on evaluates to ask, or for some causes to deny, for example when the organization is out of credits or has reached a spend limit.

                - `default_config: BetaManagedAgentsMCPToolsetDefaultConfig`

                  Resolved default configuration for all tools from an MCP server.

                  - `enabled: boolean`

                  - `permission_policy: BetaManagedAgentsAlwaysAllowPolicy or BetaManagedAgentsAlwaysAskPolicy or BetaManagedAgentsAutoPolicy`

                    Permission policy for tool execution.

                    - `BetaManagedAgentsAlwaysAllowPolicy object`

                      Tool calls are automatically approved without user confirmation.

                    - `BetaManagedAgentsAlwaysAskPolicy object`

                      Tool calls require user confirmation before execution.

                    - `BetaManagedAgentsAutoPolicy object`

                      The server decides each tool call individually: it judges, from the tool, its input, and the session content so far, whether the call is safe to execute or high-risk, and evaluates it to allow when judged safe and to deny when judged high-risk. A call the server cannot reach a judgement on evaluates to ask, or for some causes to deny, for example when the organization is out of credits or has reached a spend limit.

                - `mcp_server_name: string`

              - `BetaManagedAgentsCustomTool object`

                A custom tool as returned in API responses.

                - `type: "custom"`

                - `description: string`

                - `input_schema: BetaManagedAgentsCustomToolInputSchema`

                  JSON Schema for custom tool input parameters.

                  - `type: "object"`

                  - `properties: optional map[unknown] or null`

                  - `required: optional array of string or null`

                - `name: string`

                - `permission_policy: optional BetaManagedAgentsAlwaysAllowPolicy or BetaManagedAgentsAlwaysAskPolicy or BetaManagedAgentsAutoPolicy`

                  Permission policy for this tool. Can be absent when none was set, which means always_allow.

                  - `BetaManagedAgentsAlwaysAllowPolicy object`

                    Tool calls are automatically approved without user confirmation.

                  - `BetaManagedAgentsAlwaysAskPolicy object`

                    Tool calls require user confirmation before execution.

                  - `BetaManagedAgentsAutoPolicy object`

                    The server decides each tool call individually: it judges, from the tool, its input, and the session content so far, whether the call is safe to execute or high-risk, and evaluates it to allow when judged safe and to deny when judged high-risk. A call the server cannot reach a judgement on evaluates to ask, or for some causes to deny, for example when the organization is out of credits or has reached a spend limit.

            - `version: number`

              format: int32

          - `BetaManagedAgentsAdvisor object`

            Platform advisor roster entry: a model the session's primary thread may consult mid-turn.

            - `type: "advisor"`

            - `model: string`

              The advisor model id.

      - `BetaManagedAgentsSessionMultiagent20261001 object`

        Resolved multiagent configuration with three members, as copied to the `session` at creation.

        - `type: "multiagent_20261001"`

        - `advisor: BetaManagedAgentsMultiagentAdvisor`

          Whether the session's primary thread can consult an advisor model.

          - `BetaManagedAgentsMultiagentAdvisorEnabled object`

            The session's primary thread can consult `model` mid-turn.

            - `type: "enabled"`

            - `model: string`

              The advisor model id.

          - `BetaManagedAgentsMultiagentAdvisorDisabled object`

            The agent has no advisor.

            - `type: "disabled"`

        - `subagents: BetaManagedAgentsSessionMultiagentSubagents`

          Whether the agent can spawn session threads.

          - `BetaManagedAgentsSessionMultiagentSubagentsEnabled object`

            The agent can spawn session threads.

            - `type: "enabled"`

            - `inline_agents: BetaManagedAgentsMultiagentInlineAgents`

              Whether the agent can define inline agents, which are not saved, when it spawns session threads.

              - `BetaManagedAgentsMultiagentInlineAgentsEnabled object`

                The agent can define inline agents.

                - `type: "enabled"`

              - `BetaManagedAgentsMultiagentInlineAgentsDisabled object`

                The agent cannot define inline agents.

                - `type: "disabled"`

            - `predefined_agents: array of BetaManagedAgentsSessionThreadAgent`

              Full `agent` definitions of the predefined agents, which are saved agents that this agent can spawn as session threads.

              - `type: "agent"`

              - `id: string`

              - `description: string or null`

              - `execution_identity: BetaManagedAgentsExecutionIdentity`

                Execution principal snapshotted from the agent at session creation. Always present; `{"type": "service_account"}` when runs carry no customer-named principal.

              - `mcp_servers: array of BetaManagedAgentsMCPServerURLDefinition`

              - `model: BetaManagedAgentsModelConfig`

                Model identifier and configuration.

              - `name: string`

              - `skills: array of BetaManagedAgentsAnthropicSkill or BetaManagedAgentsCustomSkill`

              - `system: string or null`

              - `tools: array of BetaManagedAgentsAgentToolset20260401 or BetaManagedAgentsMCPToolset or BetaManagedAgentsCustomTool`

              - `version: number`

                format: int32

          - `BetaManagedAgentsMultiagentSubagentsDisabled object`

            The agent cannot spawn session threads.

            - `type: "disabled"`

        - `workflows: BetaManagedAgentsSessionMultiagentWorkflows`

          Whether the agent can start workflow runs.

          - `BetaManagedAgentsSessionMultiagentWorkflowsEnabled object`

            The agent can start workflow runs.

            - `type: "enabled"`

            - `inline_agents: BetaManagedAgentsMultiagentInlineAgents`

              Whether a run's plan can define inline agents, which are not saved.

            - `predefined_agents: array of BetaManagedAgentsSessionThreadAgent`

              Full `agent` definitions of the predefined agents, which are saved agents that a run's plan can use.

              - `type: "agent"`

              - `id: string`

              - `description: string or null`

              - `execution_identity: BetaManagedAgentsExecutionIdentity`

                Execution principal snapshotted from the agent at session creation. Always present; `{"type": "service_account"}` when runs carry no customer-named principal.

              - `mcp_servers: array of BetaManagedAgentsMCPServerURLDefinition`

              - `model: BetaManagedAgentsModelConfig`

                Model identifier and configuration.

              - `name: string`

              - `skills: array of BetaManagedAgentsAnthropicSkill or BetaManagedAgentsCustomSkill`

              - `system: string or null`

              - `tools: array of BetaManagedAgentsAgentToolset20260401 or BetaManagedAgentsMCPToolset or BetaManagedAgentsCustomTool`

              - `version: number`

                format: int32

          - `BetaManagedAgentsMultiagentWorkflowsDisabled object`

            The agent cannot start workflow runs.

            - `type: "disabled"`

    - `name: string`

    - `skills: array of BetaManagedAgentsAnthropicSkill or BetaManagedAgentsCustomSkill`

      - `BetaManagedAgentsAnthropicSkill object`

        A resolved Anthropic-managed skill.

      - `BetaManagedAgentsCustomSkill object`

        A resolved user-created custom skill.

    - `system: string or null`

    - `tools: array of BetaManagedAgentsAgentToolset20260401 or BetaManagedAgentsMCPToolset or BetaManagedAgentsCustomTool`

      - `BetaManagedAgentsAgentToolset20260401 object`

      - `BetaManagedAgentsMCPToolset object`

      - `BetaManagedAgentsCustomTool object`

        A custom tool as returned in API responses.

    - `version: number`

      format: int32

  - `archived_at: string or null`

    When the session was archived. Null if not archived.

    format: date-time

  - `async_tools: BetaManagedAgentsSessionAsyncTools`

    Whether the agent can keep working and respond to messages while its tool calls run.

    - `BetaManagedAgentsSessionAsyncToolsEnabled object`

      The agent can keep working while its tool calls run.

      - `type: "enabled"`

    - `BetaManagedAgentsSessionAsyncToolsDisabled object`

      The agent waits for the results of its tool calls before resuming work.

      - `type: "disabled"`

  - `budget: BetaManagedAgentsBudgetLimit or null`

    The session's enforced spend ceiling, or null when no budget is set.

    - `type: "limit"`

    - `max_list_cost: BetaMonetaryAmount`

      Maximum list cost the session may accrue. List price is used regardless of any negotiated discount, so the cap fires at or before the actual charge.

      - `amount: string`

        Amount in minor units of the currency, as an integer decimal string with no leading zeros: "2500" is $25.00 and "50" is fifty cents. A string rather than a number so no float rounding is ever applied.

        maxLength: 19, pattern: ^(0|[1-9]\d*)$

      - `currency: BetaCurrency`

        Uppercase ISO-4217 currency code. `USD` is the only currency currently supported; the accepted set is closed and grows only when a new currency is priced.

  - `created_at: string`

    A timestamp in RFC 3339 format

    format: date-time

  - `environment_id: string`

  - `metadata: map[string]`

  - `outcome_evaluations: array of BetaManagedAgentsOutcomeEvaluationResource`

    Per-outcome evaluation state. One entry per `define_outcome` event sent to the session.

    - `type: "outcome_evaluation"`

    - `completed_at: string or null`

      When the outcome reached a terminal result. Null while `pending`/`running`/`evaluating`.

      format: date-time

    - `description: string`

      What the agent should produce.

    - `explanation: string or null`

      Grader's verdict text from the most recent evaluation. For `satisfied`, explains why criteria are met; for `needs_revision` (intermediate), what's missing; for `failed`, why unrecoverable.

    - `iteration: number`

      0-indexed revision cycle the outcome is currently on.

      format: int32

    - `outcome_id: string`

      Server-generated outc_ ID for this outcome.

    - `result: string`

      Current evaluation state. `pending` before the agent begins work; `running` while producing or revising; `evaluating` while the grader scores; `satisfied`/`max_iterations_reached`/`failed`/`interrupted` are terminal.

  - `resources: array of BetaManagedAgentsSessionResource`

    - `BetaManagedAgentsGitHubRepositoryResource object`

      - `type: "github_repository"`

      - `id: string`

      - `created_at: string`

        A timestamp in RFC 3339 format

        format: date-time

      - `mount_path: string`

      - `updated_at: string`

        A timestamp in RFC 3339 format

        format: date-time

      - `url: string`

      - `checkout: optional BetaManagedAgentsBranchCheckout or BetaManagedAgentsCommitCheckout or null`

        - `BetaManagedAgentsBranchCheckout object`

          - `type: "branch"`

          - `name: string`

            Branch name to check out.

            minLength: 1, maxLength: 255

        - `BetaManagedAgentsCommitCheckout object`

          - `type: "commit"`

          - `sha: string`

            Full commit SHA to check out.

            minLength: 7, maxLength: 64, pattern: ^[0-9a-fA-F]+$

    - `BetaManagedAgentsFileResource object`

      - `type: "file"`

      - `id: string`

      - `created_at: string`

        A timestamp in RFC 3339 format

        format: date-time

      - `file_id: string`

      - `mount_path: string`

      - `updated_at: string`

        A timestamp in RFC 3339 format

        format: date-time

    - `BetaManagedAgentsMemoryStoreResource object`

      A memory store attached to an agent session.

      - `type: "memory_store"`

      - `memory_store_id: string`

        The memory store ID (memstore_...). Must belong to the caller's organization and workspace.

        pattern: ^memstore_[a-zA-Z0-9_]+$

      - `access: optional "read_write" or "read_only" or null`

        Access mode for the mounted store. Defaults to `read_write`. `read_only` mounts the store as a read-only filesystem.

        - `"read_write"`

        - `"read_only"`

      - `description: optional string`

        Description of the memory store, snapshotted at attach time. Rendered into the agent's system prompt. Empty string when the store has no description.

      - `instructions: optional string or null`

        Per-attachment guidance for the agent on how to use this store. Rendered into the memory section of the system prompt. Max 4096 chars.

        maxLength: 4096

      - `mount_path: optional string or null`

        Filesystem path where the store is mounted in the session container, e.g. /mnt/memory/user-preferences. Derived from the store's name. Output-only.

      - `name: optional string or null`

        Display name of the memory store, snapshotted at attach time. Later edits to the store's name do not propagate to this resource.

  - `stats: BetaManagedAgentsSessionStats`

    Timing statistics for the session.

    - `active_seconds: optional number`

      Cumulative time in seconds the session spent in `running` status. Excludes idle time.

      format: double

    - `duration_seconds: optional number`

      Elapsed time since session creation in seconds. For terminated sessions, frozen at the final update.

      format: double

  - `status: "rescheduling" or "running" or "idle" or "terminated"`

    - `"rescheduling"`

      Transient error occurred, retrying automatically.

    - `"running"`

      Agent is actively executing.

    - `"idle"`

      Agent is waiting for input, including user messages or tool confirmations. Sessions start in idle.

    - `"terminated"`

      Session has ended, either due to an error or completion.

  - `title: string or null`

  - `updated_at: string`

    A timestamp in RFC 3339 format

    format: date-time

  - `usage: BetaManagedAgentsSessionUsage`

    Cumulative token usage for the session.

    - `active_seconds: optional number`

      Cumulative time in seconds during which the session had at least one thread in running status. Overlapping activity from concurrent threads is counted once, unlike `stats.active_seconds`, which sums each thread's own active time. This is the duration the session's runtime cost is priced on.

      format: double

    - `cache_creation: optional BetaManagedAgentsCacheCreationUsage`

      Tokens used to create prompt cache entries, broken down by cache TTL.

      - `ephemeral_1h_input_tokens: optional number`

        Tokens used to create 1-hour ephemeral cache entries.

        format: int64

      - `ephemeral_5m_input_tokens: optional number`

        Tokens used to create 5-minute ephemeral cache entries.

        format: int64

    - `cache_read_input_tokens: optional number`

      Total tokens read from prompt cache.

      format: int64

    - `input_tokens: optional number`

      Total input tokens consumed across all turns.

      format: int64

    - `list_cost: optional BetaMonetaryAmount or null`

      Cumulative list cost of the session across all turns, priced at public list rates. Absent until cost tracking is available for the session.

    - `output_tokens: optional number`

      Total output tokens generated across all turns.

      format: int64

    - `server_tool_use: optional BetaManagedAgentsServerToolUsage or null`

      Cumulative server-executed tool usage across all turns. Absent until server-tool tracking is available for the session.

      - `web_fetch_requests: optional number`

        Number of server-executed web fetch requests.

        format: int32

      - `web_search_requests: optional number`

        Number of server-executed web search requests.

        format: int32

  - `vault_ids: array of string`

    Vault IDs attached to the session at creation. Empty when no vaults were supplied.

  - `deployment_id: optional string or null`

    Deployment ID when the session was created from a deployment reference. Null otherwise.

- `next_page: optional string or null`

  Opaque cursor for the next page. Null when no more results.

- `prev_page: optional string or null`

  Opaque cursor for the previous page. Null when on the first page. Pass as the `page` parameter to navigate backward.

#### Example

```bash
curl https://api.anthropic.com/v1/sessions \
    -H 'anthropic-version: 2026-10-21' \
    -H 'anthropic-beta: managed-agents-2026-04-01' \
    -H "Authorization: Bearer $ANTHROPIC_API_KEY"
```

##### Response (200)

```json
{
  "data": [
    {
      "id": "sesn_011CZkZAtmR3yMPDzynEDxu7",
      "agent": {
        "id": "agent_011CZkYpogX7uDKUyvBTophP",
        "description": "A general-purpose starter agent.",
        "execution_identity": {
          "type": "service_account"
        },
        "mcp_servers": [
          {
            "name": "example-mcp",
            "type": "url",
            "url": "https://example-server.modelcontextprotocol.io/sse"
          }
        ],
        "model": {
          "id": "claude-opus-5-5",
          "effort": {
            "type": "low"
          },
          "inference_geo": "inference_geo",
          "speed": "standard"
        },
        "multiagent": null,
        "name": "My First Agent",
        "skills": [
          {
            "skill_id": "xlsx",
            "type": "anthropic",
            "version": "1"
          },
          {
            "skill_id": "skill_011CZkZFNu9hAbo3jZPRgTmx",
            "type": "custom",
            "version": "2"
          }
        ],
        "system": "You are a general-purpose agent that can research, write code, run commands, and use connected tools to complete the user's task end to end.",
        "tools": [
          {
            "configs": [],
            "default_config": {
              "enabled": true,
              "permission_policy": {
                "type": "always_ask"
              }
            },
            "type": "agent_toolset_20260401"
          }
        ],
        "type": "agent",
        "version": 1
      },
      "archived_at": null,
      "async_tools": {
        "type": "disabled"
      },
      "budget": null,
      "created_at": "2026-03-15T10:00:00Z",
      "environment_id": "env_011CZkZ9X2dpNyB7HsEFoRfW",
      "metadata": {},
      "outcome_evaluations": [
        {
          "completed_at": "2026-03-15T10:02:31Z",
          "description": "Produce a 2-page summary as summary.md",
          "explanation": "All five sections present with inline citations.",
          "iteration": 0,
          "outcome_id": "outc_011CZkZRSw2kEfs6ncTVmjxP",
          "result": "satisfied",
          "type": "outcome_evaluation"
        }
      ],
      "resources": [
        {
          "id": "sesrsc_011CZkZBJq5dWxk9fVLNcPht",
          "created_at": "2026-03-15T10:00:00Z",
          "file_id": "file_011CNha8iCJcU1wXNR6q4V8w",
          "mount_path": "/uploads/receipt.pdf",
          "type": "file",
          "updated_at": "2026-03-15T10:00:00Z"
        },
        {
          "id": "sesrsc_011CZkZCKr6eXym1gWMPdQiu",
          "created_at": "2026-03-15T10:00:00Z",
          "mount_path": "/workspace/example-repo",
          "type": "github_repository",
          "updated_at": "2026-03-15T10:00:00Z",
          "url": "https://github.com/example-org/example-repo",
          "checkout": {
            "name": "main",
            "type": "branch"
          }
        }
      ],
      "stats": {
        "active_seconds": 0,
        "duration_seconds": 0
      },
      "status": "idle",
      "title": "Order #1234 inquiry",
      "type": "session",
      "updated_at": "2026-03-15T10:00:00Z",
      "usage": {
        "active_seconds": 0,
        "cache_creation": {
          "ephemeral_1h_input_tokens": 0,
          "ephemeral_5m_input_tokens": 0
        },
        "cache_read_input_tokens": 0,
        "input_tokens": 0,
        "list_cost": {
          "amount": "2500",
          "currency": "USD"
        },
        "output_tokens": 0,
        "server_tool_use": {
          "web_fetch_requests": 0,
          "web_search_requests": 3
        }
      },
      "vault_ids": [
        "vlt_011CZkZDLs7fYzm1hXNPeRjv"
      ],
      "deployment_id": "deployment_id"
    }
  ],
  "next_page": "page_MjAyNS0wNS0xNFQwMDowMDowMFo=",
  "prev_page": "page_MjAyNS0wNS0xM1QwMDowMDowMFo="
}
```

#### Example (Claude Platform on AWS)

```bash
curl https://aws-external-anthropic.$AWS_REGION.api.aws/v1/sessions \
    -H 'anthropic-version: 2026-10-21' \
    -H 'anthropic-beta: managed-agents-2026-04-01' \
    --aws-sigv4 "aws:amz:$AWS_REGION:aws-external-anthropic" \
    --user "$AWS_ACCESS_KEY_ID:$AWS_SECRET_ACCESS_KEY" \
    -H "x-amz-security-token: $AWS_SESSION_TOKEN" \
    -H "anthropic-workspace-id: $ANTHROPIC_AWS_WORKSPACE_ID"
```

#### Example (Google Cloud, Anthropic managed)

```bash
curl https://claude.googleapis.com/v1/projects/$ANTHROPIC_GOOGLE_CLOUD_PROJECT/locations/global/workspaces/$ANTHROPIC_GOOGLE_CLOUD_WORKSPACE_ID/invoke/v1/sessions \
    -H 'anthropic-version: 2026-10-21' \
    -H 'anthropic-beta: managed-agents-2026-04-01' \
    -H "Authorization: Bearer $(gcloud auth application-default print-access-token)"
```

### Get Session

**GET** `/v1/sessions/{session_id}`

Get Session

#### Path parameters

- `session_id: string`

#### Headers

- `"anthropic-version": optional string`

  The version of the Claude API you want to use.

  Read more about versioning and our version history [here](https://platform.claude.com/docs/en/api/versioning?sdk=http).

- `"anthropic-beta": optional array of AnthropicBeta`

  This endpoint is in beta: requests must send `managed-agents-2026-04-01` in this header.

  - `string`

  - `"computer-use-2024-10-22"`

  - `"computer-use-2025-01-24"`

  - `"output-128k-2025-02-19"`

  - `"mcp-client-2025-04-04"`

  - `"mcp-client-2025-11-20"`

  - `"dev-full-thinking-2025-05-14"`

  - `"interleaved-thinking-2025-05-14"`

  - `"code-execution-2025-05-22"`

  - `"context-1m-2025-08-07"`

  - `"context-management-2025-06-27"`

  - `"model-context-window-exceeded-2025-08-26"`

  - `"fast-mode-2026-02-01"`

  - `"output-300k-2026-03-24"`

  - `"user-profiles-2026-03-24"`

  - `"user-profiles-2026-08-18"`

  - `"user-profiles-2026-09-04"`

  - `"advisor-tool-2026-03-01"`

  - `"managed-agents-2026-04-01"`

  - `"dreaming-2026-04-21"`

  - `"thinking-token-count-2026-05-13"`

  - `"server-side-fallback-2026-06-01"`

  - `"server-side-fallback-2026-07-01"`

  - `"fallback-credit-2026-06-01"`

  - `"fallback-credit-2026-07-01"`

  - `"agent-memory-2026-07-22"`

  - `"mid-conversation-tool-changes-2026-07-01"`

  - `"compact-2026-01-12"`

  - `"computer-use-2025-11-24"`

  - `"mcp-tunnels-2026-06-22"`

  - `"structured-outputs-2025-11-13"`

  - `"task-budgets-2026-03-13"`

  - `"thinking-display-updates-2026-08-18"`

  - `"mid-conversation-output-config-2026-07-01"`

  - `"thinking-binding-controls-2026-08-01"`

  - `"mid-conversation-system-clear-at-2026-08-21"`

  - `"compact-2026-09-04"`

  - `"inline-tools-2026-09-15"`

  - `"mcp-client-2026-09-15"`

  - `"ce-plugins-2026-09-01"`

  - `"spend-limit-reads-2026-09-26"`

  - `"telemetry-destinations-2026-08-11"`

  - `"webhooks-2026-10-07"`

  - `"admin-user-sign-out-2026-10-08"`

  - `"message-threads-2026-08-12"`

  - `"analytics-usage-cost-2026-08-24"`

  - `"experimental-claude-tag-2026-10-21"`

  - `"admin-ip-allowlist-2026-10-22"`

  - `"ce-claude-code-managed-settings-2026-10-06"`

  - `"ce-connectors-2026-09-16"`

  - `"ce-project-tags-2026-10-09"`

  - `"efs-2026-10-01"`

  - `"google-managed-data-controls-2026-09-01"`

  - `"mcp-client-2026-11-21"`

  - `"platform-efs-attestation-2026-11-05"`

  - `"resumption-2026-10-08"`

  - `"thinking-display-titles-2026-12-01"`

  - `"user-profiles-billing-2026-10-01"`

- `"anthropic-workspace-id": optional string`

  Optional header to select the Workspace for this request. The value is a Workspace ID (for example, `wrkspc_011CZkZaBF1tNoB5wlCeusgy`).

  Only needed for credentials that can act on more than one Workspace. A credential that belongs to a specific Workspace may omit it; if sent, it must match that Workspace.

#### Returns

- `BetaManagedAgentsSession object`

  A Managed Agents `session`.

  - `type: "session"`

  - `id: string`

  - `agent: BetaManagedAgentsSessionAgent`

    Resolved `agent` definition for a `session`. Snapshot of the `agent` at `session` creation time.

    - `type: "agent"`

    - `id: string`

    - `description: string or null`

    - `execution_identity: BetaManagedAgentsExecutionIdentity`

      Execution principal snapshotted from the agent at session creation. Always present; `{"type": "service_account"}` when runs carry no customer-named principal.

      - `BetaManagedAgentsAWSRoleExecutionIdentity object`

        An AWS IAM role principal as returned in API responses.

        - `type: "aws_role"`

        - `role_arn: string`

          The IAM role's ARN.

      - `BetaManagedAgentsServiceAccountExecutionIdentity object`

        The Anthropic-managed service account as returned in API responses.

        - `type: "service_account"`

    - `mcp_servers: array of BetaManagedAgentsMCPServerURLDefinition`

      - `type: "url"`

      - `name: string`

      - `url: string`

    - `model: BetaManagedAgentsModelConfig`

      Model identifier and configuration.

      - `id: BetaManagedAgentsModel`

        The model that will power your agent.

        See [models](https://docs.anthropic.com/en/docs/models-overview) for additional details and options.

        - `"claude-opus-5-6"`

          Powerful intelligence for coding, knowledge work, and long-running agents

        - `"claude-sonnet-5-6"`

          Efficient model for coding and agents

        - `"claude-fable-5-2"`

          Built for the most ambitious work in coding, enterprise workflows, and the sciences

        - `"claude-haiku-5-5"`

          Fastest model for high-volume, real-time tasks

        - `"claude-sonnet-5-5"`

          Efficient model for coding and agents

        - `"claude-opus-5-5"`

          Powerful intelligence for coding, knowledge work, and long-running agents

        - `"claude-fable-5-1"`

          Frontier intelligence for ambitious tasks across coding, scientific discovery, and enterprise workflows

        - `"claude-sonnet-5"`

          Efficient model for coding and agents

        - `"claude-fable-5"`

          Next generation of intelligence for the hardest knowledge work and coding problems

        - `"claude-opus-5"`

          Powerful intelligence for long-running agents and coding

        - `"claude-opus-4-8"`

          Powerful intelligence for long-running agents and coding

        - `"claude-opus-4-7"`

          Powerful intelligence for long-running agents and coding

        - `"claude-opus-4-6"`

          Powerful intelligence for long-running agents and coding

        - `"claude-sonnet-4-6"`

          Best combination of speed and intelligence

        - `"claude-haiku-4-5"`

        - `"claude-haiku-4-5-20251001"`

        - `"claude-opus-4-5"`

          **Deprecated**: Will reach end-of-life on January 22, 2027. Please migrate to claude-opus-5-5. Visit https://docs.anthropic.com/en/docs/resources/model-deprecations for more information.

          Powerful intelligence for long-running agents and coding

        - `"claude-opus-4-5-20251101"`

          **Deprecated**: Will reach end-of-life on January 22, 2027. Please migrate to claude-opus-5-5. Visit https://docs.anthropic.com/en/docs/resources/model-deprecations for more information.

          Powerful intelligence for long-running agents and coding

        - `string`

      - `effort: optional BetaManagedAgentsEffortLow or BetaManagedAgentsEffortMedium or BetaManagedAgentsEffortHigh or 2 more`

        How hard Claude works on each inference call. One of `low`, `medium`, `high`, `xhigh`, `max`. Always present; resolved to the per-model default at save time when not supplied.

        - `BetaManagedAgentsEffortLow object`

          Low effort. Favors latency over reasoning depth.

          - `type: "low"`

        - `BetaManagedAgentsEffortMedium object`

          Medium effort. Balances latency and reasoning depth.

          - `type: "medium"`

        - `BetaManagedAgentsEffortHigh object`

          High effort. Favors reasoning depth.

          - `type: "high"`

        - `BetaManagedAgentsEffortXHigh object`

          Extra-high effort. Not all models accept this level.

          - `type: "xhigh"`

        - `BetaManagedAgentsEffortMax object`

          Maximum effort. Favors reasoning depth over latency.

          - `type: "max"`

      - `inference_geo: optional string`

        Geographic region for model inference. When unset, requests fall through to the workspace's default_inference_geo.

      - `speed: optional "standard" or "fast"`

        Inference speed mode. `fast` provides significantly faster output token generation at premium pricing. Defaults to `standard`. Not all models support `fast`; invalid combinations are rejected at create time.

        - `"standard"`

        - `"fast"`

    - `multiagent: BetaManagedAgentsSessionMultiagent or null`

      Resolved multiagent orchestration configuration. Null when the agent is single-threaded.

      - `BetaManagedAgentsSessionMultiagentCoordinator object`

        Resolved coordinator topology with full agent definitions for each roster member.

        - `type: "coordinator"`

        - `agents: array of BetaManagedAgentsSessionThreadAgent or BetaManagedAgentsAdvisor`

          Full `agent` definitions the coordinator may spawn as session threads.

          - `BetaManagedAgentsSessionThreadAgent object`

            Resolved `agent` definition for a single `session_thread`. Snapshot of the agent at thread creation time. The multiagent roster is not repeated here; read it from `Session.agent`.

            - `type: "agent"`

            - `id: string`

            - `description: string or null`

            - `execution_identity: BetaManagedAgentsExecutionIdentity`

              Execution principal snapshotted from the agent at session creation. Always present; `{"type": "service_account"}` when runs carry no customer-named principal.

            - `mcp_servers: array of BetaManagedAgentsMCPServerURLDefinition`

              - `type: "url"`

              - `name: string`

              - `url: string`

            - `model: BetaManagedAgentsModelConfig`

              Model identifier and configuration.

            - `name: string`

            - `skills: array of BetaManagedAgentsAnthropicSkill or BetaManagedAgentsCustomSkill`

              - `BetaManagedAgentsAnthropicSkill object`

                A resolved Anthropic-managed skill.

                - `type: "anthropic"`

                - `skill_id: string`

                - `version: string`

              - `BetaManagedAgentsCustomSkill object`

                A resolved user-created custom skill.

                - `type: "custom"`

                - `skill_id: string`

                - `version: string`

            - `system: string or null`

            - `tools: array of BetaManagedAgentsAgentToolset20260401 or BetaManagedAgentsMCPToolset or BetaManagedAgentsCustomTool`

              - `BetaManagedAgentsAgentToolset20260401 object`

                - `type: "agent_toolset_20260401"`

                - `configs: array of BetaManagedAgentsAgentToolConfig`

                  - `BetaManagedAgentsBashToolConfig object`

                    Configuration for the bash tool.

                    - `type: "bash"`

                    - `enabled: boolean`

                    - `name: "bash"`

                    - `permission_policy: BetaManagedAgentsAlwaysAllowPolicy or BetaManagedAgentsAlwaysAskPolicy or BetaManagedAgentsAutoPolicy`

                      Permission policy for tool execution.

                      - `BetaManagedAgentsAlwaysAllowPolicy object`

                        Tool calls are automatically approved without user confirmation.

                        - `type: "always_allow"`

                      - `BetaManagedAgentsAlwaysAskPolicy object`

                        Tool calls require user confirmation before execution.

                        - `type: "always_ask"`

                      - `BetaManagedAgentsAutoPolicy object`

                        The server decides each tool call individually: it judges, from the tool, its input, and the session content so far, whether the call is safe to execute or high-risk, and evaluates it to allow when judged safe and to deny when judged high-risk. A call the server cannot reach a judgement on evaluates to ask, or for some causes to deny, for example when the organization is out of credits or has reached a spend limit.

                        - `type: "auto"`

                  - `BetaManagedAgentsEditToolConfig object`

                    Configuration for the edit tool.

                    - `type: "edit"`

                    - `enabled: boolean`

                    - `name: "edit"`

                    - `permission_policy: BetaManagedAgentsAlwaysAllowPolicy or BetaManagedAgentsAlwaysAskPolicy or BetaManagedAgentsAutoPolicy`

                      Permission policy for tool execution.

                      - `BetaManagedAgentsAlwaysAllowPolicy object`

                        Tool calls are automatically approved without user confirmation.

                      - `BetaManagedAgentsAlwaysAskPolicy object`

                        Tool calls require user confirmation before execution.

                      - `BetaManagedAgentsAutoPolicy object`

                        The server decides each tool call individually: it judges, from the tool, its input, and the session content so far, whether the call is safe to execute or high-risk, and evaluates it to allow when judged safe and to deny when judged high-risk. A call the server cannot reach a judgement on evaluates to ask, or for some causes to deny, for example when the organization is out of credits or has reached a spend limit.

                  - `BetaManagedAgentsReadToolConfig object`

                    Configuration for the read tool.

                    - `type: "read"`

                    - `enabled: boolean`

                    - `name: "read"`

                    - `permission_policy: BetaManagedAgentsAlwaysAllowPolicy or BetaManagedAgentsAlwaysAskPolicy or BetaManagedAgentsAutoPolicy`

                      Permission policy for tool execution.

                      - `BetaManagedAgentsAlwaysAllowPolicy object`

                        Tool calls are automatically approved without user confirmation.

                      - `BetaManagedAgentsAlwaysAskPolicy object`

                        Tool calls require user confirmation before execution.

                      - `BetaManagedAgentsAutoPolicy object`

                        The server decides each tool call individually: it judges, from the tool, its input, and the session content so far, whether the call is safe to execute or high-risk, and evaluates it to allow when judged safe and to deny when judged high-risk. A call the server cannot reach a judgement on evaluates to ask, or for some causes to deny, for example when the organization is out of credits or has reached a spend limit.

                  - `BetaManagedAgentsWriteToolConfig object`

                    Configuration for the write tool.

                    - `type: "write"`

                    - `enabled: boolean`

                    - `name: "write"`

                    - `permission_policy: BetaManagedAgentsAlwaysAllowPolicy or BetaManagedAgentsAlwaysAskPolicy or BetaManagedAgentsAutoPolicy`

                      Permission policy for tool execution.

                      - `BetaManagedAgentsAlwaysAllowPolicy object`

                        Tool calls are automatically approved without user confirmation.

                      - `BetaManagedAgentsAlwaysAskPolicy object`

                        Tool calls require user confirmation before execution.

                      - `BetaManagedAgentsAutoPolicy object`

                        The server decides each tool call individually: it judges, from the tool, its input, and the session content so far, whether the call is safe to execute or high-risk, and evaluates it to allow when judged safe and to deny when judged high-risk. A call the server cannot reach a judgement on evaluates to ask, or for some causes to deny, for example when the organization is out of credits or has reached a spend limit.

                  - `BetaManagedAgentsGlobToolConfig object`

                    Configuration for the glob tool.

                    - `type: "glob"`

                    - `enabled: boolean`

                    - `name: "glob"`

                    - `permission_policy: BetaManagedAgentsAlwaysAllowPolicy or BetaManagedAgentsAlwaysAskPolicy or BetaManagedAgentsAutoPolicy`

                      Permission policy for tool execution.

                      - `BetaManagedAgentsAlwaysAllowPolicy object`

                        Tool calls are automatically approved without user confirmation.

                      - `BetaManagedAgentsAlwaysAskPolicy object`

                        Tool calls require user confirmation before execution.

                      - `BetaManagedAgentsAutoPolicy object`

                        The server decides each tool call individually: it judges, from the tool, its input, and the session content so far, whether the call is safe to execute or high-risk, and evaluates it to allow when judged safe and to deny when judged high-risk. A call the server cannot reach a judgement on evaluates to ask, or for some causes to deny, for example when the organization is out of credits or has reached a spend limit.

                  - `BetaManagedAgentsGrepToolConfig object`

                    Configuration for the grep tool.

                    - `type: "grep"`

                    - `enabled: boolean`

                    - `name: "grep"`

                    - `permission_policy: BetaManagedAgentsAlwaysAllowPolicy or BetaManagedAgentsAlwaysAskPolicy or BetaManagedAgentsAutoPolicy`

                      Permission policy for tool execution.

                      - `BetaManagedAgentsAlwaysAllowPolicy object`

                        Tool calls are automatically approved without user confirmation.

                      - `BetaManagedAgentsAlwaysAskPolicy object`

                        Tool calls require user confirmation before execution.

                      - `BetaManagedAgentsAutoPolicy object`

                        The server decides each tool call individually: it judges, from the tool, its input, and the session content so far, whether the call is safe to execute or high-risk, and evaluates it to allow when judged safe and to deny when judged high-risk. A call the server cannot reach a judgement on evaluates to ask, or for some causes to deny, for example when the organization is out of credits or has reached a spend limit.

                  - `BetaManagedAgentsWebFetchToolConfig object`

                    Configuration for the web_fetch tool.

                    - `type: "web_fetch"`

                    - `enabled: boolean`

                    - `name: "web_fetch"`

                    - `permission_policy: BetaManagedAgentsAlwaysAllowPolicy or BetaManagedAgentsAlwaysAskPolicy or BetaManagedAgentsAutoPolicy`

                      Permission policy for tool execution.

                      - `BetaManagedAgentsAlwaysAllowPolicy object`

                        Tool calls are automatically approved without user confirmation.

                      - `BetaManagedAgentsAlwaysAskPolicy object`

                        Tool calls require user confirmation before execution.

                      - `BetaManagedAgentsAutoPolicy object`

                        The server decides each tool call individually: it judges, from the tool, its input, and the session content so far, whether the call is safe to execute or high-risk, and evaluates it to allow when judged safe and to deny when judged high-risk. A call the server cannot reach a judgement on evaluates to ask, or for some causes to deny, for example when the organization is out of credits or has reached a spend limit.

                    - `url_sources: BetaManagedAgentsWebFetchURLSources or null`

                      Which sources contribute URLs the tool may fetch, always in the object form. Null when not set, which allows every source.

                      - `client_tool_results: BetaManagedAgentsWebFetchURLSourceToolFilter or null`

                        Which custom tools' results contribute URLs that may be fetched. Null when not set, which allows every custom tool's results.

                        - `BetaManagedAgentsWebFetchURLSourceAll object`

                          Every URL from this source may be fetched. This is the default.

                          - `type: "all"`

                        - `BetaManagedAgentsWebFetchURLSourceNone object`

                          This source contributes no URLs that may be fetched.

                          - `type: "none"`

                        - `BetaManagedAgentsWebFetchURLSourceOnly object`

                          Only the named tools' results contribute URLs that may be fetched.

                          - `type: "only"`

                          - `tools: array of BetaManagedAgentsWebFetchURLSourceToolReference`

                            The tools whose results contribute. Between 1 and 128 entries, each with a different name. An empty list is rejected; use "none" to allow no tool's results.

                            - `type: "tool_reference"`

                              Must be "tool_reference".

                            - `name: string`

                              Name of the tool. Compared exactly, so upper and lower case letters are different.

                              minLength: 1, maxLength: 128

                        - `BetaManagedAgentsWebFetchURLSourceExcept object`

                          Every tool's results contribute URLs that may be fetched, except the named tools' results.

                          - `type: "except"`

                          - `tools: array of BetaManagedAgentsWebFetchURLSourceToolReference`

                            The tools whose results do not contribute. Between 1 and 128 entries, each with a different name. An empty list is rejected; use "all" to leave out no tool's results.

                            - `type: "tool_reference"`

                              Must be "tool_reference".

                            - `name: string`

                              Name of the tool. Compared exactly, so upper and lower case letters are different.

                              minLength: 1, maxLength: 128

                      - `server_tool_results: BetaManagedAgentsWebFetchURLSourceToolFilter or null`

                        Which of the web_search and web_fetch tools' results contribute URLs that may be fetched. Null when not set, which allows both.

                      - `user_input: BetaManagedAgentsWebFetchURLSourceUserInput or null`

                        Whether URLs in the text of user messages may be fetched. Null when not set, which allows them.

                        - `BetaManagedAgentsWebFetchURLSourceAll object`

                          Every URL from this source may be fetched. This is the default.

                        - `BetaManagedAgentsWebFetchURLSourceNone object`

                          This source contributes no URLs that may be fetched.

                    - `allowed_domains: optional array of string`

                    - `blocked_domains: optional array of string`

                    - `max_content_tokens: optional number or null`

                      format: int32

                  - `BetaManagedAgentsWebSearchToolConfig object`

                    Configuration for the web_search tool.

                    - `type: "web_search"`

                    - `enabled: boolean`

                    - `name: "web_search"`

                    - `permission_policy: BetaManagedAgentsAlwaysAllowPolicy or BetaManagedAgentsAlwaysAskPolicy or BetaManagedAgentsAutoPolicy`

                      Permission policy for tool execution.

                      - `BetaManagedAgentsAlwaysAllowPolicy object`

                        Tool calls are automatically approved without user confirmation.

                      - `BetaManagedAgentsAlwaysAskPolicy object`

                        Tool calls require user confirmation before execution.

                      - `BetaManagedAgentsAutoPolicy object`

                        The server decides each tool call individually: it judges, from the tool, its input, and the session content so far, whether the call is safe to execute or high-risk, and evaluates it to allow when judged safe and to deny when judged high-risk. A call the server cannot reach a judgement on evaluates to ask, or for some causes to deny, for example when the organization is out of credits or has reached a spend limit.

                    - `allowed_domains: optional array of string`

                    - `blocked_domains: optional array of string`

                    - `user_location: optional BetaManagedAgentsUserLocation or null`

                      Approximate user location for search result localization.

                      - `type: "approximate"`

                        Location precision. Only "approximate" is supported.

                      - `city: optional string or null`

                        City name.

                        minLength: 1, maxLength: 255

                      - `country: optional string or null`

                        Two-letter ISO 3166-1 country code, uppercase.

                        pattern: ^[A-Z]{2}$

                      - `region: optional string or null`

                        Region or state name.

                        minLength: 1, maxLength: 255

                      - `timezone: optional string or null`

                        IANA timezone identifier, e.g. "America/Los_Angeles".

                        minLength: 1, maxLength: 255

                - `default_config: BetaManagedAgentsAgentToolsetDefaultConfig`

                  Resolved default configuration for agent tools.

                  - `enabled: boolean`

                  - `permission_policy: BetaManagedAgentsAlwaysAllowPolicy or BetaManagedAgentsAlwaysAskPolicy or BetaManagedAgentsAutoPolicy`

                    Permission policy for tool execution.

                    - `BetaManagedAgentsAlwaysAllowPolicy object`

                      Tool calls are automatically approved without user confirmation.

                    - `BetaManagedAgentsAlwaysAskPolicy object`

                      Tool calls require user confirmation before execution.

                    - `BetaManagedAgentsAutoPolicy object`

                      The server decides each tool call individually: it judges, from the tool, its input, and the session content so far, whether the call is safe to execute or high-risk, and evaluates it to allow when judged safe and to deny when judged high-risk. A call the server cannot reach a judgement on evaluates to ask, or for some causes to deny, for example when the organization is out of credits or has reached a spend limit.

              - `BetaManagedAgentsMCPToolset object`

                - `type: "mcp_toolset"`

                - `configs: array of BetaManagedAgentsMCPToolConfig`

                  - `enabled: boolean`

                  - `name: string`

                  - `permission_policy: BetaManagedAgentsAlwaysAllowPolicy or BetaManagedAgentsAlwaysAskPolicy or BetaManagedAgentsAutoPolicy`

                    Permission policy for tool execution.

                    - `BetaManagedAgentsAlwaysAllowPolicy object`

                      Tool calls are automatically approved without user confirmation.

                    - `BetaManagedAgentsAlwaysAskPolicy object`

                      Tool calls require user confirmation before execution.

                    - `BetaManagedAgentsAutoPolicy object`

                      The server decides each tool call individually: it judges, from the tool, its input, and the session content so far, whether the call is safe to execute or high-risk, and evaluates it to allow when judged safe and to deny when judged high-risk. A call the server cannot reach a judgement on evaluates to ask, or for some causes to deny, for example when the organization is out of credits or has reached a spend limit.

                - `default_config: BetaManagedAgentsMCPToolsetDefaultConfig`

                  Resolved default configuration for all tools from an MCP server.

                  - `enabled: boolean`

                  - `permission_policy: BetaManagedAgentsAlwaysAllowPolicy or BetaManagedAgentsAlwaysAskPolicy or BetaManagedAgentsAutoPolicy`

                    Permission policy for tool execution.

                    - `BetaManagedAgentsAlwaysAllowPolicy object`

                      Tool calls are automatically approved without user confirmation.

                    - `BetaManagedAgentsAlwaysAskPolicy object`

                      Tool calls require user confirmation before execution.

                    - `BetaManagedAgentsAutoPolicy object`

                      The server decides each tool call individually: it judges, from the tool, its input, and the session content so far, whether the call is safe to execute or high-risk, and evaluates it to allow when judged safe and to deny when judged high-risk. A call the server cannot reach a judgement on evaluates to ask, or for some causes to deny, for example when the organization is out of credits or has reached a spend limit.

                - `mcp_server_name: string`

              - `BetaManagedAgentsCustomTool object`

                A custom tool as returned in API responses.

                - `type: "custom"`

                - `description: string`

                - `input_schema: BetaManagedAgentsCustomToolInputSchema`

                  JSON Schema for custom tool input parameters.

                  - `type: "object"`

                  - `properties: optional map[unknown] or null`

                  - `required: optional array of string or null`

                - `name: string`

                - `permission_policy: optional BetaManagedAgentsAlwaysAllowPolicy or BetaManagedAgentsAlwaysAskPolicy or BetaManagedAgentsAutoPolicy`

                  Permission policy for this tool. Can be absent when none was set, which means always_allow.

                  - `BetaManagedAgentsAlwaysAllowPolicy object`

                    Tool calls are automatically approved without user confirmation.

                  - `BetaManagedAgentsAlwaysAskPolicy object`

                    Tool calls require user confirmation before execution.

                  - `BetaManagedAgentsAutoPolicy object`

                    The server decides each tool call individually: it judges, from the tool, its input, and the session content so far, whether the call is safe to execute or high-risk, and evaluates it to allow when judged safe and to deny when judged high-risk. A call the server cannot reach a judgement on evaluates to ask, or for some causes to deny, for example when the organization is out of credits or has reached a spend limit.

            - `version: number`

              format: int32

          - `BetaManagedAgentsAdvisor object`

            Platform advisor roster entry: a model the session's primary thread may consult mid-turn.

            - `type: "advisor"`

            - `model: string`

              The advisor model id.

      - `BetaManagedAgentsSessionMultiagent20261001 object`

        Resolved multiagent configuration with three members, as copied to the `session` at creation.

        - `type: "multiagent_20261001"`

        - `advisor: BetaManagedAgentsMultiagentAdvisor`

          Whether the session's primary thread can consult an advisor model.

          - `BetaManagedAgentsMultiagentAdvisorEnabled object`

            The session's primary thread can consult `model` mid-turn.

            - `type: "enabled"`

            - `model: string`

              The advisor model id.

          - `BetaManagedAgentsMultiagentAdvisorDisabled object`

            The agent has no advisor.

            - `type: "disabled"`

        - `subagents: BetaManagedAgentsSessionMultiagentSubagents`

          Whether the agent can spawn session threads.

          - `BetaManagedAgentsSessionMultiagentSubagentsEnabled object`

            The agent can spawn session threads.

            - `type: "enabled"`

            - `inline_agents: BetaManagedAgentsMultiagentInlineAgents`

              Whether the agent can define inline agents, which are not saved, when it spawns session threads.

              - `BetaManagedAgentsMultiagentInlineAgentsEnabled object`

                The agent can define inline agents.

                - `type: "enabled"`

              - `BetaManagedAgentsMultiagentInlineAgentsDisabled object`

                The agent cannot define inline agents.

                - `type: "disabled"`

            - `predefined_agents: array of BetaManagedAgentsSessionThreadAgent`

              Full `agent` definitions of the predefined agents, which are saved agents that this agent can spawn as session threads.

              - `type: "agent"`

              - `id: string`

              - `description: string or null`

              - `execution_identity: BetaManagedAgentsExecutionIdentity`

                Execution principal snapshotted from the agent at session creation. Always present; `{"type": "service_account"}` when runs carry no customer-named principal.

              - `mcp_servers: array of BetaManagedAgentsMCPServerURLDefinition`

              - `model: BetaManagedAgentsModelConfig`

                Model identifier and configuration.

              - `name: string`

              - `skills: array of BetaManagedAgentsAnthropicSkill or BetaManagedAgentsCustomSkill`

              - `system: string or null`

              - `tools: array of BetaManagedAgentsAgentToolset20260401 or BetaManagedAgentsMCPToolset or BetaManagedAgentsCustomTool`

              - `version: number`

                format: int32

          - `BetaManagedAgentsMultiagentSubagentsDisabled object`

            The agent cannot spawn session threads.

            - `type: "disabled"`

        - `workflows: BetaManagedAgentsSessionMultiagentWorkflows`

          Whether the agent can start workflow runs.

          - `BetaManagedAgentsSessionMultiagentWorkflowsEnabled object`

            The agent can start workflow runs.

            - `type: "enabled"`

            - `inline_agents: BetaManagedAgentsMultiagentInlineAgents`

              Whether a run's plan can define inline agents, which are not saved.

            - `predefined_agents: array of BetaManagedAgentsSessionThreadAgent`

              Full `agent` definitions of the predefined agents, which are saved agents that a run's plan can use.

              - `type: "agent"`

              - `id: string`

              - `description: string or null`

              - `execution_identity: BetaManagedAgentsExecutionIdentity`

                Execution principal snapshotted from the agent at session creation. Always present; `{"type": "service_account"}` when runs carry no customer-named principal.

              - `mcp_servers: array of BetaManagedAgentsMCPServerURLDefinition`

              - `model: BetaManagedAgentsModelConfig`

                Model identifier and configuration.

              - `name: string`

              - `skills: array of BetaManagedAgentsAnthropicSkill or BetaManagedAgentsCustomSkill`

              - `system: string or null`

              - `tools: array of BetaManagedAgentsAgentToolset20260401 or BetaManagedAgentsMCPToolset or BetaManagedAgentsCustomTool`

              - `version: number`

                format: int32

          - `BetaManagedAgentsMultiagentWorkflowsDisabled object`

            The agent cannot start workflow runs.

            - `type: "disabled"`

    - `name: string`

    - `skills: array of BetaManagedAgentsAnthropicSkill or BetaManagedAgentsCustomSkill`

      - `BetaManagedAgentsAnthropicSkill object`

        A resolved Anthropic-managed skill.

      - `BetaManagedAgentsCustomSkill object`

        A resolved user-created custom skill.

    - `system: string or null`

    - `tools: array of BetaManagedAgentsAgentToolset20260401 or BetaManagedAgentsMCPToolset or BetaManagedAgentsCustomTool`

      - `BetaManagedAgentsAgentToolset20260401 object`

      - `BetaManagedAgentsMCPToolset object`

      - `BetaManagedAgentsCustomTool object`

        A custom tool as returned in API responses.

    - `version: number`

      format: int32

  - `archived_at: string or null`

    When the session was archived. Null if not archived.

    format: date-time

  - `async_tools: BetaManagedAgentsSessionAsyncTools`

    Whether the agent can keep working and respond to messages while its tool calls run.

    - `BetaManagedAgentsSessionAsyncToolsEnabled object`

      The agent can keep working while its tool calls run.

      - `type: "enabled"`

    - `BetaManagedAgentsSessionAsyncToolsDisabled object`

      The agent waits for the results of its tool calls before resuming work.

      - `type: "disabled"`

  - `budget: BetaManagedAgentsBudgetLimit or null`

    The session's enforced spend ceiling, or null when no budget is set.

    - `type: "limit"`

    - `max_list_cost: BetaMonetaryAmount`

      Maximum list cost the session may accrue. List price is used regardless of any negotiated discount, so the cap fires at or before the actual charge.

      - `amount: string`

        Amount in minor units of the currency, as an integer decimal string with no leading zeros: "2500" is $25.00 and "50" is fifty cents. A string rather than a number so no float rounding is ever applied.

        maxLength: 19, pattern: ^(0|[1-9]\d*)$

      - `currency: BetaCurrency`

        Uppercase ISO-4217 currency code. `USD` is the only currency currently supported; the accepted set is closed and grows only when a new currency is priced.

  - `created_at: string`

    A timestamp in RFC 3339 format

    format: date-time

  - `environment_id: string`

  - `metadata: map[string]`

  - `outcome_evaluations: array of BetaManagedAgentsOutcomeEvaluationResource`

    Per-outcome evaluation state. One entry per `define_outcome` event sent to the session.

    - `type: "outcome_evaluation"`

    - `completed_at: string or null`

      When the outcome reached a terminal result. Null while `pending`/`running`/`evaluating`.

      format: date-time

    - `description: string`

      What the agent should produce.

    - `explanation: string or null`

      Grader's verdict text from the most recent evaluation. For `satisfied`, explains why criteria are met; for `needs_revision` (intermediate), what's missing; for `failed`, why unrecoverable.

    - `iteration: number`

      0-indexed revision cycle the outcome is currently on.

      format: int32

    - `outcome_id: string`

      Server-generated outc_ ID for this outcome.

    - `result: string`

      Current evaluation state. `pending` before the agent begins work; `running` while producing or revising; `evaluating` while the grader scores; `satisfied`/`max_iterations_reached`/`failed`/`interrupted` are terminal.

  - `resources: array of BetaManagedAgentsSessionResource`

    - `BetaManagedAgentsGitHubRepositoryResource object`

      - `type: "github_repository"`

      - `id: string`

      - `created_at: string`

        A timestamp in RFC 3339 format

        format: date-time

      - `mount_path: string`

      - `updated_at: string`

        A timestamp in RFC 3339 format

        format: date-time

      - `url: string`

      - `checkout: optional BetaManagedAgentsBranchCheckout or BetaManagedAgentsCommitCheckout or null`

        - `BetaManagedAgentsBranchCheckout object`

          - `type: "branch"`

          - `name: string`

            Branch name to check out.

            minLength: 1, maxLength: 255

        - `BetaManagedAgentsCommitCheckout object`

          - `type: "commit"`

          - `sha: string`

            Full commit SHA to check out.

            minLength: 7, maxLength: 64, pattern: ^[0-9a-fA-F]+$

    - `BetaManagedAgentsFileResource object`

      - `type: "file"`

      - `id: string`

      - `created_at: string`

        A timestamp in RFC 3339 format

        format: date-time

      - `file_id: string`

      - `mount_path: string`

      - `updated_at: string`

        A timestamp in RFC 3339 format

        format: date-time

    - `BetaManagedAgentsMemoryStoreResource object`

      A memory store attached to an agent session.

      - `type: "memory_store"`

      - `memory_store_id: string`

        The memory store ID (memstore_...). Must belong to the caller's organization and workspace.

        pattern: ^memstore_[a-zA-Z0-9_]+$

      - `access: optional "read_write" or "read_only" or null`

        Access mode for the mounted store. Defaults to `read_write`. `read_only` mounts the store as a read-only filesystem.

        - `"read_write"`

        - `"read_only"`

      - `description: optional string`

        Description of the memory store, snapshotted at attach time. Rendered into the agent's system prompt. Empty string when the store has no description.

      - `instructions: optional string or null`

        Per-attachment guidance for the agent on how to use this store. Rendered into the memory section of the system prompt. Max 4096 chars.

        maxLength: 4096

      - `mount_path: optional string or null`

        Filesystem path where the store is mounted in the session container, e.g. /mnt/memory/user-preferences. Derived from the store's name. Output-only.

      - `name: optional string or null`

        Display name of the memory store, snapshotted at attach time. Later edits to the store's name do not propagate to this resource.

  - `stats: BetaManagedAgentsSessionStats`

    Timing statistics for the session.

    - `active_seconds: optional number`

      Cumulative time in seconds the session spent in `running` status. Excludes idle time.

      format: double

    - `duration_seconds: optional number`

      Elapsed time since session creation in seconds. For terminated sessions, frozen at the final update.

      format: double

  - `status: "rescheduling" or "running" or "idle" or "terminated"`

    - `"rescheduling"`

      Transient error occurred, retrying automatically.

    - `"running"`

      Agent is actively executing.

    - `"idle"`

      Agent is waiting for input, including user messages or tool confirmations. Sessions start in idle.

    - `"terminated"`

      Session has ended, either due to an error or completion.

  - `title: string or null`

  - `updated_at: string`

    A timestamp in RFC 3339 format

    format: date-time

  - `usage: BetaManagedAgentsSessionUsage`

    Cumulative token usage for the session.

    - `active_seconds: optional number`

      Cumulative time in seconds during which the session had at least one thread in running status. Overlapping activity from concurrent threads is counted once, unlike `stats.active_seconds`, which sums each thread's own active time. This is the duration the session's runtime cost is priced on.

      format: double

    - `cache_creation: optional BetaManagedAgentsCacheCreationUsage`

      Tokens used to create prompt cache entries, broken down by cache TTL.

      - `ephemeral_1h_input_tokens: optional number`

        Tokens used to create 1-hour ephemeral cache entries.

        format: int64

      - `ephemeral_5m_input_tokens: optional number`

        Tokens used to create 5-minute ephemeral cache entries.

        format: int64

    - `cache_read_input_tokens: optional number`

      Total tokens read from prompt cache.

      format: int64

    - `input_tokens: optional number`

      Total input tokens consumed across all turns.

      format: int64

    - `list_cost: optional BetaMonetaryAmount or null`

      Cumulative list cost of the session across all turns, priced at public list rates. Absent until cost tracking is available for the session.

    - `output_tokens: optional number`

      Total output tokens generated across all turns.

      format: int64

    - `server_tool_use: optional BetaManagedAgentsServerToolUsage or null`

      Cumulative server-executed tool usage across all turns. Absent until server-tool tracking is available for the session.

      - `web_fetch_requests: optional number`

        Number of server-executed web fetch requests.

        format: int32

      - `web_search_requests: optional number`

        Number of server-executed web search requests.

        format: int32

  - `vault_ids: array of string`

    Vault IDs attached to the session at creation. Empty when no vaults were supplied.

  - `deployment_id: optional string or null`

    Deployment ID when the session was created from a deployment reference. Null otherwise.

#### Example

```bash
curl https://api.anthropic.com/v1/sessions/$SESSION_ID \
    -H 'anthropic-version: 2026-10-21' \
    -H 'anthropic-beta: managed-agents-2026-04-01' \
    -H "Authorization: Bearer $ANTHROPIC_API_KEY"
```

##### Response (200)

```json
{
  "id": "sesn_011CZkZAtmR3yMPDzynEDxu7",
  "agent": {
    "id": "agent_011CZkYpogX7uDKUyvBTophP",
    "description": "A general-purpose starter agent.",
    "execution_identity": {
      "type": "service_account"
    },
    "mcp_servers": [
      {
        "name": "example-mcp",
        "type": "url",
        "url": "https://example-server.modelcontextprotocol.io/sse"
      }
    ],
    "model": {
      "id": "claude-opus-5-5",
      "effort": {
        "type": "low"
      },
      "inference_geo": "inference_geo",
      "speed": "standard"
    },
    "multiagent": null,
    "name": "My First Agent",
    "skills": [
      {
        "skill_id": "xlsx",
        "type": "anthropic",
        "version": "1"
      },
      {
        "skill_id": "skill_011CZkZFNu9hAbo3jZPRgTmx",
        "type": "custom",
        "version": "2"
      }
    ],
    "system": "You are a general-purpose agent that can research, write code, run commands, and use connected tools to complete the user's task end to end.",
    "tools": [
      {
        "configs": [],
        "default_config": {
          "enabled": true,
          "permission_policy": {
            "type": "always_ask"
          }
        },
        "type": "agent_toolset_20260401"
      }
    ],
    "type": "agent",
    "version": 1
  },
  "archived_at": null,
  "async_tools": {
    "type": "disabled"
  },
  "budget": null,
  "created_at": "2026-03-15T10:00:00Z",
  "environment_id": "env_011CZkZ9X2dpNyB7HsEFoRfW",
  "metadata": {},
  "outcome_evaluations": [
    {
      "completed_at": "2026-03-15T10:02:31Z",
      "description": "Produce a 2-page summary as summary.md",
      "explanation": "All five sections present with inline citations.",
      "iteration": 0,
      "outcome_id": "outc_011CZkZRSw2kEfs6ncTVmjxP",
      "result": "satisfied",
      "type": "outcome_evaluation"
    }
  ],
  "resources": [
    {
      "id": "sesrsc_011CZkZBJq5dWxk9fVLNcPht",
      "created_at": "2026-03-15T10:00:00Z",
      "file_id": "file_011CNha8iCJcU1wXNR6q4V8w",
      "mount_path": "/uploads/receipt.pdf",
      "type": "file",
      "updated_at": "2026-03-15T10:00:00Z"
    },
    {
      "id": "sesrsc_011CZkZCKr6eXym1gWMPdQiu",
      "created_at": "2026-03-15T10:00:00Z",
      "mount_path": "/workspace/example-repo",
      "type": "github_repository",
      "updated_at": "2026-03-15T10:00:00Z",
      "url": "https://github.com/example-org/example-repo",
      "checkout": {
        "name": "main",
        "type": "branch"
      }
    }
  ],
  "stats": {
    "active_seconds": 0,
    "duration_seconds": 0
  },
  "status": "idle",
  "title": "Order #1234 inquiry",
  "type": "session",
  "updated_at": "2026-03-15T10:00:00Z",
  "usage": {
    "active_seconds": 0,
    "cache_creation": {
      "ephemeral_1h_input_tokens": 0,
      "ephemeral_5m_input_tokens": 0
    },
    "cache_read_input_tokens": 0,
    "input_tokens": 0,
    "list_cost": {
      "amount": "2500",
      "currency": "USD"
    },
    "output_tokens": 0,
    "server_tool_use": {
      "web_fetch_requests": 0,
      "web_search_requests": 3
    }
  },
  "vault_ids": [
    "vlt_011CZkZDLs7fYzm1hXNPeRjv"
  ],
  "deployment_id": "deployment_id"
}
```

#### Example (Claude Platform on AWS)

```bash
curl https://aws-external-anthropic.$AWS_REGION.api.aws/v1/sessions/$SESSION_ID \
    -H 'anthropic-version: 2026-10-21' \
    -H 'anthropic-beta: managed-agents-2026-04-01' \
    --aws-sigv4 "aws:amz:$AWS_REGION:aws-external-anthropic" \
    --user "$AWS_ACCESS_KEY_ID:$AWS_SECRET_ACCESS_KEY" \
    -H "x-amz-security-token: $AWS_SESSION_TOKEN" \
    -H "anthropic-workspace-id: $ANTHROPIC_AWS_WORKSPACE_ID"
```

#### Example (Google Cloud, Anthropic managed)

```bash
curl https://claude.googleapis.com/v1/projects/$ANTHROPIC_GOOGLE_CLOUD_PROJECT/locations/global/workspaces/$ANTHROPIC_GOOGLE_CLOUD_WORKSPACE_ID/invoke/v1/sessions/$SESSION_ID \
    -H 'anthropic-version: 2026-10-21' \
    -H 'anthropic-beta: managed-agents-2026-04-01' \
    -H "Authorization: Bearer $(gcloud auth application-default print-access-token)"
```

### Update Session

**POST** `/v1/sessions/{session_id}`

Update Session

#### Path parameters

- `session_id: string`

#### Headers

- `"anthropic-version": optional string`

  The version of the Claude API you want to use.

  Read more about versioning and our version history [here](https://platform.claude.com/docs/en/api/versioning?sdk=http).

- `"anthropic-beta": optional array of AnthropicBeta`

  This endpoint is in beta: requests must send `managed-agents-2026-04-01` in this header.

  - `string`

  - `"computer-use-2024-10-22"`

  - `"computer-use-2025-01-24"`

  - `"output-128k-2025-02-19"`

  - `"mcp-client-2025-04-04"`

  - `"mcp-client-2025-11-20"`

  - `"dev-full-thinking-2025-05-14"`

  - `"interleaved-thinking-2025-05-14"`

  - `"code-execution-2025-05-22"`

  - `"context-1m-2025-08-07"`

  - `"context-management-2025-06-27"`

  - `"model-context-window-exceeded-2025-08-26"`

  - `"fast-mode-2026-02-01"`

  - `"output-300k-2026-03-24"`

  - `"user-profiles-2026-03-24"`

  - `"user-profiles-2026-08-18"`

  - `"user-profiles-2026-09-04"`

  - `"advisor-tool-2026-03-01"`

  - `"managed-agents-2026-04-01"`

  - `"dreaming-2026-04-21"`

  - `"thinking-token-count-2026-05-13"`

  - `"server-side-fallback-2026-06-01"`

  - `"server-side-fallback-2026-07-01"`

  - `"fallback-credit-2026-06-01"`

  - `"fallback-credit-2026-07-01"`

  - `"agent-memory-2026-07-22"`

  - `"mid-conversation-tool-changes-2026-07-01"`

  - `"compact-2026-01-12"`

  - `"computer-use-2025-11-24"`

  - `"mcp-tunnels-2026-06-22"`

  - `"structured-outputs-2025-11-13"`

  - `"task-budgets-2026-03-13"`

  - `"thinking-display-updates-2026-08-18"`

  - `"mid-conversation-output-config-2026-07-01"`

  - `"thinking-binding-controls-2026-08-01"`

  - `"mid-conversation-system-clear-at-2026-08-21"`

  - `"compact-2026-09-04"`

  - `"inline-tools-2026-09-15"`

  - `"mcp-client-2026-09-15"`

  - `"ce-plugins-2026-09-01"`

  - `"spend-limit-reads-2026-09-26"`

  - `"telemetry-destinations-2026-08-11"`

  - `"webhooks-2026-10-07"`

  - `"admin-user-sign-out-2026-10-08"`

  - `"message-threads-2026-08-12"`

  - `"analytics-usage-cost-2026-08-24"`

  - `"experimental-claude-tag-2026-10-21"`

  - `"admin-ip-allowlist-2026-10-22"`

  - `"ce-claude-code-managed-settings-2026-10-06"`

  - `"ce-connectors-2026-09-16"`

  - `"ce-project-tags-2026-10-09"`

  - `"efs-2026-10-01"`

  - `"google-managed-data-controls-2026-09-01"`

  - `"mcp-client-2026-11-21"`

  - `"platform-efs-attestation-2026-11-05"`

  - `"resumption-2026-10-08"`

  - `"thinking-display-titles-2026-12-01"`

  - `"user-profiles-billing-2026-10-01"`

- `"anthropic-workspace-id": optional string`

  Optional header to select the Workspace for this request. The value is a Workspace ID (for example, `wrkspc_011CZkZaBF1tNoB5wlCeusgy`).

  Only needed for credentials that can act on more than one Workspace. A credential that belongs to a specific Workspace may omit it; if sent, it must match that Workspace.

#### Body parameters

- `agent: optional BetaManagedAgentsSessionAgentUpdate`

  Agent configuration update. Only `tools` and `mcp_servers` are updatable mid-session. Only valid for sessions created from an agent or deployment reference. The session must not be running.

  - `mcp_servers: optional array of BetaManagedAgentsURLMCPServerParams`

    Replacement MCP server list. Full replacement: the provided array becomes the new value. Send an empty array to clear; omit to preserve.

    - `type: "url"`

    - `name: string`

      Unique name for this server, referenced by mcp_toolset configurations. 1-255 characters.

      minLength: 1, maxLength: 255

    - `url: string`

      Endpoint URL for the MCP server.

      maxLength: 2048

  - `tools: optional array of BetaManagedAgentsAgentToolset20260401Params or BetaManagedAgentsMCPToolsetParams or BetaManagedAgentsCustomToolParams`

    Replacement tool list. Full replacement: the provided array becomes the new value. Send an empty array to clear; omit to preserve.

    - `BetaManagedAgentsAgentToolset20260401Params object`

      Configuration for built-in agent tools. Use this to enable or disable groups of tools available to the agent.

      - `type: "agent_toolset_20260401"`

      - `configs: optional array of BetaManagedAgentsAgentToolConfigParams`

        Per-tool configuration overrides.

        - `BetaManagedAgentsBashToolConfigParams object`

          Configuration override for the bash tool.

          - `type: optional "bash"`

          - `name: "bash"`

            Must be "bash".

          - `enabled: optional boolean or null`

            Whether this tool is enabled and available to Claude. Overrides the default_config setting.

          - `permission_policy: optional BetaManagedAgentsAlwaysAllowPolicy or BetaManagedAgentsAlwaysAskPolicy or BetaManagedAgentsAutoPolicy or null`

            Permission policy for this tool. Controls whether tool calls are auto-approved or require confirmation.

            - `BetaManagedAgentsAlwaysAllowPolicy object`

              Tool calls are automatically approved without user confirmation.

              - `type: "always_allow"`

            - `BetaManagedAgentsAlwaysAskPolicy object`

              Tool calls require user confirmation before execution.

              - `type: "always_ask"`

            - `BetaManagedAgentsAutoPolicy object`

              The server decides each tool call individually: it judges, from the tool, its input, and the session content so far, whether the call is safe to execute or high-risk, and evaluates it to allow when judged safe and to deny when judged high-risk. A call the server cannot reach a judgement on evaluates to ask, or for some causes to deny, for example when the organization is out of credits or has reached a spend limit.

              - `type: "auto"`

        - `BetaManagedAgentsEditToolConfigParams object`

          Configuration override for the edit tool.

          - `type: optional "edit"`

          - `name: "edit"`

            Must be "edit".

          - `enabled: optional boolean or null`

            Whether this tool is enabled and available to Claude. Overrides the default_config setting.

          - `permission_policy: optional BetaManagedAgentsAlwaysAllowPolicy or BetaManagedAgentsAlwaysAskPolicy or BetaManagedAgentsAutoPolicy or null`

            Permission policy for this tool. Controls whether tool calls are auto-approved or require confirmation.

            - `BetaManagedAgentsAlwaysAllowPolicy object`

              Tool calls are automatically approved without user confirmation.

            - `BetaManagedAgentsAlwaysAskPolicy object`

              Tool calls require user confirmation before execution.

            - `BetaManagedAgentsAutoPolicy object`

              The server decides each tool call individually: it judges, from the tool, its input, and the session content so far, whether the call is safe to execute or high-risk, and evaluates it to allow when judged safe and to deny when judged high-risk. A call the server cannot reach a judgement on evaluates to ask, or for some causes to deny, for example when the organization is out of credits or has reached a spend limit.

        - `BetaManagedAgentsReadToolConfigParams object`

          Configuration override for the read tool.

          - `type: optional "read"`

          - `name: "read"`

            Must be "read".

          - `enabled: optional boolean or null`

            Whether this tool is enabled and available to Claude. Overrides the default_config setting.

          - `permission_policy: optional BetaManagedAgentsAlwaysAllowPolicy or BetaManagedAgentsAlwaysAskPolicy or BetaManagedAgentsAutoPolicy or null`

            Permission policy for this tool. Controls whether tool calls are auto-approved or require confirmation.

            - `BetaManagedAgentsAlwaysAllowPolicy object`

              Tool calls are automatically approved without user confirmation.

            - `BetaManagedAgentsAlwaysAskPolicy object`

              Tool calls require user confirmation before execution.

            - `BetaManagedAgentsAutoPolicy object`

              The server decides each tool call individually: it judges, from the tool, its input, and the session content so far, whether the call is safe to execute or high-risk, and evaluates it to allow when judged safe and to deny when judged high-risk. A call the server cannot reach a judgement on evaluates to ask, or for some causes to deny, for example when the organization is out of credits or has reached a spend limit.

        - `BetaManagedAgentsWriteToolConfigParams object`

          Configuration override for the write tool.

          - `type: optional "write"`

          - `name: "write"`

            Must be "write".

          - `enabled: optional boolean or null`

            Whether this tool is enabled and available to Claude. Overrides the default_config setting.

          - `permission_policy: optional BetaManagedAgentsAlwaysAllowPolicy or BetaManagedAgentsAlwaysAskPolicy or BetaManagedAgentsAutoPolicy or null`

            Permission policy for this tool. Controls whether tool calls are auto-approved or require confirmation.

            - `BetaManagedAgentsAlwaysAllowPolicy object`

              Tool calls are automatically approved without user confirmation.

            - `BetaManagedAgentsAlwaysAskPolicy object`

              Tool calls require user confirmation before execution.

            - `BetaManagedAgentsAutoPolicy object`

              The server decides each tool call individually: it judges, from the tool, its input, and the session content so far, whether the call is safe to execute or high-risk, and evaluates it to allow when judged safe and to deny when judged high-risk. A call the server cannot reach a judgement on evaluates to ask, or for some causes to deny, for example when the organization is out of credits or has reached a spend limit.

        - `BetaManagedAgentsGlobToolConfigParams object`

          Configuration override for the glob tool.

          - `type: optional "glob"`

          - `name: "glob"`

            Must be "glob".

          - `enabled: optional boolean or null`

            Whether this tool is enabled and available to Claude. Overrides the default_config setting.

          - `permission_policy: optional BetaManagedAgentsAlwaysAllowPolicy or BetaManagedAgentsAlwaysAskPolicy or BetaManagedAgentsAutoPolicy or null`

            Permission policy for this tool. Controls whether tool calls are auto-approved or require confirmation.

            - `BetaManagedAgentsAlwaysAllowPolicy object`

              Tool calls are automatically approved without user confirmation.

            - `BetaManagedAgentsAlwaysAskPolicy object`

              Tool calls require user confirmation before execution.

            - `BetaManagedAgentsAutoPolicy object`

              The server decides each tool call individually: it judges, from the tool, its input, and the session content so far, whether the call is safe to execute or high-risk, and evaluates it to allow when judged safe and to deny when judged high-risk. A call the server cannot reach a judgement on evaluates to ask, or for some causes to deny, for example when the organization is out of credits or has reached a spend limit.

        - `BetaManagedAgentsGrepToolConfigParams object`

          Configuration override for the grep tool.

          - `type: optional "grep"`

          - `name: "grep"`

            Must be "grep".

          - `enabled: optional boolean or null`

            Whether this tool is enabled and available to Claude. Overrides the default_config setting.

          - `permission_policy: optional BetaManagedAgentsAlwaysAllowPolicy or BetaManagedAgentsAlwaysAskPolicy or BetaManagedAgentsAutoPolicy or null`

            Permission policy for this tool. Controls whether tool calls are auto-approved or require confirmation.

            - `BetaManagedAgentsAlwaysAllowPolicy object`

              Tool calls are automatically approved without user confirmation.

            - `BetaManagedAgentsAlwaysAskPolicy object`

              Tool calls require user confirmation before execution.

            - `BetaManagedAgentsAutoPolicy object`

              The server decides each tool call individually: it judges, from the tool, its input, and the session content so far, whether the call is safe to execute or high-risk, and evaluates it to allow when judged safe and to deny when judged high-risk. A call the server cannot reach a judgement on evaluates to ask, or for some causes to deny, for example when the organization is out of credits or has reached a spend limit.

        - `BetaManagedAgentsWebFetchToolConfigParams object`

          Configuration override for the web_fetch tool.

          - `type: optional "web_fetch"`

          - `name: "web_fetch"`

            Must be "web_fetch".

          - `allowed_domains: optional array of string`

            Only fetch URLs whose host is one of these domains or a subdomain of one. Each entry is a plain hostname like "docs.example.com" (no scheme, port, or path). At most 64 entries; an empty list is rejected (omit the field instead). Cannot be combined with blocked_domains.

          - `blocked_domains: optional array of string`

            Never fetch URLs whose host is one of these domains or a subdomain of one. Each entry is a plain hostname like "ads.example.com" (no scheme, port, or path). At most 64 entries; an empty list is rejected (omit the field instead). Cannot be combined with allowed_domains.

          - `enabled: optional boolean or null`

            Whether this tool is enabled and available to Claude. Overrides the default_config setting.

          - `max_content_tokens: optional number or null`

            Maximum number of tokens of fetched text content to include in context per call. Does not apply to binary content such as PDFs.

            format: int32

          - `permission_policy: optional BetaManagedAgentsAlwaysAllowPolicy or BetaManagedAgentsAlwaysAskPolicy or BetaManagedAgentsAutoPolicy or null`

            Permission policy for this tool. Controls whether tool calls are auto-approved or require confirmation.

            - `BetaManagedAgentsAlwaysAllowPolicy object`

              Tool calls are automatically approved without user confirmation.

            - `BetaManagedAgentsAlwaysAskPolicy object`

              Tool calls require user confirmation before execution.

            - `BetaManagedAgentsAutoPolicy object`

              The server decides each tool call individually: it judges, from the tool, its input, and the session content so far, whether the call is safe to execute or high-risk, and evaluates it to allow when judged safe and to deny when judged high-risk. A call the server cannot reach a judgement on evaluates to ask, or for some causes to deny, for example when the organization is out of credits or has reached a spend limit.

          - `url_sources: optional BetaManagedAgentsWebFetchURLSourcesParams or null`

            Which sources contribute URLs the tool may fetch. Omit to allow every source.

            - `client_tool_results: optional BetaManagedAgentsWebFetchURLSourceToolFilterParams or null`

              Which custom tools' results contribute URLs that may be fetched: "all" (the default), "none", or an only or except list. Each name in a list must be a custom tool in the same tools array.

              - `BetaManagedAgentsWebFetchURLSourceShorthand = "all" or "none"`

                String form of a url_sources value that has no field other than its type: "all" means {"type": "all"} and "none" means {"type": "none"}.

                - `"all"`

                - `"none"`

              - `BetaManagedAgentsWebFetchURLSourceToolFilter = BetaManagedAgentsWebFetchURLSourceAll or BetaManagedAgentsWebFetchURLSourceNone or BetaManagedAgentsWebFetchURLSourceOnly or BetaManagedAgentsWebFetchURLSourceExcept`

                Which tools' results contribute URLs that may be fetched.

                - `BetaManagedAgentsWebFetchURLSourceAll object`

                  Every URL from this source may be fetched. This is the default.

                  - `type: "all"`

                - `BetaManagedAgentsWebFetchURLSourceNone object`

                  This source contributes no URLs that may be fetched.

                  - `type: "none"`

                - `BetaManagedAgentsWebFetchURLSourceOnly object`

                  Only the named tools' results contribute URLs that may be fetched.

                  - `type: "only"`

                  - `tools: array of BetaManagedAgentsWebFetchURLSourceToolReference`

                    The tools whose results contribute. Between 1 and 128 entries, each with a different name. An empty list is rejected; use "none" to allow no tool's results.

                    - `type: "tool_reference"`

                      Must be "tool_reference".

                    - `name: string`

                      Name of the tool. Compared exactly, so upper and lower case letters are different.

                      minLength: 1, maxLength: 128

                - `BetaManagedAgentsWebFetchURLSourceExcept object`

                  Every tool's results contribute URLs that may be fetched, except the named tools' results.

                  - `type: "except"`

                  - `tools: array of BetaManagedAgentsWebFetchURLSourceToolReference`

                    The tools whose results do not contribute. Between 1 and 128 entries, each with a different name. An empty list is rejected; use "all" to leave out no tool's results.

                    - `type: "tool_reference"`

                      Must be "tool_reference".

                    - `name: string`

                      Name of the tool. Compared exactly, so upper and lower case letters are different.

                      minLength: 1, maxLength: 128

            - `server_tool_results: optional BetaManagedAgentsWebFetchURLSourceToolFilterParams or null`

              Which of the web_search and web_fetch tools' results contribute URLs that may be fetched: "all" (the default), "none", or an only or except list. Each name in a list must be "web_search" or "web_fetch".

            - `user_input: optional BetaManagedAgentsWebFetchURLSourceUserInputParams or null`

              Whether URLs in the text of user messages may be fetched: "all" (the default) or "none".

              - `BetaManagedAgentsWebFetchURLSourceShorthand = "all" or "none"`

                String form of a url_sources value that has no field other than its type: "all" means {"type": "all"} and "none" means {"type": "none"}.

              - `BetaManagedAgentsWebFetchURLSourceUserInput = BetaManagedAgentsWebFetchURLSourceAll or BetaManagedAgentsWebFetchURLSourceNone`

                Whether URLs in the text of user messages may be fetched.

                - `BetaManagedAgentsWebFetchURLSourceAll object`

                  Every URL from this source may be fetched. This is the default.

                - `BetaManagedAgentsWebFetchURLSourceNone object`

                  This source contributes no URLs that may be fetched.

        - `BetaManagedAgentsWebSearchToolConfigParams object`

          Configuration override for the web_search tool.

          - `type: optional "web_search"`

          - `name: "web_search"`

            Must be "web_search".

          - `allowed_domains: optional array of string`

            Only return search results whose host is one of these domains or a subdomain of one. Each entry is a plain hostname like "docs.example.com" (no scheme or port; an optional path suffix is accepted). At most 64 entries; an empty list is rejected (omit the field instead). Cannot be combined with blocked_domains.

          - `blocked_domains: optional array of string`

            Never return search results whose host is one of these domains or a subdomain of one. Each entry is a plain hostname like "ads.example.com" (no scheme or port; an optional path suffix is accepted). At most 64 entries; an empty list is rejected (omit the field instead). Cannot be combined with allowed_domains.

          - `enabled: optional boolean or null`

            Whether this tool is enabled and available to Claude. Overrides the default_config setting.

          - `permission_policy: optional BetaManagedAgentsAlwaysAllowPolicy or BetaManagedAgentsAlwaysAskPolicy or BetaManagedAgentsAutoPolicy or null`

            Permission policy for this tool. Controls whether tool calls are auto-approved or require confirmation.

            - `BetaManagedAgentsAlwaysAllowPolicy object`

              Tool calls are automatically approved without user confirmation.

            - `BetaManagedAgentsAlwaysAskPolicy object`

              Tool calls require user confirmation before execution.

            - `BetaManagedAgentsAutoPolicy object`

              The server decides each tool call individually: it judges, from the tool, its input, and the session content so far, whether the call is safe to execute or high-risk, and evaluates it to allow when judged safe and to deny when judged high-risk. A call the server cannot reach a judgement on evaluates to ask, or for some causes to deny, for example when the organization is out of credits or has reached a spend limit.

          - `user_location: optional BetaManagedAgentsUserLocation or null`

            Approximate user location for search result localization.

            - `type: "approximate"`

              Location precision. Only "approximate" is supported.

            - `city: optional string or null`

              City name.

              minLength: 1, maxLength: 255

            - `country: optional string or null`

              Two-letter ISO 3166-1 country code, uppercase.

              pattern: ^[A-Z]{2}$

            - `region: optional string or null`

              Region or state name.

              minLength: 1, maxLength: 255

            - `timezone: optional string or null`

              IANA timezone identifier, e.g. "America/Los_Angeles".

              minLength: 1, maxLength: 255

      - `default_config: optional BetaManagedAgentsAgentToolsetDefaultConfigParams or null`

        Default configuration applied to all tools in this set.

        - `enabled: optional boolean or null`

          Whether tools are enabled and available to Claude by default. Defaults to true if not specified.

        - `permission_policy: optional BetaManagedAgentsAlwaysAllowPolicy or BetaManagedAgentsAlwaysAskPolicy or BetaManagedAgentsAutoPolicy or null`

          Default permission policy for tools. Controls whether tool calls are auto-approved or require confirmation.

          - `BetaManagedAgentsAlwaysAllowPolicy object`

            Tool calls are automatically approved without user confirmation.

          - `BetaManagedAgentsAlwaysAskPolicy object`

            Tool calls require user confirmation before execution.

          - `BetaManagedAgentsAutoPolicy object`

            The server decides each tool call individually: it judges, from the tool, its input, and the session content so far, whether the call is safe to execute or high-risk, and evaluates it to allow when judged safe and to deny when judged high-risk. A call the server cannot reach a judgement on evaluates to ask, or for some causes to deny, for example when the organization is out of credits or has reached a spend limit.

    - `BetaManagedAgentsMCPToolsetParams object`

      Configuration for tools from an MCP server defined in `mcp_servers`.

      - `type: "mcp_toolset"`

      - `mcp_server_name: string`

        Name of the MCP server. Must match a server name from the mcp_servers array. 1-255 characters.

        minLength: 1, maxLength: 255

      - `configs: optional array of BetaManagedAgentsMCPToolConfigParams`

        Per-tool configuration overrides.

        - `name: string`

          Name of the MCP tool to configure. 1-128 characters.

          minLength: 1, maxLength: 128

        - `enabled: optional boolean or null`

          Whether this tool is enabled. Overrides the `default_config` setting.

        - `permission_policy: optional BetaManagedAgentsAlwaysAllowPolicy or BetaManagedAgentsAlwaysAskPolicy or BetaManagedAgentsAutoPolicy or null`

          Permission policy for this tool. Overrides the `default_config` setting.

          - `BetaManagedAgentsAlwaysAllowPolicy object`

            Tool calls are automatically approved without user confirmation.

          - `BetaManagedAgentsAlwaysAskPolicy object`

            Tool calls require user confirmation before execution.

          - `BetaManagedAgentsAutoPolicy object`

            The server decides each tool call individually: it judges, from the tool, its input, and the session content so far, whether the call is safe to execute or high-risk, and evaluates it to allow when judged safe and to deny when judged high-risk. A call the server cannot reach a judgement on evaluates to ask, or for some causes to deny, for example when the organization is out of credits or has reached a spend limit.

      - `default_config: optional BetaManagedAgentsMCPToolsetDefaultConfigParams or null`

        Default configuration for all tools from this server.

        - `enabled: optional boolean or null`

          Whether tools are enabled by default. Defaults to true if not specified.

        - `permission_policy: optional BetaManagedAgentsAlwaysAllowPolicy or BetaManagedAgentsAlwaysAskPolicy or BetaManagedAgentsAutoPolicy or null`

          Default permission policy for tools from this server.

          - `BetaManagedAgentsAlwaysAllowPolicy object`

            Tool calls are automatically approved without user confirmation.

          - `BetaManagedAgentsAlwaysAskPolicy object`

            Tool calls require user confirmation before execution.

          - `BetaManagedAgentsAutoPolicy object`

            The server decides each tool call individually: it judges, from the tool, its input, and the session content so far, whether the call is safe to execute or high-risk, and evaluates it to allow when judged safe and to deny when judged high-risk. A call the server cannot reach a judgement on evaluates to ask, or for some causes to deny, for example when the organization is out of credits or has reached a spend limit.

    - `BetaManagedAgentsCustomToolParams object`

      A custom tool that the API client runs rather than the agent. Calls reach the client as `agent.custom_tool_use` events, and each event says what the client does next. The tool's `permission_policy` sets how the server decides each call: it allows the call (`always_allow`), asks for a `user.tool_confirmation` first (`always_ask`), or judges each call and can allow it, ask or refuse it (`auto`).

      - `type: "custom"`

      - `description: string`

        Description of what the tool does, shown to the agent to help it decide when to use the tool.

        minLength: 1

      - `input_schema: BetaManagedAgentsCustomToolInputSchema`

        JSON Schema defining the expected input parameters for the tool.

        - `type: "object"`

        - `properties: optional map[unknown] or null`

        - `required: optional array of string or null`

      - `name: string`

        Unique name for the tool. 1-128 characters; letters, digits, underscores, and hyphens.

        minLength: 1, maxLength: 128, pattern: ^[a-zA-Z0-9_-]{1,128}$

      - `permission_policy: optional BetaManagedAgentsAlwaysAllowPolicy or BetaManagedAgentsAlwaysAskPolicy or BetaManagedAgentsAutoPolicy or null`

        Permission policy for this tool, evaluated by the server for each call. The decision is in `evaluated_permission` on the call's `agent.custom_tool_use` event. On allow the client runs the tool and sends `user.custom_tool_result`. On ask the client first answers with `user.tool_confirmation` naming the event id and, if it allowed the call, runs the tool and sends `user.custom_tool_result` for the same id. On deny the client does not run the tool: the server closes the call with an error result itself, any result the client sends for that id has no effect, and the agent continues. Defaults to always_allow.

        - `BetaManagedAgentsAlwaysAllowPolicy object`

          Tool calls are automatically approved without user confirmation.

        - `BetaManagedAgentsAlwaysAskPolicy object`

          Tool calls require user confirmation before execution.

        - `BetaManagedAgentsAutoPolicy object`

          The server decides each tool call individually: it judges, from the tool, its input, and the session content so far, whether the call is safe to execute or high-risk, and evaluates it to allow when judged safe and to deny when judged high-risk. A call the server cannot reach a judgement on evaluates to ask, or for some causes to deny, for example when the organization is out of credits or has reached a spend limit.

- `budget: optional BetaManagedAgentsBudgetLimit or null`

  Enforced spend ceiling for the session. Set an object to replace the budget of a session that was created with one, or `null` to remove it; omit to preserve. A budget cannot be added to a session created without one (rejected with reason `budget_create_only`), and a removed budget cannot be re-added. Allowed in any non-terminated status. Lowering `max_list_cost` to at or below the session's consumed list cost is rejected with reason `budget_not_raised`, and every model the session can run must have a public list price or the request is rejected with reason `model_not_budgetable`.

  - `type: "limit"`

  - `max_list_cost: BetaMonetaryAmount`

    Maximum list cost the session may accrue. List price is used regardless of any negotiated discount, so the cap fires at or before the actual charge.

    - `amount: string`

      Amount in minor units of the currency, as an integer decimal string with no leading zeros: "2500" is $25.00 and "50" is fifty cents. A string rather than a number so no float rounding is ever applied.

      maxLength: 19, pattern: ^(0|[1-9]\d*)$

    - `currency: BetaCurrency`

      Uppercase ISO-4217 currency code. `USD` is the only currency currently supported; the accepted set is closed and grows only when a new currency is priced.

- `metadata: optional map[string] or null`

  Metadata patch. Set a key to a string to upsert it, or to null to delete it. Omit the field to preserve.

- `title: optional string or null`

  Human-readable session title.

  minLength: 1, maxLength: 500

- `vault_ids: optional array of string`

  Vault IDs (`vlt_*`) to attach to the session. Not yet supported; requests setting this field are rejected. Reserved for future use.

#### Returns

- `BetaManagedAgentsSession object`

  A Managed Agents `session`.

  - `type: "session"`

  - `id: string`

  - `agent: BetaManagedAgentsSessionAgent`

    Resolved `agent` definition for a `session`. Snapshot of the `agent` at `session` creation time.

    - `type: "agent"`

    - `id: string`

    - `description: string or null`

    - `execution_identity: BetaManagedAgentsExecutionIdentity`

      Execution principal snapshotted from the agent at session creation. Always present; `{"type": "service_account"}` when runs carry no customer-named principal.

      - `BetaManagedAgentsAWSRoleExecutionIdentity object`

        An AWS IAM role principal as returned in API responses.

        - `type: "aws_role"`

        - `role_arn: string`

          The IAM role's ARN.

      - `BetaManagedAgentsServiceAccountExecutionIdentity object`

        The Anthropic-managed service account as returned in API responses.

        - `type: "service_account"`

    - `mcp_servers: array of BetaManagedAgentsMCPServerURLDefinition`

      - `type: "url"`

      - `name: string`

      - `url: string`

    - `model: BetaManagedAgentsModelConfig`

      Model identifier and configuration.

      - `id: BetaManagedAgentsModel`

        The model that will power your agent.

        See [models](https://docs.anthropic.com/en/docs/models-overview) for additional details and options.

        - `"claude-opus-5-6"`

          Powerful intelligence for coding, knowledge work, and long-running agents

        - `"claude-sonnet-5-6"`

          Efficient model for coding and agents

        - `"claude-fable-5-2"`

          Built for the most ambitious work in coding, enterprise workflows, and the sciences

        - `"claude-haiku-5-5"`

          Fastest model for high-volume, real-time tasks

        - `"claude-sonnet-5-5"`

          Efficient model for coding and agents

        - `"claude-opus-5-5"`

          Powerful intelligence for coding, knowledge work, and long-running agents

        - `"claude-fable-5-1"`

          Frontier intelligence for ambitious tasks across coding, scientific discovery, and enterprise workflows

        - `"claude-sonnet-5"`

          Efficient model for coding and agents

        - `"claude-fable-5"`

          Next generation of intelligence for the hardest knowledge work and coding problems

        - `"claude-opus-5"`

          Powerful intelligence for long-running agents and coding

        - `"claude-opus-4-8"`

          Powerful intelligence for long-running agents and coding

        - `"claude-opus-4-7"`

          Powerful intelligence for long-running agents and coding

        - `"claude-opus-4-6"`

          Powerful intelligence for long-running agents and coding

        - `"claude-sonnet-4-6"`

          Best combination of speed and intelligence

        - `"claude-haiku-4-5"`

        - `"claude-haiku-4-5-20251001"`

        - `"claude-opus-4-5"`

          **Deprecated**: Will reach end-of-life on January 22, 2027. Please migrate to claude-opus-5-5. Visit https://docs.anthropic.com/en/docs/resources/model-deprecations for more information.

          Powerful intelligence for long-running agents and coding

        - `"claude-opus-4-5-20251101"`

          **Deprecated**: Will reach end-of-life on January 22, 2027. Please migrate to claude-opus-5-5. Visit https://docs.anthropic.com/en/docs/resources/model-deprecations for more information.

          Powerful intelligence for long-running agents and coding

        - `string`

      - `effort: optional BetaManagedAgentsEffortLow or BetaManagedAgentsEffortMedium or BetaManagedAgentsEffortHigh or 2 more`

        How hard Claude works on each inference call. One of `low`, `medium`, `high`, `xhigh`, `max`. Always present; resolved to the per-model default at save time when not supplied.

        - `BetaManagedAgentsEffortLow object`

          Low effort. Favors latency over reasoning depth.

          - `type: "low"`

        - `BetaManagedAgentsEffortMedium object`

          Medium effort. Balances latency and reasoning depth.

          - `type: "medium"`

        - `BetaManagedAgentsEffortHigh object`

          High effort. Favors reasoning depth.

          - `type: "high"`

        - `BetaManagedAgentsEffortXHigh object`

          Extra-high effort. Not all models accept this level.

          - `type: "xhigh"`

        - `BetaManagedAgentsEffortMax object`

          Maximum effort. Favors reasoning depth over latency.

          - `type: "max"`

      - `inference_geo: optional string`

        Geographic region for model inference. When unset, requests fall through to the workspace's default_inference_geo.

      - `speed: optional "standard" or "fast"`

        Inference speed mode. `fast` provides significantly faster output token generation at premium pricing. Defaults to `standard`. Not all models support `fast`; invalid combinations are rejected at create time.

        - `"standard"`

        - `"fast"`

    - `multiagent: BetaManagedAgentsSessionMultiagent or null`

      Resolved multiagent orchestration configuration. Null when the agent is single-threaded.

      - `BetaManagedAgentsSessionMultiagentCoordinator object`

        Resolved coordinator topology with full agent definitions for each roster member.

        - `type: "coordinator"`

        - `agents: array of BetaManagedAgentsSessionThreadAgent or BetaManagedAgentsAdvisor`

          Full `agent` definitions the coordinator may spawn as session threads.

          - `BetaManagedAgentsSessionThreadAgent object`

            Resolved `agent` definition for a single `session_thread`. Snapshot of the agent at thread creation time. The multiagent roster is not repeated here; read it from `Session.agent`.

            - `type: "agent"`

            - `id: string`

            - `description: string or null`

            - `execution_identity: BetaManagedAgentsExecutionIdentity`

              Execution principal snapshotted from the agent at session creation. Always present; `{"type": "service_account"}` when runs carry no customer-named principal.

            - `mcp_servers: array of BetaManagedAgentsMCPServerURLDefinition`

              - `type: "url"`

              - `name: string`

              - `url: string`

            - `model: BetaManagedAgentsModelConfig`

              Model identifier and configuration.

            - `name: string`

            - `skills: array of BetaManagedAgentsAnthropicSkill or BetaManagedAgentsCustomSkill`

              - `BetaManagedAgentsAnthropicSkill object`

                A resolved Anthropic-managed skill.

                - `type: "anthropic"`

                - `skill_id: string`

                - `version: string`

              - `BetaManagedAgentsCustomSkill object`

                A resolved user-created custom skill.

                - `type: "custom"`

                - `skill_id: string`

                - `version: string`

            - `system: string or null`

            - `tools: array of BetaManagedAgentsAgentToolset20260401 or BetaManagedAgentsMCPToolset or BetaManagedAgentsCustomTool`

              - `BetaManagedAgentsAgentToolset20260401 object`

                - `type: "agent_toolset_20260401"`

                - `configs: array of BetaManagedAgentsAgentToolConfig`

                  - `BetaManagedAgentsBashToolConfig object`

                    Configuration for the bash tool.

                    - `type: "bash"`

                    - `enabled: boolean`

                    - `name: "bash"`

                    - `permission_policy: BetaManagedAgentsAlwaysAllowPolicy or BetaManagedAgentsAlwaysAskPolicy or BetaManagedAgentsAutoPolicy`

                      Permission policy for tool execution.

                      - `BetaManagedAgentsAlwaysAllowPolicy object`

                        Tool calls are automatically approved without user confirmation.

                        - `type: "always_allow"`

                      - `BetaManagedAgentsAlwaysAskPolicy object`

                        Tool calls require user confirmation before execution.

                        - `type: "always_ask"`

                      - `BetaManagedAgentsAutoPolicy object`

                        The server decides each tool call individually: it judges, from the tool, its input, and the session content so far, whether the call is safe to execute or high-risk, and evaluates it to allow when judged safe and to deny when judged high-risk. A call the server cannot reach a judgement on evaluates to ask, or for some causes to deny, for example when the organization is out of credits or has reached a spend limit.

                        - `type: "auto"`

                  - `BetaManagedAgentsEditToolConfig object`

                    Configuration for the edit tool.

                    - `type: "edit"`

                    - `enabled: boolean`

                    - `name: "edit"`

                    - `permission_policy: BetaManagedAgentsAlwaysAllowPolicy or BetaManagedAgentsAlwaysAskPolicy or BetaManagedAgentsAutoPolicy`

                      Permission policy for tool execution.

                      - `BetaManagedAgentsAlwaysAllowPolicy object`

                        Tool calls are automatically approved without user confirmation.

                      - `BetaManagedAgentsAlwaysAskPolicy object`

                        Tool calls require user confirmation before execution.

                      - `BetaManagedAgentsAutoPolicy object`

                        The server decides each tool call individually: it judges, from the tool, its input, and the session content so far, whether the call is safe to execute or high-risk, and evaluates it to allow when judged safe and to deny when judged high-risk. A call the server cannot reach a judgement on evaluates to ask, or for some causes to deny, for example when the organization is out of credits or has reached a spend limit.

                  - `BetaManagedAgentsReadToolConfig object`

                    Configuration for the read tool.

                    - `type: "read"`

                    - `enabled: boolean`

                    - `name: "read"`

                    - `permission_policy: BetaManagedAgentsAlwaysAllowPolicy or BetaManagedAgentsAlwaysAskPolicy or BetaManagedAgentsAutoPolicy`

                      Permission policy for tool execution.

                      - `BetaManagedAgentsAlwaysAllowPolicy object`

                        Tool calls are automatically approved without user confirmation.

                      - `BetaManagedAgentsAlwaysAskPolicy object`

                        Tool calls require user confirmation before execution.

                      - `BetaManagedAgentsAutoPolicy object`

                        The server decides each tool call individually: it judges, from the tool, its input, and the session content so far, whether the call is safe to execute or high-risk, and evaluates it to allow when judged safe and to deny when judged high-risk. A call the server cannot reach a judgement on evaluates to ask, or for some causes to deny, for example when the organization is out of credits or has reached a spend limit.

                  - `BetaManagedAgentsWriteToolConfig object`

                    Configuration for the write tool.

                    - `type: "write"`

                    - `enabled: boolean`

                    - `name: "write"`

                    - `permission_policy: BetaManagedAgentsAlwaysAllowPolicy or BetaManagedAgentsAlwaysAskPolicy or BetaManagedAgentsAutoPolicy`

                      Permission policy for tool execution.

                      - `BetaManagedAgentsAlwaysAllowPolicy object`

                        Tool calls are automatically approved without user confirmation.

                      - `BetaManagedAgentsAlwaysAskPolicy object`

                        Tool calls require user confirmation before execution.

                      - `BetaManagedAgentsAutoPolicy object`

                        The server decides each tool call individually: it judges, from the tool, its input, and the session content so far, whether the call is safe to execute or high-risk, and evaluates it to allow when judged safe and to deny when judged high-risk. A call the server cannot reach a judgement on evaluates to ask, or for some causes to deny, for example when the organization is out of credits or has reached a spend limit.

                  - `BetaManagedAgentsGlobToolConfig object`

                    Configuration for the glob tool.

                    - `type: "glob"`

                    - `enabled: boolean`

                    - `name: "glob"`

                    - `permission_policy: BetaManagedAgentsAlwaysAllowPolicy or BetaManagedAgentsAlwaysAskPolicy or BetaManagedAgentsAutoPolicy`

                      Permission policy for tool execution.

                      - `BetaManagedAgentsAlwaysAllowPolicy object`

                        Tool calls are automatically approved without user confirmation.

                      - `BetaManagedAgentsAlwaysAskPolicy object`

                        Tool calls require user confirmation before execution.

                      - `BetaManagedAgentsAutoPolicy object`

                        The server decides each tool call individually: it judges, from the tool, its input, and the session content so far, whether the call is safe to execute or high-risk, and evaluates it to allow when judged safe and to deny when judged high-risk. A call the server cannot reach a judgement on evaluates to ask, or for some causes to deny, for example when the organization is out of credits or has reached a spend limit.

                  - `BetaManagedAgentsGrepToolConfig object`

                    Configuration for the grep tool.

                    - `type: "grep"`

                    - `enabled: boolean`

                    - `name: "grep"`

                    - `permission_policy: BetaManagedAgentsAlwaysAllowPolicy or BetaManagedAgentsAlwaysAskPolicy or BetaManagedAgentsAutoPolicy`

                      Permission policy for tool execution.

                      - `BetaManagedAgentsAlwaysAllowPolicy object`

                        Tool calls are automatically approved without user confirmation.

                      - `BetaManagedAgentsAlwaysAskPolicy object`

                        Tool calls require user confirmation before execution.

                      - `BetaManagedAgentsAutoPolicy object`

                        The server decides each tool call individually: it judges, from the tool, its input, and the session content so far, whether the call is safe to execute or high-risk, and evaluates it to allow when judged safe and to deny when judged high-risk. A call the server cannot reach a judgement on evaluates to ask, or for some causes to deny, for example when the organization is out of credits or has reached a spend limit.

                  - `BetaManagedAgentsWebFetchToolConfig object`

                    Configuration for the web_fetch tool.

                    - `type: "web_fetch"`

                    - `enabled: boolean`

                    - `name: "web_fetch"`

                    - `permission_policy: BetaManagedAgentsAlwaysAllowPolicy or BetaManagedAgentsAlwaysAskPolicy or BetaManagedAgentsAutoPolicy`

                      Permission policy for tool execution.

                      - `BetaManagedAgentsAlwaysAllowPolicy object`

                        Tool calls are automatically approved without user confirmation.

                      - `BetaManagedAgentsAlwaysAskPolicy object`

                        Tool calls require user confirmation before execution.

                      - `BetaManagedAgentsAutoPolicy object`

                        The server decides each tool call individually: it judges, from the tool, its input, and the session content so far, whether the call is safe to execute or high-risk, and evaluates it to allow when judged safe and to deny when judged high-risk. A call the server cannot reach a judgement on evaluates to ask, or for some causes to deny, for example when the organization is out of credits or has reached a spend limit.

                    - `url_sources: BetaManagedAgentsWebFetchURLSources or null`

                      Which sources contribute URLs the tool may fetch, always in the object form. Null when not set, which allows every source.

                      - `client_tool_results: BetaManagedAgentsWebFetchURLSourceToolFilter or null`

                        Which custom tools' results contribute URLs that may be fetched. Null when not set, which allows every custom tool's results.

                        - `BetaManagedAgentsWebFetchURLSourceAll object`

                          Every URL from this source may be fetched. This is the default.

                          - `type: "all"`

                        - `BetaManagedAgentsWebFetchURLSourceNone object`

                          This source contributes no URLs that may be fetched.

                          - `type: "none"`

                        - `BetaManagedAgentsWebFetchURLSourceOnly object`

                          Only the named tools' results contribute URLs that may be fetched.

                          - `type: "only"`

                          - `tools: array of BetaManagedAgentsWebFetchURLSourceToolReference`

                            The tools whose results contribute. Between 1 and 128 entries, each with a different name. An empty list is rejected; use "none" to allow no tool's results.

                            - `type: "tool_reference"`

                              Must be "tool_reference".

                            - `name: string`

                              Name of the tool. Compared exactly, so upper and lower case letters are different.

                              minLength: 1, maxLength: 128

                        - `BetaManagedAgentsWebFetchURLSourceExcept object`

                          Every tool's results contribute URLs that may be fetched, except the named tools' results.

                          - `type: "except"`

                          - `tools: array of BetaManagedAgentsWebFetchURLSourceToolReference`

                            The tools whose results do not contribute. Between 1 and 128 entries, each with a different name. An empty list is rejected; use "all" to leave out no tool's results.

                            - `type: "tool_reference"`

                              Must be "tool_reference".

                            - `name: string`

                              Name of the tool. Compared exactly, so upper and lower case letters are different.

                              minLength: 1, maxLength: 128

                      - `server_tool_results: BetaManagedAgentsWebFetchURLSourceToolFilter or null`

                        Which of the web_search and web_fetch tools' results contribute URLs that may be fetched. Null when not set, which allows both.

                      - `user_input: BetaManagedAgentsWebFetchURLSourceUserInput or null`

                        Whether URLs in the text of user messages may be fetched. Null when not set, which allows them.

                        - `BetaManagedAgentsWebFetchURLSourceAll object`

                          Every URL from this source may be fetched. This is the default.

                        - `BetaManagedAgentsWebFetchURLSourceNone object`

                          This source contributes no URLs that may be fetched.

                    - `allowed_domains: optional array of string`

                    - `blocked_domains: optional array of string`

                    - `max_content_tokens: optional number or null`

                      format: int32

                  - `BetaManagedAgentsWebSearchToolConfig object`

                    Configuration for the web_search tool.

                    - `type: "web_search"`

                    - `enabled: boolean`

                    - `name: "web_search"`

                    - `permission_policy: BetaManagedAgentsAlwaysAllowPolicy or BetaManagedAgentsAlwaysAskPolicy or BetaManagedAgentsAutoPolicy`

                      Permission policy for tool execution.

                      - `BetaManagedAgentsAlwaysAllowPolicy object`

                        Tool calls are automatically approved without user confirmation.

                      - `BetaManagedAgentsAlwaysAskPolicy object`

                        Tool calls require user confirmation before execution.

                      - `BetaManagedAgentsAutoPolicy object`

                        The server decides each tool call individually: it judges, from the tool, its input, and the session content so far, whether the call is safe to execute or high-risk, and evaluates it to allow when judged safe and to deny when judged high-risk. A call the server cannot reach a judgement on evaluates to ask, or for some causes to deny, for example when the organization is out of credits or has reached a spend limit.

                    - `allowed_domains: optional array of string`

                    - `blocked_domains: optional array of string`

                    - `user_location: optional BetaManagedAgentsUserLocation or null`

                      Approximate user location for search result localization.

                      - `type: "approximate"`

                        Location precision. Only "approximate" is supported.

                      - `city: optional string or null`

                        City name.

                        minLength: 1, maxLength: 255

                      - `country: optional string or null`

                        Two-letter ISO 3166-1 country code, uppercase.

                        pattern: ^[A-Z]{2}$

                      - `region: optional string or null`

                        Region or state name.

                        minLength: 1, maxLength: 255

                      - `timezone: optional string or null`

                        IANA timezone identifier, e.g. "America/Los_Angeles".

                        minLength: 1, maxLength: 255

                - `default_config: BetaManagedAgentsAgentToolsetDefaultConfig`

                  Resolved default configuration for agent tools.

                  - `enabled: boolean`

                  - `permission_policy: BetaManagedAgentsAlwaysAllowPolicy or BetaManagedAgentsAlwaysAskPolicy or BetaManagedAgentsAutoPolicy`

                    Permission policy for tool execution.

                    - `BetaManagedAgentsAlwaysAllowPolicy object`

                      Tool calls are automatically approved without user confirmation.

                    - `BetaManagedAgentsAlwaysAskPolicy object`

                      Tool calls require user confirmation before execution.

                    - `BetaManagedAgentsAutoPolicy object`

                      The server decides each tool call individually: it judges, from the tool, its input, and the session content so far, whether the call is safe to execute or high-risk, and evaluates it to allow when judged safe and to deny when judged high-risk. A call the server cannot reach a judgement on evaluates to ask, or for some causes to deny, for example when the organization is out of credits or has reached a spend limit.

              - `BetaManagedAgentsMCPToolset object`

                - `type: "mcp_toolset"`

                - `configs: array of BetaManagedAgentsMCPToolConfig`

                  - `enabled: boolean`

                  - `name: string`

                  - `permission_policy: BetaManagedAgentsAlwaysAllowPolicy or BetaManagedAgentsAlwaysAskPolicy or BetaManagedAgentsAutoPolicy`

                    Permission policy for tool execution.

                    - `BetaManagedAgentsAlwaysAllowPolicy object`

                      Tool calls are automatically approved without user confirmation.

                    - `BetaManagedAgentsAlwaysAskPolicy object`

                      Tool calls require user confirmation before execution.

                    - `BetaManagedAgentsAutoPolicy object`

                      The server decides each tool call individually: it judges, from the tool, its input, and the session content so far, whether the call is safe to execute or high-risk, and evaluates it to allow when judged safe and to deny when judged high-risk. A call the server cannot reach a judgement on evaluates to ask, or for some causes to deny, for example when the organization is out of credits or has reached a spend limit.

                - `default_config: BetaManagedAgentsMCPToolsetDefaultConfig`

                  Resolved default configuration for all tools from an MCP server.

                  - `enabled: boolean`

                  - `permission_policy: BetaManagedAgentsAlwaysAllowPolicy or BetaManagedAgentsAlwaysAskPolicy or BetaManagedAgentsAutoPolicy`

                    Permission policy for tool execution.

                    - `BetaManagedAgentsAlwaysAllowPolicy object`

                      Tool calls are automatically approved without user confirmation.

                    - `BetaManagedAgentsAlwaysAskPolicy object`

                      Tool calls require user confirmation before execution.

                    - `BetaManagedAgentsAutoPolicy object`

                      The server decides each tool call individually: it judges, from the tool, its input, and the session content so far, whether the call is safe to execute or high-risk, and evaluates it to allow when judged safe and to deny when judged high-risk. A call the server cannot reach a judgement on evaluates to ask, or for some causes to deny, for example when the organization is out of credits or has reached a spend limit.

                - `mcp_server_name: string`

              - `BetaManagedAgentsCustomTool object`

                A custom tool as returned in API responses.

                - `type: "custom"`

                - `description: string`

                - `input_schema: BetaManagedAgentsCustomToolInputSchema`

                  JSON Schema for custom tool input parameters.

                  - `type: "object"`

                  - `properties: optional map[unknown] or null`

                  - `required: optional array of string or null`

                - `name: string`

                - `permission_policy: optional BetaManagedAgentsAlwaysAllowPolicy or BetaManagedAgentsAlwaysAskPolicy or BetaManagedAgentsAutoPolicy`

                  Permission policy for this tool. Can be absent when none was set, which means always_allow.

                  - `BetaManagedAgentsAlwaysAllowPolicy object`

                    Tool calls are automatically approved without user confirmation.

                  - `BetaManagedAgentsAlwaysAskPolicy object`

                    Tool calls require user confirmation before execution.

                  - `BetaManagedAgentsAutoPolicy object`

                    The server decides each tool call individually: it judges, from the tool, its input, and the session content so far, whether the call is safe to execute or high-risk, and evaluates it to allow when judged safe and to deny when judged high-risk. A call the server cannot reach a judgement on evaluates to ask, or for some causes to deny, for example when the organization is out of credits or has reached a spend limit.

            - `version: number`

              format: int32

          - `BetaManagedAgentsAdvisor object`

            Platform advisor roster entry: a model the session's primary thread may consult mid-turn.

            - `type: "advisor"`

            - `model: string`

              The advisor model id.

      - `BetaManagedAgentsSessionMultiagent20261001 object`

        Resolved multiagent configuration with three members, as copied to the `session` at creation.

        - `type: "multiagent_20261001"`

        - `advisor: BetaManagedAgentsMultiagentAdvisor`

          Whether the session's primary thread can consult an advisor model.

          - `BetaManagedAgentsMultiagentAdvisorEnabled object`

            The session's primary thread can consult `model` mid-turn.

            - `type: "enabled"`

            - `model: string`

              The advisor model id.

          - `BetaManagedAgentsMultiagentAdvisorDisabled object`

            The agent has no advisor.

            - `type: "disabled"`

        - `subagents: BetaManagedAgentsSessionMultiagentSubagents`

          Whether the agent can spawn session threads.

          - `BetaManagedAgentsSessionMultiagentSubagentsEnabled object`

            The agent can spawn session threads.

            - `type: "enabled"`

            - `inline_agents: BetaManagedAgentsMultiagentInlineAgents`

              Whether the agent can define inline agents, which are not saved, when it spawns session threads.

              - `BetaManagedAgentsMultiagentInlineAgentsEnabled object`

                The agent can define inline agents.

                - `type: "enabled"`

              - `BetaManagedAgentsMultiagentInlineAgentsDisabled object`

                The agent cannot define inline agents.

                - `type: "disabled"`

            - `predefined_agents: array of BetaManagedAgentsSessionThreadAgent`

              Full `agent` definitions of the predefined agents, which are saved agents that this agent can spawn as session threads.

              - `type: "agent"`

              - `id: string`

              - `description: string or null`

              - `execution_identity: BetaManagedAgentsExecutionIdentity`

                Execution principal snapshotted from the agent at session creation. Always present; `{"type": "service_account"}` when runs carry no customer-named principal.

              - `mcp_servers: array of BetaManagedAgentsMCPServerURLDefinition`

              - `model: BetaManagedAgentsModelConfig`

                Model identifier and configuration.

              - `name: string`

              - `skills: array of BetaManagedAgentsAnthropicSkill or BetaManagedAgentsCustomSkill`

              - `system: string or null`

              - `tools: array of BetaManagedAgentsAgentToolset20260401 or BetaManagedAgentsMCPToolset or BetaManagedAgentsCustomTool`

              - `version: number`

                format: int32

          - `BetaManagedAgentsMultiagentSubagentsDisabled object`

            The agent cannot spawn session threads.

            - `type: "disabled"`

        - `workflows: BetaManagedAgentsSessionMultiagentWorkflows`

          Whether the agent can start workflow runs.

          - `BetaManagedAgentsSessionMultiagentWorkflowsEnabled object`

            The agent can start workflow runs.

            - `type: "enabled"`

            - `inline_agents: BetaManagedAgentsMultiagentInlineAgents`

              Whether a run's plan can define inline agents, which are not saved.

            - `predefined_agents: array of BetaManagedAgentsSessionThreadAgent`

              Full `agent` definitions of the predefined agents, which are saved agents that a run's plan can use.

              - `type: "agent"`

              - `id: string`

              - `description: string or null`

              - `execution_identity: BetaManagedAgentsExecutionIdentity`

                Execution principal snapshotted from the agent at session creation. Always present; `{"type": "service_account"}` when runs carry no customer-named principal.

              - `mcp_servers: array of BetaManagedAgentsMCPServerURLDefinition`

              - `model: BetaManagedAgentsModelConfig`

                Model identifier and configuration.

              - `name: string`

              - `skills: array of BetaManagedAgentsAnthropicSkill or BetaManagedAgentsCustomSkill`

              - `system: string or null`

              - `tools: array of BetaManagedAgentsAgentToolset20260401 or BetaManagedAgentsMCPToolset or BetaManagedAgentsCustomTool`

              - `version: number`

                format: int32

          - `BetaManagedAgentsMultiagentWorkflowsDisabled object`

            The agent cannot start workflow runs.

            - `type: "disabled"`

    - `name: string`

    - `skills: array of BetaManagedAgentsAnthropicSkill or BetaManagedAgentsCustomSkill`

      - `BetaManagedAgentsAnthropicSkill object`

        A resolved Anthropic-managed skill.

      - `BetaManagedAgentsCustomSkill object`

        A resolved user-created custom skill.

    - `system: string or null`

    - `tools: array of BetaManagedAgentsAgentToolset20260401 or BetaManagedAgentsMCPToolset or BetaManagedAgentsCustomTool`

      - `BetaManagedAgentsAgentToolset20260401 object`

      - `BetaManagedAgentsMCPToolset object`

      - `BetaManagedAgentsCustomTool object`

        A custom tool as returned in API responses.

    - `version: number`

      format: int32

  - `archived_at: string or null`

    When the session was archived. Null if not archived.

    format: date-time

  - `async_tools: BetaManagedAgentsSessionAsyncTools`

    Whether the agent can keep working and respond to messages while its tool calls run.

    - `BetaManagedAgentsSessionAsyncToolsEnabled object`

      The agent can keep working while its tool calls run.

      - `type: "enabled"`

    - `BetaManagedAgentsSessionAsyncToolsDisabled object`

      The agent waits for the results of its tool calls before resuming work.

      - `type: "disabled"`

  - `budget: BetaManagedAgentsBudgetLimit or null`

    The session's enforced spend ceiling, or null when no budget is set.

    - `type: "limit"`

    - `max_list_cost: BetaMonetaryAmount`

      Maximum list cost the session may accrue. List price is used regardless of any negotiated discount, so the cap fires at or before the actual charge.

      - `amount: string`

        Amount in minor units of the currency, as an integer decimal string with no leading zeros: "2500" is $25.00 and "50" is fifty cents. A string rather than a number so no float rounding is ever applied.

        maxLength: 19, pattern: ^(0|[1-9]\d*)$

      - `currency: BetaCurrency`

        Uppercase ISO-4217 currency code. `USD` is the only currency currently supported; the accepted set is closed and grows only when a new currency is priced.

  - `created_at: string`

    A timestamp in RFC 3339 format

    format: date-time

  - `environment_id: string`

  - `metadata: map[string]`

  - `outcome_evaluations: array of BetaManagedAgentsOutcomeEvaluationResource`

    Per-outcome evaluation state. One entry per `define_outcome` event sent to the session.

    - `type: "outcome_evaluation"`

    - `completed_at: string or null`

      When the outcome reached a terminal result. Null while `pending`/`running`/`evaluating`.

      format: date-time

    - `description: string`

      What the agent should produce.

    - `explanation: string or null`

      Grader's verdict text from the most recent evaluation. For `satisfied`, explains why criteria are met; for `needs_revision` (intermediate), what's missing; for `failed`, why unrecoverable.

    - `iteration: number`

      0-indexed revision cycle the outcome is currently on.

      format: int32

    - `outcome_id: string`

      Server-generated outc_ ID for this outcome.

    - `result: string`

      Current evaluation state. `pending` before the agent begins work; `running` while producing or revising; `evaluating` while the grader scores; `satisfied`/`max_iterations_reached`/`failed`/`interrupted` are terminal.

  - `resources: array of BetaManagedAgentsSessionResource`

    - `BetaManagedAgentsGitHubRepositoryResource object`

      - `type: "github_repository"`

      - `id: string`

      - `created_at: string`

        A timestamp in RFC 3339 format

        format: date-time

      - `mount_path: string`

      - `updated_at: string`

        A timestamp in RFC 3339 format

        format: date-time

      - `url: string`

      - `checkout: optional BetaManagedAgentsBranchCheckout or BetaManagedAgentsCommitCheckout or null`

        - `BetaManagedAgentsBranchCheckout object`

          - `type: "branch"`

          - `name: string`

            Branch name to check out.

            minLength: 1, maxLength: 255

        - `BetaManagedAgentsCommitCheckout object`

          - `type: "commit"`

          - `sha: string`

            Full commit SHA to check out.

            minLength: 7, maxLength: 64, pattern: ^[0-9a-fA-F]+$

    - `BetaManagedAgentsFileResource object`

      - `type: "file"`

      - `id: string`

      - `created_at: string`

        A timestamp in RFC 3339 format

        format: date-time

      - `file_id: string`

      - `mount_path: string`

      - `updated_at: string`

        A timestamp in RFC 3339 format

        format: date-time

    - `BetaManagedAgentsMemoryStoreResource object`

      A memory store attached to an agent session.

      - `type: "memory_store"`

      - `memory_store_id: string`

        The memory store ID (memstore_...). Must belong to the caller's organization and workspace.

        pattern: ^memstore_[a-zA-Z0-9_]+$

      - `access: optional "read_write" or "read_only" or null`

        Access mode for the mounted store. Defaults to `read_write`. `read_only` mounts the store as a read-only filesystem.

        - `"read_write"`

        - `"read_only"`

      - `description: optional string`

        Description of the memory store, snapshotted at attach time. Rendered into the agent's system prompt. Empty string when the store has no description.

      - `instructions: optional string or null`

        Per-attachment guidance for the agent on how to use this store. Rendered into the memory section of the system prompt. Max 4096 chars.

        maxLength: 4096

      - `mount_path: optional string or null`

        Filesystem path where the store is mounted in the session container, e.g. /mnt/memory/user-preferences. Derived from the store's name. Output-only.

      - `name: optional string or null`

        Display name of the memory store, snapshotted at attach time. Later edits to the store's name do not propagate to this resource.

  - `stats: BetaManagedAgentsSessionStats`

    Timing statistics for the session.

    - `active_seconds: optional number`

      Cumulative time in seconds the session spent in `running` status. Excludes idle time.

      format: double

    - `duration_seconds: optional number`

      Elapsed time since session creation in seconds. For terminated sessions, frozen at the final update.

      format: double

  - `status: "rescheduling" or "running" or "idle" or "terminated"`

    - `"rescheduling"`

      Transient error occurred, retrying automatically.

    - `"running"`

      Agent is actively executing.

    - `"idle"`

      Agent is waiting for input, including user messages or tool confirmations. Sessions start in idle.

    - `"terminated"`

      Session has ended, either due to an error or completion.

  - `title: string or null`

  - `updated_at: string`

    A timestamp in RFC 3339 format

    format: date-time

  - `usage: BetaManagedAgentsSessionUsage`

    Cumulative token usage for the session.

    - `active_seconds: optional number`

      Cumulative time in seconds during which the session had at least one thread in running status. Overlapping activity from concurrent threads is counted once, unlike `stats.active_seconds`, which sums each thread's own active time. This is the duration the session's runtime cost is priced on.

      format: double

    - `cache_creation: optional BetaManagedAgentsCacheCreationUsage`

      Tokens used to create prompt cache entries, broken down by cache TTL.

      - `ephemeral_1h_input_tokens: optional number`

        Tokens used to create 1-hour ephemeral cache entries.

        format: int64

      - `ephemeral_5m_input_tokens: optional number`

        Tokens used to create 5-minute ephemeral cache entries.

        format: int64

    - `cache_read_input_tokens: optional number`

      Total tokens read from prompt cache.

      format: int64

    - `input_tokens: optional number`

      Total input tokens consumed across all turns.

      format: int64

    - `list_cost: optional BetaMonetaryAmount or null`

      Cumulative list cost of the session across all turns, priced at public list rates. Absent until cost tracking is available for the session.

    - `output_tokens: optional number`

      Total output tokens generated across all turns.

      format: int64

    - `server_tool_use: optional BetaManagedAgentsServerToolUsage or null`

      Cumulative server-executed tool usage across all turns. Absent until server-tool tracking is available for the session.

      - `web_fetch_requests: optional number`

        Number of server-executed web fetch requests.

        format: int32

      - `web_search_requests: optional number`

        Number of server-executed web search requests.

        format: int32

  - `vault_ids: array of string`

    Vault IDs attached to the session at creation. Empty when no vaults were supplied.

  - `deployment_id: optional string or null`

    Deployment ID when the session was created from a deployment reference. Null otherwise.

#### Example

```bash
curl https://api.anthropic.com/v1/sessions/$SESSION_ID \
    -H 'Content-Type: application/json' \
    -H 'anthropic-version: 2026-10-21' \
    -H 'anthropic-beta: managed-agents-2026-04-01' \
    -H "Authorization: Bearer $ANTHROPIC_API_KEY" \
    -d '{
          "title": "Order #1234 inquiry"
        }'
```

##### Response (200)

```json
{
  "id": "sesn_011CZkZAtmR3yMPDzynEDxu7",
  "agent": {
    "id": "agent_011CZkYpogX7uDKUyvBTophP",
    "description": "A general-purpose starter agent.",
    "execution_identity": {
      "type": "service_account"
    },
    "mcp_servers": [
      {
        "name": "example-mcp",
        "type": "url",
        "url": "https://example-server.modelcontextprotocol.io/sse"
      }
    ],
    "model": {
      "id": "claude-opus-5-5",
      "effort": {
        "type": "low"
      },
      "inference_geo": "inference_geo",
      "speed": "standard"
    },
    "multiagent": null,
    "name": "My First Agent",
    "skills": [
      {
        "skill_id": "xlsx",
        "type": "anthropic",
        "version": "1"
      },
      {
        "skill_id": "skill_011CZkZFNu9hAbo3jZPRgTmx",
        "type": "custom",
        "version": "2"
      }
    ],
    "system": "You are a general-purpose agent that can research, write code, run commands, and use connected tools to complete the user's task end to end.",
    "tools": [
      {
        "configs": [],
        "default_config": {
          "enabled": true,
          "permission_policy": {
            "type": "always_ask"
          }
        },
        "type": "agent_toolset_20260401"
      }
    ],
    "type": "agent",
    "version": 1
  },
  "archived_at": null,
  "async_tools": {
    "type": "disabled"
  },
  "budget": null,
  "created_at": "2026-03-15T10:00:00Z",
  "environment_id": "env_011CZkZ9X2dpNyB7HsEFoRfW",
  "metadata": {},
  "outcome_evaluations": [
    {
      "completed_at": "2026-03-15T10:02:31Z",
      "description": "Produce a 2-page summary as summary.md",
      "explanation": "All five sections present with inline citations.",
      "iteration": 0,
      "outcome_id": "outc_011CZkZRSw2kEfs6ncTVmjxP",
      "result": "satisfied",
      "type": "outcome_evaluation"
    }
  ],
  "resources": [
    {
      "id": "sesrsc_011CZkZBJq5dWxk9fVLNcPht",
      "created_at": "2026-03-15T10:00:00Z",
      "file_id": "file_011CNha8iCJcU1wXNR6q4V8w",
      "mount_path": "/uploads/receipt.pdf",
      "type": "file",
      "updated_at": "2026-03-15T10:00:00Z"
    },
    {
      "id": "sesrsc_011CZkZCKr6eXym1gWMPdQiu",
      "created_at": "2026-03-15T10:00:00Z",
      "mount_path": "/workspace/example-repo",
      "type": "github_repository",
      "updated_at": "2026-03-15T10:00:00Z",
      "url": "https://github.com/example-org/example-repo",
      "checkout": {
        "name": "main",
        "type": "branch"
      }
    }
  ],
  "stats": {
    "active_seconds": 0,
    "duration_seconds": 0
  },
  "status": "idle",
  "title": "Order #1234 inquiry",
  "type": "session",
  "updated_at": "2026-03-15T10:00:00Z",
  "usage": {
    "active_seconds": 0,
    "cache_creation": {
      "ephemeral_1h_input_tokens": 0,
      "ephemeral_5m_input_tokens": 0
    },
    "cache_read_input_tokens": 0,
    "input_tokens": 0,
    "list_cost": {
      "amount": "2500",
      "currency": "USD"
    },
    "output_tokens": 0,
    "server_tool_use": {
      "web_fetch_requests": 0,
      "web_search_requests": 3
    }
  },
  "vault_ids": [
    "vlt_011CZkZDLs7fYzm1hXNPeRjv"
  ],
  "deployment_id": "deployment_id"
}
```

#### Example (Claude Platform on AWS)

```bash
curl https://aws-external-anthropic.$AWS_REGION.api.aws/v1/sessions/$SESSION_ID \
    -H 'Content-Type: application/json' \
    -H 'anthropic-version: 2026-10-21' \
    -H 'anthropic-beta: managed-agents-2026-04-01' \
    --aws-sigv4 "aws:amz:$AWS_REGION:aws-external-anthropic" \
    --user "$AWS_ACCESS_KEY_ID:$AWS_SECRET_ACCESS_KEY" \
    -H "x-amz-security-token: $AWS_SESSION_TOKEN" \
    -H "anthropic-workspace-id: $ANTHROPIC_AWS_WORKSPACE_ID" \
    -d '{
          "title": "Order #1234 inquiry"
        }'
```

#### Example (Google Cloud, Anthropic managed)

```bash
curl https://claude.googleapis.com/v1/projects/$ANTHROPIC_GOOGLE_CLOUD_PROJECT/locations/global/workspaces/$ANTHROPIC_GOOGLE_CLOUD_WORKSPACE_ID/invoke/v1/sessions/$SESSION_ID \
    -H 'Content-Type: application/json' \
    -H 'anthropic-version: 2026-10-21' \
    -H 'anthropic-beta: managed-agents-2026-04-01' \
    -H "Authorization: Bearer $(gcloud auth application-default print-access-token)" \
    -d '{
          "title": "Order #1234 inquiry"
        }'
```

### Delete Session

**DELETE** `/v1/sessions/{session_id}`

Delete Session

#### Path parameters

- `session_id: string`

#### Headers

- `"anthropic-version": optional string`

  The version of the Claude API you want to use.

  Read more about versioning and our version history [here](https://platform.claude.com/docs/en/api/versioning?sdk=http).

- `"anthropic-beta": optional array of AnthropicBeta`

  This endpoint is in beta: requests must send `managed-agents-2026-04-01` in this header.

  - `string`

  - `"computer-use-2024-10-22"`

  - `"computer-use-2025-01-24"`

  - `"output-128k-2025-02-19"`

  - `"mcp-client-2025-04-04"`

  - `"mcp-client-2025-11-20"`

  - `"dev-full-thinking-2025-05-14"`

  - `"interleaved-thinking-2025-05-14"`

  - `"code-execution-2025-05-22"`

  - `"context-1m-2025-08-07"`

  - `"context-management-2025-06-27"`

  - `"model-context-window-exceeded-2025-08-26"`

  - `"fast-mode-2026-02-01"`

  - `"output-300k-2026-03-24"`

  - `"user-profiles-2026-03-24"`

  - `"user-profiles-2026-08-18"`

  - `"user-profiles-2026-09-04"`

  - `"advisor-tool-2026-03-01"`

  - `"managed-agents-2026-04-01"`

  - `"dreaming-2026-04-21"`

  - `"thinking-token-count-2026-05-13"`

  - `"server-side-fallback-2026-06-01"`

  - `"server-side-fallback-2026-07-01"`

  - `"fallback-credit-2026-06-01"`

  - `"fallback-credit-2026-07-01"`

  - `"agent-memory-2026-07-22"`

  - `"mid-conversation-tool-changes-2026-07-01"`

  - `"compact-2026-01-12"`

  - `"computer-use-2025-11-24"`

  - `"mcp-tunnels-2026-06-22"`

  - `"structured-outputs-2025-11-13"`

  - `"task-budgets-2026-03-13"`

  - `"thinking-display-updates-2026-08-18"`

  - `"mid-conversation-output-config-2026-07-01"`

  - `"thinking-binding-controls-2026-08-01"`

  - `"mid-conversation-system-clear-at-2026-08-21"`

  - `"compact-2026-09-04"`

  - `"inline-tools-2026-09-15"`

  - `"mcp-client-2026-09-15"`

  - `"ce-plugins-2026-09-01"`

  - `"spend-limit-reads-2026-09-26"`

  - `"telemetry-destinations-2026-08-11"`

  - `"webhooks-2026-10-07"`

  - `"admin-user-sign-out-2026-10-08"`

  - `"message-threads-2026-08-12"`

  - `"analytics-usage-cost-2026-08-24"`

  - `"experimental-claude-tag-2026-10-21"`

  - `"admin-ip-allowlist-2026-10-22"`

  - `"ce-claude-code-managed-settings-2026-10-06"`

  - `"ce-connectors-2026-09-16"`

  - `"ce-project-tags-2026-10-09"`

  - `"efs-2026-10-01"`

  - `"google-managed-data-controls-2026-09-01"`

  - `"mcp-client-2026-11-21"`

  - `"platform-efs-attestation-2026-11-05"`

  - `"resumption-2026-10-08"`

  - `"thinking-display-titles-2026-12-01"`

  - `"user-profiles-billing-2026-10-01"`

- `"anthropic-workspace-id": optional string`

  Optional header to select the Workspace for this request. The value is a Workspace ID (for example, `wrkspc_011CZkZaBF1tNoB5wlCeusgy`).

  Only needed for credentials that can act on more than one Workspace. A credential that belongs to a specific Workspace may omit it; if sent, it must match that Workspace.

#### Returns

- `BetaManagedAgentsDeletedSession object`

  Confirmation that a `session` has been permanently deleted.

  - `type: "session_deleted"`

  - `session_id: string`

    ID of the deleted session.

  - `id: string`

    **Deprecated**: Use `session_id` instead.

#### Example

```bash
curl https://api.anthropic.com/v1/sessions/$SESSION_ID \
    -X DELETE \
    -H 'anthropic-version: 2026-10-21' \
    -H 'anthropic-beta: managed-agents-2026-04-01' \
    -H "Authorization: Bearer $ANTHROPIC_API_KEY"
```

##### Response (200)

```json
{
  "id": "sesn_011CZkZAtmR3yMPDzynEDxu7",
  "session_id": "sesn_011CZkZAtmR3yMPDzynEDxu7",
  "type": "session_deleted"
}
```

#### Example (Claude Platform on AWS)

```bash
curl https://aws-external-anthropic.$AWS_REGION.api.aws/v1/sessions/$SESSION_ID \
    -X DELETE \
    -H 'anthropic-version: 2026-10-21' \
    -H 'anthropic-beta: managed-agents-2026-04-01' \
    --aws-sigv4 "aws:amz:$AWS_REGION:aws-external-anthropic" \
    --user "$AWS_ACCESS_KEY_ID:$AWS_SECRET_ACCESS_KEY" \
    -H "x-amz-security-token: $AWS_SESSION_TOKEN" \
    -H "anthropic-workspace-id: $ANTHROPIC_AWS_WORKSPACE_ID"
```

#### Example (Google Cloud, Anthropic managed)

```bash
curl https://claude.googleapis.com/v1/projects/$ANTHROPIC_GOOGLE_CLOUD_PROJECT/locations/global/workspaces/$ANTHROPIC_GOOGLE_CLOUD_WORKSPACE_ID/invoke/v1/sessions/$SESSION_ID \
    -X DELETE \
    -H 'anthropic-version: 2026-10-21' \
    -H 'anthropic-beta: managed-agents-2026-04-01' \
    -H "Authorization: Bearer $(gcloud auth application-default print-access-token)"
```

### Archive Session

**POST** `/v1/sessions/{session_id}/archive`

Archive Session

#### Path parameters

- `session_id: string`

#### Headers

- `"anthropic-version": optional string`

  The version of the Claude API you want to use.

  Read more about versioning and our version history [here](https://platform.claude.com/docs/en/api/versioning?sdk=http).

- `"anthropic-beta": optional array of AnthropicBeta`

  This endpoint is in beta: requests must send `managed-agents-2026-04-01` in this header.

  - `string`

  - `"computer-use-2024-10-22"`

  - `"computer-use-2025-01-24"`

  - `"output-128k-2025-02-19"`

  - `"mcp-client-2025-04-04"`

  - `"mcp-client-2025-11-20"`

  - `"dev-full-thinking-2025-05-14"`

  - `"interleaved-thinking-2025-05-14"`

  - `"code-execution-2025-05-22"`

  - `"context-1m-2025-08-07"`

  - `"context-management-2025-06-27"`

  - `"model-context-window-exceeded-2025-08-26"`

  - `"fast-mode-2026-02-01"`

  - `"output-300k-2026-03-24"`

  - `"user-profiles-2026-03-24"`

  - `"user-profiles-2026-08-18"`

  - `"user-profiles-2026-09-04"`

  - `"advisor-tool-2026-03-01"`

  - `"managed-agents-2026-04-01"`

  - `"dreaming-2026-04-21"`

  - `"thinking-token-count-2026-05-13"`

  - `"server-side-fallback-2026-06-01"`

  - `"server-side-fallback-2026-07-01"`

  - `"fallback-credit-2026-06-01"`

  - `"fallback-credit-2026-07-01"`

  - `"agent-memory-2026-07-22"`

  - `"mid-conversation-tool-changes-2026-07-01"`

  - `"compact-2026-01-12"`

  - `"computer-use-2025-11-24"`

  - `"mcp-tunnels-2026-06-22"`

  - `"structured-outputs-2025-11-13"`

  - `"task-budgets-2026-03-13"`

  - `"thinking-display-updates-2026-08-18"`

  - `"mid-conversation-output-config-2026-07-01"`

  - `"thinking-binding-controls-2026-08-01"`

  - `"mid-conversation-system-clear-at-2026-08-21"`

  - `"compact-2026-09-04"`

  - `"inline-tools-2026-09-15"`

  - `"mcp-client-2026-09-15"`

  - `"ce-plugins-2026-09-01"`

  - `"spend-limit-reads-2026-09-26"`

  - `"telemetry-destinations-2026-08-11"`

  - `"webhooks-2026-10-07"`

  - `"admin-user-sign-out-2026-10-08"`

  - `"message-threads-2026-08-12"`

  - `"analytics-usage-cost-2026-08-24"`

  - `"experimental-claude-tag-2026-10-21"`

  - `"admin-ip-allowlist-2026-10-22"`

  - `"ce-claude-code-managed-settings-2026-10-06"`

  - `"ce-connectors-2026-09-16"`

  - `"ce-project-tags-2026-10-09"`

  - `"efs-2026-10-01"`

  - `"google-managed-data-controls-2026-09-01"`

  - `"mcp-client-2026-11-21"`

  - `"platform-efs-attestation-2026-11-05"`

  - `"resumption-2026-10-08"`

  - `"thinking-display-titles-2026-12-01"`

  - `"user-profiles-billing-2026-10-01"`

- `"anthropic-workspace-id": optional string`

  Optional header to select the Workspace for this request. The value is a Workspace ID (for example, `wrkspc_011CZkZaBF1tNoB5wlCeusgy`).

  Only needed for credentials that can act on more than one Workspace. A credential that belongs to a specific Workspace may omit it; if sent, it must match that Workspace.

#### Returns

- `BetaManagedAgentsSession object`

  A Managed Agents `session`.

  - `type: "session"`

  - `id: string`

  - `agent: BetaManagedAgentsSessionAgent`

    Resolved `agent` definition for a `session`. Snapshot of the `agent` at `session` creation time.

    - `type: "agent"`

    - `id: string`

    - `description: string or null`

    - `execution_identity: BetaManagedAgentsExecutionIdentity`

      Execution principal snapshotted from the agent at session creation. Always present; `{"type": "service_account"}` when runs carry no customer-named principal.

      - `BetaManagedAgentsAWSRoleExecutionIdentity object`

        An AWS IAM role principal as returned in API responses.

        - `type: "aws_role"`

        - `role_arn: string`

          The IAM role's ARN.

      - `BetaManagedAgentsServiceAccountExecutionIdentity object`

        The Anthropic-managed service account as returned in API responses.

        - `type: "service_account"`

    - `mcp_servers: array of BetaManagedAgentsMCPServerURLDefinition`

      - `type: "url"`

      - `name: string`

      - `url: string`

    - `model: BetaManagedAgentsModelConfig`

      Model identifier and configuration.

      - `id: BetaManagedAgentsModel`

        The model that will power your agent.

        See [models](https://docs.anthropic.com/en/docs/models-overview) for additional details and options.

        - `"claude-opus-5-6"`

          Powerful intelligence for coding, knowledge work, and long-running agents

        - `"claude-sonnet-5-6"`

          Efficient model for coding and agents

        - `"claude-fable-5-2"`

          Built for the most ambitious work in coding, enterprise workflows, and the sciences

        - `"claude-haiku-5-5"`

          Fastest model for high-volume, real-time tasks

        - `"claude-sonnet-5-5"`

          Efficient model for coding and agents

        - `"claude-opus-5-5"`

          Powerful intelligence for coding, knowledge work, and long-running agents

        - `"claude-fable-5-1"`

          Frontier intelligence for ambitious tasks across coding, scientific discovery, and enterprise workflows

        - `"claude-sonnet-5"`

          Efficient model for coding and agents

        - `"claude-fable-5"`

          Next generation of intelligence for the hardest knowledge work and coding problems

        - `"claude-opus-5"`

          Powerful intelligence for long-running agents and coding

        - `"claude-opus-4-8"`

          Powerful intelligence for long-running agents and coding

        - `"claude-opus-4-7"`

          Powerful intelligence for long-running agents and coding

        - `"claude-opus-4-6"`

          Powerful intelligence for long-running agents and coding

        - `"claude-sonnet-4-6"`

          Best combination of speed and intelligence

        - `"claude-haiku-4-5"`

        - `"claude-haiku-4-5-20251001"`

        - `"claude-opus-4-5"`

          **Deprecated**: Will reach end-of-life on January 22, 2027. Please migrate to claude-opus-5-5. Visit https://docs.anthropic.com/en/docs/resources/model-deprecations for more information.

          Powerful intelligence for long-running agents and coding

        - `"claude-opus-4-5-20251101"`

          **Deprecated**: Will reach end-of-life on January 22, 2027. Please migrate to claude-opus-5-5. Visit https://docs.anthropic.com/en/docs/resources/model-deprecations for more information.

          Powerful intelligence for long-running agents and coding

        - `string`

      - `effort: optional BetaManagedAgentsEffortLow or BetaManagedAgentsEffortMedium or BetaManagedAgentsEffortHigh or 2 more`

        How hard Claude works on each inference call. One of `low`, `medium`, `high`, `xhigh`, `max`. Always present; resolved to the per-model default at save time when not supplied.

        - `BetaManagedAgentsEffortLow object`

          Low effort. Favors latency over reasoning depth.

          - `type: "low"`

        - `BetaManagedAgentsEffortMedium object`

          Medium effort. Balances latency and reasoning depth.

          - `type: "medium"`

        - `BetaManagedAgentsEffortHigh object`

          High effort. Favors reasoning depth.

          - `type: "high"`

        - `BetaManagedAgentsEffortXHigh object`

          Extra-high effort. Not all models accept this level.

          - `type: "xhigh"`

        - `BetaManagedAgentsEffortMax object`

          Maximum effort. Favors reasoning depth over latency.

          - `type: "max"`

      - `inference_geo: optional string`

        Geographic region for model inference. When unset, requests fall through to the workspace's default_inference_geo.

      - `speed: optional "standard" or "fast"`

        Inference speed mode. `fast` provides significantly faster output token generation at premium pricing. Defaults to `standard`. Not all models support `fast`; invalid combinations are rejected at create time.

        - `"standard"`

        - `"fast"`

    - `multiagent: BetaManagedAgentsSessionMultiagent or null`

      Resolved multiagent orchestration configuration. Null when the agent is single-threaded.

      - `BetaManagedAgentsSessionMultiagentCoordinator object`

        Resolved coordinator topology with full agent definitions for each roster member.

        - `type: "coordinator"`

        - `agents: array of BetaManagedAgentsSessionThreadAgent or BetaManagedAgentsAdvisor`

          Full `agent` definitions the coordinator may spawn as session threads.

          - `BetaManagedAgentsSessionThreadAgent object`

            Resolved `agent` definition for a single `session_thread`. Snapshot of the agent at thread creation time. The multiagent roster is not repeated here; read it from `Session.agent`.

            - `type: "agent"`

            - `id: string`

            - `description: string or null`

            - `execution_identity: BetaManagedAgentsExecutionIdentity`

              Execution principal snapshotted from the agent at session creation. Always present; `{"type": "service_account"}` when runs carry no customer-named principal.

            - `mcp_servers: array of BetaManagedAgentsMCPServerURLDefinition`

              - `type: "url"`

              - `name: string`

              - `url: string`

            - `model: BetaManagedAgentsModelConfig`

              Model identifier and configuration.

            - `name: string`

            - `skills: array of BetaManagedAgentsAnthropicSkill or BetaManagedAgentsCustomSkill`

              - `BetaManagedAgentsAnthropicSkill object`

                A resolved Anthropic-managed skill.

                - `type: "anthropic"`

                - `skill_id: string`

                - `version: string`

              - `BetaManagedAgentsCustomSkill object`

                A resolved user-created custom skill.

                - `type: "custom"`

                - `skill_id: string`

                - `version: string`

            - `system: string or null`

            - `tools: array of BetaManagedAgentsAgentToolset20260401 or BetaManagedAgentsMCPToolset or BetaManagedAgentsCustomTool`

              - `BetaManagedAgentsAgentToolset20260401 object`

                - `type: "agent_toolset_20260401"`

                - `configs: array of BetaManagedAgentsAgentToolConfig`

                  - `BetaManagedAgentsBashToolConfig object`

                    Configuration for the bash tool.

                    - `type: "bash"`

                    - `enabled: boolean`

                    - `name: "bash"`

                    - `permission_policy: BetaManagedAgentsAlwaysAllowPolicy or BetaManagedAgentsAlwaysAskPolicy or BetaManagedAgentsAutoPolicy`

                      Permission policy for tool execution.

                      - `BetaManagedAgentsAlwaysAllowPolicy object`

                        Tool calls are automatically approved without user confirmation.

                        - `type: "always_allow"`

                      - `BetaManagedAgentsAlwaysAskPolicy object`

                        Tool calls require user confirmation before execution.

                        - `type: "always_ask"`

                      - `BetaManagedAgentsAutoPolicy object`

                        The server decides each tool call individually: it judges, from the tool, its input, and the session content so far, whether the call is safe to execute or high-risk, and evaluates it to allow when judged safe and to deny when judged high-risk. A call the server cannot reach a judgement on evaluates to ask, or for some causes to deny, for example when the organization is out of credits or has reached a spend limit.

                        - `type: "auto"`

                  - `BetaManagedAgentsEditToolConfig object`

                    Configuration for the edit tool.

                    - `type: "edit"`

                    - `enabled: boolean`

                    - `name: "edit"`

                    - `permission_policy: BetaManagedAgentsAlwaysAllowPolicy or BetaManagedAgentsAlwaysAskPolicy or BetaManagedAgentsAutoPolicy`

                      Permission policy for tool execution.

                      - `BetaManagedAgentsAlwaysAllowPolicy object`

                        Tool calls are automatically approved without user confirmation.

                      - `BetaManagedAgentsAlwaysAskPolicy object`

                        Tool calls require user confirmation before execution.

                      - `BetaManagedAgentsAutoPolicy object`

                        The server decides each tool call individually: it judges, from the tool, its input, and the session content so far, whether the call is safe to execute or high-risk, and evaluates it to allow when judged safe and to deny when judged high-risk. A call the server cannot reach a judgement on evaluates to ask, or for some causes to deny, for example when the organization is out of credits or has reached a spend limit.

                  - `BetaManagedAgentsReadToolConfig object`

                    Configuration for the read tool.

                    - `type: "read"`

                    - `enabled: boolean`

                    - `name: "read"`

                    - `permission_policy: BetaManagedAgentsAlwaysAllowPolicy or BetaManagedAgentsAlwaysAskPolicy or BetaManagedAgentsAutoPolicy`

                      Permission policy for tool execution.

                      - `BetaManagedAgentsAlwaysAllowPolicy object`

                        Tool calls are automatically approved without user confirmation.

                      - `BetaManagedAgentsAlwaysAskPolicy object`

                        Tool calls require user confirmation before execution.

                      - `BetaManagedAgentsAutoPolicy object`

                        The server decides each tool call individually: it judges, from the tool, its input, and the session content so far, whether the call is safe to execute or high-risk, and evaluates it to allow when judged safe and to deny when judged high-risk. A call the server cannot reach a judgement on evaluates to ask, or for some causes to deny, for example when the organization is out of credits or has reached a spend limit.

                  - `BetaManagedAgentsWriteToolConfig object`

                    Configuration for the write tool.

                    - `type: "write"`

                    - `enabled: boolean`

                    - `name: "write"`

                    - `permission_policy: BetaManagedAgentsAlwaysAllowPolicy or BetaManagedAgentsAlwaysAskPolicy or BetaManagedAgentsAutoPolicy`

                      Permission policy for tool execution.

                      - `BetaManagedAgentsAlwaysAllowPolicy object`

                        Tool calls are automatically approved without user confirmation.

                      - `BetaManagedAgentsAlwaysAskPolicy object`

                        Tool calls require user confirmation before execution.

                      - `BetaManagedAgentsAutoPolicy object`

                        The server decides each tool call individually: it judges, from the tool, its input, and the session content so far, whether the call is safe to execute or high-risk, and evaluates it to allow when judged safe and to deny when judged high-risk. A call the server cannot reach a judgement on evaluates to ask, or for some causes to deny, for example when the organization is out of credits or has reached a spend limit.

                  - `BetaManagedAgentsGlobToolConfig object`

                    Configuration for the glob tool.

                    - `type: "glob"`

                    - `enabled: boolean`

                    - `name: "glob"`

                    - `permission_policy: BetaManagedAgentsAlwaysAllowPolicy or BetaManagedAgentsAlwaysAskPolicy or BetaManagedAgentsAutoPolicy`

                      Permission policy for tool execution.

                      - `BetaManagedAgentsAlwaysAllowPolicy object`

                        Tool calls are automatically approved without user confirmation.

                      - `BetaManagedAgentsAlwaysAskPolicy object`

                        Tool calls require user confirmation before execution.

                      - `BetaManagedAgentsAutoPolicy object`

                        The server decides each tool call individually: it judges, from the tool, its input, and the session content so far, whether the call is safe to execute or high-risk, and evaluates it to allow when judged safe and to deny when judged high-risk. A call the server cannot reach a judgement on evaluates to ask, or for some causes to deny, for example when the organization is out of credits or has reached a spend limit.

                  - `BetaManagedAgentsGrepToolConfig object`

                    Configuration for the grep tool.

                    - `type: "grep"`

                    - `enabled: boolean`

                    - `name: "grep"`

                    - `permission_policy: BetaManagedAgentsAlwaysAllowPolicy or BetaManagedAgentsAlwaysAskPolicy or BetaManagedAgentsAutoPolicy`

                      Permission policy for tool execution.

                      - `BetaManagedAgentsAlwaysAllowPolicy object`

                        Tool calls are automatically approved without user confirmation.

                      - `BetaManagedAgentsAlwaysAskPolicy object`

                        Tool calls require user confirmation before execution.

                      - `BetaManagedAgentsAutoPolicy object`

                        The server decides each tool call individually: it judges, from the tool, its input, and the session content so far, whether the call is safe to execute or high-risk, and evaluates it to allow when judged safe and to deny when judged high-risk. A call the server cannot reach a judgement on evaluates to ask, or for some causes to deny, for example when the organization is out of credits or has reached a spend limit.

                  - `BetaManagedAgentsWebFetchToolConfig object`

                    Configuration for the web_fetch tool.

                    - `type: "web_fetch"`

                    - `enabled: boolean`

                    - `name: "web_fetch"`

                    - `permission_policy: BetaManagedAgentsAlwaysAllowPolicy or BetaManagedAgentsAlwaysAskPolicy or BetaManagedAgentsAutoPolicy`

                      Permission policy for tool execution.

                      - `BetaManagedAgentsAlwaysAllowPolicy object`

                        Tool calls are automatically approved without user confirmation.

                      - `BetaManagedAgentsAlwaysAskPolicy object`

                        Tool calls require user confirmation before execution.

                      - `BetaManagedAgentsAutoPolicy object`

                        The server decides each tool call individually: it judges, from the tool, its input, and the session content so far, whether the call is safe to execute or high-risk, and evaluates it to allow when judged safe and to deny when judged high-risk. A call the server cannot reach a judgement on evaluates to ask, or for some causes to deny, for example when the organization is out of credits or has reached a spend limit.

                    - `url_sources: BetaManagedAgentsWebFetchURLSources or null`

                      Which sources contribute URLs the tool may fetch, always in the object form. Null when not set, which allows every source.

                      - `client_tool_results: BetaManagedAgentsWebFetchURLSourceToolFilter or null`

                        Which custom tools' results contribute URLs that may be fetched. Null when not set, which allows every custom tool's results.

                        - `BetaManagedAgentsWebFetchURLSourceAll object`

                          Every URL from this source may be fetched. This is the default.

                          - `type: "all"`

                        - `BetaManagedAgentsWebFetchURLSourceNone object`

                          This source contributes no URLs that may be fetched.

                          - `type: "none"`

                        - `BetaManagedAgentsWebFetchURLSourceOnly object`

                          Only the named tools' results contribute URLs that may be fetched.

                          - `type: "only"`

                          - `tools: array of BetaManagedAgentsWebFetchURLSourceToolReference`

                            The tools whose results contribute. Between 1 and 128 entries, each with a different name. An empty list is rejected; use "none" to allow no tool's results.

                            - `type: "tool_reference"`

                              Must be "tool_reference".

                            - `name: string`

                              Name of the tool. Compared exactly, so upper and lower case letters are different.

                              minLength: 1, maxLength: 128

                        - `BetaManagedAgentsWebFetchURLSourceExcept object`

                          Every tool's results contribute URLs that may be fetched, except the named tools' results.

                          - `type: "except"`

                          - `tools: array of BetaManagedAgentsWebFetchURLSourceToolReference`

                            The tools whose results do not contribute. Between 1 and 128 entries, each with a different name. An empty list is rejected; use "all" to leave out no tool's results.

                            - `type: "tool_reference"`

                              Must be "tool_reference".

                            - `name: string`

                              Name of the tool. Compared exactly, so upper and lower case letters are different.

                              minLength: 1, maxLength: 128

                      - `server_tool_results: BetaManagedAgentsWebFetchURLSourceToolFilter or null`

                        Which of the web_search and web_fetch tools' results contribute URLs that may be fetched. Null when not set, which allows both.

                      - `user_input: BetaManagedAgentsWebFetchURLSourceUserInput or null`

                        Whether URLs in the text of user messages may be fetched. Null when not set, which allows them.

                        - `BetaManagedAgentsWebFetchURLSourceAll object`

                          Every URL from this source may be fetched. This is the default.

                        - `BetaManagedAgentsWebFetchURLSourceNone object`

                          This source contributes no URLs that may be fetched.

                    - `allowed_domains: optional array of string`

                    - `blocked_domains: optional array of string`

                    - `max_content_tokens: optional number or null`

                      format: int32

                  - `BetaManagedAgentsWebSearchToolConfig object`

                    Configuration for the web_search tool.

                    - `type: "web_search"`

                    - `enabled: boolean`

                    - `name: "web_search"`

                    - `permission_policy: BetaManagedAgentsAlwaysAllowPolicy or BetaManagedAgentsAlwaysAskPolicy or BetaManagedAgentsAutoPolicy`

                      Permission policy for tool execution.

                      - `BetaManagedAgentsAlwaysAllowPolicy object`

                        Tool calls are automatically approved without user confirmation.

                      - `BetaManagedAgentsAlwaysAskPolicy object`

                        Tool calls require user confirmation before execution.

                      - `BetaManagedAgentsAutoPolicy object`

                        The server decides each tool call individually: it judges, from the tool, its input, and the session content so far, whether the call is safe to execute or high-risk, and evaluates it to allow when judged safe and to deny when judged high-risk. A call the server cannot reach a judgement on evaluates to ask, or for some causes to deny, for example when the organization is out of credits or has reached a spend limit.

                    - `allowed_domains: optional array of string`

                    - `blocked_domains: optional array of string`

                    - `user_location: optional BetaManagedAgentsUserLocation or null`

                      Approximate user location for search result localization.

                      - `type: "approximate"`

                        Location precision. Only "approximate" is supported.

                      - `city: optional string or null`

                        City name.

                        minLength: 1, maxLength: 255

                      - `country: optional string or null`

                        Two-letter ISO 3166-1 country code, uppercase.

                        pattern: ^[A-Z]{2}$

                      - `region: optional string or null`

                        Region or state name.

                        minLength: 1, maxLength: 255

                      - `timezone: optional string or null`

                        IANA timezone identifier, e.g. "America/Los_Angeles".

                        minLength: 1, maxLength: 255

                - `default_config: BetaManagedAgentsAgentToolsetDefaultConfig`

                  Resolved default configuration for agent tools.

                  - `enabled: boolean`

                  - `permission_policy: BetaManagedAgentsAlwaysAllowPolicy or BetaManagedAgentsAlwaysAskPolicy or BetaManagedAgentsAutoPolicy`

                    Permission policy for tool execution.

                    - `BetaManagedAgentsAlwaysAllowPolicy object`

                      Tool calls are automatically approved without user confirmation.

                    - `BetaManagedAgentsAlwaysAskPolicy object`

                      Tool calls require user confirmation before execution.

                    - `BetaManagedAgentsAutoPolicy object`

                      The server decides each tool call individually: it judges, from the tool, its input, and the session content so far, whether the call is safe to execute or high-risk, and evaluates it to allow when judged safe and to deny when judged high-risk. A call the server cannot reach a judgement on evaluates to ask, or for some causes to deny, for example when the organization is out of credits or has reached a spend limit.

              - `BetaManagedAgentsMCPToolset object`

                - `type: "mcp_toolset"`

                - `configs: array of BetaManagedAgentsMCPToolConfig`

                  - `enabled: boolean`

                  - `name: string`

                  - `permission_policy: BetaManagedAgentsAlwaysAllowPolicy or BetaManagedAgentsAlwaysAskPolicy or BetaManagedAgentsAutoPolicy`

                    Permission policy for tool execution.

                    - `BetaManagedAgentsAlwaysAllowPolicy object`

                      Tool calls are automatically approved without user confirmation.

                    - `BetaManagedAgentsAlwaysAskPolicy object`

                      Tool calls require user confirmation before execution.

                    - `BetaManagedAgentsAutoPolicy object`

                      The server decides each tool call individually: it judges, from the tool, its input, and the session content so far, whether the call is safe to execute or high-risk, and evaluates it to allow when judged safe and to deny when judged high-risk. A call the server cannot reach a judgement on evaluates to ask, or for some causes to deny, for example when the organization is out of credits or has reached a spend limit.

                - `default_config: BetaManagedAgentsMCPToolsetDefaultConfig`

                  Resolved default configuration for all tools from an MCP server.

                  - `enabled: boolean`

                  - `permission_policy: BetaManagedAgentsAlwaysAllowPolicy or BetaManagedAgentsAlwaysAskPolicy or BetaManagedAgentsAutoPolicy`

                    Permission policy for tool execution.

                    - `BetaManagedAgentsAlwaysAllowPolicy object`

                      Tool calls are automatically approved without user confirmation.

                    - `BetaManagedAgentsAlwaysAskPolicy object`

                      Tool calls require user confirmation before execution.

                    - `BetaManagedAgentsAutoPolicy object`

                      The server decides each tool call individually: it judges, from the tool, its input, and the session content so far, whether the call is safe to execute or high-risk, and evaluates it to allow when judged safe and to deny when judged high-risk. A call the server cannot reach a judgement on evaluates to ask, or for some causes to deny, for example when the organization is out of credits or has reached a spend limit.

                - `mcp_server_name: string`

              - `BetaManagedAgentsCustomTool object`

                A custom tool as returned in API responses.

                - `type: "custom"`

                - `description: string`

                - `input_schema: BetaManagedAgentsCustomToolInputSchema`

                  JSON Schema for custom tool input parameters.

                  - `type: "object"`

                  - `properties: optional map[unknown] or null`

                  - `required: optional array of string or null`

                - `name: string`

                - `permission_policy: optional BetaManagedAgentsAlwaysAllowPolicy or BetaManagedAgentsAlwaysAskPolicy or BetaManagedAgentsAutoPolicy`

                  Permission policy for this tool. Can be absent when none was set, which means always_allow.

                  - `BetaManagedAgentsAlwaysAllowPolicy object`

                    Tool calls are automatically approved without user confirmation.

                  - `BetaManagedAgentsAlwaysAskPolicy object`

                    Tool calls require user confirmation before execution.

                  - `BetaManagedAgentsAutoPolicy object`

                    The server decides each tool call individually: it judges, from the tool, its input, and the session content so far, whether the call is safe to execute or high-risk, and evaluates it to allow when judged safe and to deny when judged high-risk. A call the server cannot reach a judgement on evaluates to ask, or for some causes to deny, for example when the organization is out of credits or has reached a spend limit.

            - `version: number`

              format: int32

          - `BetaManagedAgentsAdvisor object`

            Platform advisor roster entry: a model the session's primary thread may consult mid-turn.

            - `type: "advisor"`

            - `model: string`

              The advisor model id.

      - `BetaManagedAgentsSessionMultiagent20261001 object`

        Resolved multiagent configuration with three members, as copied to the `session` at creation.

        - `type: "multiagent_20261001"`

        - `advisor: BetaManagedAgentsMultiagentAdvisor`

          Whether the session's primary thread can consult an advisor model.

          - `BetaManagedAgentsMultiagentAdvisorEnabled object`

            The session's primary thread can consult `model` mid-turn.

            - `type: "enabled"`

            - `model: string`

              The advisor model id.

          - `BetaManagedAgentsMultiagentAdvisorDisabled object`

            The agent has no advisor.

            - `type: "disabled"`

        - `subagents: BetaManagedAgentsSessionMultiagentSubagents`

          Whether the agent can spawn session threads.

          - `BetaManagedAgentsSessionMultiagentSubagentsEnabled object`

            The agent can spawn session threads.

            - `type: "enabled"`

            - `inline_agents: BetaManagedAgentsMultiagentInlineAgents`

              Whether the agent can define inline agents, which are not saved, when it spawns session threads.

              - `BetaManagedAgentsMultiagentInlineAgentsEnabled object`

                The agent can define inline agents.

                - `type: "enabled"`

              - `BetaManagedAgentsMultiagentInlineAgentsDisabled object`

                The agent cannot define inline agents.

                - `type: "disabled"`

            - `predefined_agents: array of BetaManagedAgentsSessionThreadAgent`

              Full `agent` definitions of the predefined agents, which are saved agents that this agent can spawn as session threads.

              - `type: "agent"`

              - `id: string`

              - `description: string or null`

              - `execution_identity: BetaManagedAgentsExecutionIdentity`

                Execution principal snapshotted from the agent at session creation. Always present; `{"type": "service_account"}` when runs carry no customer-named principal.

              - `mcp_servers: array of BetaManagedAgentsMCPServerURLDefinition`

              - `model: BetaManagedAgentsModelConfig`

                Model identifier and configuration.

              - `name: string`

              - `skills: array of BetaManagedAgentsAnthropicSkill or BetaManagedAgentsCustomSkill`

              - `system: string or null`

              - `tools: array of BetaManagedAgentsAgentToolset20260401 or BetaManagedAgentsMCPToolset or BetaManagedAgentsCustomTool`

              - `version: number`

                format: int32

          - `BetaManagedAgentsMultiagentSubagentsDisabled object`

            The agent cannot spawn session threads.

            - `type: "disabled"`

        - `workflows: BetaManagedAgentsSessionMultiagentWorkflows`

          Whether the agent can start workflow runs.

          - `BetaManagedAgentsSessionMultiagentWorkflowsEnabled object`

            The agent can start workflow runs.

            - `type: "enabled"`

            - `inline_agents: BetaManagedAgentsMultiagentInlineAgents`

              Whether a run's plan can define inline agents, which are not saved.

            - `predefined_agents: array of BetaManagedAgentsSessionThreadAgent`

              Full `agent` definitions of the predefined agents, which are saved agents that a run's plan can use.

              - `type: "agent"`

              - `id: string`

              - `description: string or null`

              - `execution_identity: BetaManagedAgentsExecutionIdentity`

                Execution principal snapshotted from the agent at session creation. Always present; `{"type": "service_account"}` when runs carry no customer-named principal.

              - `mcp_servers: array of BetaManagedAgentsMCPServerURLDefinition`

              - `model: BetaManagedAgentsModelConfig`

                Model identifier and configuration.

              - `name: string`

              - `skills: array of BetaManagedAgentsAnthropicSkill or BetaManagedAgentsCustomSkill`

              - `system: string or null`

              - `tools: array of BetaManagedAgentsAgentToolset20260401 or BetaManagedAgentsMCPToolset or BetaManagedAgentsCustomTool`

              - `version: number`

                format: int32

          - `BetaManagedAgentsMultiagentWorkflowsDisabled object`

            The agent cannot start workflow runs.

            - `type: "disabled"`

    - `name: string`

    - `skills: array of BetaManagedAgentsAnthropicSkill or BetaManagedAgentsCustomSkill`

      - `BetaManagedAgentsAnthropicSkill object`

        A resolved Anthropic-managed skill.

      - `BetaManagedAgentsCustomSkill object`

        A resolved user-created custom skill.

    - `system: string or null`

    - `tools: array of BetaManagedAgentsAgentToolset20260401 or BetaManagedAgentsMCPToolset or BetaManagedAgentsCustomTool`

      - `BetaManagedAgentsAgentToolset20260401 object`

      - `BetaManagedAgentsMCPToolset object`

      - `BetaManagedAgentsCustomTool object`

        A custom tool as returned in API responses.

    - `version: number`

      format: int32

  - `archived_at: string or null`

    When the session was archived. Null if not archived.

    format: date-time

  - `async_tools: BetaManagedAgentsSessionAsyncTools`

    Whether the agent can keep working and respond to messages while its tool calls run.

    - `BetaManagedAgentsSessionAsyncToolsEnabled object`

      The agent can keep working while its tool calls run.

      - `type: "enabled"`

    - `BetaManagedAgentsSessionAsyncToolsDisabled object`

      The agent waits for the results of its tool calls before resuming work.

      - `type: "disabled"`

  - `budget: BetaManagedAgentsBudgetLimit or null`

    The session's enforced spend ceiling, or null when no budget is set.

    - `type: "limit"`

    - `max_list_cost: BetaMonetaryAmount`

      Maximum list cost the session may accrue. List price is used regardless of any negotiated discount, so the cap fires at or before the actual charge.

      - `amount: string`

        Amount in minor units of the currency, as an integer decimal string with no leading zeros: "2500" is $25.00 and "50" is fifty cents. A string rather than a number so no float rounding is ever applied.

        maxLength: 19, pattern: ^(0|[1-9]\d*)$

      - `currency: BetaCurrency`

        Uppercase ISO-4217 currency code. `USD` is the only currency currently supported; the accepted set is closed and grows only when a new currency is priced.

  - `created_at: string`

    A timestamp in RFC 3339 format

    format: date-time

  - `environment_id: string`

  - `metadata: map[string]`

  - `outcome_evaluations: array of BetaManagedAgentsOutcomeEvaluationResource`

    Per-outcome evaluation state. One entry per `define_outcome` event sent to the session.

    - `type: "outcome_evaluation"`

    - `completed_at: string or null`

      When the outcome reached a terminal result. Null while `pending`/`running`/`evaluating`.

      format: date-time

    - `description: string`

      What the agent should produce.

    - `explanation: string or null`

      Grader's verdict text from the most recent evaluation. For `satisfied`, explains why criteria are met; for `needs_revision` (intermediate), what's missing; for `failed`, why unrecoverable.

    - `iteration: number`

      0-indexed revision cycle the outcome is currently on.

      format: int32

    - `outcome_id: string`

      Server-generated outc_ ID for this outcome.

    - `result: string`

      Current evaluation state. `pending` before the agent begins work; `running` while producing or revising; `evaluating` while the grader scores; `satisfied`/`max_iterations_reached`/`failed`/`interrupted` are terminal.

  - `resources: array of BetaManagedAgentsSessionResource`

    - `BetaManagedAgentsGitHubRepositoryResource object`

      - `type: "github_repository"`

      - `id: string`

      - `created_at: string`

        A timestamp in RFC 3339 format

        format: date-time

      - `mount_path: string`

      - `updated_at: string`

        A timestamp in RFC 3339 format

        format: date-time

      - `url: string`

      - `checkout: optional BetaManagedAgentsBranchCheckout or BetaManagedAgentsCommitCheckout or null`

        - `BetaManagedAgentsBranchCheckout object`

          - `type: "branch"`

          - `name: string`

            Branch name to check out.

            minLength: 1, maxLength: 255

        - `BetaManagedAgentsCommitCheckout object`

          - `type: "commit"`

          - `sha: string`

            Full commit SHA to check out.

            minLength: 7, maxLength: 64, pattern: ^[0-9a-fA-F]+$

    - `BetaManagedAgentsFileResource object`

      - `type: "file"`

      - `id: string`

      - `created_at: string`

        A timestamp in RFC 3339 format

        format: date-time

      - `file_id: string`

      - `mount_path: string`

      - `updated_at: string`

        A timestamp in RFC 3339 format

        format: date-time

    - `BetaManagedAgentsMemoryStoreResource object`

      A memory store attached to an agent session.

      - `type: "memory_store"`

      - `memory_store_id: string`

        The memory store ID (memstore_...). Must belong to the caller's organization and workspace.

        pattern: ^memstore_[a-zA-Z0-9_]+$

      - `access: optional "read_write" or "read_only" or null`

        Access mode for the mounted store. Defaults to `read_write`. `read_only` mounts the store as a read-only filesystem.

        - `"read_write"`

        - `"read_only"`

      - `description: optional string`

        Description of the memory store, snapshotted at attach time. Rendered into the agent's system prompt. Empty string when the store has no description.

      - `instructions: optional string or null`

        Per-attachment guidance for the agent on how to use this store. Rendered into the memory section of the system prompt. Max 4096 chars.

        maxLength: 4096

      - `mount_path: optional string or null`

        Filesystem path where the store is mounted in the session container, e.g. /mnt/memory/user-preferences. Derived from the store's name. Output-only.

      - `name: optional string or null`

        Display name of the memory store, snapshotted at attach time. Later edits to the store's name do not propagate to this resource.

  - `stats: BetaManagedAgentsSessionStats`

    Timing statistics for the session.

    - `active_seconds: optional number`

      Cumulative time in seconds the session spent in `running` status. Excludes idle time.

      format: double

    - `duration_seconds: optional number`

      Elapsed time since session creation in seconds. For terminated sessions, frozen at the final update.

      format: double

  - `status: "rescheduling" or "running" or "idle" or "terminated"`

    - `"rescheduling"`

      Transient error occurred, retrying automatically.

    - `"running"`

      Agent is actively executing.

    - `"idle"`

      Agent is waiting for input, including user messages or tool confirmations. Sessions start in idle.

    - `"terminated"`

      Session has ended, either due to an error or completion.

  - `title: string or null`

  - `updated_at: string`

    A timestamp in RFC 3339 format

    format: date-time

  - `usage: BetaManagedAgentsSessionUsage`

    Cumulative token usage for the session.

    - `active_seconds: optional number`

      Cumulative time in seconds during which the session had at least one thread in running status. Overlapping activity from concurrent threads is counted once, unlike `stats.active_seconds`, which sums each thread's own active time. This is the duration the session's runtime cost is priced on.

      format: double

    - `cache_creation: optional BetaManagedAgentsCacheCreationUsage`

      Tokens used to create prompt cache entries, broken down by cache TTL.

      - `ephemeral_1h_input_tokens: optional number`

        Tokens used to create 1-hour ephemeral cache entries.

        format: int64

      - `ephemeral_5m_input_tokens: optional number`

        Tokens used to create 5-minute ephemeral cache entries.

        format: int64

    - `cache_read_input_tokens: optional number`

      Total tokens read from prompt cache.

      format: int64

    - `input_tokens: optional number`

      Total input tokens consumed across all turns.

      format: int64

    - `list_cost: optional BetaMonetaryAmount or null`

      Cumulative list cost of the session across all turns, priced at public list rates. Absent until cost tracking is available for the session.

    - `output_tokens: optional number`

      Total output tokens generated across all turns.

      format: int64

    - `server_tool_use: optional BetaManagedAgentsServerToolUsage or null`

      Cumulative server-executed tool usage across all turns. Absent until server-tool tracking is available for the session.

      - `web_fetch_requests: optional number`

        Number of server-executed web fetch requests.

        format: int32

      - `web_search_requests: optional number`

        Number of server-executed web search requests.

        format: int32

  - `vault_ids: array of string`

    Vault IDs attached to the session at creation. Empty when no vaults were supplied.

  - `deployment_id: optional string or null`

    Deployment ID when the session was created from a deployment reference. Null otherwise.

#### Example

```bash
curl https://api.anthropic.com/v1/sessions/$SESSION_ID/archive \
    -X POST \
    -H 'Content-Length: 0' \
    -H 'anthropic-version: 2026-10-21' \
    -H 'anthropic-beta: managed-agents-2026-04-01' \
    -H "Authorization: Bearer $ANTHROPIC_API_KEY"
```

##### Response (200)

```json
{
  "id": "sesn_011CZkZAtmR3yMPDzynEDxu7",
  "agent": {
    "id": "agent_011CZkYpogX7uDKUyvBTophP",
    "description": "A general-purpose starter agent.",
    "execution_identity": {
      "type": "service_account"
    },
    "mcp_servers": [
      {
        "name": "example-mcp",
        "type": "url",
        "url": "https://example-server.modelcontextprotocol.io/sse"
      }
    ],
    "model": {
      "id": "claude-opus-5-5",
      "effort": {
        "type": "low"
      },
      "inference_geo": "inference_geo",
      "speed": "standard"
    },
    "multiagent": null,
    "name": "My First Agent",
    "skills": [
      {
        "skill_id": "xlsx",
        "type": "anthropic",
        "version": "1"
      },
      {
        "skill_id": "skill_011CZkZFNu9hAbo3jZPRgTmx",
        "type": "custom",
        "version": "2"
      }
    ],
    "system": "You are a general-purpose agent that can research, write code, run commands, and use connected tools to complete the user's task end to end.",
    "tools": [
      {
        "configs": [],
        "default_config": {
          "enabled": true,
          "permission_policy": {
            "type": "always_ask"
          }
        },
        "type": "agent_toolset_20260401"
      }
    ],
    "type": "agent",
    "version": 1
  },
  "archived_at": null,
  "async_tools": {
    "type": "disabled"
  },
  "budget": null,
  "created_at": "2026-03-15T10:00:00Z",
  "environment_id": "env_011CZkZ9X2dpNyB7HsEFoRfW",
  "metadata": {},
  "outcome_evaluations": [
    {
      "completed_at": "2026-03-15T10:02:31Z",
      "description": "Produce a 2-page summary as summary.md",
      "explanation": "All five sections present with inline citations.",
      "iteration": 0,
      "outcome_id": "outc_011CZkZRSw2kEfs6ncTVmjxP",
      "result": "satisfied",
      "type": "outcome_evaluation"
    }
  ],
  "resources": [
    {
      "id": "sesrsc_011CZkZBJq5dWxk9fVLNcPht",
      "created_at": "2026-03-15T10:00:00Z",
      "file_id": "file_011CNha8iCJcU1wXNR6q4V8w",
      "mount_path": "/uploads/receipt.pdf",
      "type": "file",
      "updated_at": "2026-03-15T10:00:00Z"
    },
    {
      "id": "sesrsc_011CZkZCKr6eXym1gWMPdQiu",
      "created_at": "2026-03-15T10:00:00Z",
      "mount_path": "/workspace/example-repo",
      "type": "github_repository",
      "updated_at": "2026-03-15T10:00:00Z",
      "url": "https://github.com/example-org/example-repo",
      "checkout": {
        "name": "main",
        "type": "branch"
      }
    }
  ],
  "stats": {
    "active_seconds": 0,
    "duration_seconds": 0
  },
  "status": "idle",
  "title": "Order #1234 inquiry",
  "type": "session",
  "updated_at": "2026-03-15T10:00:00Z",
  "usage": {
    "active_seconds": 0,
    "cache_creation": {
      "ephemeral_1h_input_tokens": 0,
      "ephemeral_5m_input_tokens": 0
    },
    "cache_read_input_tokens": 0,
    "input_tokens": 0,
    "list_cost": {
      "amount": "2500",
      "currency": "USD"
    },
    "output_tokens": 0,
    "server_tool_use": {
      "web_fetch_requests": 0,
      "web_search_requests": 3
    }
  },
  "vault_ids": [
    "vlt_011CZkZDLs7fYzm1hXNPeRjv"
  ],
  "deployment_id": "deployment_id"
}
```

#### Example (Claude Platform on AWS)

```bash
curl https://aws-external-anthropic.$AWS_REGION.api.aws/v1/sessions/$SESSION_ID/archive \
    -X POST \
    -H 'anthropic-version: 2026-10-21' \
    -H 'anthropic-beta: managed-agents-2026-04-01' \
    --aws-sigv4 "aws:amz:$AWS_REGION:aws-external-anthropic" \
    --user "$AWS_ACCESS_KEY_ID:$AWS_SECRET_ACCESS_KEY" \
    -H "x-amz-security-token: $AWS_SESSION_TOKEN" \
    -H "anthropic-workspace-id: $ANTHROPIC_AWS_WORKSPACE_ID"
```

#### Example (Google Cloud, Anthropic managed)

```bash
curl https://claude.googleapis.com/v1/projects/$ANTHROPIC_GOOGLE_CLOUD_PROJECT/locations/global/workspaces/$ANTHROPIC_GOOGLE_CLOUD_WORKSPACE_ID/invoke/v1/sessions/$SESSION_ID/archive \
    -X POST \
    -H 'Content-Length: 0' \
    -H 'anthropic-version: 2026-10-21' \
    -H 'anthropic-beta: managed-agents-2026-04-01' \
    -H "Authorization: Bearer $(gcloud auth application-default print-access-token)"
```

## Beta › Sessions › Events

### List Events

**GET** `/v1/sessions/{session_id}/events`

List Events

#### Path parameters

- `session_id: string`

#### Query parameters

- `"created_at[gt]": optional string`

  Return events created after this time (exclusive). Compared against the event's `processed_at` value.

  format: date-time

- `"created_at[gte]": optional string`

  Return events created at or after this time (inclusive). Compared against the event's `processed_at` value.

  format: date-time

- `"created_at[lt]": optional string`

  Return events created before this time (exclusive). Compared against the event's `processed_at` value.

  format: date-time

- `"created_at[lte]": optional string`

  Return events created at or before this time (inclusive). Compared against the event's `processed_at` value.

  format: date-time

- `limit: optional number`

  format: int32, maximum: 1000

- `order: optional "asc" or "desc"`

  Sort direction for results, ordered by the event's `processed_at`. Defaults to `asc` (chronological).

  - `"asc"`

  - `"desc"`

- `page: optional string`

  Opaque pagination cursor from a previous response's `next_page`.

- `"types[]": optional array of BetaManagedAgentsSessionEventType`

  Filter by event type. Values match the `type` field on returned events (for example, `user.message` or `agent.tool_use`). Omit to return all event types.

  - `"user.message"`

  - `"user.interrupt"`

  - `"user.tool_confirmation"`

  - `"user.custom_tool_result"`

  - `"agent.custom_tool_use"`

  - `"agent.message"`

  - `"agent.thinking"`

  - `"agent.mcp_tool_use"`

  - `"agent.mcp_tool_result"`

  - `"agent.tool_use"`

  - `"agent.tool_result"`

  - `"agent.thread_message_received"`

  - `"agent.thread_message_sent"`

  - `"agent.thread_context_compacted"`

  - `"session.error"`

  - `"session.status_rescheduled"`

  - `"session.status_running"`

  - `"session.status_idle"`

  - `"session.status_terminated"`

  - `"session.thread_created"`

  - `"span.outcome_evaluation_start"`

  - `"span.outcome_evaluation_end"`

  - `"span.model_request_start"`

  - `"span.model_request_end"`

  - `"span.outcome_evaluation_ongoing"`

  - `"user.define_outcome"`

  - `"session.thread_status_running"`

  - `"session.thread_status_idle"`

  - `"session.thread_status_terminated"`

  - `"user.tool_result"`

  - `"session.thread_status_rescheduled"`

  - `"session.updated"`

  - `"system.message"`

  - `"session.usage"`

  - `"workflow_run.created"`

  - `"workflow_run.status_running"`

  - `"workflow_run.status_idle"`

  - `"workflow_run.status_ended"`

  - `"workflow_run.error"`

  - `"workflow_run.phase_started"`

  - `"workflow_run.phase_ended"`

#### Headers

- `"anthropic-version": optional string`

  The version of the Claude API you want to use.

  Read more about versioning and our version history [here](https://platform.claude.com/docs/en/api/versioning?sdk=http).

- `"anthropic-beta": optional array of AnthropicBeta`

  This endpoint is in beta: requests must send `managed-agents-2026-04-01` in this header.

  - `string`

  - `"computer-use-2024-10-22"`

  - `"computer-use-2025-01-24"`

  - `"output-128k-2025-02-19"`

  - `"mcp-client-2025-04-04"`

  - `"mcp-client-2025-11-20"`

  - `"dev-full-thinking-2025-05-14"`

  - `"interleaved-thinking-2025-05-14"`

  - `"code-execution-2025-05-22"`

  - `"context-1m-2025-08-07"`

  - `"context-management-2025-06-27"`

  - `"model-context-window-exceeded-2025-08-26"`

  - `"fast-mode-2026-02-01"`

  - `"output-300k-2026-03-24"`

  - `"user-profiles-2026-03-24"`

  - `"user-profiles-2026-08-18"`

  - `"user-profiles-2026-09-04"`

  - `"advisor-tool-2026-03-01"`

  - `"managed-agents-2026-04-01"`

  - `"dreaming-2026-04-21"`

  - `"thinking-token-count-2026-05-13"`

  - `"server-side-fallback-2026-06-01"`

  - `"server-side-fallback-2026-07-01"`

  - `"fallback-credit-2026-06-01"`

  - `"fallback-credit-2026-07-01"`

  - `"agent-memory-2026-07-22"`

  - `"mid-conversation-tool-changes-2026-07-01"`

  - `"compact-2026-01-12"`

  - `"computer-use-2025-11-24"`

  - `"mcp-tunnels-2026-06-22"`

  - `"structured-outputs-2025-11-13"`

  - `"task-budgets-2026-03-13"`

  - `"thinking-display-updates-2026-08-18"`

  - `"mid-conversation-output-config-2026-07-01"`

  - `"thinking-binding-controls-2026-08-01"`

  - `"mid-conversation-system-clear-at-2026-08-21"`

  - `"compact-2026-09-04"`

  - `"inline-tools-2026-09-15"`

  - `"mcp-client-2026-09-15"`

  - `"ce-plugins-2026-09-01"`

  - `"spend-limit-reads-2026-09-26"`

  - `"telemetry-destinations-2026-08-11"`

  - `"webhooks-2026-10-07"`

  - `"admin-user-sign-out-2026-10-08"`

  - `"message-threads-2026-08-12"`

  - `"analytics-usage-cost-2026-08-24"`

  - `"experimental-claude-tag-2026-10-21"`

  - `"admin-ip-allowlist-2026-10-22"`

  - `"ce-claude-code-managed-settings-2026-10-06"`

  - `"ce-connectors-2026-09-16"`

  - `"ce-project-tags-2026-10-09"`

  - `"efs-2026-10-01"`

  - `"google-managed-data-controls-2026-09-01"`

  - `"mcp-client-2026-11-21"`

  - `"platform-efs-attestation-2026-11-05"`

  - `"resumption-2026-10-08"`

  - `"thinking-display-titles-2026-12-01"`

  - `"user-profiles-billing-2026-10-01"`

- `"anthropic-workspace-id": optional string`

  Optional header to select the Workspace for this request. The value is a Workspace ID (for example, `wrkspc_011CZkZaBF1tNoB5wlCeusgy`).

  Only needed for credentials that can act on more than one Workspace. A credential that belongs to a specific Workspace may omit it; if sent, it must match that Workspace.

#### Returns

- `data: optional array of BetaManagedAgentsSessionEvent`

  Events for the session, ordered by `processed_at`.

  - `BetaManagedAgentsUserMessageEvent object`

    A user message event in the session conversation.

    - `type: "user.message"`

    - `id: string`

      Unique identifier for this event.

    - `content: array of BetaManagedAgentsTextBlock or BetaManagedAgentsImageBlock or BetaManagedAgentsDocumentBlock or BetaManagedAgentsRedactedBlock`

      Array of content blocks comprising the user message.

      - `BetaManagedAgentsTextBlock object`

        Regular text content.

        - `type: "text"`

        - `text: string`

          The text content.

          minLength: 1

      - `BetaManagedAgentsImageBlock object`

        Image content specified directly as base64 data or as a reference via a URL.

        - `type: "image"`

        - `source: BetaManagedAgentsBase64ImageSource or BetaManagedAgentsURLImageSource or BetaManagedAgentsFileImageSource`

          The source of the image data.

          - `BetaManagedAgentsBase64ImageSource object`

            Base64-encoded image data.

            - `type: "base64"`

            - `data: string`

              Base64-encoded image data.

              minLength: 1

            - `media_type: string`

              MIME type of the image (e.g., "image/png", "image/jpeg", "image/gif", "image/webp").

              minLength: 1

          - `BetaManagedAgentsURLImageSource object`

            Image referenced by URL.

            - `type: "url"`

            - `url: string`

              URL of the image to fetch.

              minLength: 1

          - `BetaManagedAgentsFileImageSource object`

            Image referenced by file ID.

            - `type: "file"`

            - `file_id: string`

              ID of a previously uploaded file.

              minLength: 1

      - `BetaManagedAgentsDocumentBlock object`

        Document content, either specified directly as base64 data, as text, or as a reference via a URL.

        - `type: "document"`

        - `source: BetaManagedAgentsBase64DocumentSource or BetaManagedAgentsPlainTextDocumentSource or BetaManagedAgentsURLDocumentSource or BetaManagedAgentsFileDocumentSource`

          The source of the document data.

          - `BetaManagedAgentsBase64DocumentSource object`

            Base64-encoded document data.

            - `type: "base64"`

            - `data: string`

              Base64-encoded document data.

              minLength: 1

            - `media_type: string`

              MIME type of the document (e.g., "application/pdf").

              minLength: 1

          - `BetaManagedAgentsPlainTextDocumentSource object`

            Plain text document content.

            - `type: "text"`

            - `data: string`

              The plain text content.

              minLength: 1

            - `media_type: "text/plain"`

              MIME type of the text content. Must be "text/plain".

          - `BetaManagedAgentsURLDocumentSource object`

            Document referenced by URL.

            - `type: "url"`

            - `url: string`

              URL of the document to fetch.

              minLength: 1

          - `BetaManagedAgentsFileDocumentSource object`

            Document referenced by file ID.

            - `type: "file"`

            - `file_id: string`

              ID of a previously uploaded file.

              minLength: 1

        - `context: optional string or null`

          Additional context about the document for the model.

        - `title: optional string or null`

          The title of the document.

      - `BetaManagedAgentsRedactedBlock object`

        Placeholder for content withheld by Anthropic model policy.

        - `type: "redacted"`

    - `processed_at: optional string or null`

      Timestamp when the agent finished processing this message.

      format: date-time

  - `BetaManagedAgentsUserInterruptEvent object`

    An interrupt event that pauses agent execution and returns control to the user.

    - `type: "user.interrupt"`

    - `id: string`

      Unique identifier for this event.

    - `processed_at: optional string or null`

      Timestamp when the interrupt was processed.

      format: date-time

    - `session_thread_id: optional string or null`

      If absent, interrupts every non-archived thread in a multiagent session (or the primary alone in a single-agent session). If present, interrupts only the named thread.

  - `BetaManagedAgentsUserToolConfirmationEvent object`

    A tool confirmation event that approves or denies a pending tool execution.

    - `type: "user.tool_confirmation"`

    - `id: string`

      Unique identifier for this event.

    - `result: "allow" or "deny"`

      The confirmation result: 'allow' or 'deny'.

      - `"allow"`

      - `"deny"`

    - `tool_use_id: string`

      The id of the `agent.tool_use`, `agent.mcp_tool_use` or `agent.custom_tool_use` event this confirmation answers. That event has `evaluated_permission` `ask`. A `session.status_idle` [event's](https://platform.claude.com/docs/en/api/beta/sessions/events/list?sdk=http#beta_managed_agents_session_requires_action.event_ids) `stop_reason.event_ids` field can also list the id, but that event can come much later, or never.

    - `deny_message: optional string or null`

      Optional message providing context for a 'deny' decision. Only allowed when result is 'deny'.

      maxLength: 10000

    - `processed_at: optional string or null`

      Timestamp when the confirmation was processed.

      format: date-time

    - `session_thread_id: optional string or null`

      Set by the server to the subagent thread this confirmation was routed to. Omitted when it was routed to the primary thread.

  - `BetaManagedAgentsUserCustomToolResultEvent object`

    Event sent by the client providing the result of a custom tool execution.

    - `type: "user.custom_tool_result"`

    - `id: string`

      Unique identifier for this event.

    - `custom_tool_use_id: string`

      The id of the `agent.custom_tool_use` event this result corresponds to. A `session.status_idle` [event's](https://platform.claude.com/docs/en/api/beta/sessions/events/list?sdk=http#beta_managed_agents_session_requires_action.event_ids) `stop_reason.event_ids` field can also list the id, but that event can come much later, or never.

    - `content: optional array of BetaManagedAgentsTextBlock or BetaManagedAgentsImageBlock or BetaManagedAgentsDocumentBlock or BetaManagedAgentsSearchResultBlock`

      The result content returned by the tool.

      - `BetaManagedAgentsTextBlock object`

        Regular text content.

      - `BetaManagedAgentsImageBlock object`

        Image content specified directly as base64 data or as a reference via a URL.

      - `BetaManagedAgentsDocumentBlock object`

        Document content, either specified directly as base64 data, as text, or as a reference via a URL.

      - `BetaManagedAgentsSearchResultBlock object`

        A block containing a web search result.

        - `type: "search_result"`

        - `citations: BetaManagedAgentsSearchResultCitations`

          Citation settings for this search result.

          - `enabled: boolean`

            Whether citations are enabled for this search result.

        - `content: array of BetaManagedAgentsSearchResultContent`

          Array of text content blocks from the search result.

          - `type: "text"`

          - `text: string`

            The text content.

            minLength: 1

        - `source: string`

          The URL source of the search result.

          minLength: 1

        - `title: string`

          The title of the search result.

          minLength: 1

    - `is_error: optional boolean or null`

      Whether the tool execution resulted in an error.

    - `processed_at: optional string or null`

      Timestamp when this result was processed.

      format: date-time

    - `session_thread_id: optional string or null`

      Set by the server to the subagent thread this result was routed to. Omitted when it was routed to the primary thread.

  - `BetaManagedAgentsAgentCustomToolUseEvent object`

    Event emitted when the agent calls a custom tool. When `evaluated_permission` is present, act on it as soon as this event arrives, without waiting for `session.status_idle`: on `allow`, run the tool and send `user.custom_tool_result`; on `ask`, send `user.tool_confirmation`; on `deny`, do not run the tool. The session stays `running` while it has other work to do, so an idle event for this call can come much later, or never. When `evaluated_permission` is absent, no decision is shown and the server may have refused the call: run it only once a `session.status_idle` lists its id in `stop_reason.event_ids`, even if that takes a long time or never happens. In either case, the server can close a call before the client answers it, for example at an interrupt: a result for this event's id that the client did not send then appears on the thread that made the call. The call is then over: do not start the tool, stop it if it is running, and send nothing more for this id.

    - `type: "agent.custom_tool_use"`

    - `id: string`

      Unique identifier for this event.

    - `input: map[unknown]`

      Input parameters for the tool call.

    - `name: string`

      Name of the custom tool being called.

    - `processed_at: string`

      Timestamp when this tool use was processed.

      format: date-time

    - `evaluated_permission: optional BetaManagedAgentsAgentEvaluatedPermission`

      The server's permission decision for this call. allow: the call waits for the client to run the tool and send `user.custom_tool_result`. ask: the call waits for a `user.tool_confirmation` naming this event's id; if the client allows the call, it then runs the tool and sends `user.custom_tool_result` for the same id, and no new `agent.custom_tool_use` event comes for it. deny: the call is not for the client to run; the server closes it with an error result itself, and any result the client sends for this id has no effect. Can be absent, for example on events recorded before custom tools carried a permission policy. An absent value is not a decision, and the server may have refused the call: run such a call only once a `session.status_idle` lists its id in `stop_reason.event_ids`. If `evaluated_permission` is present, do not wait for an idle event.

      - `"allow"`

      - `"ask"`

      - `"deny"`

    - `evaluation: optional BetaManagedAgentsAgentToolEvaluation`

      Which resolved permission_policy produced evaluated_permission: always_allow, always_ask, or auto (with the server's per-invocation judgement). Absent when evaluated_permission is absent, and when the server refused the call before any policy applied (for example, the tool was removed from the session); such a refusal has evaluated_permission deny.

      - `BetaManagedAgentsAgentToolEvaluationAlwaysAllow object`

        The resolved permission_policy was always_allow; accompanies evaluated_permission "allow".

        - `type: "always_allow"`

      - `BetaManagedAgentsAgentToolEvaluationAlwaysAsk object`

        The resolved permission_policy was always_ask; accompanies evaluated_permission "ask".

        - `type: "always_ask"`

      - `BetaManagedAgentsAgentToolEvaluationAuto object`

        The resolved permission_policy was auto: the server judged this invocation individually.

        - `type: "auto"`

        - `evaluated_permission: BetaManagedAgentsAgentAutoEvaluatedPermission`

          The server's judgement for this invocation.

          - `BetaManagedAgentsAgentAutoEvaluatedPermissionAllow object`

            The server judged the invocation safe to execute without client approval.

            - `type: "allow"`

          - `BetaManagedAgentsAgentAutoEvaluatedPermissionAsk object`

            The server reached no judgement; the invocation is held for client approval.

            - `type: "ask"`

            - `reason_code: string`

              The judgement's grounds in registry-bound terms, for client branching and audit rather than end-user display. Open registry; currently "indeterminate" (no judgement was reached). Clients must tolerate values outside this set.

              maxLength: 64

          - `BetaManagedAgentsAgentAutoEvaluatedPermissionDeny object`

            The server judged the invocation high-risk, or reached no judgement and did not hold it for client approval (for example, because the organization is out of credits or has reached a spend limit): it is not executed, and an error tool result is appended in its place.

            - `type: "deny"`

            - `reason_code: string`

              The judgement's grounds in registry-bound terms. Open registry; currently "high_risk" (judged high-risk; the call does not run) and "indeterminate" (no judgement was reached; the call does not run). Clients must tolerate values outside this set.

              maxLength: 64

    - `session_thread_id: optional string or null`

      When set, this event was cross-posted from a subagent's thread to surface its custom tool use on the primary thread's stream. Empty on the thread's own events. Informational only: the server routes the matching `user.custom_tool_result` by `custom_tool_use_id`, so clients do not send it back.

  - `BetaManagedAgentsAgentMessageEvent object`

    An agent response event in the session conversation.

    - `type: "agent.message"`

    - `id: string`

      Unique identifier for this event.

    - `content: array of BetaManagedAgentsTextBlock or BetaManagedAgentsRedactedBlock`

      Array of text blocks comprising the agent response.

      - `BetaManagedAgentsTextBlock object`

        Regular text content.

      - `BetaManagedAgentsRedactedBlock object`

        Placeholder for content withheld by Anthropic model policy.

    - `processed_at: string`

      Timestamp when this response was generated.

      format: date-time

  - `BetaManagedAgentsAgentThinkingEvent object`

    Indicates the agent is making forward progress via extended thinking. A progress signal, not a content carrier.

    - `type: "agent.thinking"`

    - `id: string`

      Unique identifier for this event.

    - `processed_at: string`

      Timestamp when this thinking was produced.

      format: date-time

  - `BetaManagedAgentsAgentMCPToolUseEvent object`

    Event emitted when the agent invokes a tool provided by an MCP server.

    - `type: "agent.mcp_tool_use"`

    - `id: string`

      Unique identifier for this event.

    - `input: map[unknown]`

      Input parameters for the tool call.

    - `mcp_server_name: string`

      Name of the MCP server providing the tool.

    - `name: string`

      Name of the MCP tool being used.

    - `processed_at: string`

      Timestamp when this event was processed.

      format: date-time

    - `evaluated_permission: optional BetaManagedAgentsAgentEvaluatedPermission`

      The evaluated permission policy for this tool invocation.

    - `evaluation: optional BetaManagedAgentsAgentToolEvaluation`

      Which resolved permission_policy produced evaluated_permission: always_allow, always_ask, or auto (with the server's per-invocation judgement). Absent only when the server refused the call before any policy applied (for example, the named tool is not enabled in the session); such a refusal has evaluated_permission deny. An event recorded before this field existed reads as the arm its evaluated_permission implies (always_allow for allow, always_ask for ask).

    - `session_thread_id: optional string or null`

      When set, this event was cross-posted from a subagent's thread to surface its permission request on the primary thread's stream. Empty on the thread's own events. Informational only: the server routes the matching `user.tool_confirmation` by `tool_use_id`, so clients do not send it back.

  - `BetaManagedAgentsAgentMCPToolResultEvent object`

    Event representing the result of an MCP tool execution.

    - `type: "agent.mcp_tool_result"`

    - `id: string`

      Unique identifier for this event.

    - `mcp_tool_use_id: string`

      The id of the `agent.mcp_tool_use` event this result corresponds to.

    - `processed_at: string`

      Timestamp when this event was processed.

      format: date-time

    - `content: optional array of BetaManagedAgentsTextBlock or BetaManagedAgentsImageBlock or BetaManagedAgentsDocumentBlock or BetaManagedAgentsSearchResultBlock`

      The result content returned by the tool.

      - `BetaManagedAgentsTextBlock object`

        Regular text content.

      - `BetaManagedAgentsImageBlock object`

        Image content specified directly as base64 data or as a reference via a URL.

      - `BetaManagedAgentsDocumentBlock object`

        Document content, either specified directly as base64 data, as text, or as a reference via a URL.

      - `BetaManagedAgentsSearchResultBlock object`

        A block containing a web search result.

    - `is_error: optional boolean or null`

      Whether the tool execution resulted in an error.

  - `BetaManagedAgentsAgentToolUseEvent object`

    Event emitted when the agent invokes a built-in agent tool.

    - `type: "agent.tool_use"`

    - `id: string`

      Unique identifier for this event.

    - `input: map[unknown]`

      Input parameters for the tool call.

    - `name: string`

      Name of the agent tool being used.

    - `processed_at: string`

      Timestamp when this event was processed.

      format: date-time

    - `evaluated_permission: optional BetaManagedAgentsAgentEvaluatedPermission`

      The evaluated permission policy for this tool invocation.

    - `evaluation: optional BetaManagedAgentsAgentToolEvaluation`

      Which resolved permission_policy produced evaluated_permission: always_allow, always_ask, or auto (with the server's per-invocation judgement). Absent only when the server refused the call before any policy applied (for example, the named tool is not enabled in the session); such a refusal has evaluated_permission deny. An event recorded before this field existed reads as the arm its evaluated_permission implies (always_allow for allow, always_ask for ask).

    - `session_thread_id: optional string or null`

      When set, this event was cross-posted from a subagent's thread to surface its permission request on the primary thread's stream. Empty on the thread's own events. Informational only: the server routes the matching `user.tool_confirmation` or `user.tool_result` by `tool_use_id`, so clients do not send it back.

  - `BetaManagedAgentsAgentToolResultEvent object`

    Event representing the result of an agent tool execution.

    - `type: "agent.tool_result"`

    - `id: string`

      Unique identifier for this event.

    - `processed_at: string`

      Timestamp when this event was processed.

      format: date-time

    - `tool_use_id: string`

      The id of the `agent.tool_use` event this result corresponds to.

    - `content: optional array of BetaManagedAgentsTextBlock or BetaManagedAgentsImageBlock or BetaManagedAgentsDocumentBlock or BetaManagedAgentsSearchResultBlock`

      The result content returned by the tool.

      - `BetaManagedAgentsTextBlock object`

        Regular text content.

      - `BetaManagedAgentsImageBlock object`

        Image content specified directly as base64 data or as a reference via a URL.

      - `BetaManagedAgentsDocumentBlock object`

        Document content, either specified directly as base64 data, as text, or as a reference via a URL.

      - `BetaManagedAgentsSearchResultBlock object`

        A block containing a web search result.

    - `is_error: optional boolean or null`

      Whether the tool execution resulted in an error.

  - `BetaManagedAgentsAgentThreadMessageReceivedEvent object`

    Delivery event written to the target thread's input stream when an agent-to-agent message arrives.

    - `type: "agent.thread_message_received"`

    - `id: string`

      Unique identifier for this event.

    - `content: array of BetaManagedAgentsTextBlock or BetaManagedAgentsImageBlock or BetaManagedAgentsDocumentBlock or BetaManagedAgentsRedactedBlock`

      Message content blocks.

      - `BetaManagedAgentsTextBlock object`

        Regular text content.

      - `BetaManagedAgentsImageBlock object`

        Image content specified directly as base64 data or as a reference via a URL.

      - `BetaManagedAgentsDocumentBlock object`

        Document content, either specified directly as base64 data, as text, or as a reference via a URL.

      - `BetaManagedAgentsRedactedBlock object`

        Placeholder for content withheld by Anthropic model policy.

    - `from_session_thread_id: string`

      Public `sthr_` ID of the thread that sent the message.

    - `processed_at: string`

      Timestamp when the message was received.

      format: date-time

    - `from_agent_name: optional string or null`

      Name of the callable agent this message came from. Absent when received from the primary agent.

  - `BetaManagedAgentsAgentThreadMessageSentEvent object`

    Observability event emitted to the sender's output stream when an agent-to-agent message is sent.

    - `type: "agent.thread_message_sent"`

    - `id: string`

      Unique identifier for this event.

    - `content: array of BetaManagedAgentsTextBlock or BetaManagedAgentsImageBlock or BetaManagedAgentsDocumentBlock or BetaManagedAgentsRedactedBlock`

      Message content blocks.

      - `BetaManagedAgentsTextBlock object`

        Regular text content.

      - `BetaManagedAgentsImageBlock object`

        Image content specified directly as base64 data or as a reference via a URL.

      - `BetaManagedAgentsDocumentBlock object`

        Document content, either specified directly as base64 data, as text, or as a reference via a URL.

      - `BetaManagedAgentsRedactedBlock object`

        Placeholder for content withheld by Anthropic model policy.

    - `processed_at: string`

      Timestamp when the message was sent.

      format: date-time

    - `to_session_thread_id: string`

      Public `sthr_` ID of the thread the message was sent to.

    - `to_agent_name: optional string or null`

      Name of the callable agent this message was sent to. Absent when sent to the primary agent.

  - `BetaManagedAgentsAgentThreadContextCompactedEvent object`

    Indicates that context compaction (summarization) occurred during the session.

    - `type: "agent.thread_context_compacted"`

    - `id: string`

      Unique identifier for this event.

    - `processed_at: string`

      Timestamp when compaction was processed.

      format: date-time

  - `BetaManagedAgentsSessionErrorEvent object`

    An error event indicating a problem occurred during session execution.

    - `type: "session.error"`

    - `id: string`

      Unique identifier for this event.

    - `error: BetaManagedAgentsUnknownErrorObject or BetaManagedAgentsModelOverloadedErrorObject or BetaManagedAgentsModelRateLimitedErrorObject or 17 more`

      - `BetaManagedAgentsUnknownErrorObject object`

        An unknown or unexpected error occurred during session execution. A fallback variant; clients that don't recognize a new error code can match on `retry_status` and `message` alone.

        - `type: "unknown_error"`

        - `message: string`

          Human-readable error description.

        - `retry_status: BetaManagedAgentsRetryStatusRetrying or BetaManagedAgentsRetryStatusExhausted or BetaManagedAgentsRetryStatusTerminal`

          What the client should do next.

          - `BetaManagedAgentsRetryStatusRetrying object`

            The server is retrying automatically. Client should wait; the same error type may fire again as retrying, then once as exhausted when the retry budget runs out.

            - `type: "retrying"`

          - `BetaManagedAgentsRetryStatusExhausted object`

            This turn is dead and the session returns to idle. Client may send a new prompt. User messages that the agent has not yet read stay queued for a later turn. If the session has `async_tools` enabled, it can stay `running` with no time limit. The client can send a new prompt before it goes idle, which can end open tool calls. It can also go idle with `requires_action` if a tool call still waits on the client.

            - `type: "exhausted"`

          - `BetaManagedAgentsRetryStatusTerminal object`

            The session encountered a terminal error and will transition to `terminated` state.

            - `type: "terminal"`

      - `BetaManagedAgentsModelOverloadedErrorObject object`

        The model is currently overloaded. Emitted after automatic retries are exhausted.

        - `type: "model_overloaded_error"`

        - `message: string`

          Human-readable error description.

        - `retry_status: BetaManagedAgentsRetryStatusRetrying or BetaManagedAgentsRetryStatusExhausted or BetaManagedAgentsRetryStatusTerminal`

          What the client should do next.

          - `BetaManagedAgentsRetryStatusRetrying object`

            The server is retrying automatically. Client should wait; the same error type may fire again as retrying, then once as exhausted when the retry budget runs out.

          - `BetaManagedAgentsRetryStatusExhausted object`

            This turn is dead and the session returns to idle. Client may send a new prompt. User messages that the agent has not yet read stay queued for a later turn. If the session has `async_tools` enabled, it can stay `running` with no time limit. The client can send a new prompt before it goes idle, which can end open tool calls. It can also go idle with `requires_action` if a tool call still waits on the client.

          - `BetaManagedAgentsRetryStatusTerminal object`

            The session encountered a terminal error and will transition to `terminated` state.

      - `BetaManagedAgentsModelRateLimitedErrorObject object`

        The model request was rate-limited.

        - `type: "model_rate_limited_error"`

        - `message: string`

          Human-readable error description.

        - `retry_status: BetaManagedAgentsRetryStatusRetrying or BetaManagedAgentsRetryStatusExhausted or BetaManagedAgentsRetryStatusTerminal`

          What the client should do next.

          - `BetaManagedAgentsRetryStatusRetrying object`

            The server is retrying automatically. Client should wait; the same error type may fire again as retrying, then once as exhausted when the retry budget runs out.

          - `BetaManagedAgentsRetryStatusExhausted object`

            This turn is dead and the session returns to idle. Client may send a new prompt. User messages that the agent has not yet read stay queued for a later turn. If the session has `async_tools` enabled, it can stay `running` with no time limit. The client can send a new prompt before it goes idle, which can end open tool calls. It can also go idle with `requires_action` if a tool call still waits on the client.

          - `BetaManagedAgentsRetryStatusTerminal object`

            The session encountered a terminal error and will transition to `terminated` state.

      - `BetaManagedAgentsModelRequestFailedErrorObject object`

        A model request failed for a reason other than overload or rate-limiting.

        - `type: "model_request_failed_error"`

        - `message: string`

          Human-readable error description.

        - `retry_status: BetaManagedAgentsRetryStatusRetrying or BetaManagedAgentsRetryStatusExhausted or BetaManagedAgentsRetryStatusTerminal`

          What the client should do next.

          - `BetaManagedAgentsRetryStatusRetrying object`

            The server is retrying automatically. Client should wait; the same error type may fire again as retrying, then once as exhausted when the retry budget runs out.

          - `BetaManagedAgentsRetryStatusExhausted object`

            This turn is dead and the session returns to idle. Client may send a new prompt. User messages that the agent has not yet read stay queued for a later turn. If the session has `async_tools` enabled, it can stay `running` with no time limit. The client can send a new prompt before it goes idle, which can end open tool calls. It can also go idle with `requires_action` if a tool call still waits on the client.

          - `BetaManagedAgentsRetryStatusTerminal object`

            The session encountered a terminal error and will transition to `terminated` state.

      - `BetaManagedAgentsMCPConnectionFailedErrorObject object`

        Failed to connect to an MCP server.

        - `type: "mcp_connection_failed_error"`

        - `mcp_server_name: string`

          Name of the MCP server that failed to connect.

        - `message: string`

          Human-readable error description.

        - `retry_status: BetaManagedAgentsRetryStatusRetrying or BetaManagedAgentsRetryStatusExhausted or BetaManagedAgentsRetryStatusTerminal`

          What the client should do next.

          - `BetaManagedAgentsRetryStatusRetrying object`

            The server is retrying automatically. Client should wait; the same error type may fire again as retrying, then once as exhausted when the retry budget runs out.

          - `BetaManagedAgentsRetryStatusExhausted object`

            This turn is dead and the session returns to idle. Client may send a new prompt. User messages that the agent has not yet read stay queued for a later turn. If the session has `async_tools` enabled, it can stay `running` with no time limit. The client can send a new prompt before it goes idle, which can end open tool calls. It can also go idle with `requires_action` if a tool call still waits on the client.

          - `BetaManagedAgentsRetryStatusTerminal object`

            The session encountered a terminal error and will transition to `terminated` state.

      - `BetaManagedAgentsMCPAuthenticationFailedErrorObject object`

        Authentication to an MCP server failed.

        - `type: "mcp_authentication_failed_error"`

        - `mcp_server_name: string`

          Name of the MCP server that failed authentication.

        - `message: string`

          Human-readable error description.

        - `retry_status: BetaManagedAgentsRetryStatusRetrying or BetaManagedAgentsRetryStatusExhausted or BetaManagedAgentsRetryStatusTerminal`

          What the client should do next.

          - `BetaManagedAgentsRetryStatusRetrying object`

            The server is retrying automatically. Client should wait; the same error type may fire again as retrying, then once as exhausted when the retry budget runs out.

          - `BetaManagedAgentsRetryStatusExhausted object`

            This turn is dead and the session returns to idle. Client may send a new prompt. User messages that the agent has not yet read stay queued for a later turn. If the session has `async_tools` enabled, it can stay `running` with no time limit. The client can send a new prompt before it goes idle, which can end open tool calls. It can also go idle with `requires_action` if a tool call still waits on the client.

          - `BetaManagedAgentsRetryStatusTerminal object`

            The session encountered a terminal error and will transition to `terminated` state.

      - `BetaManagedAgentsBillingErrorObject object`

        The caller's organization or workspace cannot make model requests — out of credits or spend limit reached. Retrying with the same credentials will not succeed; the caller must resolve the billing state.

        - `type: "billing_error"`

        - `message: string`

          Human-readable error description.

        - `retry_status: BetaManagedAgentsRetryStatusRetrying or BetaManagedAgentsRetryStatusExhausted or BetaManagedAgentsRetryStatusTerminal`

          What the client should do next.

          - `BetaManagedAgentsRetryStatusRetrying object`

            The server is retrying automatically. Client should wait; the same error type may fire again as retrying, then once as exhausted when the retry budget runs out.

          - `BetaManagedAgentsRetryStatusExhausted object`

            This turn is dead and the session returns to idle. Client may send a new prompt. User messages that the agent has not yet read stay queued for a later turn. If the session has `async_tools` enabled, it can stay `running` with no time limit. The client can send a new prompt before it goes idle, which can end open tool calls. It can also go idle with `requires_action` if a tool call still waits on the client.

          - `BetaManagedAgentsRetryStatusTerminal object`

            The session encountered a terminal error and will transition to `terminated` state.

      - `BetaManagedAgentsCredentialHostUnreachableErrorObject object`

        An `environment_variable` credential's `auth.networking.allowed_hosts` includes a host the environment's network policy does not permit.

        - `type: "credential_host_unreachable_error"`

        - `credential_id: string`

          ID of the affected credential.

        - `message: string`

          Human-readable error description.

        - `retry_status: BetaManagedAgentsRetryStatusRetrying or BetaManagedAgentsRetryStatusExhausted or BetaManagedAgentsRetryStatusTerminal`

          What the client should do next.

          - `BetaManagedAgentsRetryStatusRetrying object`

            The server is retrying automatically. Client should wait; the same error type may fire again as retrying, then once as exhausted when the retry budget runs out.

          - `BetaManagedAgentsRetryStatusExhausted object`

            This turn is dead and the session returns to idle. Client may send a new prompt. User messages that the agent has not yet read stay queued for a later turn. If the session has `async_tools` enabled, it can stay `running` with no time limit. The client can send a new prompt before it goes idle, which can end open tool calls. It can also go idle with `requires_action` if a tool call still waits on the client.

          - `BetaManagedAgentsRetryStatusTerminal object`

            The session encountered a terminal error and will transition to `terminated` state.

        - `vault_id: string`

          ID of the vault containing the affected credential.

      - `BetaManagedAgentsToolUseLimitReachedErrorObject object`

        The turn stopped at one of two limits on tool use, not because a request failed. One limit is on tool-use rounds (one model response that calls tools, plus running those tools, is one round). The other is on model responses in a row that each request a single tool call and are cut off by the model's output or context limit before the call is complete. None of those calls runs. `message` states the limit that applied. The thread goes idle with `stop_reason: retries_exhausted` (a child thread then terminates); the next `user.message` starts a new turn. If the session has `async_tools` enabled, the thread can stay `running` first. It can also go idle with `requires_action`, without terminating, if a tool call still waits on the client.

        - `type: "tool_use_limit_reached_error"`

        - `message: string`

          Human-readable error description.

        - `retry_status: BetaManagedAgentsRetryStatusRetrying or BetaManagedAgentsRetryStatusExhausted or BetaManagedAgentsRetryStatusTerminal`

          What the client should do next.

          - `BetaManagedAgentsRetryStatusRetrying object`

            The server is retrying automatically. Client should wait; the same error type may fire again as retrying, then once as exhausted when the retry budget runs out.

          - `BetaManagedAgentsRetryStatusExhausted object`

            This turn is dead and the session returns to idle. Client may send a new prompt. User messages that the agent has not yet read stay queued for a later turn. If the session has `async_tools` enabled, it can stay `running` with no time limit. The client can send a new prompt before it goes idle, which can end open tool calls. It can also go idle with `requires_action` if a tool call still waits on the client.

          - `BetaManagedAgentsRetryStatusTerminal object`

            The session encountered a terminal error and will transition to `terminated` state.

      - `BetaManagedAgentsCompactionLimitReachedErrorObject object`

        The turn stopped because the context was compacted the maximum number of times in a row without the model producing a message or a tool call, not because a request failed. The thread goes idle with `stop_reason: retries_exhausted` (a child thread then terminates); the next `user.message` starts a new turn. If the session has `async_tools` enabled, the thread can stay `running` first. It can also go idle with `requires_action`, without terminating, if a tool call still waits on the client.

        - `type: "compaction_limit_reached_error"`

        - `message: string`

          Human-readable error description.

        - `retry_status: BetaManagedAgentsRetryStatusRetrying or BetaManagedAgentsRetryStatusExhausted or BetaManagedAgentsRetryStatusTerminal`

          What the client should do next.

          - `BetaManagedAgentsRetryStatusRetrying object`

            The server is retrying automatically. Client should wait; the same error type may fire again as retrying, then once as exhausted when the retry budget runs out.

          - `BetaManagedAgentsRetryStatusExhausted object`

            This turn is dead and the session returns to idle. Client may send a new prompt. User messages that the agent has not yet read stay queued for a later turn. If the session has `async_tools` enabled, it can stay `running` with no time limit. The client can send a new prompt before it goes idle, which can end open tool calls. It can also go idle with `requires_action` if a tool call still waits on the client.

          - `BetaManagedAgentsRetryStatusTerminal object`

            The session encountered a terminal error and will transition to `terminated` state.

      - `BetaManagedAgentsRepositoryAuthenticationErrorObject object`

        The repository host rejected the credentials, or required credentials and received none.

        - `type: "repository_authentication_error"`

        - `message: string`

          Human-readable error description.

        - `repository_url: string or null`

          URL of the repository that could not be cloned. Null when it could not be identified.

        - `retry_status: BetaManagedAgentsRetryStatusRetrying or BetaManagedAgentsRetryStatusExhausted or BetaManagedAgentsRetryStatusTerminal`

          What the client should do next. Always `retrying`: the session keeps running without the repository.

          - `BetaManagedAgentsRetryStatusRetrying object`

            The server is retrying automatically. Client should wait; the same error type may fire again as retrying, then once as exhausted when the retry budget runs out.

          - `BetaManagedAgentsRetryStatusExhausted object`

            This turn is dead and the session returns to idle. Client may send a new prompt. User messages that the agent has not yet read stay queued for a later turn. If the session has `async_tools` enabled, it can stay `running` with no time limit. The client can send a new prompt before it goes idle, which can end open tool calls. It can also go idle with `requires_action` if a tool call still waits on the client.

          - `BetaManagedAgentsRetryStatusTerminal object`

            The session encountered a terminal error and will transition to `terminated` state.

      - `BetaManagedAgentsRepositoryForbiddenErrorObject object`

        The repository host refused access to the repository.

        - `type: "repository_forbidden_error"`

        - `message: string`

          Human-readable error description.

        - `repository_url: string or null`

          URL of the repository that could not be cloned. Null when it could not be identified.

        - `retry_status: BetaManagedAgentsRetryStatusRetrying or BetaManagedAgentsRetryStatusExhausted or BetaManagedAgentsRetryStatusTerminal`

          What the client should do next. Always `retrying`: the session keeps running without the repository.

          - `BetaManagedAgentsRetryStatusRetrying object`

            The server is retrying automatically. Client should wait; the same error type may fire again as retrying, then once as exhausted when the retry budget runs out.

          - `BetaManagedAgentsRetryStatusExhausted object`

            This turn is dead and the session returns to idle. Client may send a new prompt. User messages that the agent has not yet read stay queued for a later turn. If the session has `async_tools` enabled, it can stay `running` with no time limit. The client can send a new prompt before it goes idle, which can end open tool calls. It can also go idle with `requires_action` if a tool call still waits on the client.

          - `BetaManagedAgentsRetryStatusTerminal object`

            The session encountered a terminal error and will transition to `terminated` state.

      - `BetaManagedAgentsRepositoryNotFoundErrorObject object`

        The repository host reported the repository as not found.

        - `type: "repository_not_found_error"`

        - `message: string`

          Human-readable error description.

        - `repository_url: string or null`

          URL of the repository that could not be cloned. Null when it could not be identified.

        - `retry_status: BetaManagedAgentsRetryStatusRetrying or BetaManagedAgentsRetryStatusExhausted or BetaManagedAgentsRetryStatusTerminal`

          What the client should do next. Always `retrying`: the session keeps running without the repository.

          - `BetaManagedAgentsRetryStatusRetrying object`

            The server is retrying automatically. Client should wait; the same error type may fire again as retrying, then once as exhausted when the retry budget runs out.

          - `BetaManagedAgentsRetryStatusExhausted object`

            This turn is dead and the session returns to idle. Client may send a new prompt. User messages that the agent has not yet read stay queued for a later turn. If the session has `async_tools` enabled, it can stay `running` with no time limit. The client can send a new prompt before it goes idle, which can end open tool calls. It can also go idle with `requires_action` if a tool call still waits on the client.

          - `BetaManagedAgentsRetryStatusTerminal object`

            The session encountered a terminal error and will transition to `terminated` state.

      - `BetaManagedAgentsRepositoryCheckoutErrorObject object`

        The requested branch or commit does not exist in the repository.

        - `type: "repository_checkout_error"`

        - `message: string`

          Human-readable error description.

        - `repository_url: string or null`

          URL of the repository that could not be cloned. Null when it could not be identified.

        - `retry_status: BetaManagedAgentsRetryStatusRetrying or BetaManagedAgentsRetryStatusExhausted or BetaManagedAgentsRetryStatusTerminal`

          What the client should do next. Always `retrying`: the session keeps running without the repository.

          - `BetaManagedAgentsRetryStatusRetrying object`

            The server is retrying automatically. Client should wait; the same error type may fire again as retrying, then once as exhausted when the retry budget runs out.

          - `BetaManagedAgentsRetryStatusExhausted object`

            This turn is dead and the session returns to idle. Client may send a new prompt. User messages that the agent has not yet read stay queued for a later turn. If the session has `async_tools` enabled, it can stay `running` with no time limit. The client can send a new prompt before it goes idle, which can end open tool calls. It can also go idle with `requires_action` if a tool call still waits on the client.

          - `BetaManagedAgentsRetryStatusTerminal object`

            The session encountered a terminal error and will transition to `terminated` state.

      - `BetaManagedAgentsRepositoryCloneErrorObject object`

        The repository could not be cloned.

        - `type: "repository_clone_error"`

        - `message: string`

          Human-readable error description.

        - `repository_url: string or null`

          URL of the repository that could not be cloned. Null when it could not be identified.

        - `retry_status: BetaManagedAgentsRetryStatusRetrying or BetaManagedAgentsRetryStatusExhausted or BetaManagedAgentsRetryStatusTerminal`

          What the client should do next. Always `retrying`: the session keeps running without the repository.

          - `BetaManagedAgentsRetryStatusRetrying object`

            The server is retrying automatically. Client should wait; the same error type may fire again as retrying, then once as exhausted when the retry budget runs out.

          - `BetaManagedAgentsRetryStatusExhausted object`

            This turn is dead and the session returns to idle. Client may send a new prompt. User messages that the agent has not yet read stay queued for a later turn. If the session has `async_tools` enabled, it can stay `running` with no time limit. The client can send a new prompt before it goes idle, which can end open tool calls. It can also go idle with `requires_action` if a tool call still waits on the client.

          - `BetaManagedAgentsRetryStatusTerminal object`

            The session encountered a terminal error and will transition to `terminated` state.

      - `BetaManagedAgentsMediaDownloadFailedErrorObject object`

        The agent went on without an image or document, because its URL could not be downloaded.

        - `type: "media_download_failed_error"`

        - `content_index: number or null`

          The block's zero-based position in that event's `content`. Null when the position is not known.

          format: int32

        - `event_id: string or null`

          The `id` of the event whose `content` holds the block. Null when the event is not known.

        - `message: string`

          Human-readable error description.

        - `retry_status: BetaManagedAgentsRetryStatusRetrying or BetaManagedAgentsRetryStatusExhausted or BetaManagedAgentsRetryStatusTerminal`

          What the client should do next. Always `retrying`: the session keeps running without the content block.

          - `BetaManagedAgentsRetryStatusRetrying object`

            The server is retrying automatically. Client should wait; the same error type may fire again as retrying, then once as exhausted when the retry budget runs out.

          - `BetaManagedAgentsRetryStatusExhausted object`

            This turn is dead and the session returns to idle. Client may send a new prompt. User messages that the agent has not yet read stay queued for a later turn. If the session has `async_tools` enabled, it can stay `running` with no time limit. The client can send a new prompt before it goes idle, which can end open tool calls. It can also go idle with `requires_action` if a tool call still waits on the client.

          - `BetaManagedAgentsRetryStatusTerminal object`

            The session encountered a terminal error and will transition to `terminated` state.

      - `BetaManagedAgentsMediaProcessingFailedErrorObject object`

        The agent went on without an image or document, because its content could not be read.

        - `type: "media_processing_failed_error"`

        - `content_index: number or null`

          The block's zero-based position in that event's `content`. Null when the position is not known.

          format: int32

        - `event_id: string or null`

          The `id` of the event whose `content` holds the block. Null when the event is not known.

        - `message: string`

          Human-readable error description.

        - `retry_status: BetaManagedAgentsRetryStatusRetrying or BetaManagedAgentsRetryStatusExhausted or BetaManagedAgentsRetryStatusTerminal`

          What the client should do next. Always `retrying`: the session keeps running without the content block.

          - `BetaManagedAgentsRetryStatusRetrying object`

            The server is retrying automatically. Client should wait; the same error type may fire again as retrying, then once as exhausted when the retry budget runs out.

          - `BetaManagedAgentsRetryStatusExhausted object`

            This turn is dead and the session returns to idle. Client may send a new prompt. User messages that the agent has not yet read stay queued for a later turn. If the session has `async_tools` enabled, it can stay `running` with no time limit. The client can send a new prompt before it goes idle, which can end open tool calls. It can also go idle with `requires_action` if a tool call still waits on the client.

          - `BetaManagedAgentsRetryStatusTerminal object`

            The session encountered a terminal error and will transition to `terminated` state.

      - `BetaManagedAgentsImageDimensionsTooLargeErrorObject object`

        The agent went on without an image, because its width or height is over the limit. The limit is lower on a model request with many images.

        - `type: "image_dimensions_too_large_error"`

        - `content_index: number or null`

          The block's zero-based position in that event's `content`. Null when the position is not known.

          format: int32

        - `event_id: string or null`

          The `id` of the event whose `content` holds the block. Null when the event is not known.

        - `message: string`

          Human-readable error description.

        - `retry_status: BetaManagedAgentsRetryStatusRetrying or BetaManagedAgentsRetryStatusExhausted or BetaManagedAgentsRetryStatusTerminal`

          What the client should do next. Always `retrying`: the session keeps running without the content block.

          - `BetaManagedAgentsRetryStatusRetrying object`

            The server is retrying automatically. Client should wait; the same error type may fire again as retrying, then once as exhausted when the retry budget runs out.

          - `BetaManagedAgentsRetryStatusExhausted object`

            This turn is dead and the session returns to idle. Client may send a new prompt. User messages that the agent has not yet read stay queued for a later turn. If the session has `async_tools` enabled, it can stay `running` with no time limit. The client can send a new prompt before it goes idle, which can end open tool calls. It can also go idle with `requires_action` if a tool call still waits on the client.

          - `BetaManagedAgentsRetryStatusTerminal object`

            The session encountered a terminal error and will transition to `terminated` state.

      - `BetaManagedAgentsFileNotFoundErrorObject object`

        The agent went on without an image or document, because its File no longer exists or the session cannot access it.

        - `type: "file_not_found_error"`

        - `content_index: number or null`

          The block's zero-based position in that event's `content`. Null when the position is not known.

          format: int32

        - `event_id: string or null`

          The `id` of the event whose `content` holds the block. Null when the event is not known.

        - `message: string`

          Human-readable error description.

        - `retry_status: BetaManagedAgentsRetryStatusRetrying or BetaManagedAgentsRetryStatusExhausted or BetaManagedAgentsRetryStatusTerminal`

          What the client should do next. Always `retrying`: the session keeps running without the content block.

          - `BetaManagedAgentsRetryStatusRetrying object`

            The server is retrying automatically. Client should wait; the same error type may fire again as retrying, then once as exhausted when the retry budget runs out.

          - `BetaManagedAgentsRetryStatusExhausted object`

            This turn is dead and the session returns to idle. Client may send a new prompt. User messages that the agent has not yet read stay queued for a later turn. If the session has `async_tools` enabled, it can stay `running` with no time limit. The client can send a new prompt before it goes idle, which can end open tool calls. It can also go idle with `requires_action` if a tool call still waits on the client.

          - `BetaManagedAgentsRetryStatusTerminal object`

            The session encountered a terminal error and will transition to `terminated` state.

      - `BetaManagedAgentsMediaRejectedErrorObject object`

        The agent went on without an image or document, because a model request was rejected for a cause that has no type of its own. The image or document may be fine.

        - `type: "media_rejected_error"`

        - `content_index: number or null`

          The block's zero-based position in that event's `content`. Null when the position is not known.

          format: int32

        - `event_id: string or null`

          The `id` of the event whose `content` holds the block. Null when the event is not known.

        - `message: string`

          Human-readable error description.

        - `retry_status: BetaManagedAgentsRetryStatusRetrying or BetaManagedAgentsRetryStatusExhausted or BetaManagedAgentsRetryStatusTerminal`

          What the client should do next. Always `retrying`: the session keeps running without the content block.

          - `BetaManagedAgentsRetryStatusRetrying object`

            The server is retrying automatically. Client should wait; the same error type may fire again as retrying, then once as exhausted when the retry budget runs out.

          - `BetaManagedAgentsRetryStatusExhausted object`

            This turn is dead and the session returns to idle. Client may send a new prompt. User messages that the agent has not yet read stay queued for a later turn. If the session has `async_tools` enabled, it can stay `running` with no time limit. The client can send a new prompt before it goes idle, which can end open tool calls. It can also go idle with `requires_action` if a tool call still waits on the client.

          - `BetaManagedAgentsRetryStatusTerminal object`

            The session encountered a terminal error and will transition to `terminated` state.

    - `processed_at: string`

      Timestamp when the error occurred.

      format: date-time

  - `BetaManagedAgentsSessionStatusRescheduledEvent object`

    Indicates the session is recovering from an error state and is rescheduled for execution.

    - `type: "session.status_rescheduled"`

    - `id: string`

      Unique identifier for this event.

    - `processed_at: string`

      Timestamp of status change.

      format: date-time

  - `BetaManagedAgentsSessionStatusRunningEvent object`

    Indicates the session is actively running and the agent is working.

    - `type: "session.status_running"`

    - `id: string`

      Unique identifier for this event.

    - `processed_at: string`

      Timestamp of status change.

      format: date-time

  - `BetaManagedAgentsSessionStatusIdleEvent object`

    Indicates the agent has paused and is awaiting user input.

    - `type: "session.status_idle"`

    - `id: string`

      Unique identifier for this event.

    - `processed_at: string`

      Timestamp of status change.

      format: date-time

    - `stop_details: BetaManagedAgentsSessionRefusalStopDetails or null`

      Structured information about why the session stopped. `null` when there is nothing more to report.

      - `type: "refusal"`

      - `category: "cyber" or "bio" or "frontier_llm" or 3 more or null`

        The policy category that triggered the refusal, or `null` when there is no named category. New values can be added over time.

        - `"cyber"`

        - `"bio"`

        - `"frontier_llm"`

        - `"reasoning_extraction"`

        - `"general_harms"`

        - `"cryptanalysis"`

      - `explanation: string or null`

        Human-readable explanation of the refusal, or `null` when none is available. The wording can change, so do not parse it.

    - `stop_reason: BetaManagedAgentsSessionEndTurn or BetaManagedAgentsSessionRequiresAction or BetaManagedAgentsSessionRetriesExhausted or 2 more`

      - `BetaManagedAgentsSessionEndTurn object`

        The agent completed its turn naturally and is ready for the next user message.

        - `type: "end_turn"`

      - `BetaManagedAgentsSessionRequiresAction object`

        The agent is idle waiting on one or more blocking user-input events (tool confirmation, custom tool result, etc.). Resolving all of them transitions the session back to running. If the session has `async_tools` enabled, it can also go back to running after some of them are resolved, after an accepted `user.message`, or with no input from the client.

        - `type: "requires_action"`

        - `event_ids: array of string`

          The ids of events the agent is blocked on. Resolving fewer than all re-emits `session.status_idle` with the remainder. If the session has `async_tools` enabled, it can go to `running` first, and the next idle event can list other ids. Several idle events can list the same id, so execute each call only once.

      - `BetaManagedAgentsSessionRetriesExhausted object`

        The turn ended because repeated errors exhausted the retry budget or an error escalated to `retry_status: 'exhausted'`.

        - `type: "retries_exhausted"`

      - `BetaManagedAgentsSessionBudgetReached object`

        The agent stopped because the session's tracked list cost reached its budget, or because its usage includes a model with no list price (which the budget cannot measure). Raise the budget to continue — or, if raising is rejected because a model has no list price, remove the budget.

        - `type: "budget_reached"`

      - `BetaManagedAgentsSessionRefusal object`

        The turn ended because the model's response was refused, for example by a safety classifier.

        - `type: "refusal"`

  - `BetaManagedAgentsSessionStatusTerminatedEvent object`

    Indicates the session has terminated, either due to an error or completion.

    - `type: "session.status_terminated"`

    - `id: string`

      Unique identifier for this event.

    - `processed_at: string`

      Timestamp of status change.

      format: date-time

  - `BetaManagedAgentsSessionThreadCreatedEvent object`

    Emitted when a child thread is created. Written to the parent thread's output stream so clients observing the session see child creation.

    - `type: "session.thread_created"`

    - `id: string`

      Unique identifier for this event.

    - `agent_name: string`

      Name of the callable agent the thread runs.

    - `processed_at: string`

      Timestamp when the thread was created.

      format: date-time

    - `session_thread_id: string`

      Public `sthr_` ID of the newly created thread.

    - `workflow_run_id: string or null`

      Identifier of the workflow run that created the thread, or `null` for any other thread.

  - `BetaManagedAgentsSpanOutcomeEvaluationStartEvent object`

    Emitted when an outcome evaluation cycle begins.

    - `type: "span.outcome_evaluation_start"`

    - `id: string`

      Unique identifier for this event.

    - `iteration: number`

      0-indexed revision cycle. 0 is the first evaluation; 1 is the re-evaluation after the first revision; etc.

      format: int32

    - `outcome_id: string`

      The `outc_` ID of the outcome being evaluated.

    - `processed_at: string`

      Timestamp when outcome evaluation started.

      format: date-time

  - `BetaManagedAgentsSpanOutcomeEvaluationEndEvent object`

    Emitted when an outcome evaluation cycle completes. Carries the verdict and aggregate token usage. A verdict of `needs_revision` means another evaluation cycle follows; `satisfied`, `max_iterations_reached`, `failed`, or `interrupted` are terminal — no further evaluation cycles follow.

    - `type: "span.outcome_evaluation_end"`

    - `id: string`

      Unique identifier for this event.

    - `explanation: string`

      Human-readable explanation of the verdict. For `needs_revision`, describes which criteria failed and why.

    - `iteration: number`

      0-indexed revision cycle, matching the corresponding `span.outcome_evaluation_start`.

      format: int32

    - `outcome_evaluation_start_id: string`

      The id of the corresponding `span.outcome_evaluation_start` event.

    - `outcome_id: string`

      The `outc_` ID of the outcome being evaluated.

    - `processed_at: string`

      Timestamp when outcome evaluation ended.

      format: date-time

    - `result: string`

      Evaluation verdict. 'satisfied': criteria met, session goes idle. 'needs_revision': criteria not met, another revision cycle follows. 'max_iterations_reached': evaluation budget exhausted with criteria still unmet — one final acknowledgment turn follows before the session goes idle, but no further evaluation runs. 'failed': grader determined the rubric does not apply to the deliverables. 'interrupted': user sent an interrupt while evaluation was in progress.

    - `usage: BetaManagedAgentsSpanModelUsage`

      Aggregate token usage for this evaluation cycle. Sums across all grader model requests within the cycle.

      - `cache_creation_input_tokens: number`

        Tokens used to create prompt cache in this request.

        format: int32

      - `cache_read_input_tokens: number`

        Tokens read from prompt cache in this request.

        format: int32

      - `input_tokens: number`

        Input tokens consumed by this request.

        format: int32

      - `output_tokens: number`

        Output tokens generated by this request.

        format: int32

      - `speed: optional "standard" or "fast" or null`

        Inference speed tier this request actually ran at. Mirrors `usage.speed` on /v1/messages. Only present when the fast-mode beta is active.

        - `"standard"`

        - `"fast"`

  - `BetaManagedAgentsSpanModelRequestStartEvent object`

    Emitted when a model request is initiated by the agent.

    - `type: "span.model_request_start"`

    - `id: string`

      Unique identifier for this event.

    - `processed_at: string`

      Timestamp when the model request started.

      format: date-time

  - `BetaManagedAgentsSpanModelRequestEndEvent object`

    Emitted when a model request completes.

    - `type: "span.model_request_end"`

    - `id: string`

      Unique identifier for this event.

    - `is_error: boolean or null`

      Whether the model request resulted in an error.

    - `model_request_start_id: string`

      The id of the corresponding `span.model_request_start` event.

    - `model_usage: BetaManagedAgentsSpanModelUsage`

      Token usage for this model request.

    - `processed_at: string`

      Timestamp when the model request completed.

      format: date-time

  - `BetaManagedAgentsSpanOutcomeEvaluationOngoingEvent object`

    Periodic heartbeat emitted while an outcome evaluation cycle is in progress. Distinguishes 'evaluation is actively running' from 'evaluation is stuck' between the corresponding `span.outcome_evaluation_start` and `span.outcome_evaluation_end` events.

    - `type: "span.outcome_evaluation_ongoing"`

    - `id: string`

      Unique identifier for this event.

    - `iteration: number`

      0-indexed revision cycle, matching the corresponding `span.outcome_evaluation_start`.

      format: int32

    - `outcome_id: string`

      The `outc_` ID of the outcome being evaluated.

    - `processed_at: string`

      Timestamp when this heartbeat was emitted.

      format: date-time

  - `BetaManagedAgentsUserDefineOutcomeEvent object`

    Echo of a `user.define_outcome` input event. Carries the server-generated `outcome_id` that subsequent `span.outcome_evaluation_*` events reference.

    - `type: "user.define_outcome"`

    - `id: string`

      Unique identifier for this event.

    - `description: string`

      What the agent should produce. Copied from the input event.

    - `max_iterations: number or null`

      Evaluate-then-revise cycles before giving up. Default 3, max 20.

      format: int32

    - `outcome_id: string`

      Server-generated `outc_` ID for this outcome. Referenced by `span.outcome_evaluation_*` events and the session's `outcome_evaluations` list.

    - `processed_at: string`

      Timestamp when the outcome was accepted.

      format: date-time

    - `rubric: BetaManagedAgentsFileRubric or BetaManagedAgentsTextRubric`

      How to grade the outcome. File rubrics are currently resolved to their text content; clients should handle both variants.

      - `BetaManagedAgentsFileRubric object`

        Rubric referenced by a file uploaded via the Files API.

        - `type: "file"`

        - `file_id: string`

          ID of the rubric file.

      - `BetaManagedAgentsTextRubric object`

        Rubric content provided inline as text.

        - `type: "text"`

        - `content: string`

          Rubric content. Plain text or markdown — the grader treats it as freeform text.

  - `BetaManagedAgentsSessionDeletedEvent object`

    Emitted when a session has been deleted. Terminates any active event stream — no further events will be emitted for this session.

    - `type: "session.deleted"`

    - `id: string`

      Unique identifier for this event.

    - `processed_at: string`

      Timestamp when the session was deleted.

      format: date-time

  - `BetaManagedAgentsSessionThreadStatusRunningEvent object`

    A session thread has begun executing. Emitted on the thread's own stream and cross-posted to the primary stream for child threads.

    - `type: "session.thread_status_running"`

    - `id: string`

      Unique identifier for this event.

    - `agent_name: string`

      Name of the agent the thread runs.

    - `processed_at: string`

      Timestamp of the status transition.

      format: date-time

    - `session_thread_id: string`

      Public sthr_ ID of the thread that started running.

  - `BetaManagedAgentsSessionThreadStatusIdleEvent object`

    A session thread has yielded and is awaiting input. Emitted on the thread's own stream and cross-posted to the primary stream for child threads.

    - `type: "session.thread_status_idle"`

    - `id: string`

      Unique identifier for this event.

    - `agent_name: string`

      Name of the agent the thread runs.

    - `processed_at: string`

      Timestamp of the status transition.

      format: date-time

    - `session_thread_id: string`

      Public sthr_ ID of the thread that went idle.

    - `stop_details: BetaManagedAgentsSessionRefusalStopDetails or null`

      Structured information about why the thread stopped. `null` when there is nothing more to report.

    - `stop_reason: BetaManagedAgentsSessionEndTurn or BetaManagedAgentsSessionRequiresAction or BetaManagedAgentsSessionRetriesExhausted or 2 more`

      - `BetaManagedAgentsSessionEndTurn object`

        The agent completed its turn naturally and is ready for the next user message.

      - `BetaManagedAgentsSessionRequiresAction object`

        The agent is idle waiting on one or more blocking user-input events (tool confirmation, custom tool result, etc.). Resolving all of them transitions the session back to running. If the session has `async_tools` enabled, it can also go back to running after some of them are resolved, after an accepted `user.message`, or with no input from the client.

      - `BetaManagedAgentsSessionRetriesExhausted object`

        The turn ended because repeated errors exhausted the retry budget or an error escalated to `retry_status: 'exhausted'`.

      - `BetaManagedAgentsSessionBudgetReached object`

        The agent stopped because the session's tracked list cost reached its budget, or because its usage includes a model with no list price (which the budget cannot measure). Raise the budget to continue — or, if raising is rejected because a model has no list price, remove the budget.

      - `BetaManagedAgentsSessionRefusal object`

        The turn ended because the model's response was refused, for example by a safety classifier.

  - `BetaManagedAgentsSessionThreadStatusTerminatedEvent object`

    A session thread has terminated and will accept no further input. Emitted on the thread's own stream and cross-posted to the primary stream for child threads.

    - `type: "session.thread_status_terminated"`

    - `id: string`

      Unique identifier for this event.

    - `agent_name: string`

      Name of the agent the thread runs.

    - `processed_at: string`

      Timestamp of the status transition.

      format: date-time

    - `session_thread_id: string`

      Public sthr_ ID of the thread that terminated.

  - `BetaManagedAgentsUserToolResultEvent object`

    Event sent by the client providing the result of an agent-toolset tool execution. Only valid on `self_hosted` environments, where sandbox-routed tools are executed by the client rather than the server.

    - `type: "user.tool_result"`

    - `id: string`

      Unique identifier for this event.

    - `tool_use_id: string`

      The id of the `agent.tool_use` event this result corresponds to, which can be found in the last `session.status_idle` [event's](https://platform.claude.com/docs/en/api/beta/sessions/events/list?sdk=http#beta_managed_agents_session_requires_action.event_ids) `stop_reason.event_ids` field. If the session has `async_tools` enabled, the session may never enter the idle state, so watch for `agent.tool_use` events and not session status. Run a call only if its `evaluated_permission` is `allow`, or after a `user.tool_confirmation` allows it.

    - `content: optional array of BetaManagedAgentsTextBlock or BetaManagedAgentsImageBlock or BetaManagedAgentsDocumentBlock or BetaManagedAgentsSearchResultBlock`

      The result content returned by the tool.

      - `BetaManagedAgentsTextBlock object`

        Regular text content.

      - `BetaManagedAgentsImageBlock object`

        Image content specified directly as base64 data or as a reference via a URL.

      - `BetaManagedAgentsDocumentBlock object`

        Document content, either specified directly as base64 data, as text, or as a reference via a URL.

      - `BetaManagedAgentsSearchResultBlock object`

        A block containing a web search result.

    - `is_error: optional boolean or null`

      Whether the tool execution resulted in an error.

    - `processed_at: optional string or null`

      Timestamp when this result was processed.

      format: date-time

    - `session_thread_id: optional string or null`

      Set by the server to the subagent thread this result was routed to. Omitted when it was routed to the primary thread.

  - `BetaManagedAgentsSessionThreadStatusRescheduledEvent object`

    A session thread hit a transient error and is retrying automatically. Emitted on the thread's own stream and cross-posted to the primary stream for child threads.

    - `type: "session.thread_status_rescheduled"`

    - `id: string`

      Unique identifier for this event.

    - `agent_name: string`

      Name of the agent the thread runs.

    - `processed_at: string`

      Timestamp of the status transition.

      format: date-time

    - `session_thread_id: string`

      Public sthr_ ID of the thread that is retrying.

  - `BetaManagedAgentsSessionUpdatedEvent object`

    Emitted when an UpdateSession request changed at least one field. Carries only the fields that changed; absent fields were not part of the update. The new configuration applies from the next turn.

    - `type: "session.updated"`

    - `id: string`

      Unique identifier for this event.

    - `processed_at: string`

      Timestamp when the update was applied.

      format: date-time

    - `agent: optional BetaManagedAgentsSessionAgent or null`

      The session's effective agent configuration after the update. Present only when the update changed `agent` (tools or mcp_servers); when present it is the full materialised snapshot, not a diff.

      - `type: "agent"`

      - `id: string`

      - `description: string or null`

      - `execution_identity: BetaManagedAgentsExecutionIdentity`

        Execution principal snapshotted from the agent at session creation. Always present; `{"type": "service_account"}` when runs carry no customer-named principal.

        - `BetaManagedAgentsAWSRoleExecutionIdentity object`

          An AWS IAM role principal as returned in API responses.

          - `type: "aws_role"`

          - `role_arn: string`

            The IAM role's ARN.

        - `BetaManagedAgentsServiceAccountExecutionIdentity object`

          The Anthropic-managed service account as returned in API responses.

          - `type: "service_account"`

      - `mcp_servers: array of BetaManagedAgentsMCPServerURLDefinition`

        - `type: "url"`

        - `name: string`

        - `url: string`

      - `model: BetaManagedAgentsModelConfig`

        Model identifier and configuration.

        - `id: BetaManagedAgentsModel`

          The model that will power your agent.

          See [models](https://docs.anthropic.com/en/docs/models-overview) for additional details and options.

          - `"claude-opus-5-6"`

            Powerful intelligence for coding, knowledge work, and long-running agents

          - `"claude-sonnet-5-6"`

            Efficient model for coding and agents

          - `"claude-fable-5-2"`

            Built for the most ambitious work in coding, enterprise workflows, and the sciences

          - `"claude-haiku-5-5"`

            Fastest model for high-volume, real-time tasks

          - `"claude-sonnet-5-5"`

            Efficient model for coding and agents

          - `"claude-opus-5-5"`

            Powerful intelligence for coding, knowledge work, and long-running agents

          - `"claude-fable-5-1"`

            Frontier intelligence for ambitious tasks across coding, scientific discovery, and enterprise workflows

          - `"claude-sonnet-5"`

            Efficient model for coding and agents

          - `"claude-fable-5"`

            Next generation of intelligence for the hardest knowledge work and coding problems

          - `"claude-opus-5"`

            Powerful intelligence for long-running agents and coding

          - `"claude-opus-4-8"`

            Powerful intelligence for long-running agents and coding

          - `"claude-opus-4-7"`

            Powerful intelligence for long-running agents and coding

          - `"claude-opus-4-6"`

            Powerful intelligence for long-running agents and coding

          - `"claude-sonnet-4-6"`

            Best combination of speed and intelligence

          - `"claude-haiku-4-5"`

          - `"claude-haiku-4-5-20251001"`

          - `"claude-opus-4-5"`

            **Deprecated**: Will reach end-of-life on January 22, 2027. Please migrate to claude-opus-5-5. Visit https://docs.anthropic.com/en/docs/resources/model-deprecations for more information.

            Powerful intelligence for long-running agents and coding

          - `"claude-opus-4-5-20251101"`

            **Deprecated**: Will reach end-of-life on January 22, 2027. Please migrate to claude-opus-5-5. Visit https://docs.anthropic.com/en/docs/resources/model-deprecations for more information.

            Powerful intelligence for long-running agents and coding

          - `string`

        - `effort: optional BetaManagedAgentsEffortLow or BetaManagedAgentsEffortMedium or BetaManagedAgentsEffortHigh or 2 more`

          How hard Claude works on each inference call. One of `low`, `medium`, `high`, `xhigh`, `max`. Always present; resolved to the per-model default at save time when not supplied.

          - `BetaManagedAgentsEffortLow object`

            Low effort. Favors latency over reasoning depth.

            - `type: "low"`

          - `BetaManagedAgentsEffortMedium object`

            Medium effort. Balances latency and reasoning depth.

            - `type: "medium"`

          - `BetaManagedAgentsEffortHigh object`

            High effort. Favors reasoning depth.

            - `type: "high"`

          - `BetaManagedAgentsEffortXHigh object`

            Extra-high effort. Not all models accept this level.

            - `type: "xhigh"`

          - `BetaManagedAgentsEffortMax object`

            Maximum effort. Favors reasoning depth over latency.

            - `type: "max"`

        - `inference_geo: optional string`

          Geographic region for model inference. When unset, requests fall through to the workspace's default_inference_geo.

        - `speed: optional "standard" or "fast"`

          Inference speed mode. `fast` provides significantly faster output token generation at premium pricing. Defaults to `standard`. Not all models support `fast`; invalid combinations are rejected at create time.

          - `"standard"`

          - `"fast"`

      - `multiagent: BetaManagedAgentsSessionMultiagent or null`

        Resolved multiagent orchestration configuration. Null when the agent is single-threaded.

        - `BetaManagedAgentsSessionMultiagentCoordinator object`

          Resolved coordinator topology with full agent definitions for each roster member.

          - `type: "coordinator"`

          - `agents: array of BetaManagedAgentsSessionThreadAgent or BetaManagedAgentsAdvisor`

            Full `agent` definitions the coordinator may spawn as session threads.

            - `BetaManagedAgentsSessionThreadAgent object`

              Resolved `agent` definition for a single `session_thread`. Snapshot of the agent at thread creation time. The multiagent roster is not repeated here; read it from `Session.agent`.

              - `type: "agent"`

              - `id: string`

              - `description: string or null`

              - `execution_identity: BetaManagedAgentsExecutionIdentity`

                Execution principal snapshotted from the agent at session creation. Always present; `{"type": "service_account"}` when runs carry no customer-named principal.

              - `mcp_servers: array of BetaManagedAgentsMCPServerURLDefinition`

                - `type: "url"`

                - `name: string`

                - `url: string`

              - `model: BetaManagedAgentsModelConfig`

                Model identifier and configuration.

              - `name: string`

              - `skills: array of BetaManagedAgentsAnthropicSkill or BetaManagedAgentsCustomSkill`

                - `BetaManagedAgentsAnthropicSkill object`

                  A resolved Anthropic-managed skill.

                  - `type: "anthropic"`

                  - `skill_id: string`

                  - `version: string`

                - `BetaManagedAgentsCustomSkill object`

                  A resolved user-created custom skill.

                  - `type: "custom"`

                  - `skill_id: string`

                  - `version: string`

              - `system: string or null`

              - `tools: array of BetaManagedAgentsAgentToolset20260401 or BetaManagedAgentsMCPToolset or BetaManagedAgentsCustomTool`

                - `BetaManagedAgentsAgentToolset20260401 object`

                  - `type: "agent_toolset_20260401"`

                  - `configs: array of BetaManagedAgentsAgentToolConfig`

                    - `BetaManagedAgentsBashToolConfig object`

                      Configuration for the bash tool.

                      - `type: "bash"`

                      - `enabled: boolean`

                      - `name: "bash"`

                      - `permission_policy: BetaManagedAgentsAlwaysAllowPolicy or BetaManagedAgentsAlwaysAskPolicy or BetaManagedAgentsAutoPolicy`

                        Permission policy for tool execution.

                        - `BetaManagedAgentsAlwaysAllowPolicy object`

                          Tool calls are automatically approved without user confirmation.

                          - `type: "always_allow"`

                        - `BetaManagedAgentsAlwaysAskPolicy object`

                          Tool calls require user confirmation before execution.

                          - `type: "always_ask"`

                        - `BetaManagedAgentsAutoPolicy object`

                          The server decides each tool call individually: it judges, from the tool, its input, and the session content so far, whether the call is safe to execute or high-risk, and evaluates it to allow when judged safe and to deny when judged high-risk. A call the server cannot reach a judgement on evaluates to ask, or for some causes to deny, for example when the organization is out of credits or has reached a spend limit.

                          - `type: "auto"`

                    - `BetaManagedAgentsEditToolConfig object`

                      Configuration for the edit tool.

                      - `type: "edit"`

                      - `enabled: boolean`

                      - `name: "edit"`

                      - `permission_policy: BetaManagedAgentsAlwaysAllowPolicy or BetaManagedAgentsAlwaysAskPolicy or BetaManagedAgentsAutoPolicy`

                        Permission policy for tool execution.

                        - `BetaManagedAgentsAlwaysAllowPolicy object`

                          Tool calls are automatically approved without user confirmation.

                        - `BetaManagedAgentsAlwaysAskPolicy object`

                          Tool calls require user confirmation before execution.

                        - `BetaManagedAgentsAutoPolicy object`

                          The server decides each tool call individually: it judges, from the tool, its input, and the session content so far, whether the call is safe to execute or high-risk, and evaluates it to allow when judged safe and to deny when judged high-risk. A call the server cannot reach a judgement on evaluates to ask, or for some causes to deny, for example when the organization is out of credits or has reached a spend limit.

                    - `BetaManagedAgentsReadToolConfig object`

                      Configuration for the read tool.

                      - `type: "read"`

                      - `enabled: boolean`

                      - `name: "read"`

                      - `permission_policy: BetaManagedAgentsAlwaysAllowPolicy or BetaManagedAgentsAlwaysAskPolicy or BetaManagedAgentsAutoPolicy`

                        Permission policy for tool execution.

                        - `BetaManagedAgentsAlwaysAllowPolicy object`

                          Tool calls are automatically approved without user confirmation.

                        - `BetaManagedAgentsAlwaysAskPolicy object`

                          Tool calls require user confirmation before execution.

                        - `BetaManagedAgentsAutoPolicy object`

                          The server decides each tool call individually: it judges, from the tool, its input, and the session content so far, whether the call is safe to execute or high-risk, and evaluates it to allow when judged safe and to deny when judged high-risk. A call the server cannot reach a judgement on evaluates to ask, or for some causes to deny, for example when the organization is out of credits or has reached a spend limit.

                    - `BetaManagedAgentsWriteToolConfig object`

                      Configuration for the write tool.

                      - `type: "write"`

                      - `enabled: boolean`

                      - `name: "write"`

                      - `permission_policy: BetaManagedAgentsAlwaysAllowPolicy or BetaManagedAgentsAlwaysAskPolicy or BetaManagedAgentsAutoPolicy`

                        Permission policy for tool execution.

                        - `BetaManagedAgentsAlwaysAllowPolicy object`

                          Tool calls are automatically approved without user confirmation.

                        - `BetaManagedAgentsAlwaysAskPolicy object`

                          Tool calls require user confirmation before execution.

                        - `BetaManagedAgentsAutoPolicy object`

                          The server decides each tool call individually: it judges, from the tool, its input, and the session content so far, whether the call is safe to execute or high-risk, and evaluates it to allow when judged safe and to deny when judged high-risk. A call the server cannot reach a judgement on evaluates to ask, or for some causes to deny, for example when the organization is out of credits or has reached a spend limit.

                    - `BetaManagedAgentsGlobToolConfig object`

                      Configuration for the glob tool.

                      - `type: "glob"`

                      - `enabled: boolean`

                      - `name: "glob"`

                      - `permission_policy: BetaManagedAgentsAlwaysAllowPolicy or BetaManagedAgentsAlwaysAskPolicy or BetaManagedAgentsAutoPolicy`

                        Permission policy for tool execution.

                        - `BetaManagedAgentsAlwaysAllowPolicy object`

                          Tool calls are automatically approved without user confirmation.

                        - `BetaManagedAgentsAlwaysAskPolicy object`

                          Tool calls require user confirmation before execution.

                        - `BetaManagedAgentsAutoPolicy object`

                          The server decides each tool call individually: it judges, from the tool, its input, and the session content so far, whether the call is safe to execute or high-risk, and evaluates it to allow when judged safe and to deny when judged high-risk. A call the server cannot reach a judgement on evaluates to ask, or for some causes to deny, for example when the organization is out of credits or has reached a spend limit.

                    - `BetaManagedAgentsGrepToolConfig object`

                      Configuration for the grep tool.

                      - `type: "grep"`

                      - `enabled: boolean`

                      - `name: "grep"`

                      - `permission_policy: BetaManagedAgentsAlwaysAllowPolicy or BetaManagedAgentsAlwaysAskPolicy or BetaManagedAgentsAutoPolicy`

                        Permission policy for tool execution.

                        - `BetaManagedAgentsAlwaysAllowPolicy object`

                          Tool calls are automatically approved without user confirmation.

                        - `BetaManagedAgentsAlwaysAskPolicy object`

                          Tool calls require user confirmation before execution.

                        - `BetaManagedAgentsAutoPolicy object`

                          The server decides each tool call individually: it judges, from the tool, its input, and the session content so far, whether the call is safe to execute or high-risk, and evaluates it to allow when judged safe and to deny when judged high-risk. A call the server cannot reach a judgement on evaluates to ask, or for some causes to deny, for example when the organization is out of credits or has reached a spend limit.

                    - `BetaManagedAgentsWebFetchToolConfig object`

                      Configuration for the web_fetch tool.

                      - `type: "web_fetch"`

                      - `enabled: boolean`

                      - `name: "web_fetch"`

                      - `permission_policy: BetaManagedAgentsAlwaysAllowPolicy or BetaManagedAgentsAlwaysAskPolicy or BetaManagedAgentsAutoPolicy`

                        Permission policy for tool execution.

                        - `BetaManagedAgentsAlwaysAllowPolicy object`

                          Tool calls are automatically approved without user confirmation.

                        - `BetaManagedAgentsAlwaysAskPolicy object`

                          Tool calls require user confirmation before execution.

                        - `BetaManagedAgentsAutoPolicy object`

                          The server decides each tool call individually: it judges, from the tool, its input, and the session content so far, whether the call is safe to execute or high-risk, and evaluates it to allow when judged safe and to deny when judged high-risk. A call the server cannot reach a judgement on evaluates to ask, or for some causes to deny, for example when the organization is out of credits or has reached a spend limit.

                      - `url_sources: BetaManagedAgentsWebFetchURLSources or null`

                        Which sources contribute URLs the tool may fetch, always in the object form. Null when not set, which allows every source.

                        - `client_tool_results: BetaManagedAgentsWebFetchURLSourceToolFilter or null`

                          Which custom tools' results contribute URLs that may be fetched. Null when not set, which allows every custom tool's results.

                          - `BetaManagedAgentsWebFetchURLSourceAll object`

                            Every URL from this source may be fetched. This is the default.

                            - `type: "all"`

                          - `BetaManagedAgentsWebFetchURLSourceNone object`

                            This source contributes no URLs that may be fetched.

                            - `type: "none"`

                          - `BetaManagedAgentsWebFetchURLSourceOnly object`

                            Only the named tools' results contribute URLs that may be fetched.

                            - `type: "only"`

                            - `tools: array of BetaManagedAgentsWebFetchURLSourceToolReference`

                              The tools whose results contribute. Between 1 and 128 entries, each with a different name. An empty list is rejected; use "none" to allow no tool's results.

                              - `type: "tool_reference"`

                                Must be "tool_reference".

                              - `name: string`

                                Name of the tool. Compared exactly, so upper and lower case letters are different.

                                minLength: 1, maxLength: 128

                          - `BetaManagedAgentsWebFetchURLSourceExcept object`

                            Every tool's results contribute URLs that may be fetched, except the named tools' results.

                            - `type: "except"`

                            - `tools: array of BetaManagedAgentsWebFetchURLSourceToolReference`

                              The tools whose results do not contribute. Between 1 and 128 entries, each with a different name. An empty list is rejected; use "all" to leave out no tool's results.

                              - `type: "tool_reference"`

                                Must be "tool_reference".

                              - `name: string`

                                Name of the tool. Compared exactly, so upper and lower case letters are different.

                                minLength: 1, maxLength: 128

                        - `server_tool_results: BetaManagedAgentsWebFetchURLSourceToolFilter or null`

                          Which of the web_search and web_fetch tools' results contribute URLs that may be fetched. Null when not set, which allows both.

                        - `user_input: BetaManagedAgentsWebFetchURLSourceUserInput or null`

                          Whether URLs in the text of user messages may be fetched. Null when not set, which allows them.

                          - `BetaManagedAgentsWebFetchURLSourceAll object`

                            Every URL from this source may be fetched. This is the default.

                          - `BetaManagedAgentsWebFetchURLSourceNone object`

                            This source contributes no URLs that may be fetched.

                      - `allowed_domains: optional array of string`

                      - `blocked_domains: optional array of string`

                      - `max_content_tokens: optional number or null`

                        format: int32

                    - `BetaManagedAgentsWebSearchToolConfig object`

                      Configuration for the web_search tool.

                      - `type: "web_search"`

                      - `enabled: boolean`

                      - `name: "web_search"`

                      - `permission_policy: BetaManagedAgentsAlwaysAllowPolicy or BetaManagedAgentsAlwaysAskPolicy or BetaManagedAgentsAutoPolicy`

                        Permission policy for tool execution.

                        - `BetaManagedAgentsAlwaysAllowPolicy object`

                          Tool calls are automatically approved without user confirmation.

                        - `BetaManagedAgentsAlwaysAskPolicy object`

                          Tool calls require user confirmation before execution.

                        - `BetaManagedAgentsAutoPolicy object`

                          The server decides each tool call individually: it judges, from the tool, its input, and the session content so far, whether the call is safe to execute or high-risk, and evaluates it to allow when judged safe and to deny when judged high-risk. A call the server cannot reach a judgement on evaluates to ask, or for some causes to deny, for example when the organization is out of credits or has reached a spend limit.

                      - `allowed_domains: optional array of string`

                      - `blocked_domains: optional array of string`

                      - `user_location: optional BetaManagedAgentsUserLocation or null`

                        Approximate user location for search result localization.

                        - `type: "approximate"`

                          Location precision. Only "approximate" is supported.

                        - `city: optional string or null`

                          City name.

                          minLength: 1, maxLength: 255

                        - `country: optional string or null`

                          Two-letter ISO 3166-1 country code, uppercase.

                          pattern: ^[A-Z]{2}$

                        - `region: optional string or null`

                          Region or state name.

                          minLength: 1, maxLength: 255

                        - `timezone: optional string or null`

                          IANA timezone identifier, e.g. "America/Los_Angeles".

                          minLength: 1, maxLength: 255

                  - `default_config: BetaManagedAgentsAgentToolsetDefaultConfig`

                    Resolved default configuration for agent tools.

                    - `enabled: boolean`

                    - `permission_policy: BetaManagedAgentsAlwaysAllowPolicy or BetaManagedAgentsAlwaysAskPolicy or BetaManagedAgentsAutoPolicy`

                      Permission policy for tool execution.

                      - `BetaManagedAgentsAlwaysAllowPolicy object`

                        Tool calls are automatically approved without user confirmation.

                      - `BetaManagedAgentsAlwaysAskPolicy object`

                        Tool calls require user confirmation before execution.

                      - `BetaManagedAgentsAutoPolicy object`

                        The server decides each tool call individually: it judges, from the tool, its input, and the session content so far, whether the call is safe to execute or high-risk, and evaluates it to allow when judged safe and to deny when judged high-risk. A call the server cannot reach a judgement on evaluates to ask, or for some causes to deny, for example when the organization is out of credits or has reached a spend limit.

                - `BetaManagedAgentsMCPToolset object`

                  - `type: "mcp_toolset"`

                  - `configs: array of BetaManagedAgentsMCPToolConfig`

                    - `enabled: boolean`

                    - `name: string`

                    - `permission_policy: BetaManagedAgentsAlwaysAllowPolicy or BetaManagedAgentsAlwaysAskPolicy or BetaManagedAgentsAutoPolicy`

                      Permission policy for tool execution.

                      - `BetaManagedAgentsAlwaysAllowPolicy object`

                        Tool calls are automatically approved without user confirmation.

                      - `BetaManagedAgentsAlwaysAskPolicy object`

                        Tool calls require user confirmation before execution.

                      - `BetaManagedAgentsAutoPolicy object`

                        The server decides each tool call individually: it judges, from the tool, its input, and the session content so far, whether the call is safe to execute or high-risk, and evaluates it to allow when judged safe and to deny when judged high-risk. A call the server cannot reach a judgement on evaluates to ask, or for some causes to deny, for example when the organization is out of credits or has reached a spend limit.

                  - `default_config: BetaManagedAgentsMCPToolsetDefaultConfig`

                    Resolved default configuration for all tools from an MCP server.

                    - `enabled: boolean`

                    - `permission_policy: BetaManagedAgentsAlwaysAllowPolicy or BetaManagedAgentsAlwaysAskPolicy or BetaManagedAgentsAutoPolicy`

                      Permission policy for tool execution.

                      - `BetaManagedAgentsAlwaysAllowPolicy object`

                        Tool calls are automatically approved without user confirmation.

                      - `BetaManagedAgentsAlwaysAskPolicy object`

                        Tool calls require user confirmation before execution.

                      - `BetaManagedAgentsAutoPolicy object`

                        The server decides each tool call individually: it judges, from the tool, its input, and the session content so far, whether the call is safe to execute or high-risk, and evaluates it to allow when judged safe and to deny when judged high-risk. A call the server cannot reach a judgement on evaluates to ask, or for some causes to deny, for example when the organization is out of credits or has reached a spend limit.

                  - `mcp_server_name: string`

                - `BetaManagedAgentsCustomTool object`

                  A custom tool as returned in API responses.

                  - `type: "custom"`

                  - `description: string`

                  - `input_schema: BetaManagedAgentsCustomToolInputSchema`

                    JSON Schema for custom tool input parameters.

                    - `type: "object"`

                    - `properties: optional map[unknown] or null`

                    - `required: optional array of string or null`

                  - `name: string`

                  - `permission_policy: optional BetaManagedAgentsAlwaysAllowPolicy or BetaManagedAgentsAlwaysAskPolicy or BetaManagedAgentsAutoPolicy`

                    Permission policy for this tool. Can be absent when none was set, which means always_allow.

                    - `BetaManagedAgentsAlwaysAllowPolicy object`

                      Tool calls are automatically approved without user confirmation.

                    - `BetaManagedAgentsAlwaysAskPolicy object`

                      Tool calls require user confirmation before execution.

                    - `BetaManagedAgentsAutoPolicy object`

                      The server decides each tool call individually: it judges, from the tool, its input, and the session content so far, whether the call is safe to execute or high-risk, and evaluates it to allow when judged safe and to deny when judged high-risk. A call the server cannot reach a judgement on evaluates to ask, or for some causes to deny, for example when the organization is out of credits or has reached a spend limit.

              - `version: number`

                format: int32

            - `BetaManagedAgentsAdvisor object`

              Platform advisor roster entry: a model the session's primary thread may consult mid-turn.

              - `type: "advisor"`

              - `model: string`

                The advisor model id.

        - `BetaManagedAgentsSessionMultiagent20261001 object`

          Resolved multiagent configuration with three members, as copied to the `session` at creation.

          - `type: "multiagent_20261001"`

          - `advisor: BetaManagedAgentsMultiagentAdvisor`

            Whether the session's primary thread can consult an advisor model.

            - `BetaManagedAgentsMultiagentAdvisorEnabled object`

              The session's primary thread can consult `model` mid-turn.

              - `type: "enabled"`

              - `model: string`

                The advisor model id.

            - `BetaManagedAgentsMultiagentAdvisorDisabled object`

              The agent has no advisor.

              - `type: "disabled"`

          - `subagents: BetaManagedAgentsSessionMultiagentSubagents`

            Whether the agent can spawn session threads.

            - `BetaManagedAgentsSessionMultiagentSubagentsEnabled object`

              The agent can spawn session threads.

              - `type: "enabled"`

              - `inline_agents: BetaManagedAgentsMultiagentInlineAgents`

                Whether the agent can define inline agents, which are not saved, when it spawns session threads.

                - `BetaManagedAgentsMultiagentInlineAgentsEnabled object`

                  The agent can define inline agents.

                  - `type: "enabled"`

                - `BetaManagedAgentsMultiagentInlineAgentsDisabled object`

                  The agent cannot define inline agents.

                  - `type: "disabled"`

              - `predefined_agents: array of BetaManagedAgentsSessionThreadAgent`

                Full `agent` definitions of the predefined agents, which are saved agents that this agent can spawn as session threads.

                - `type: "agent"`

                - `id: string`

                - `description: string or null`

                - `execution_identity: BetaManagedAgentsExecutionIdentity`

                  Execution principal snapshotted from the agent at session creation. Always present; `{"type": "service_account"}` when runs carry no customer-named principal.

                - `mcp_servers: array of BetaManagedAgentsMCPServerURLDefinition`

                - `model: BetaManagedAgentsModelConfig`

                  Model identifier and configuration.

                - `name: string`

                - `skills: array of BetaManagedAgentsAnthropicSkill or BetaManagedAgentsCustomSkill`

                - `system: string or null`

                - `tools: array of BetaManagedAgentsAgentToolset20260401 or BetaManagedAgentsMCPToolset or BetaManagedAgentsCustomTool`

                - `version: number`

                  format: int32

            - `BetaManagedAgentsMultiagentSubagentsDisabled object`

              The agent cannot spawn session threads.

              - `type: "disabled"`

          - `workflows: BetaManagedAgentsSessionMultiagentWorkflows`

            Whether the agent can start workflow runs.

            - `BetaManagedAgentsSessionMultiagentWorkflowsEnabled object`

              The agent can start workflow runs.

              - `type: "enabled"`

              - `inline_agents: BetaManagedAgentsMultiagentInlineAgents`

                Whether a run's plan can define inline agents, which are not saved.

              - `predefined_agents: array of BetaManagedAgentsSessionThreadAgent`

                Full `agent` definitions of the predefined agents, which are saved agents that a run's plan can use.

                - `type: "agent"`

                - `id: string`

                - `description: string or null`

                - `execution_identity: BetaManagedAgentsExecutionIdentity`

                  Execution principal snapshotted from the agent at session creation. Always present; `{"type": "service_account"}` when runs carry no customer-named principal.

                - `mcp_servers: array of BetaManagedAgentsMCPServerURLDefinition`

                - `model: BetaManagedAgentsModelConfig`

                  Model identifier and configuration.

                - `name: string`

                - `skills: array of BetaManagedAgentsAnthropicSkill or BetaManagedAgentsCustomSkill`

                - `system: string or null`

                - `tools: array of BetaManagedAgentsAgentToolset20260401 or BetaManagedAgentsMCPToolset or BetaManagedAgentsCustomTool`

                - `version: number`

                  format: int32

            - `BetaManagedAgentsMultiagentWorkflowsDisabled object`

              The agent cannot start workflow runs.

              - `type: "disabled"`

      - `name: string`

      - `skills: array of BetaManagedAgentsAnthropicSkill or BetaManagedAgentsCustomSkill`

        - `BetaManagedAgentsAnthropicSkill object`

          A resolved Anthropic-managed skill.

        - `BetaManagedAgentsCustomSkill object`

          A resolved user-created custom skill.

      - `system: string or null`

      - `tools: array of BetaManagedAgentsAgentToolset20260401 or BetaManagedAgentsMCPToolset or BetaManagedAgentsCustomTool`

        - `BetaManagedAgentsAgentToolset20260401 object`

        - `BetaManagedAgentsMCPToolset object`

        - `BetaManagedAgentsCustomTool object`

          A custom tool as returned in API responses.

      - `version: number`

        format: int32

    - `budget: optional BetaManagedAgentsBudgetLimit or null`

      The session's budget after the update: the new budget when set or replaced, or null when the update removed it. Present only when the update changed the budget.

      - `type: "limit"`

      - `max_list_cost: BetaMonetaryAmount`

        Maximum list cost the session may accrue. List price is used regardless of any negotiated discount, so the cap fires at or before the actual charge.

        - `amount: string`

          Amount in minor units of the currency, as an integer decimal string with no leading zeros: "2500" is $25.00 and "50" is fifty cents. A string rather than a number so no float rounding is ever applied.

          maxLength: 19, pattern: ^(0|[1-9]\d*)$

        - `currency: BetaCurrency`

          Uppercase ISO-4217 currency code. `USD` is the only currency currently supported; the accepted set is closed and grows only when a new currency is priced.

    - `metadata: optional map[string]`

      The session's full metadata bag after the update. Present when the update set non-empty metadata; absent when metadata was unchanged or cleared to empty.

    - `title: optional string or null`

      The session's new title. Present only when the update changed it.

  - `BetaManagedAgentsSystemMessageEvent object`

    A mid-conversation system message event. Carries system-role content that is appended to the session as a `role: "system"` turn.

    - `type: "system.message"`

    - `id: string`

      Unique identifier for this event.

    - `content: array of BetaManagedAgentsSystemContentBlock`

      System content blocks. Text-only.

      - `type: "text"`

      - `text: string`

        The text content.

        minLength: 1

    - `processed_at: optional string or null`

      Timestamp when this system message was processed.

      format: date-time

  - `BetaManagedAgentsSessionUsageEvent object`

    Periodic snapshot of the session's cumulative usage and tracked list cost.

    - `type: "session.usage"`

    - `id: string`

      Unique identifier for this event.

    - `processed_at: string`

      Timestamp when the snapshot was taken.

      format: date-time

    - `usage: BetaManagedAgentsSessionUsageSnapshot`

      The session's cumulative usage at the snapshot time.

      - `active_seconds: optional number`

        Cumulative time in seconds during which the session had at least one thread in running status. Overlapping activity from concurrent threads is counted once. This is the duration the session's runtime cost is priced on.

        format: double

      - `cache_creation: optional BetaManagedAgentsCacheCreationUsage`

        Tokens used to create prompt cache entries, broken down by cache TTL.

        - `ephemeral_1h_input_tokens: optional number`

          Tokens used to create 1-hour ephemeral cache entries.

          format: int64

        - `ephemeral_5m_input_tokens: optional number`

          Tokens used to create 5-minute ephemeral cache entries.

          format: int64

      - `cache_read_input_tokens: optional number`

        Total tokens read from prompt cache.

        format: int64

      - `input_tokens: optional number`

        Total input tokens consumed across all turns.

        format: int64

      - `list_cost: optional BetaMonetaryAmount`

        Cumulative list cost of the session across all turns, priced at public list rates.

      - `output_tokens: optional number`

        Total output tokens generated across all turns.

        format: int64

      - `server_tool_use: optional BetaManagedAgentsServerToolUsage`

        Cumulative server-executed tool usage across all turns.

        - `web_fetch_requests: optional number`

          Number of server-executed web fetch requests.

          format: int32

        - `web_search_requests: optional number`

          Number of server-executed web search requests.

          format: int32

    - `budget: optional BetaManagedAgentsBudgetLimit or null`

      The session's configured budget at the snapshot time, or null when the session has no budget.

  - `BetaManagedAgentsWorkflowRunCreatedEvent object`

    A workflow run was created. A workflow run is background work that the session's agent starts. Emitted once per run, before the run's other `workflow_run.*` events.

    - `type: "workflow_run.created"`

    - `id: string`

      Unique identifier for this event.

    - `description: string or null`

      Description that the agent gave the run, passed on as written, or `null` if it gave none.

    - `name: string`

      Name that the agent gave the run, passed on as written, or a name that the server assigned.

    - `phases: array of BetaManagedAgentsWorkflowRunPhase`

      The phases that the run's plan declares, in the plan's order. Can be empty.

      - `id: string`

        Unique identifier for the phase.

      - `description: string or null`

        Description that the agent gave the phase, passed on as written, or `null` if it gave none.

      - `name: string`

        Name that the agent gave the phase, passed on as written.

    - `processed_at: string`

      Timestamp when this event was processed.

      format: date-time

    - `workflow_run_id: string`

      Identifier of the run. The same value is on all of the run's `workflow_run.*` events.

  - `BetaManagedAgentsWorkflowRunStatusEndedEvent object`

    A workflow run ended. Emitted once per run, as the last of the run's `workflow_run.*` events.

    - `type: "workflow_run.status_ended"`

    - `id: string`

      Unique identifier for this event.

    - `processed_at: string`

      Timestamp when this event was processed.

      format: date-time

    - `result: BetaManagedAgentsWorkflowRunResult`

      How the run ended.

      - `BetaManagedAgentsWorkflowRunResultCompleted object`

        The run's plan, a program that the agent wrote, finished. This does not say whether the work succeeded.

        - `type: "completed"`

      - `BetaManagedAgentsWorkflowRunResultErrorObject object`

        The run failed or reached its time limit.

        - `type: "error"`

        - `error: BetaManagedAgentsWorkflowRunErrorObject`

          Why the run did not finish.

          - `BetaManagedAgentsTimeoutWorkflowRunErrorObject object`

            The run reached its time limit.

            - `type: "timeout_error"`

            - `message: string`

              Short explanation written by the server. It never contains content from the run or its agents.

          - `BetaManagedAgentsProgramWorkflowRunErrorObject object`

            The plan, a program that the agent wrote, failed, or the server refused it.

            - `type: "program_error"`

            - `message: string`

              Short explanation written by the server. It never contains content from the run or its agents.

          - `BetaManagedAgentsUnknownWorkflowRunErrorObject object`

            A failure that has no type of its own.

            - `type: "unknown_error"`

            - `message: string`

              Short explanation written by the server. It never contains content from the run or its agents.

          - `BetaManagedAgentsThreadLimitWorkflowRunErrorObject object`

            The run exceeded the limit on the number of threads that a run can create.

            - `type: "thread_limit_error"`

            - `message: string`

              Short explanation written by the server. It never contains content from the run or its agents.

          - `BetaManagedAgentsMaxWorkflowRunsWorkflowRunErrorObject object`

            No run was created, because the session was at its limit of open workflow runs, which are runs that have not ended. Only `workflow_run.error` carries this type.

            - `type: "max_workflow_runs_error"`

            - `message: string`

              Short explanation written by the server. It never contains content from the run or its agents.

      - `BetaManagedAgentsWorkflowRunResultStopped object`

        The agent stopped the run.

        - `type: "stopped"`

    - `workflow_run_id: string`

      Identifier of the run. The same value is on all of the run's `workflow_run.*` events.

  - `BetaManagedAgentsWorkflowRunPhaseStartedEvent object`

    A workflow run's plan entered a phase.

    - `type: "workflow_run.phase_started"`

    - `id: string`

      Unique identifier for this event.

    - `processed_at: string`

      Timestamp when this event was processed.

      format: date-time

    - `workflow_run_id: string`

      Identifier of the run. The same value is on all of the run's `workflow_run.*` events.

    - `workflow_run_phase_id: string`

      Identifier of the phase, as in `phases` on the run's `workflow_run.created` event.

  - `BetaManagedAgentsWorkflowRunPhaseEndedEvent object`

    A workflow run's plan left a phase, or the run's end closed it. Emitted once for every `workflow_run.phase_started` event, before the run's `workflow_run.status_ended` event. The event does not say whether the plan finished the phase's work, or why it left.

    - `type: "workflow_run.phase_ended"`

    - `id: string`

      Unique identifier for this event.

    - `phase_started_id: string`

      Identifier of the `workflow_run.phase_started` event that opened the phase.

    - `processed_at: string`

      Timestamp when this event was processed.

      format: date-time

    - `workflow_run_id: string`

      Identifier of the run. The same value is on all of the run's `workflow_run.*` events.

    - `workflow_run_phase_id: string`

      Identifier of the phase, as in `phases` on the run's `workflow_run.created` event.

  - `BetaManagedAgentsWorkflowRunStatusRunningEvent object`

    A workflow run is running. Emitted when the run starts to execute, and each time it resumes after being idle. A run that starts idle emits `workflow_run.status_idle` first.

    - `type: "workflow_run.status_running"`

    - `id: string`

      Unique identifier for this event.

    - `processed_at: string`

      Timestamp when this event was processed.

      format: date-time

    - `workflow_run_id: string`

      Identifier of the run. The same value is on all of the run's `workflow_run.*` events.

  - `BetaManagedAgentsWorkflowRunStatusIdleEvent object`

    A workflow run is idle. Emitted each time the run goes idle, whatever the cause. If the run ends while idle, no `workflow_run.status_running` comes between this event and its `workflow_run.status_ended`.

    - `type: "workflow_run.status_idle"`

    - `id: string`

      Unique identifier for this event.

    - `processed_at: string`

      Timestamp when this event was processed.

      format: date-time

    - `workflow_run_id: string`

      Identifier of the run. The same value is on all of the run's `workflow_run.*` events.

  - `BetaManagedAgentsWorkflowRunErrorEvent object`

    A workflow run met an error, or an error kept a run from being created. A run that ends with a `result.type` of `error` emits this event before its `workflow_run.status_ended`, with the same `error`.

    - `type: "workflow_run.error"`

    - `id: string`

      Unique identifier for this event.

    - `error: BetaManagedAgentsWorkflowRunErrorObject`

      Why the run did not finish, or was not created.

    - `processed_at: string`

      Timestamp when this event was processed.

      format: date-time

    - `workflow_run_id: string or null`

      Identifier of the run that met the error, or `null` when the error kept a run from being created.

- `next_page: optional string or null`

  Opaque cursor for the next page. Null when no more results.

#### Example

```bash
curl https://api.anthropic.com/v1/sessions/$SESSION_ID/events \
    -H 'anthropic-version: 2026-10-21' \
    -H 'anthropic-beta: managed-agents-2026-04-01' \
    -H "Authorization: Bearer $ANTHROPIC_API_KEY"
```

##### Response (200)

```json
{
  "data": [
    {
      "id": "sevt_011CZkZGPp1iBcp4kaQSihUm",
      "content": [
        {
          "text": "Where is my order #1234?",
          "type": "text"
        }
      ],
      "type": "user.message",
      "processed_at": "2026-03-15T10:00:00Z"
    },
    {
      "id": "sevt_011CZkZHPq1jCdq5mbRTjiVn",
      "content": [
        {
          "text": "Let me look up order #1234 for you.",
          "type": "text"
        }
      ],
      "processed_at": "2026-03-15T10:00:00Z",
      "type": "agent.message"
    }
  ],
  "next_page": "page_MjAyNS0wNS0xNFQwMDowMDowMFo="
}
```

#### Example (Claude Platform on AWS)

```bash
curl https://aws-external-anthropic.$AWS_REGION.api.aws/v1/sessions/$SESSION_ID/events \
    -H 'anthropic-version: 2026-10-21' \
    -H 'anthropic-beta: managed-agents-2026-04-01' \
    --aws-sigv4 "aws:amz:$AWS_REGION:aws-external-anthropic" \
    --user "$AWS_ACCESS_KEY_ID:$AWS_SECRET_ACCESS_KEY" \
    -H "x-amz-security-token: $AWS_SESSION_TOKEN" \
    -H "anthropic-workspace-id: $ANTHROPIC_AWS_WORKSPACE_ID"
```

#### Example (Google Cloud, Anthropic managed)

```bash
curl https://claude.googleapis.com/v1/projects/$ANTHROPIC_GOOGLE_CLOUD_PROJECT/locations/global/workspaces/$ANTHROPIC_GOOGLE_CLOUD_WORKSPACE_ID/invoke/v1/sessions/$SESSION_ID/events \
    -H 'anthropic-version: 2026-10-21' \
    -H 'anthropic-beta: managed-agents-2026-04-01' \
    -H "Authorization: Bearer $(gcloud auth application-default print-access-token)"
```

### Send Events

**POST** `/v1/sessions/{session_id}/events`

Send Events

#### Path parameters

- `session_id: string`

#### Headers

- `"anthropic-version": optional string`

  The version of the Claude API you want to use.

  Read more about versioning and our version history [here](https://platform.claude.com/docs/en/api/versioning?sdk=http).

- `"anthropic-beta": optional array of AnthropicBeta`

  This endpoint is in beta: requests must send `managed-agents-2026-04-01` in this header.

  - `string`

  - `"computer-use-2024-10-22"`

  - `"computer-use-2025-01-24"`

  - `"output-128k-2025-02-19"`

  - `"mcp-client-2025-04-04"`

  - `"mcp-client-2025-11-20"`

  - `"dev-full-thinking-2025-05-14"`

  - `"interleaved-thinking-2025-05-14"`

  - `"code-execution-2025-05-22"`

  - `"context-1m-2025-08-07"`

  - `"context-management-2025-06-27"`

  - `"model-context-window-exceeded-2025-08-26"`

  - `"fast-mode-2026-02-01"`

  - `"output-300k-2026-03-24"`

  - `"user-profiles-2026-03-24"`

  - `"user-profiles-2026-08-18"`

  - `"user-profiles-2026-09-04"`

  - `"advisor-tool-2026-03-01"`

  - `"managed-agents-2026-04-01"`

  - `"dreaming-2026-04-21"`

  - `"thinking-token-count-2026-05-13"`

  - `"server-side-fallback-2026-06-01"`

  - `"server-side-fallback-2026-07-01"`

  - `"fallback-credit-2026-06-01"`

  - `"fallback-credit-2026-07-01"`

  - `"agent-memory-2026-07-22"`

  - `"mid-conversation-tool-changes-2026-07-01"`

  - `"compact-2026-01-12"`

  - `"computer-use-2025-11-24"`

  - `"mcp-tunnels-2026-06-22"`

  - `"structured-outputs-2025-11-13"`

  - `"task-budgets-2026-03-13"`

  - `"thinking-display-updates-2026-08-18"`

  - `"mid-conversation-output-config-2026-07-01"`

  - `"thinking-binding-controls-2026-08-01"`

  - `"mid-conversation-system-clear-at-2026-08-21"`

  - `"compact-2026-09-04"`

  - `"inline-tools-2026-09-15"`

  - `"mcp-client-2026-09-15"`

  - `"ce-plugins-2026-09-01"`

  - `"spend-limit-reads-2026-09-26"`

  - `"telemetry-destinations-2026-08-11"`

  - `"webhooks-2026-10-07"`

  - `"admin-user-sign-out-2026-10-08"`

  - `"message-threads-2026-08-12"`

  - `"analytics-usage-cost-2026-08-24"`

  - `"experimental-claude-tag-2026-10-21"`

  - `"admin-ip-allowlist-2026-10-22"`

  - `"ce-claude-code-managed-settings-2026-10-06"`

  - `"ce-connectors-2026-09-16"`

  - `"ce-project-tags-2026-10-09"`

  - `"efs-2026-10-01"`

  - `"google-managed-data-controls-2026-09-01"`

  - `"mcp-client-2026-11-21"`

  - `"platform-efs-attestation-2026-11-05"`

  - `"resumption-2026-10-08"`

  - `"thinking-display-titles-2026-12-01"`

  - `"user-profiles-billing-2026-10-01"`

- `"anthropic-workspace-id": optional string`

  Optional header to select the Workspace for this request. The value is a Workspace ID (for example, `wrkspc_011CZkZaBF1tNoB5wlCeusgy`).

  Only needed for credentials that can act on more than one Workspace. A credential that belongs to a specific Workspace may omit it; if sent, it must match that Workspace.

#### Body parameters

- `events: array of BetaManagedAgentsEventParams`

  Events to send to the `session`.

  - `BetaManagedAgentsUserMessageEventParams object`

    Parameters for sending a user message to the session.

    - `type: "user.message"`

    - `content: array of BetaManagedAgentsTextBlock or BetaManagedAgentsImageBlock or BetaManagedAgentsDocumentBlock or BetaManagedAgentsRedactedBlock`

      Array of content blocks for the user message.

      - `BetaManagedAgentsTextBlock object`

        Regular text content.

        - `type: "text"`

        - `text: string`

          The text content.

          minLength: 1

      - `BetaManagedAgentsImageBlock object`

        Image content specified directly as base64 data or as a reference via a URL.

        - `type: "image"`

        - `source: BetaManagedAgentsBase64ImageSource or BetaManagedAgentsURLImageSource or BetaManagedAgentsFileImageSource`

          The source of the image data.

          - `BetaManagedAgentsBase64ImageSource object`

            Base64-encoded image data.

            - `type: "base64"`

            - `data: string`

              Base64-encoded image data.

              minLength: 1

            - `media_type: string`

              MIME type of the image (e.g., "image/png", "image/jpeg", "image/gif", "image/webp").

              minLength: 1

          - `BetaManagedAgentsURLImageSource object`

            Image referenced by URL.

            - `type: "url"`

            - `url: string`

              URL of the image to fetch.

              minLength: 1

          - `BetaManagedAgentsFileImageSource object`

            Image referenced by file ID.

            - `type: "file"`

            - `file_id: string`

              ID of a previously uploaded file.

              minLength: 1

      - `BetaManagedAgentsDocumentBlock object`

        Document content, either specified directly as base64 data, as text, or as a reference via a URL.

        - `type: "document"`

        - `source: BetaManagedAgentsBase64DocumentSource or BetaManagedAgentsPlainTextDocumentSource or BetaManagedAgentsURLDocumentSource or BetaManagedAgentsFileDocumentSource`

          The source of the document data.

          - `BetaManagedAgentsBase64DocumentSource object`

            Base64-encoded document data.

            - `type: "base64"`

            - `data: string`

              Base64-encoded document data.

              minLength: 1

            - `media_type: string`

              MIME type of the document (e.g., "application/pdf").

              minLength: 1

          - `BetaManagedAgentsPlainTextDocumentSource object`

            Plain text document content.

            - `type: "text"`

            - `data: string`

              The plain text content.

              minLength: 1

            - `media_type: "text/plain"`

              MIME type of the text content. Must be "text/plain".

          - `BetaManagedAgentsURLDocumentSource object`

            Document referenced by URL.

            - `type: "url"`

            - `url: string`

              URL of the document to fetch.

              minLength: 1

          - `BetaManagedAgentsFileDocumentSource object`

            Document referenced by file ID.

            - `type: "file"`

            - `file_id: string`

              ID of a previously uploaded file.

              minLength: 1

        - `context: optional string or null`

          Additional context about the document for the model.

        - `title: optional string or null`

          The title of the document.

      - `BetaManagedAgentsRedactedBlock object`

        Placeholder for content withheld by Anthropic model policy.

        - `type: "redacted"`

  - `BetaManagedAgentsUserInterruptEventParams object`

    Parameters for sending an interrupt to pause the agent.

    - `type: "user.interrupt"`

    - `session_thread_id: optional string or null`

      If absent, interrupts every non-archived thread in a multiagent session (or the primary alone in a single-agent session). If present, interrupts only the named thread.

  - `BetaManagedAgentsUserToolConfirmationEventParams object`

    Parameters for confirming or denying a tool execution request.

    - `type: "user.tool_confirmation"`

    - `result: "allow" or "deny"`

      The confirmation result: 'allow' or 'deny'.

      - `"allow"`

      - `"deny"`

    - `tool_use_id: string`

      The id of the `agent.tool_use`, `agent.mcp_tool_use` or `agent.custom_tool_use` event this confirmation answers. That event has `evaluated_permission` `ask`. Answer as soon as it arrives. A `session.status_idle` [event's](https://platform.claude.com/docs/en/api/beta/sessions/events/list?sdk=http#beta_managed_agents_session_requires_action.event_ids) `stop_reason.event_ids` field can also list the id, but that event can come much later, or never.

      minLength: 1, maxLength: 128

    - `deny_message: optional string or null`

      Optional message providing context for a 'deny' decision. Only allowed when result is 'deny'.

      maxLength: 10000

  - `BetaManagedAgentsUserCustomToolResultEventParams object`

    Parameters for providing the result of a custom tool execution.

    - `type: "user.custom_tool_result"`

    - `custom_tool_use_id: string`

      The id of the `agent.custom_tool_use` event this result corresponds to. A `session.status_idle` [event's](https://platform.claude.com/docs/en/api/beta/sessions/events/list?sdk=http#beta_managed_agents_session_requires_action.event_ids) `stop_reason.event_ids` field can also list the id, but that event can come much later, or never.

      minLength: 1, maxLength: 128

    - `content: optional array of BetaManagedAgentsTextBlock or BetaManagedAgentsImageBlock or BetaManagedAgentsDocumentBlock or BetaManagedAgentsSearchResultBlock`

      The result content returned by the tool.

      - `BetaManagedAgentsTextBlock object`

        Regular text content.

      - `BetaManagedAgentsImageBlock object`

        Image content specified directly as base64 data or as a reference via a URL.

      - `BetaManagedAgentsDocumentBlock object`

        Document content, either specified directly as base64 data, as text, or as a reference via a URL.

      - `BetaManagedAgentsSearchResultBlock object`

        A block containing a web search result.

        - `type: "search_result"`

        - `citations: BetaManagedAgentsSearchResultCitations`

          Citation settings for this search result.

          - `enabled: boolean`

            Whether citations are enabled for this search result.

        - `content: array of BetaManagedAgentsSearchResultContent`

          Array of text content blocks from the search result.

          - `type: "text"`

          - `text: string`

            The text content.

            minLength: 1

        - `source: string`

          The URL source of the search result.

          minLength: 1

        - `title: string`

          The title of the search result.

          minLength: 1

    - `is_error: optional boolean or null`

      Whether the tool execution resulted in an error.

  - `BetaManagedAgentsUserDefineOutcomeEventParams object`

    Parameters for defining an outcome the agent should work toward. The agent begins work on receipt.

    - `type: "user.define_outcome"`

    - `description: string`

      What the agent should produce. This is the task specification.

    - `rubric: BetaManagedAgentsFileRubricParams or BetaManagedAgentsTextRubricParams`

      How to grade the outcome. Text or file reference.

      - `BetaManagedAgentsFileRubricParams object`

        Rubric referenced by a file uploaded via the Files API.

        - `type: "file"`

        - `file_id: string`

          ID of the rubric file.

      - `BetaManagedAgentsTextRubricParams object`

        Rubric content provided inline as text.

        - `type: "text"`

        - `content: string`

          Rubric content. Plain text or markdown — the grader treats it as freeform text. Maximum 262144 characters.

          maxLength: 262144

    - `max_iterations: optional number or null`

      Eval→revision cycles before giving up. Default 3, max 20.

      format: int32

  - `BetaManagedAgentsUserToolResultEventParams object`

    Parameters for providing the result of an agent-toolset tool execution. Only valid on `self_hosted` environments, where sandbox-routed tools are executed by the client rather than the server.

    - `type: "user.tool_result"`

    - `tool_use_id: string`

      The id of the `agent.tool_use` event this result corresponds to, which can be found in the last `session.status_idle` [event's](https://platform.claude.com/docs/en/api/beta/sessions/events/list?sdk=http#beta_managed_agents_session_requires_action.event_ids) `stop_reason.event_ids` field. If the session has `async_tools` enabled, the session may never enter the idle state, so watch for `agent.tool_use` events and not session status. Run a call only if its `evaluated_permission` is `allow`, or after a `user.tool_confirmation` allows it.

      minLength: 1, maxLength: 128

    - `content: optional array of BetaManagedAgentsTextBlock or BetaManagedAgentsImageBlock or BetaManagedAgentsDocumentBlock or BetaManagedAgentsSearchResultBlock`

      The result content returned by the tool.

      - `BetaManagedAgentsTextBlock object`

        Regular text content.

      - `BetaManagedAgentsImageBlock object`

        Image content specified directly as base64 data or as a reference via a URL.

      - `BetaManagedAgentsDocumentBlock object`

        Document content, either specified directly as base64 data, as text, or as a reference via a URL.

      - `BetaManagedAgentsSearchResultBlock object`

        A block containing a web search result.

    - `is_error: optional boolean or null`

      Whether the tool execution resulted in an error.

  - `BetaManagedAgentsSystemMessageEventParams object`

    Privileged context for the accompanying turn and all subsequent turns, appended to the session's system context as a `role: "system"` turn rather than replacing the top-level system prompt. At most one per request: it must be the final event and immediately follow the `user.message`, `user.tool_result`, or `user.custom_tool_result` it accompanies. Only supported on models that accept mid-conversation system messages.

    - `type: "system.message"`

    - `content: array of BetaManagedAgentsSystemContentBlock`

      System content blocks to append. Text-only.

      - `type: "text"`

      - `text: string`

        The text content.

        minLength: 1

#### Returns

- `BetaManagedAgentsSendSessionEvents object`

  Events that were successfully sent to the session.

  - `data: optional array of BetaManagedAgentsUserMessageEvent or BetaManagedAgentsUserInterruptEvent or BetaManagedAgentsUserToolConfirmationEvent or 4 more`

    Sent events

    - `BetaManagedAgentsUserMessageEvent object`

      A user message event in the session conversation.

      - `type: "user.message"`

      - `id: string`

        Unique identifier for this event.

      - `content: array of BetaManagedAgentsTextBlock or BetaManagedAgentsImageBlock or BetaManagedAgentsDocumentBlock or BetaManagedAgentsRedactedBlock`

        Array of content blocks comprising the user message.

        - `BetaManagedAgentsTextBlock object`

          Regular text content.

          - `type: "text"`

          - `text: string`

            The text content.

            minLength: 1

        - `BetaManagedAgentsImageBlock object`

          Image content specified directly as base64 data or as a reference via a URL.

          - `type: "image"`

          - `source: BetaManagedAgentsBase64ImageSource or BetaManagedAgentsURLImageSource or BetaManagedAgentsFileImageSource`

            The source of the image data.

            - `BetaManagedAgentsBase64ImageSource object`

              Base64-encoded image data.

              - `type: "base64"`

              - `data: string`

                Base64-encoded image data.

                minLength: 1

              - `media_type: string`

                MIME type of the image (e.g., "image/png", "image/jpeg", "image/gif", "image/webp").

                minLength: 1

            - `BetaManagedAgentsURLImageSource object`

              Image referenced by URL.

              - `type: "url"`

              - `url: string`

                URL of the image to fetch.

                minLength: 1

            - `BetaManagedAgentsFileImageSource object`

              Image referenced by file ID.

              - `type: "file"`

              - `file_id: string`

                ID of a previously uploaded file.

                minLength: 1

        - `BetaManagedAgentsDocumentBlock object`

          Document content, either specified directly as base64 data, as text, or as a reference via a URL.

          - `type: "document"`

          - `source: BetaManagedAgentsBase64DocumentSource or BetaManagedAgentsPlainTextDocumentSource or BetaManagedAgentsURLDocumentSource or BetaManagedAgentsFileDocumentSource`

            The source of the document data.

            - `BetaManagedAgentsBase64DocumentSource object`

              Base64-encoded document data.

              - `type: "base64"`

              - `data: string`

                Base64-encoded document data.

                minLength: 1

              - `media_type: string`

                MIME type of the document (e.g., "application/pdf").

                minLength: 1

            - `BetaManagedAgentsPlainTextDocumentSource object`

              Plain text document content.

              - `type: "text"`

              - `data: string`

                The plain text content.

                minLength: 1

              - `media_type: "text/plain"`

                MIME type of the text content. Must be "text/plain".

            - `BetaManagedAgentsURLDocumentSource object`

              Document referenced by URL.

              - `type: "url"`

              - `url: string`

                URL of the document to fetch.

                minLength: 1

            - `BetaManagedAgentsFileDocumentSource object`

              Document referenced by file ID.

              - `type: "file"`

              - `file_id: string`

                ID of a previously uploaded file.

                minLength: 1

          - `context: optional string or null`

            Additional context about the document for the model.

          - `title: optional string or null`

            The title of the document.

        - `BetaManagedAgentsRedactedBlock object`

          Placeholder for content withheld by Anthropic model policy.

          - `type: "redacted"`

      - `processed_at: optional string or null`

        Timestamp when the agent finished processing this message.

        format: date-time

    - `BetaManagedAgentsUserInterruptEvent object`

      An interrupt event that pauses agent execution and returns control to the user.

      - `type: "user.interrupt"`

      - `id: string`

        Unique identifier for this event.

      - `processed_at: optional string or null`

        Timestamp when the interrupt was processed.

        format: date-time

      - `session_thread_id: optional string or null`

        If absent, interrupts every non-archived thread in a multiagent session (or the primary alone in a single-agent session). If present, interrupts only the named thread.

    - `BetaManagedAgentsUserToolConfirmationEvent object`

      A tool confirmation event that approves or denies a pending tool execution.

      - `type: "user.tool_confirmation"`

      - `id: string`

        Unique identifier for this event.

      - `result: "allow" or "deny"`

        The confirmation result: 'allow' or 'deny'.

        - `"allow"`

        - `"deny"`

      - `tool_use_id: string`

        The id of the `agent.tool_use`, `agent.mcp_tool_use` or `agent.custom_tool_use` event this confirmation answers. That event has `evaluated_permission` `ask`. A `session.status_idle` [event's](https://platform.claude.com/docs/en/api/beta/sessions/events/list?sdk=http#beta_managed_agents_session_requires_action.event_ids) `stop_reason.event_ids` field can also list the id, but that event can come much later, or never.

      - `deny_message: optional string or null`

        Optional message providing context for a 'deny' decision. Only allowed when result is 'deny'.

        maxLength: 10000

      - `processed_at: optional string or null`

        Timestamp when the confirmation was processed.

        format: date-time

      - `session_thread_id: optional string or null`

        Set by the server to the subagent thread this confirmation was routed to. Omitted when it was routed to the primary thread.

    - `BetaManagedAgentsUserCustomToolResultEvent object`

      Event sent by the client providing the result of a custom tool execution.

      - `type: "user.custom_tool_result"`

      - `id: string`

        Unique identifier for this event.

      - `custom_tool_use_id: string`

        The id of the `agent.custom_tool_use` event this result corresponds to. A `session.status_idle` [event's](https://platform.claude.com/docs/en/api/beta/sessions/events/list?sdk=http#beta_managed_agents_session_requires_action.event_ids) `stop_reason.event_ids` field can also list the id, but that event can come much later, or never.

      - `content: optional array of BetaManagedAgentsTextBlock or BetaManagedAgentsImageBlock or BetaManagedAgentsDocumentBlock or BetaManagedAgentsSearchResultBlock`

        The result content returned by the tool.

        - `BetaManagedAgentsTextBlock object`

          Regular text content.

        - `BetaManagedAgentsImageBlock object`

          Image content specified directly as base64 data or as a reference via a URL.

        - `BetaManagedAgentsDocumentBlock object`

          Document content, either specified directly as base64 data, as text, or as a reference via a URL.

        - `BetaManagedAgentsSearchResultBlock object`

          A block containing a web search result.

          - `type: "search_result"`

          - `citations: BetaManagedAgentsSearchResultCitations`

            Citation settings for this search result.

            - `enabled: boolean`

              Whether citations are enabled for this search result.

          - `content: array of BetaManagedAgentsSearchResultContent`

            Array of text content blocks from the search result.

            - `type: "text"`

            - `text: string`

              The text content.

              minLength: 1

          - `source: string`

            The URL source of the search result.

            minLength: 1

          - `title: string`

            The title of the search result.

            minLength: 1

      - `is_error: optional boolean or null`

        Whether the tool execution resulted in an error.

      - `processed_at: optional string or null`

        Timestamp when this result was processed.

        format: date-time

      - `session_thread_id: optional string or null`

        Set by the server to the subagent thread this result was routed to. Omitted when it was routed to the primary thread.

    - `BetaManagedAgentsUserDefineOutcomeEvent object`

      Echo of a `user.define_outcome` input event. Carries the server-generated `outcome_id` that subsequent `span.outcome_evaluation_*` events reference.

      - `type: "user.define_outcome"`

      - `id: string`

        Unique identifier for this event.

      - `description: string`

        What the agent should produce. Copied from the input event.

      - `max_iterations: number or null`

        Evaluate-then-revise cycles before giving up. Default 3, max 20.

        format: int32

      - `outcome_id: string`

        Server-generated `outc_` ID for this outcome. Referenced by `span.outcome_evaluation_*` events and the session's `outcome_evaluations` list.

      - `processed_at: string`

        Timestamp when the outcome was accepted.

        format: date-time

      - `rubric: BetaManagedAgentsFileRubric or BetaManagedAgentsTextRubric`

        How to grade the outcome. File rubrics are currently resolved to their text content; clients should handle both variants.

        - `BetaManagedAgentsFileRubric object`

          Rubric referenced by a file uploaded via the Files API.

          - `type: "file"`

          - `file_id: string`

            ID of the rubric file.

        - `BetaManagedAgentsTextRubric object`

          Rubric content provided inline as text.

          - `type: "text"`

          - `content: string`

            Rubric content. Plain text or markdown — the grader treats it as freeform text.

    - `BetaManagedAgentsUserToolResultEvent object`

      Event sent by the client providing the result of an agent-toolset tool execution. Only valid on `self_hosted` environments, where sandbox-routed tools are executed by the client rather than the server.

      - `type: "user.tool_result"`

      - `id: string`

        Unique identifier for this event.

      - `tool_use_id: string`

        The id of the `agent.tool_use` event this result corresponds to, which can be found in the last `session.status_idle` [event's](https://platform.claude.com/docs/en/api/beta/sessions/events/list?sdk=http#beta_managed_agents_session_requires_action.event_ids) `stop_reason.event_ids` field. If the session has `async_tools` enabled, the session may never enter the idle state, so watch for `agent.tool_use` events and not session status. Run a call only if its `evaluated_permission` is `allow`, or after a `user.tool_confirmation` allows it.

      - `content: optional array of BetaManagedAgentsTextBlock or BetaManagedAgentsImageBlock or BetaManagedAgentsDocumentBlock or BetaManagedAgentsSearchResultBlock`

        The result content returned by the tool.

        - `BetaManagedAgentsTextBlock object`

          Regular text content.

        - `BetaManagedAgentsImageBlock object`

          Image content specified directly as base64 data or as a reference via a URL.

        - `BetaManagedAgentsDocumentBlock object`

          Document content, either specified directly as base64 data, as text, or as a reference via a URL.

        - `BetaManagedAgentsSearchResultBlock object`

          A block containing a web search result.

      - `is_error: optional boolean or null`

        Whether the tool execution resulted in an error.

      - `processed_at: optional string or null`

        Timestamp when this result was processed.

        format: date-time

      - `session_thread_id: optional string or null`

        Set by the server to the subagent thread this result was routed to. Omitted when it was routed to the primary thread.

    - `BetaManagedAgentsSystemMessageEvent object`

      A mid-conversation system message event. Carries system-role content that is appended to the session as a `role: "system"` turn.

      - `type: "system.message"`

      - `id: string`

        Unique identifier for this event.

      - `content: array of BetaManagedAgentsSystemContentBlock`

        System content blocks. Text-only.

        - `type: "text"`

        - `text: string`

          The text content.

          minLength: 1

      - `processed_at: optional string or null`

        Timestamp when this system message was processed.

        format: date-time

#### Example

```bash
curl https://api.anthropic.com/v1/sessions/$SESSION_ID/events \
    -H 'Content-Type: application/json' \
    -H 'anthropic-version: 2026-10-21' \
    -H 'anthropic-beta: managed-agents-2026-04-01' \
    -H "Authorization: Bearer $ANTHROPIC_API_KEY" \
    -d '{
          "events": [
            {
              "content": [
                {
                  "text": "Where is my order #1234?",
                  "type": "text"
                }
              ],
              "type": "user.message"
            }
          ]
        }'
```

##### Response (200)

```json
{
  "data": [
    {
      "id": "sevt_011CZkZGPp1iBcp4kaQSihUm",
      "content": [
        {
          "text": "Where is my order #1234?",
          "type": "text"
        }
      ],
      "type": "user.message",
      "processed_at": "2026-03-15T10:00:00Z"
    }
  ]
}
```

#### Example (Claude Platform on AWS)

```bash
curl https://aws-external-anthropic.$AWS_REGION.api.aws/v1/sessions/$SESSION_ID/events \
    -H 'Content-Type: application/json' \
    -H 'anthropic-version: 2026-10-21' \
    -H 'anthropic-beta: managed-agents-2026-04-01' \
    --aws-sigv4 "aws:amz:$AWS_REGION:aws-external-anthropic" \
    --user "$AWS_ACCESS_KEY_ID:$AWS_SECRET_ACCESS_KEY" \
    -H "x-amz-security-token: $AWS_SESSION_TOKEN" \
    -H "anthropic-workspace-id: $ANTHROPIC_AWS_WORKSPACE_ID" \
    -d '{
          "events": [
            {
              "content": [
                {
                  "text": "Where is my order #1234?",
                  "type": "text"
                }
              ],
              "type": "user.message"
            }
          ]
        }'
```

#### Example (Google Cloud, Anthropic managed)

```bash
curl https://claude.googleapis.com/v1/projects/$ANTHROPIC_GOOGLE_CLOUD_PROJECT/locations/global/workspaces/$ANTHROPIC_GOOGLE_CLOUD_WORKSPACE_ID/invoke/v1/sessions/$SESSION_ID/events \
    -H 'Content-Type: application/json' \
    -H 'anthropic-version: 2026-10-21' \
    -H 'anthropic-beta: managed-agents-2026-04-01' \
    -H "Authorization: Bearer $(gcloud auth application-default print-access-token)" \
    -d '{
          "events": [
            {
              "content": [
                {
                  "text": "Where is my order #1234?",
                  "type": "text"
                }
              ],
              "type": "user.message"
            }
          ]
        }'
```

### Stream Events

**GET** `/v1/sessions/{session_id}/events/stream`

Stream Events

#### Path parameters

- `session_id: string`

#### Query parameters

- `"event_deltas[]": optional array of BetaManagedAgentsDeltaType`

  When set, this connection also receives streaming deltas (`event_start`, `event_delta`) while an event is being produced, before the event itself arrives. Deltas are best-effort; when the final event is produced it carries the complete content. A model request that ends early (an error or interrupt) produces no final event — its terminal `span.model_request_end` closes the preview. Accepts one or more event types to preview and may be repeated: `agent.message` streams `content_delta` fragments; `agent.thinking` is start-only — a signal that the agent has begun extended thinking, concluded by the `agent.thinking` event itself. Only previews of the requested event types are sent.

  - `"agent.message"`

  - `"agent.thinking"`

#### Headers

- `"anthropic-version": optional string`

  The version of the Claude API you want to use.

  Read more about versioning and our version history [here](https://platform.claude.com/docs/en/api/versioning?sdk=http).

- `"anthropic-beta": optional array of AnthropicBeta`

  This endpoint is in beta: requests must send `managed-agents-2026-04-01` in this header.

  - `string`

  - `"computer-use-2024-10-22"`

  - `"computer-use-2025-01-24"`

  - `"output-128k-2025-02-19"`

  - `"mcp-client-2025-04-04"`

  - `"mcp-client-2025-11-20"`

  - `"dev-full-thinking-2025-05-14"`

  - `"interleaved-thinking-2025-05-14"`

  - `"code-execution-2025-05-22"`

  - `"context-1m-2025-08-07"`

  - `"context-management-2025-06-27"`

  - `"model-context-window-exceeded-2025-08-26"`

  - `"fast-mode-2026-02-01"`

  - `"output-300k-2026-03-24"`

  - `"user-profiles-2026-03-24"`

  - `"user-profiles-2026-08-18"`

  - `"user-profiles-2026-09-04"`

  - `"advisor-tool-2026-03-01"`

  - `"managed-agents-2026-04-01"`

  - `"dreaming-2026-04-21"`

  - `"thinking-token-count-2026-05-13"`

  - `"server-side-fallback-2026-06-01"`

  - `"server-side-fallback-2026-07-01"`

  - `"fallback-credit-2026-06-01"`

  - `"fallback-credit-2026-07-01"`

  - `"agent-memory-2026-07-22"`

  - `"mid-conversation-tool-changes-2026-07-01"`

  - `"compact-2026-01-12"`

  - `"computer-use-2025-11-24"`

  - `"mcp-tunnels-2026-06-22"`

  - `"structured-outputs-2025-11-13"`

  - `"task-budgets-2026-03-13"`

  - `"thinking-display-updates-2026-08-18"`

  - `"mid-conversation-output-config-2026-07-01"`

  - `"thinking-binding-controls-2026-08-01"`

  - `"mid-conversation-system-clear-at-2026-08-21"`

  - `"compact-2026-09-04"`

  - `"inline-tools-2026-09-15"`

  - `"mcp-client-2026-09-15"`

  - `"ce-plugins-2026-09-01"`

  - `"spend-limit-reads-2026-09-26"`

  - `"telemetry-destinations-2026-08-11"`

  - `"webhooks-2026-10-07"`

  - `"admin-user-sign-out-2026-10-08"`

  - `"message-threads-2026-08-12"`

  - `"analytics-usage-cost-2026-08-24"`

  - `"experimental-claude-tag-2026-10-21"`

  - `"admin-ip-allowlist-2026-10-22"`

  - `"ce-claude-code-managed-settings-2026-10-06"`

  - `"ce-connectors-2026-09-16"`

  - `"ce-project-tags-2026-10-09"`

  - `"efs-2026-10-01"`

  - `"google-managed-data-controls-2026-09-01"`

  - `"mcp-client-2026-11-21"`

  - `"platform-efs-attestation-2026-11-05"`

  - `"resumption-2026-10-08"`

  - `"thinking-display-titles-2026-12-01"`

  - `"user-profiles-billing-2026-10-01"`

- `"anthropic-workspace-id": optional string`

  Optional header to select the Workspace for this request. The value is a Workspace ID (for example, `wrkspc_011CZkZaBF1tNoB5wlCeusgy`).

  Only needed for credentials that can act on more than one Workspace. A credential that belongs to a specific Workspace may omit it; if sent, it must match that Workspace.

#### Returns

- `BetaManagedAgentsStreamSessionEvents = BetaManagedAgentsUserMessageEvent or BetaManagedAgentsUserInterruptEvent or BetaManagedAgentsUserToolConfirmationEvent or 41 more`

  Server-sent event in the session stream.

  - `BetaManagedAgentsUserMessageEvent object`

    A user message event in the session conversation.

    - `type: "user.message"`

    - `id: string`

      Unique identifier for this event.

    - `content: array of BetaManagedAgentsTextBlock or BetaManagedAgentsImageBlock or BetaManagedAgentsDocumentBlock or BetaManagedAgentsRedactedBlock`

      Array of content blocks comprising the user message.

      - `BetaManagedAgentsTextBlock object`

        Regular text content.

        - `type: "text"`

        - `text: string`

          The text content.

          minLength: 1

      - `BetaManagedAgentsImageBlock object`

        Image content specified directly as base64 data or as a reference via a URL.

        - `type: "image"`

        - `source: BetaManagedAgentsBase64ImageSource or BetaManagedAgentsURLImageSource or BetaManagedAgentsFileImageSource`

          The source of the image data.

          - `BetaManagedAgentsBase64ImageSource object`

            Base64-encoded image data.

            - `type: "base64"`

            - `data: string`

              Base64-encoded image data.

              minLength: 1

            - `media_type: string`

              MIME type of the image (e.g., "image/png", "image/jpeg", "image/gif", "image/webp").

              minLength: 1

          - `BetaManagedAgentsURLImageSource object`

            Image referenced by URL.

            - `type: "url"`

            - `url: string`

              URL of the image to fetch.

              minLength: 1

          - `BetaManagedAgentsFileImageSource object`

            Image referenced by file ID.

            - `type: "file"`

            - `file_id: string`

              ID of a previously uploaded file.

              minLength: 1

      - `BetaManagedAgentsDocumentBlock object`

        Document content, either specified directly as base64 data, as text, or as a reference via a URL.

        - `type: "document"`

        - `source: BetaManagedAgentsBase64DocumentSource or BetaManagedAgentsPlainTextDocumentSource or BetaManagedAgentsURLDocumentSource or BetaManagedAgentsFileDocumentSource`

          The source of the document data.

          - `BetaManagedAgentsBase64DocumentSource object`

            Base64-encoded document data.

            - `type: "base64"`

            - `data: string`

              Base64-encoded document data.

              minLength: 1

            - `media_type: string`

              MIME type of the document (e.g., "application/pdf").

              minLength: 1

          - `BetaManagedAgentsPlainTextDocumentSource object`

            Plain text document content.

            - `type: "text"`

            - `data: string`

              The plain text content.

              minLength: 1

            - `media_type: "text/plain"`

              MIME type of the text content. Must be "text/plain".

          - `BetaManagedAgentsURLDocumentSource object`

            Document referenced by URL.

            - `type: "url"`

            - `url: string`

              URL of the document to fetch.

              minLength: 1

          - `BetaManagedAgentsFileDocumentSource object`

            Document referenced by file ID.

            - `type: "file"`

            - `file_id: string`

              ID of a previously uploaded file.

              minLength: 1

        - `context: optional string or null`

          Additional context about the document for the model.

        - `title: optional string or null`

          The title of the document.

      - `BetaManagedAgentsRedactedBlock object`

        Placeholder for content withheld by Anthropic model policy.

        - `type: "redacted"`

    - `processed_at: optional string or null`

      Timestamp when the agent finished processing this message.

      format: date-time

  - `BetaManagedAgentsUserInterruptEvent object`

    An interrupt event that pauses agent execution and returns control to the user.

    - `type: "user.interrupt"`

    - `id: string`

      Unique identifier for this event.

    - `processed_at: optional string or null`

      Timestamp when the interrupt was processed.

      format: date-time

    - `session_thread_id: optional string or null`

      If absent, interrupts every non-archived thread in a multiagent session (or the primary alone in a single-agent session). If present, interrupts only the named thread.

  - `BetaManagedAgentsUserToolConfirmationEvent object`

    A tool confirmation event that approves or denies a pending tool execution.

    - `type: "user.tool_confirmation"`

    - `id: string`

      Unique identifier for this event.

    - `result: "allow" or "deny"`

      The confirmation result: 'allow' or 'deny'.

      - `"allow"`

      - `"deny"`

    - `tool_use_id: string`

      The id of the `agent.tool_use`, `agent.mcp_tool_use` or `agent.custom_tool_use` event this confirmation answers. That event has `evaluated_permission` `ask`. A `session.status_idle` [event's](https://platform.claude.com/docs/en/api/beta/sessions/events/list?sdk=http#beta_managed_agents_session_requires_action.event_ids) `stop_reason.event_ids` field can also list the id, but that event can come much later, or never.

    - `deny_message: optional string or null`

      Optional message providing context for a 'deny' decision. Only allowed when result is 'deny'.

      maxLength: 10000

    - `processed_at: optional string or null`

      Timestamp when the confirmation was processed.

      format: date-time

    - `session_thread_id: optional string or null`

      Set by the server to the subagent thread this confirmation was routed to. Omitted when it was routed to the primary thread.

  - `BetaManagedAgentsUserCustomToolResultEvent object`

    Event sent by the client providing the result of a custom tool execution.

    - `type: "user.custom_tool_result"`

    - `id: string`

      Unique identifier for this event.

    - `custom_tool_use_id: string`

      The id of the `agent.custom_tool_use` event this result corresponds to. A `session.status_idle` [event's](https://platform.claude.com/docs/en/api/beta/sessions/events/list?sdk=http#beta_managed_agents_session_requires_action.event_ids) `stop_reason.event_ids` field can also list the id, but that event can come much later, or never.

    - `content: optional array of BetaManagedAgentsTextBlock or BetaManagedAgentsImageBlock or BetaManagedAgentsDocumentBlock or BetaManagedAgentsSearchResultBlock`

      The result content returned by the tool.

      - `BetaManagedAgentsTextBlock object`

        Regular text content.

      - `BetaManagedAgentsImageBlock object`

        Image content specified directly as base64 data or as a reference via a URL.

      - `BetaManagedAgentsDocumentBlock object`

        Document content, either specified directly as base64 data, as text, or as a reference via a URL.

      - `BetaManagedAgentsSearchResultBlock object`

        A block containing a web search result.

        - `type: "search_result"`

        - `citations: BetaManagedAgentsSearchResultCitations`

          Citation settings for this search result.

          - `enabled: boolean`

            Whether citations are enabled for this search result.

        - `content: array of BetaManagedAgentsSearchResultContent`

          Array of text content blocks from the search result.

          - `type: "text"`

          - `text: string`

            The text content.

            minLength: 1

        - `source: string`

          The URL source of the search result.

          minLength: 1

        - `title: string`

          The title of the search result.

          minLength: 1

    - `is_error: optional boolean or null`

      Whether the tool execution resulted in an error.

    - `processed_at: optional string or null`

      Timestamp when this result was processed.

      format: date-time

    - `session_thread_id: optional string or null`

      Set by the server to the subagent thread this result was routed to. Omitted when it was routed to the primary thread.

  - `BetaManagedAgentsAgentCustomToolUseEvent object`

    Event emitted when the agent calls a custom tool. When `evaluated_permission` is present, act on it as soon as this event arrives, without waiting for `session.status_idle`: on `allow`, run the tool and send `user.custom_tool_result`; on `ask`, send `user.tool_confirmation`; on `deny`, do not run the tool. The session stays `running` while it has other work to do, so an idle event for this call can come much later, or never. When `evaluated_permission` is absent, no decision is shown and the server may have refused the call: run it only once a `session.status_idle` lists its id in `stop_reason.event_ids`, even if that takes a long time or never happens. In either case, the server can close a call before the client answers it, for example at an interrupt: a result for this event's id that the client did not send then appears on the thread that made the call. The call is then over: do not start the tool, stop it if it is running, and send nothing more for this id.

    - `type: "agent.custom_tool_use"`

    - `id: string`

      Unique identifier for this event.

    - `input: map[unknown]`

      Input parameters for the tool call.

    - `name: string`

      Name of the custom tool being called.

    - `processed_at: string`

      Timestamp when this tool use was processed.

      format: date-time

    - `evaluated_permission: optional BetaManagedAgentsAgentEvaluatedPermission`

      The server's permission decision for this call. allow: the call waits for the client to run the tool and send `user.custom_tool_result`. ask: the call waits for a `user.tool_confirmation` naming this event's id; if the client allows the call, it then runs the tool and sends `user.custom_tool_result` for the same id, and no new `agent.custom_tool_use` event comes for it. deny: the call is not for the client to run; the server closes it with an error result itself, and any result the client sends for this id has no effect. Can be absent, for example on events recorded before custom tools carried a permission policy. An absent value is not a decision, and the server may have refused the call: run such a call only once a `session.status_idle` lists its id in `stop_reason.event_ids`. If `evaluated_permission` is present, do not wait for an idle event.

      - `"allow"`

      - `"ask"`

      - `"deny"`

    - `evaluation: optional BetaManagedAgentsAgentToolEvaluation`

      Which resolved permission_policy produced evaluated_permission: always_allow, always_ask, or auto (with the server's per-invocation judgement). Absent when evaluated_permission is absent, and when the server refused the call before any policy applied (for example, the tool was removed from the session); such a refusal has evaluated_permission deny.

      - `BetaManagedAgentsAgentToolEvaluationAlwaysAllow object`

        The resolved permission_policy was always_allow; accompanies evaluated_permission "allow".

        - `type: "always_allow"`

      - `BetaManagedAgentsAgentToolEvaluationAlwaysAsk object`

        The resolved permission_policy was always_ask; accompanies evaluated_permission "ask".

        - `type: "always_ask"`

      - `BetaManagedAgentsAgentToolEvaluationAuto object`

        The resolved permission_policy was auto: the server judged this invocation individually.

        - `type: "auto"`

        - `evaluated_permission: BetaManagedAgentsAgentAutoEvaluatedPermission`

          The server's judgement for this invocation.

          - `BetaManagedAgentsAgentAutoEvaluatedPermissionAllow object`

            The server judged the invocation safe to execute without client approval.

            - `type: "allow"`

          - `BetaManagedAgentsAgentAutoEvaluatedPermissionAsk object`

            The server reached no judgement; the invocation is held for client approval.

            - `type: "ask"`

            - `reason_code: string`

              The judgement's grounds in registry-bound terms, for client branching and audit rather than end-user display. Open registry; currently "indeterminate" (no judgement was reached). Clients must tolerate values outside this set.

              maxLength: 64

          - `BetaManagedAgentsAgentAutoEvaluatedPermissionDeny object`

            The server judged the invocation high-risk, or reached no judgement and did not hold it for client approval (for example, because the organization is out of credits or has reached a spend limit): it is not executed, and an error tool result is appended in its place.

            - `type: "deny"`

            - `reason_code: string`

              The judgement's grounds in registry-bound terms. Open registry; currently "high_risk" (judged high-risk; the call does not run) and "indeterminate" (no judgement was reached; the call does not run). Clients must tolerate values outside this set.

              maxLength: 64

    - `session_thread_id: optional string or null`

      When set, this event was cross-posted from a subagent's thread to surface its custom tool use on the primary thread's stream. Empty on the thread's own events. Informational only: the server routes the matching `user.custom_tool_result` by `custom_tool_use_id`, so clients do not send it back.

  - `BetaManagedAgentsAgentMessageEvent object`

    An agent response event in the session conversation.

    - `type: "agent.message"`

    - `id: string`

      Unique identifier for this event.

    - `content: array of BetaManagedAgentsTextBlock or BetaManagedAgentsRedactedBlock`

      Array of text blocks comprising the agent response.

      - `BetaManagedAgentsTextBlock object`

        Regular text content.

      - `BetaManagedAgentsRedactedBlock object`

        Placeholder for content withheld by Anthropic model policy.

    - `processed_at: string`

      Timestamp when this response was generated.

      format: date-time

  - `BetaManagedAgentsAgentThinkingEvent object`

    Indicates the agent is making forward progress via extended thinking. A progress signal, not a content carrier.

    - `type: "agent.thinking"`

    - `id: string`

      Unique identifier for this event.

    - `processed_at: string`

      Timestamp when this thinking was produced.

      format: date-time

  - `BetaManagedAgentsAgentMCPToolUseEvent object`

    Event emitted when the agent invokes a tool provided by an MCP server.

    - `type: "agent.mcp_tool_use"`

    - `id: string`

      Unique identifier for this event.

    - `input: map[unknown]`

      Input parameters for the tool call.

    - `mcp_server_name: string`

      Name of the MCP server providing the tool.

    - `name: string`

      Name of the MCP tool being used.

    - `processed_at: string`

      Timestamp when this event was processed.

      format: date-time

    - `evaluated_permission: optional BetaManagedAgentsAgentEvaluatedPermission`

      The evaluated permission policy for this tool invocation.

    - `evaluation: optional BetaManagedAgentsAgentToolEvaluation`

      Which resolved permission_policy produced evaluated_permission: always_allow, always_ask, or auto (with the server's per-invocation judgement). Absent only when the server refused the call before any policy applied (for example, the named tool is not enabled in the session); such a refusal has evaluated_permission deny. An event recorded before this field existed reads as the arm its evaluated_permission implies (always_allow for allow, always_ask for ask).

    - `session_thread_id: optional string or null`

      When set, this event was cross-posted from a subagent's thread to surface its permission request on the primary thread's stream. Empty on the thread's own events. Informational only: the server routes the matching `user.tool_confirmation` by `tool_use_id`, so clients do not send it back.

  - `BetaManagedAgentsAgentMCPToolResultEvent object`

    Event representing the result of an MCP tool execution.

    - `type: "agent.mcp_tool_result"`

    - `id: string`

      Unique identifier for this event.

    - `mcp_tool_use_id: string`

      The id of the `agent.mcp_tool_use` event this result corresponds to.

    - `processed_at: string`

      Timestamp when this event was processed.

      format: date-time

    - `content: optional array of BetaManagedAgentsTextBlock or BetaManagedAgentsImageBlock or BetaManagedAgentsDocumentBlock or BetaManagedAgentsSearchResultBlock`

      The result content returned by the tool.

      - `BetaManagedAgentsTextBlock object`

        Regular text content.

      - `BetaManagedAgentsImageBlock object`

        Image content specified directly as base64 data or as a reference via a URL.

      - `BetaManagedAgentsDocumentBlock object`

        Document content, either specified directly as base64 data, as text, or as a reference via a URL.

      - `BetaManagedAgentsSearchResultBlock object`

        A block containing a web search result.

    - `is_error: optional boolean or null`

      Whether the tool execution resulted in an error.

  - `BetaManagedAgentsAgentToolUseEvent object`

    Event emitted when the agent invokes a built-in agent tool.

    - `type: "agent.tool_use"`

    - `id: string`

      Unique identifier for this event.

    - `input: map[unknown]`

      Input parameters for the tool call.

    - `name: string`

      Name of the agent tool being used.

    - `processed_at: string`

      Timestamp when this event was processed.

      format: date-time

    - `evaluated_permission: optional BetaManagedAgentsAgentEvaluatedPermission`

      The evaluated permission policy for this tool invocation.

    - `evaluation: optional BetaManagedAgentsAgentToolEvaluation`

      Which resolved permission_policy produced evaluated_permission: always_allow, always_ask, or auto (with the server's per-invocation judgement). Absent only when the server refused the call before any policy applied (for example, the named tool is not enabled in the session); such a refusal has evaluated_permission deny. An event recorded before this field existed reads as the arm its evaluated_permission implies (always_allow for allow, always_ask for ask).

    - `session_thread_id: optional string or null`

      When set, this event was cross-posted from a subagent's thread to surface its permission request on the primary thread's stream. Empty on the thread's own events. Informational only: the server routes the matching `user.tool_confirmation` or `user.tool_result` by `tool_use_id`, so clients do not send it back.

  - `BetaManagedAgentsAgentToolResultEvent object`

    Event representing the result of an agent tool execution.

    - `type: "agent.tool_result"`

    - `id: string`

      Unique identifier for this event.

    - `processed_at: string`

      Timestamp when this event was processed.

      format: date-time

    - `tool_use_id: string`

      The id of the `agent.tool_use` event this result corresponds to.

    - `content: optional array of BetaManagedAgentsTextBlock or BetaManagedAgentsImageBlock or BetaManagedAgentsDocumentBlock or BetaManagedAgentsSearchResultBlock`

      The result content returned by the tool.

      - `BetaManagedAgentsTextBlock object`

        Regular text content.

      - `BetaManagedAgentsImageBlock object`

        Image content specified directly as base64 data or as a reference via a URL.

      - `BetaManagedAgentsDocumentBlock object`

        Document content, either specified directly as base64 data, as text, or as a reference via a URL.

      - `BetaManagedAgentsSearchResultBlock object`

        A block containing a web search result.

    - `is_error: optional boolean or null`

      Whether the tool execution resulted in an error.

  - `BetaManagedAgentsAgentThreadMessageReceivedEvent object`

    Delivery event written to the target thread's input stream when an agent-to-agent message arrives.

    - `type: "agent.thread_message_received"`

    - `id: string`

      Unique identifier for this event.

    - `content: array of BetaManagedAgentsTextBlock or BetaManagedAgentsImageBlock or BetaManagedAgentsDocumentBlock or BetaManagedAgentsRedactedBlock`

      Message content blocks.

      - `BetaManagedAgentsTextBlock object`

        Regular text content.

      - `BetaManagedAgentsImageBlock object`

        Image content specified directly as base64 data or as a reference via a URL.

      - `BetaManagedAgentsDocumentBlock object`

        Document content, either specified directly as base64 data, as text, or as a reference via a URL.

      - `BetaManagedAgentsRedactedBlock object`

        Placeholder for content withheld by Anthropic model policy.

    - `from_session_thread_id: string`

      Public `sthr_` ID of the thread that sent the message.

    - `processed_at: string`

      Timestamp when the message was received.

      format: date-time

    - `from_agent_name: optional string or null`

      Name of the callable agent this message came from. Absent when received from the primary agent.

  - `BetaManagedAgentsAgentThreadMessageSentEvent object`

    Observability event emitted to the sender's output stream when an agent-to-agent message is sent.

    - `type: "agent.thread_message_sent"`

    - `id: string`

      Unique identifier for this event.

    - `content: array of BetaManagedAgentsTextBlock or BetaManagedAgentsImageBlock or BetaManagedAgentsDocumentBlock or BetaManagedAgentsRedactedBlock`

      Message content blocks.

      - `BetaManagedAgentsTextBlock object`

        Regular text content.

      - `BetaManagedAgentsImageBlock object`

        Image content specified directly as base64 data or as a reference via a URL.

      - `BetaManagedAgentsDocumentBlock object`

        Document content, either specified directly as base64 data, as text, or as a reference via a URL.

      - `BetaManagedAgentsRedactedBlock object`

        Placeholder for content withheld by Anthropic model policy.

    - `processed_at: string`

      Timestamp when the message was sent.

      format: date-time

    - `to_session_thread_id: string`

      Public `sthr_` ID of the thread the message was sent to.

    - `to_agent_name: optional string or null`

      Name of the callable agent this message was sent to. Absent when sent to the primary agent.

  - `BetaManagedAgentsAgentThreadContextCompactedEvent object`

    Indicates that context compaction (summarization) occurred during the session.

    - `type: "agent.thread_context_compacted"`

    - `id: string`

      Unique identifier for this event.

    - `processed_at: string`

      Timestamp when compaction was processed.

      format: date-time

  - `BetaManagedAgentsSessionErrorEvent object`

    An error event indicating a problem occurred during session execution.

    - `type: "session.error"`

    - `id: string`

      Unique identifier for this event.

    - `error: BetaManagedAgentsUnknownErrorObject or BetaManagedAgentsModelOverloadedErrorObject or BetaManagedAgentsModelRateLimitedErrorObject or 17 more`

      - `BetaManagedAgentsUnknownErrorObject object`

        An unknown or unexpected error occurred during session execution. A fallback variant; clients that don't recognize a new error code can match on `retry_status` and `message` alone.

        - `type: "unknown_error"`

        - `message: string`

          Human-readable error description.

        - `retry_status: BetaManagedAgentsRetryStatusRetrying or BetaManagedAgentsRetryStatusExhausted or BetaManagedAgentsRetryStatusTerminal`

          What the client should do next.

          - `BetaManagedAgentsRetryStatusRetrying object`

            The server is retrying automatically. Client should wait; the same error type may fire again as retrying, then once as exhausted when the retry budget runs out.

            - `type: "retrying"`

          - `BetaManagedAgentsRetryStatusExhausted object`

            This turn is dead and the session returns to idle. Client may send a new prompt. User messages that the agent has not yet read stay queued for a later turn. If the session has `async_tools` enabled, it can stay `running` with no time limit. The client can send a new prompt before it goes idle, which can end open tool calls. It can also go idle with `requires_action` if a tool call still waits on the client.

            - `type: "exhausted"`

          - `BetaManagedAgentsRetryStatusTerminal object`

            The session encountered a terminal error and will transition to `terminated` state.

            - `type: "terminal"`

      - `BetaManagedAgentsModelOverloadedErrorObject object`

        The model is currently overloaded. Emitted after automatic retries are exhausted.

        - `type: "model_overloaded_error"`

        - `message: string`

          Human-readable error description.

        - `retry_status: BetaManagedAgentsRetryStatusRetrying or BetaManagedAgentsRetryStatusExhausted or BetaManagedAgentsRetryStatusTerminal`

          What the client should do next.

          - `BetaManagedAgentsRetryStatusRetrying object`

            The server is retrying automatically. Client should wait; the same error type may fire again as retrying, then once as exhausted when the retry budget runs out.

          - `BetaManagedAgentsRetryStatusExhausted object`

            This turn is dead and the session returns to idle. Client may send a new prompt. User messages that the agent has not yet read stay queued for a later turn. If the session has `async_tools` enabled, it can stay `running` with no time limit. The client can send a new prompt before it goes idle, which can end open tool calls. It can also go idle with `requires_action` if a tool call still waits on the client.

          - `BetaManagedAgentsRetryStatusTerminal object`

            The session encountered a terminal error and will transition to `terminated` state.

      - `BetaManagedAgentsModelRateLimitedErrorObject object`

        The model request was rate-limited.

        - `type: "model_rate_limited_error"`

        - `message: string`

          Human-readable error description.

        - `retry_status: BetaManagedAgentsRetryStatusRetrying or BetaManagedAgentsRetryStatusExhausted or BetaManagedAgentsRetryStatusTerminal`

          What the client should do next.

          - `BetaManagedAgentsRetryStatusRetrying object`

            The server is retrying automatically. Client should wait; the same error type may fire again as retrying, then once as exhausted when the retry budget runs out.

          - `BetaManagedAgentsRetryStatusExhausted object`

            This turn is dead and the session returns to idle. Client may send a new prompt. User messages that the agent has not yet read stay queued for a later turn. If the session has `async_tools` enabled, it can stay `running` with no time limit. The client can send a new prompt before it goes idle, which can end open tool calls. It can also go idle with `requires_action` if a tool call still waits on the client.

          - `BetaManagedAgentsRetryStatusTerminal object`

            The session encountered a terminal error and will transition to `terminated` state.

      - `BetaManagedAgentsModelRequestFailedErrorObject object`

        A model request failed for a reason other than overload or rate-limiting.

        - `type: "model_request_failed_error"`

        - `message: string`

          Human-readable error description.

        - `retry_status: BetaManagedAgentsRetryStatusRetrying or BetaManagedAgentsRetryStatusExhausted or BetaManagedAgentsRetryStatusTerminal`

          What the client should do next.

          - `BetaManagedAgentsRetryStatusRetrying object`

            The server is retrying automatically. Client should wait; the same error type may fire again as retrying, then once as exhausted when the retry budget runs out.

          - `BetaManagedAgentsRetryStatusExhausted object`

            This turn is dead and the session returns to idle. Client may send a new prompt. User messages that the agent has not yet read stay queued for a later turn. If the session has `async_tools` enabled, it can stay `running` with no time limit. The client can send a new prompt before it goes idle, which can end open tool calls. It can also go idle with `requires_action` if a tool call still waits on the client.

          - `BetaManagedAgentsRetryStatusTerminal object`

            The session encountered a terminal error and will transition to `terminated` state.

      - `BetaManagedAgentsMCPConnectionFailedErrorObject object`

        Failed to connect to an MCP server.

        - `type: "mcp_connection_failed_error"`

        - `mcp_server_name: string`

          Name of the MCP server that failed to connect.

        - `message: string`

          Human-readable error description.

        - `retry_status: BetaManagedAgentsRetryStatusRetrying or BetaManagedAgentsRetryStatusExhausted or BetaManagedAgentsRetryStatusTerminal`

          What the client should do next.

          - `BetaManagedAgentsRetryStatusRetrying object`

            The server is retrying automatically. Client should wait; the same error type may fire again as retrying, then once as exhausted when the retry budget runs out.

          - `BetaManagedAgentsRetryStatusExhausted object`

            This turn is dead and the session returns to idle. Client may send a new prompt. User messages that the agent has not yet read stay queued for a later turn. If the session has `async_tools` enabled, it can stay `running` with no time limit. The client can send a new prompt before it goes idle, which can end open tool calls. It can also go idle with `requires_action` if a tool call still waits on the client.

          - `BetaManagedAgentsRetryStatusTerminal object`

            The session encountered a terminal error and will transition to `terminated` state.

      - `BetaManagedAgentsMCPAuthenticationFailedErrorObject object`

        Authentication to an MCP server failed.

        - `type: "mcp_authentication_failed_error"`

        - `mcp_server_name: string`

          Name of the MCP server that failed authentication.

        - `message: string`

          Human-readable error description.

        - `retry_status: BetaManagedAgentsRetryStatusRetrying or BetaManagedAgentsRetryStatusExhausted or BetaManagedAgentsRetryStatusTerminal`

          What the client should do next.

          - `BetaManagedAgentsRetryStatusRetrying object`

            The server is retrying automatically. Client should wait; the same error type may fire again as retrying, then once as exhausted when the retry budget runs out.

          - `BetaManagedAgentsRetryStatusExhausted object`

            This turn is dead and the session returns to idle. Client may send a new prompt. User messages that the agent has not yet read stay queued for a later turn. If the session has `async_tools` enabled, it can stay `running` with no time limit. The client can send a new prompt before it goes idle, which can end open tool calls. It can also go idle with `requires_action` if a tool call still waits on the client.

          - `BetaManagedAgentsRetryStatusTerminal object`

            The session encountered a terminal error and will transition to `terminated` state.

      - `BetaManagedAgentsBillingErrorObject object`

        The caller's organization or workspace cannot make model requests — out of credits or spend limit reached. Retrying with the same credentials will not succeed; the caller must resolve the billing state.

        - `type: "billing_error"`

        - `message: string`

          Human-readable error description.

        - `retry_status: BetaManagedAgentsRetryStatusRetrying or BetaManagedAgentsRetryStatusExhausted or BetaManagedAgentsRetryStatusTerminal`

          What the client should do next.

          - `BetaManagedAgentsRetryStatusRetrying object`

            The server is retrying automatically. Client should wait; the same error type may fire again as retrying, then once as exhausted when the retry budget runs out.

          - `BetaManagedAgentsRetryStatusExhausted object`

            This turn is dead and the session returns to idle. Client may send a new prompt. User messages that the agent has not yet read stay queued for a later turn. If the session has `async_tools` enabled, it can stay `running` with no time limit. The client can send a new prompt before it goes idle, which can end open tool calls. It can also go idle with `requires_action` if a tool call still waits on the client.

          - `BetaManagedAgentsRetryStatusTerminal object`

            The session encountered a terminal error and will transition to `terminated` state.

      - `BetaManagedAgentsCredentialHostUnreachableErrorObject object`

        An `environment_variable` credential's `auth.networking.allowed_hosts` includes a host the environment's network policy does not permit.

        - `type: "credential_host_unreachable_error"`

        - `credential_id: string`

          ID of the affected credential.

        - `message: string`

          Human-readable error description.

        - `retry_status: BetaManagedAgentsRetryStatusRetrying or BetaManagedAgentsRetryStatusExhausted or BetaManagedAgentsRetryStatusTerminal`

          What the client should do next.

          - `BetaManagedAgentsRetryStatusRetrying object`

            The server is retrying automatically. Client should wait; the same error type may fire again as retrying, then once as exhausted when the retry budget runs out.

          - `BetaManagedAgentsRetryStatusExhausted object`

            This turn is dead and the session returns to idle. Client may send a new prompt. User messages that the agent has not yet read stay queued for a later turn. If the session has `async_tools` enabled, it can stay `running` with no time limit. The client can send a new prompt before it goes idle, which can end open tool calls. It can also go idle with `requires_action` if a tool call still waits on the client.

          - `BetaManagedAgentsRetryStatusTerminal object`

            The session encountered a terminal error and will transition to `terminated` state.

        - `vault_id: string`

          ID of the vault containing the affected credential.

      - `BetaManagedAgentsToolUseLimitReachedErrorObject object`

        The turn stopped at one of two limits on tool use, not because a request failed. One limit is on tool-use rounds (one model response that calls tools, plus running those tools, is one round). The other is on model responses in a row that each request a single tool call and are cut off by the model's output or context limit before the call is complete. None of those calls runs. `message` states the limit that applied. The thread goes idle with `stop_reason: retries_exhausted` (a child thread then terminates); the next `user.message` starts a new turn. If the session has `async_tools` enabled, the thread can stay `running` first. It can also go idle with `requires_action`, without terminating, if a tool call still waits on the client.

        - `type: "tool_use_limit_reached_error"`

        - `message: string`

          Human-readable error description.

        - `retry_status: BetaManagedAgentsRetryStatusRetrying or BetaManagedAgentsRetryStatusExhausted or BetaManagedAgentsRetryStatusTerminal`

          What the client should do next.

          - `BetaManagedAgentsRetryStatusRetrying object`

            The server is retrying automatically. Client should wait; the same error type may fire again as retrying, then once as exhausted when the retry budget runs out.

          - `BetaManagedAgentsRetryStatusExhausted object`

            This turn is dead and the session returns to idle. Client may send a new prompt. User messages that the agent has not yet read stay queued for a later turn. If the session has `async_tools` enabled, it can stay `running` with no time limit. The client can send a new prompt before it goes idle, which can end open tool calls. It can also go idle with `requires_action` if a tool call still waits on the client.

          - `BetaManagedAgentsRetryStatusTerminal object`

            The session encountered a terminal error and will transition to `terminated` state.

      - `BetaManagedAgentsCompactionLimitReachedErrorObject object`

        The turn stopped because the context was compacted the maximum number of times in a row without the model producing a message or a tool call, not because a request failed. The thread goes idle with `stop_reason: retries_exhausted` (a child thread then terminates); the next `user.message` starts a new turn. If the session has `async_tools` enabled, the thread can stay `running` first. It can also go idle with `requires_action`, without terminating, if a tool call still waits on the client.

        - `type: "compaction_limit_reached_error"`

        - `message: string`

          Human-readable error description.

        - `retry_status: BetaManagedAgentsRetryStatusRetrying or BetaManagedAgentsRetryStatusExhausted or BetaManagedAgentsRetryStatusTerminal`

          What the client should do next.

          - `BetaManagedAgentsRetryStatusRetrying object`

            The server is retrying automatically. Client should wait; the same error type may fire again as retrying, then once as exhausted when the retry budget runs out.

          - `BetaManagedAgentsRetryStatusExhausted object`

            This turn is dead and the session returns to idle. Client may send a new prompt. User messages that the agent has not yet read stay queued for a later turn. If the session has `async_tools` enabled, it can stay `running` with no time limit. The client can send a new prompt before it goes idle, which can end open tool calls. It can also go idle with `requires_action` if a tool call still waits on the client.

          - `BetaManagedAgentsRetryStatusTerminal object`

            The session encountered a terminal error and will transition to `terminated` state.

      - `BetaManagedAgentsRepositoryAuthenticationErrorObject object`

        The repository host rejected the credentials, or required credentials and received none.

        - `type: "repository_authentication_error"`

        - `message: string`

          Human-readable error description.

        - `repository_url: string or null`

          URL of the repository that could not be cloned. Null when it could not be identified.

        - `retry_status: BetaManagedAgentsRetryStatusRetrying or BetaManagedAgentsRetryStatusExhausted or BetaManagedAgentsRetryStatusTerminal`

          What the client should do next. Always `retrying`: the session keeps running without the repository.

          - `BetaManagedAgentsRetryStatusRetrying object`

            The server is retrying automatically. Client should wait; the same error type may fire again as retrying, then once as exhausted when the retry budget runs out.

          - `BetaManagedAgentsRetryStatusExhausted object`

            This turn is dead and the session returns to idle. Client may send a new prompt. User messages that the agent has not yet read stay queued for a later turn. If the session has `async_tools` enabled, it can stay `running` with no time limit. The client can send a new prompt before it goes idle, which can end open tool calls. It can also go idle with `requires_action` if a tool call still waits on the client.

          - `BetaManagedAgentsRetryStatusTerminal object`

            The session encountered a terminal error and will transition to `terminated` state.

      - `BetaManagedAgentsRepositoryForbiddenErrorObject object`

        The repository host refused access to the repository.

        - `type: "repository_forbidden_error"`

        - `message: string`

          Human-readable error description.

        - `repository_url: string or null`

          URL of the repository that could not be cloned. Null when it could not be identified.

        - `retry_status: BetaManagedAgentsRetryStatusRetrying or BetaManagedAgentsRetryStatusExhausted or BetaManagedAgentsRetryStatusTerminal`

          What the client should do next. Always `retrying`: the session keeps running without the repository.

          - `BetaManagedAgentsRetryStatusRetrying object`

            The server is retrying automatically. Client should wait; the same error type may fire again as retrying, then once as exhausted when the retry budget runs out.

          - `BetaManagedAgentsRetryStatusExhausted object`

            This turn is dead and the session returns to idle. Client may send a new prompt. User messages that the agent has not yet read stay queued for a later turn. If the session has `async_tools` enabled, it can stay `running` with no time limit. The client can send a new prompt before it goes idle, which can end open tool calls. It can also go idle with `requires_action` if a tool call still waits on the client.

          - `BetaManagedAgentsRetryStatusTerminal object`

            The session encountered a terminal error and will transition to `terminated` state.

      - `BetaManagedAgentsRepositoryNotFoundErrorObject object`

        The repository host reported the repository as not found.

        - `type: "repository_not_found_error"`

        - `message: string`

          Human-readable error description.

        - `repository_url: string or null`

          URL of the repository that could not be cloned. Null when it could not be identified.

        - `retry_status: BetaManagedAgentsRetryStatusRetrying or BetaManagedAgentsRetryStatusExhausted or BetaManagedAgentsRetryStatusTerminal`

          What the client should do next. Always `retrying`: the session keeps running without the repository.

          - `BetaManagedAgentsRetryStatusRetrying object`

            The server is retrying automatically. Client should wait; the same error type may fire again as retrying, then once as exhausted when the retry budget runs out.

          - `BetaManagedAgentsRetryStatusExhausted object`

            This turn is dead and the session returns to idle. Client may send a new prompt. User messages that the agent has not yet read stay queued for a later turn. If the session has `async_tools` enabled, it can stay `running` with no time limit. The client can send a new prompt before it goes idle, which can end open tool calls. It can also go idle with `requires_action` if a tool call still waits on the client.

          - `BetaManagedAgentsRetryStatusTerminal object`

            The session encountered a terminal error and will transition to `terminated` state.

      - `BetaManagedAgentsRepositoryCheckoutErrorObject object`

        The requested branch or commit does not exist in the repository.

        - `type: "repository_checkout_error"`

        - `message: string`

          Human-readable error description.

        - `repository_url: string or null`

          URL of the repository that could not be cloned. Null when it could not be identified.

        - `retry_status: BetaManagedAgentsRetryStatusRetrying or BetaManagedAgentsRetryStatusExhausted or BetaManagedAgentsRetryStatusTerminal`

          What the client should do next. Always `retrying`: the session keeps running without the repository.

          - `BetaManagedAgentsRetryStatusRetrying object`

            The server is retrying automatically. Client should wait; the same error type may fire again as retrying, then once as exhausted when the retry budget runs out.

          - `BetaManagedAgentsRetryStatusExhausted object`

            This turn is dead and the session returns to idle. Client may send a new prompt. User messages that the agent has not yet read stay queued for a later turn. If the session has `async_tools` enabled, it can stay `running` with no time limit. The client can send a new prompt before it goes idle, which can end open tool calls. It can also go idle with `requires_action` if a tool call still waits on the client.

          - `BetaManagedAgentsRetryStatusTerminal object`

            The session encountered a terminal error and will transition to `terminated` state.

      - `BetaManagedAgentsRepositoryCloneErrorObject object`

        The repository could not be cloned.

        - `type: "repository_clone_error"`

        - `message: string`

          Human-readable error description.

        - `repository_url: string or null`

          URL of the repository that could not be cloned. Null when it could not be identified.

        - `retry_status: BetaManagedAgentsRetryStatusRetrying or BetaManagedAgentsRetryStatusExhausted or BetaManagedAgentsRetryStatusTerminal`

          What the client should do next. Always `retrying`: the session keeps running without the repository.

          - `BetaManagedAgentsRetryStatusRetrying object`

            The server is retrying automatically. Client should wait; the same error type may fire again as retrying, then once as exhausted when the retry budget runs out.

          - `BetaManagedAgentsRetryStatusExhausted object`

            This turn is dead and the session returns to idle. Client may send a new prompt. User messages that the agent has not yet read stay queued for a later turn. If the session has `async_tools` enabled, it can stay `running` with no time limit. The client can send a new prompt before it goes idle, which can end open tool calls. It can also go idle with `requires_action` if a tool call still waits on the client.

          - `BetaManagedAgentsRetryStatusTerminal object`

            The session encountered a terminal error and will transition to `terminated` state.

      - `BetaManagedAgentsMediaDownloadFailedErrorObject object`

        The agent went on without an image or document, because its URL could not be downloaded.

        - `type: "media_download_failed_error"`

        - `content_index: number or null`

          The block's zero-based position in that event's `content`. Null when the position is not known.

          format: int32

        - `event_id: string or null`

          The `id` of the event whose `content` holds the block. Null when the event is not known.

        - `message: string`

          Human-readable error description.

        - `retry_status: BetaManagedAgentsRetryStatusRetrying or BetaManagedAgentsRetryStatusExhausted or BetaManagedAgentsRetryStatusTerminal`

          What the client should do next. Always `retrying`: the session keeps running without the content block.

          - `BetaManagedAgentsRetryStatusRetrying object`

            The server is retrying automatically. Client should wait; the same error type may fire again as retrying, then once as exhausted when the retry budget runs out.

          - `BetaManagedAgentsRetryStatusExhausted object`

            This turn is dead and the session returns to idle. Client may send a new prompt. User messages that the agent has not yet read stay queued for a later turn. If the session has `async_tools` enabled, it can stay `running` with no time limit. The client can send a new prompt before it goes idle, which can end open tool calls. It can also go idle with `requires_action` if a tool call still waits on the client.

          - `BetaManagedAgentsRetryStatusTerminal object`

            The session encountered a terminal error and will transition to `terminated` state.

      - `BetaManagedAgentsMediaProcessingFailedErrorObject object`

        The agent went on without an image or document, because its content could not be read.

        - `type: "media_processing_failed_error"`

        - `content_index: number or null`

          The block's zero-based position in that event's `content`. Null when the position is not known.

          format: int32

        - `event_id: string or null`

          The `id` of the event whose `content` holds the block. Null when the event is not known.

        - `message: string`

          Human-readable error description.

        - `retry_status: BetaManagedAgentsRetryStatusRetrying or BetaManagedAgentsRetryStatusExhausted or BetaManagedAgentsRetryStatusTerminal`

          What the client should do next. Always `retrying`: the session keeps running without the content block.

          - `BetaManagedAgentsRetryStatusRetrying object`

            The server is retrying automatically. Client should wait; the same error type may fire again as retrying, then once as exhausted when the retry budget runs out.

          - `BetaManagedAgentsRetryStatusExhausted object`

            This turn is dead and the session returns to idle. Client may send a new prompt. User messages that the agent has not yet read stay queued for a later turn. If the session has `async_tools` enabled, it can stay `running` with no time limit. The client can send a new prompt before it goes idle, which can end open tool calls. It can also go idle with `requires_action` if a tool call still waits on the client.

          - `BetaManagedAgentsRetryStatusTerminal object`

            The session encountered a terminal error and will transition to `terminated` state.

      - `BetaManagedAgentsImageDimensionsTooLargeErrorObject object`

        The agent went on without an image, because its width or height is over the limit. The limit is lower on a model request with many images.

        - `type: "image_dimensions_too_large_error"`

        - `content_index: number or null`

          The block's zero-based position in that event's `content`. Null when the position is not known.

          format: int32

        - `event_id: string or null`

          The `id` of the event whose `content` holds the block. Null when the event is not known.

        - `message: string`

          Human-readable error description.

        - `retry_status: BetaManagedAgentsRetryStatusRetrying or BetaManagedAgentsRetryStatusExhausted or BetaManagedAgentsRetryStatusTerminal`

          What the client should do next. Always `retrying`: the session keeps running without the content block.

          - `BetaManagedAgentsRetryStatusRetrying object`

            The server is retrying automatically. Client should wait; the same error type may fire again as retrying, then once as exhausted when the retry budget runs out.

          - `BetaManagedAgentsRetryStatusExhausted object`

            This turn is dead and the session returns to idle. Client may send a new prompt. User messages that the agent has not yet read stay queued for a later turn. If the session has `async_tools` enabled, it can stay `running` with no time limit. The client can send a new prompt before it goes idle, which can end open tool calls. It can also go idle with `requires_action` if a tool call still waits on the client.

          - `BetaManagedAgentsRetryStatusTerminal object`

            The session encountered a terminal error and will transition to `terminated` state.

      - `BetaManagedAgentsFileNotFoundErrorObject object`

        The agent went on without an image or document, because its File no longer exists or the session cannot access it.

        - `type: "file_not_found_error"`

        - `content_index: number or null`

          The block's zero-based position in that event's `content`. Null when the position is not known.

          format: int32

        - `event_id: string or null`

          The `id` of the event whose `content` holds the block. Null when the event is not known.

        - `message: string`

          Human-readable error description.

        - `retry_status: BetaManagedAgentsRetryStatusRetrying or BetaManagedAgentsRetryStatusExhausted or BetaManagedAgentsRetryStatusTerminal`

          What the client should do next. Always `retrying`: the session keeps running without the content block.

          - `BetaManagedAgentsRetryStatusRetrying object`

            The server is retrying automatically. Client should wait; the same error type may fire again as retrying, then once as exhausted when the retry budget runs out.

          - `BetaManagedAgentsRetryStatusExhausted object`

            This turn is dead and the session returns to idle. Client may send a new prompt. User messages that the agent has not yet read stay queued for a later turn. If the session has `async_tools` enabled, it can stay `running` with no time limit. The client can send a new prompt before it goes idle, which can end open tool calls. It can also go idle with `requires_action` if a tool call still waits on the client.

          - `BetaManagedAgentsRetryStatusTerminal object`

            The session encountered a terminal error and will transition to `terminated` state.

      - `BetaManagedAgentsMediaRejectedErrorObject object`

        The agent went on without an image or document, because a model request was rejected for a cause that has no type of its own. The image or document may be fine.

        - `type: "media_rejected_error"`

        - `content_index: number or null`

          The block's zero-based position in that event's `content`. Null when the position is not known.

          format: int32

        - `event_id: string or null`

          The `id` of the event whose `content` holds the block. Null when the event is not known.

        - `message: string`

          Human-readable error description.

        - `retry_status: BetaManagedAgentsRetryStatusRetrying or BetaManagedAgentsRetryStatusExhausted or BetaManagedAgentsRetryStatusTerminal`

          What the client should do next. Always `retrying`: the session keeps running without the content block.

          - `BetaManagedAgentsRetryStatusRetrying object`

            The server is retrying automatically. Client should wait; the same error type may fire again as retrying, then once as exhausted when the retry budget runs out.

          - `BetaManagedAgentsRetryStatusExhausted object`

            This turn is dead and the session returns to idle. Client may send a new prompt. User messages that the agent has not yet read stay queued for a later turn. If the session has `async_tools` enabled, it can stay `running` with no time limit. The client can send a new prompt before it goes idle, which can end open tool calls. It can also go idle with `requires_action` if a tool call still waits on the client.

          - `BetaManagedAgentsRetryStatusTerminal object`

            The session encountered a terminal error and will transition to `terminated` state.

    - `processed_at: string`

      Timestamp when the error occurred.

      format: date-time

  - `BetaManagedAgentsSessionStatusRescheduledEvent object`

    Indicates the session is recovering from an error state and is rescheduled for execution.

    - `type: "session.status_rescheduled"`

    - `id: string`

      Unique identifier for this event.

    - `processed_at: string`

      Timestamp of status change.

      format: date-time

  - `BetaManagedAgentsSessionStatusRunningEvent object`

    Indicates the session is actively running and the agent is working.

    - `type: "session.status_running"`

    - `id: string`

      Unique identifier for this event.

    - `processed_at: string`

      Timestamp of status change.

      format: date-time

  - `BetaManagedAgentsSessionStatusIdleEvent object`

    Indicates the agent has paused and is awaiting user input.

    - `type: "session.status_idle"`

    - `id: string`

      Unique identifier for this event.

    - `processed_at: string`

      Timestamp of status change.

      format: date-time

    - `stop_details: BetaManagedAgentsSessionRefusalStopDetails or null`

      Structured information about why the session stopped. `null` when there is nothing more to report.

      - `type: "refusal"`

      - `category: "cyber" or "bio" or "frontier_llm" or 3 more or null`

        The policy category that triggered the refusal, or `null` when there is no named category. New values can be added over time.

        - `"cyber"`

        - `"bio"`

        - `"frontier_llm"`

        - `"reasoning_extraction"`

        - `"general_harms"`

        - `"cryptanalysis"`

      - `explanation: string or null`

        Human-readable explanation of the refusal, or `null` when none is available. The wording can change, so do not parse it.

    - `stop_reason: BetaManagedAgentsSessionEndTurn or BetaManagedAgentsSessionRequiresAction or BetaManagedAgentsSessionRetriesExhausted or 2 more`

      - `BetaManagedAgentsSessionEndTurn object`

        The agent completed its turn naturally and is ready for the next user message.

        - `type: "end_turn"`

      - `BetaManagedAgentsSessionRequiresAction object`

        The agent is idle waiting on one or more blocking user-input events (tool confirmation, custom tool result, etc.). Resolving all of them transitions the session back to running. If the session has `async_tools` enabled, it can also go back to running after some of them are resolved, after an accepted `user.message`, or with no input from the client.

        - `type: "requires_action"`

        - `event_ids: array of string`

          The ids of events the agent is blocked on. Resolving fewer than all re-emits `session.status_idle` with the remainder. If the session has `async_tools` enabled, it can go to `running` first, and the next idle event can list other ids. Several idle events can list the same id, so execute each call only once.

      - `BetaManagedAgentsSessionRetriesExhausted object`

        The turn ended because repeated errors exhausted the retry budget or an error escalated to `retry_status: 'exhausted'`.

        - `type: "retries_exhausted"`

      - `BetaManagedAgentsSessionBudgetReached object`

        The agent stopped because the session's tracked list cost reached its budget, or because its usage includes a model with no list price (which the budget cannot measure). Raise the budget to continue — or, if raising is rejected because a model has no list price, remove the budget.

        - `type: "budget_reached"`

      - `BetaManagedAgentsSessionRefusal object`

        The turn ended because the model's response was refused, for example by a safety classifier.

        - `type: "refusal"`

  - `BetaManagedAgentsSessionStatusTerminatedEvent object`

    Indicates the session has terminated, either due to an error or completion.

    - `type: "session.status_terminated"`

    - `id: string`

      Unique identifier for this event.

    - `processed_at: string`

      Timestamp of status change.

      format: date-time

  - `BetaManagedAgentsSessionThreadCreatedEvent object`

    Emitted when a child thread is created. Written to the parent thread's output stream so clients observing the session see child creation.

    - `type: "session.thread_created"`

    - `id: string`

      Unique identifier for this event.

    - `agent_name: string`

      Name of the callable agent the thread runs.

    - `processed_at: string`

      Timestamp when the thread was created.

      format: date-time

    - `session_thread_id: string`

      Public `sthr_` ID of the newly created thread.

    - `workflow_run_id: string or null`

      Identifier of the workflow run that created the thread, or `null` for any other thread.

  - `BetaManagedAgentsSpanOutcomeEvaluationStartEvent object`

    Emitted when an outcome evaluation cycle begins.

    - `type: "span.outcome_evaluation_start"`

    - `id: string`

      Unique identifier for this event.

    - `iteration: number`

      0-indexed revision cycle. 0 is the first evaluation; 1 is the re-evaluation after the first revision; etc.

      format: int32

    - `outcome_id: string`

      The `outc_` ID of the outcome being evaluated.

    - `processed_at: string`

      Timestamp when outcome evaluation started.

      format: date-time

  - `BetaManagedAgentsSpanOutcomeEvaluationEndEvent object`

    Emitted when an outcome evaluation cycle completes. Carries the verdict and aggregate token usage. A verdict of `needs_revision` means another evaluation cycle follows; `satisfied`, `max_iterations_reached`, `failed`, or `interrupted` are terminal — no further evaluation cycles follow.

    - `type: "span.outcome_evaluation_end"`

    - `id: string`

      Unique identifier for this event.

    - `explanation: string`

      Human-readable explanation of the verdict. For `needs_revision`, describes which criteria failed and why.

    - `iteration: number`

      0-indexed revision cycle, matching the corresponding `span.outcome_evaluation_start`.

      format: int32

    - `outcome_evaluation_start_id: string`

      The id of the corresponding `span.outcome_evaluation_start` event.

    - `outcome_id: string`

      The `outc_` ID of the outcome being evaluated.

    - `processed_at: string`

      Timestamp when outcome evaluation ended.

      format: date-time

    - `result: string`

      Evaluation verdict. 'satisfied': criteria met, session goes idle. 'needs_revision': criteria not met, another revision cycle follows. 'max_iterations_reached': evaluation budget exhausted with criteria still unmet — one final acknowledgment turn follows before the session goes idle, but no further evaluation runs. 'failed': grader determined the rubric does not apply to the deliverables. 'interrupted': user sent an interrupt while evaluation was in progress.

    - `usage: BetaManagedAgentsSpanModelUsage`

      Aggregate token usage for this evaluation cycle. Sums across all grader model requests within the cycle.

      - `cache_creation_input_tokens: number`

        Tokens used to create prompt cache in this request.

        format: int32

      - `cache_read_input_tokens: number`

        Tokens read from prompt cache in this request.

        format: int32

      - `input_tokens: number`

        Input tokens consumed by this request.

        format: int32

      - `output_tokens: number`

        Output tokens generated by this request.

        format: int32

      - `speed: optional "standard" or "fast" or null`

        Inference speed tier this request actually ran at. Mirrors `usage.speed` on /v1/messages. Only present when the fast-mode beta is active.

        - `"standard"`

        - `"fast"`

  - `BetaManagedAgentsSpanModelRequestStartEvent object`

    Emitted when a model request is initiated by the agent.

    - `type: "span.model_request_start"`

    - `id: string`

      Unique identifier for this event.

    - `processed_at: string`

      Timestamp when the model request started.

      format: date-time

  - `BetaManagedAgentsSpanModelRequestEndEvent object`

    Emitted when a model request completes.

    - `type: "span.model_request_end"`

    - `id: string`

      Unique identifier for this event.

    - `is_error: boolean or null`

      Whether the model request resulted in an error.

    - `model_request_start_id: string`

      The id of the corresponding `span.model_request_start` event.

    - `model_usage: BetaManagedAgentsSpanModelUsage`

      Token usage for this model request.

    - `processed_at: string`

      Timestamp when the model request completed.

      format: date-time

  - `BetaManagedAgentsSpanOutcomeEvaluationOngoingEvent object`

    Periodic heartbeat emitted while an outcome evaluation cycle is in progress. Distinguishes 'evaluation is actively running' from 'evaluation is stuck' between the corresponding `span.outcome_evaluation_start` and `span.outcome_evaluation_end` events.

    - `type: "span.outcome_evaluation_ongoing"`

    - `id: string`

      Unique identifier for this event.

    - `iteration: number`

      0-indexed revision cycle, matching the corresponding `span.outcome_evaluation_start`.

      format: int32

    - `outcome_id: string`

      The `outc_` ID of the outcome being evaluated.

    - `processed_at: string`

      Timestamp when this heartbeat was emitted.

      format: date-time

  - `BetaManagedAgentsUserDefineOutcomeEvent object`

    Echo of a `user.define_outcome` input event. Carries the server-generated `outcome_id` that subsequent `span.outcome_evaluation_*` events reference.

    - `type: "user.define_outcome"`

    - `id: string`

      Unique identifier for this event.

    - `description: string`

      What the agent should produce. Copied from the input event.

    - `max_iterations: number or null`

      Evaluate-then-revise cycles before giving up. Default 3, max 20.

      format: int32

    - `outcome_id: string`

      Server-generated `outc_` ID for this outcome. Referenced by `span.outcome_evaluation_*` events and the session's `outcome_evaluations` list.

    - `processed_at: string`

      Timestamp when the outcome was accepted.

      format: date-time

    - `rubric: BetaManagedAgentsFileRubric or BetaManagedAgentsTextRubric`

      How to grade the outcome. File rubrics are currently resolved to their text content; clients should handle both variants.

      - `BetaManagedAgentsFileRubric object`

        Rubric referenced by a file uploaded via the Files API.

        - `type: "file"`

        - `file_id: string`

          ID of the rubric file.

      - `BetaManagedAgentsTextRubric object`

        Rubric content provided inline as text.

        - `type: "text"`

        - `content: string`

          Rubric content. Plain text or markdown — the grader treats it as freeform text.

  - `BetaManagedAgentsSessionDeletedEvent object`

    Emitted when a session has been deleted. Terminates any active event stream — no further events will be emitted for this session.

    - `type: "session.deleted"`

    - `id: string`

      Unique identifier for this event.

    - `processed_at: string`

      Timestamp when the session was deleted.

      format: date-time

  - `BetaManagedAgentsSessionThreadStatusRunningEvent object`

    A session thread has begun executing. Emitted on the thread's own stream and cross-posted to the primary stream for child threads.

    - `type: "session.thread_status_running"`

    - `id: string`

      Unique identifier for this event.

    - `agent_name: string`

      Name of the agent the thread runs.

    - `processed_at: string`

      Timestamp of the status transition.

      format: date-time

    - `session_thread_id: string`

      Public sthr_ ID of the thread that started running.

  - `BetaManagedAgentsSessionThreadStatusIdleEvent object`

    A session thread has yielded and is awaiting input. Emitted on the thread's own stream and cross-posted to the primary stream for child threads.

    - `type: "session.thread_status_idle"`

    - `id: string`

      Unique identifier for this event.

    - `agent_name: string`

      Name of the agent the thread runs.

    - `processed_at: string`

      Timestamp of the status transition.

      format: date-time

    - `session_thread_id: string`

      Public sthr_ ID of the thread that went idle.

    - `stop_details: BetaManagedAgentsSessionRefusalStopDetails or null`

      Structured information about why the thread stopped. `null` when there is nothing more to report.

    - `stop_reason: BetaManagedAgentsSessionEndTurn or BetaManagedAgentsSessionRequiresAction or BetaManagedAgentsSessionRetriesExhausted or 2 more`

      - `BetaManagedAgentsSessionEndTurn object`

        The agent completed its turn naturally and is ready for the next user message.

      - `BetaManagedAgentsSessionRequiresAction object`

        The agent is idle waiting on one or more blocking user-input events (tool confirmation, custom tool result, etc.). Resolving all of them transitions the session back to running. If the session has `async_tools` enabled, it can also go back to running after some of them are resolved, after an accepted `user.message`, or with no input from the client.

      - `BetaManagedAgentsSessionRetriesExhausted object`

        The turn ended because repeated errors exhausted the retry budget or an error escalated to `retry_status: 'exhausted'`.

      - `BetaManagedAgentsSessionBudgetReached object`

        The agent stopped because the session's tracked list cost reached its budget, or because its usage includes a model with no list price (which the budget cannot measure). Raise the budget to continue — or, if raising is rejected because a model has no list price, remove the budget.

      - `BetaManagedAgentsSessionRefusal object`

        The turn ended because the model's response was refused, for example by a safety classifier.

  - `BetaManagedAgentsSessionThreadStatusTerminatedEvent object`

    A session thread has terminated and will accept no further input. Emitted on the thread's own stream and cross-posted to the primary stream for child threads.

    - `type: "session.thread_status_terminated"`

    - `id: string`

      Unique identifier for this event.

    - `agent_name: string`

      Name of the agent the thread runs.

    - `processed_at: string`

      Timestamp of the status transition.

      format: date-time

    - `session_thread_id: string`

      Public sthr_ ID of the thread that terminated.

  - `BetaManagedAgentsUserToolResultEvent object`

    Event sent by the client providing the result of an agent-toolset tool execution. Only valid on `self_hosted` environments, where sandbox-routed tools are executed by the client rather than the server.

    - `type: "user.tool_result"`

    - `id: string`

      Unique identifier for this event.

    - `tool_use_id: string`

      The id of the `agent.tool_use` event this result corresponds to, which can be found in the last `session.status_idle` [event's](https://platform.claude.com/docs/en/api/beta/sessions/events/list?sdk=http#beta_managed_agents_session_requires_action.event_ids) `stop_reason.event_ids` field. If the session has `async_tools` enabled, the session may never enter the idle state, so watch for `agent.tool_use` events and not session status. Run a call only if its `evaluated_permission` is `allow`, or after a `user.tool_confirmation` allows it.

    - `content: optional array of BetaManagedAgentsTextBlock or BetaManagedAgentsImageBlock or BetaManagedAgentsDocumentBlock or BetaManagedAgentsSearchResultBlock`

      The result content returned by the tool.

      - `BetaManagedAgentsTextBlock object`

        Regular text content.

      - `BetaManagedAgentsImageBlock object`

        Image content specified directly as base64 data or as a reference via a URL.

      - `BetaManagedAgentsDocumentBlock object`

        Document content, either specified directly as base64 data, as text, or as a reference via a URL.

      - `BetaManagedAgentsSearchResultBlock object`

        A block containing a web search result.

    - `is_error: optional boolean or null`

      Whether the tool execution resulted in an error.

    - `processed_at: optional string or null`

      Timestamp when this result was processed.

      format: date-time

    - `session_thread_id: optional string or null`

      Set by the server to the subagent thread this result was routed to. Omitted when it was routed to the primary thread.

  - `BetaManagedAgentsSessionThreadStatusRescheduledEvent object`

    A session thread hit a transient error and is retrying automatically. Emitted on the thread's own stream and cross-posted to the primary stream for child threads.

    - `type: "session.thread_status_rescheduled"`

    - `id: string`

      Unique identifier for this event.

    - `agent_name: string`

      Name of the agent the thread runs.

    - `processed_at: string`

      Timestamp of the status transition.

      format: date-time

    - `session_thread_id: string`

      Public sthr_ ID of the thread that is retrying.

  - `BetaManagedAgentsSessionUpdatedEvent object`

    Emitted when an UpdateSession request changed at least one field. Carries only the fields that changed; absent fields were not part of the update. The new configuration applies from the next turn.

    - `type: "session.updated"`

    - `id: string`

      Unique identifier for this event.

    - `processed_at: string`

      Timestamp when the update was applied.

      format: date-time

    - `agent: optional BetaManagedAgentsSessionAgent or null`

      The session's effective agent configuration after the update. Present only when the update changed `agent` (tools or mcp_servers); when present it is the full materialised snapshot, not a diff.

      - `type: "agent"`

      - `id: string`

      - `description: string or null`

      - `execution_identity: BetaManagedAgentsExecutionIdentity`

        Execution principal snapshotted from the agent at session creation. Always present; `{"type": "service_account"}` when runs carry no customer-named principal.

        - `BetaManagedAgentsAWSRoleExecutionIdentity object`

          An AWS IAM role principal as returned in API responses.

          - `type: "aws_role"`

          - `role_arn: string`

            The IAM role's ARN.

        - `BetaManagedAgentsServiceAccountExecutionIdentity object`

          The Anthropic-managed service account as returned in API responses.

          - `type: "service_account"`

      - `mcp_servers: array of BetaManagedAgentsMCPServerURLDefinition`

        - `type: "url"`

        - `name: string`

        - `url: string`

      - `model: BetaManagedAgentsModelConfig`

        Model identifier and configuration.

        - `id: BetaManagedAgentsModel`

          The model that will power your agent.

          See [models](https://docs.anthropic.com/en/docs/models-overview) for additional details and options.

          - `"claude-opus-5-6"`

            Powerful intelligence for coding, knowledge work, and long-running agents

          - `"claude-sonnet-5-6"`

            Efficient model for coding and agents

          - `"claude-fable-5-2"`

            Built for the most ambitious work in coding, enterprise workflows, and the sciences

          - `"claude-haiku-5-5"`

            Fastest model for high-volume, real-time tasks

          - `"claude-sonnet-5-5"`

            Efficient model for coding and agents

          - `"claude-opus-5-5"`

            Powerful intelligence for coding, knowledge work, and long-running agents

          - `"claude-fable-5-1"`

            Frontier intelligence for ambitious tasks across coding, scientific discovery, and enterprise workflows

          - `"claude-sonnet-5"`

            Efficient model for coding and agents

          - `"claude-fable-5"`

            Next generation of intelligence for the hardest knowledge work and coding problems

          - `"claude-opus-5"`

            Powerful intelligence for long-running agents and coding

          - `"claude-opus-4-8"`

            Powerful intelligence for long-running agents and coding

          - `"claude-opus-4-7"`

            Powerful intelligence for long-running agents and coding

          - `"claude-opus-4-6"`

            Powerful intelligence for long-running agents and coding

          - `"claude-sonnet-4-6"`

            Best combination of speed and intelligence

          - `"claude-haiku-4-5"`

          - `"claude-haiku-4-5-20251001"`

          - `"claude-opus-4-5"`

            **Deprecated**: Will reach end-of-life on January 22, 2027. Please migrate to claude-opus-5-5. Visit https://docs.anthropic.com/en/docs/resources/model-deprecations for more information.

            Powerful intelligence for long-running agents and coding

          - `"claude-opus-4-5-20251101"`

            **Deprecated**: Will reach end-of-life on January 22, 2027. Please migrate to claude-opus-5-5. Visit https://docs.anthropic.com/en/docs/resources/model-deprecations for more information.

            Powerful intelligence for long-running agents and coding

          - `string`

        - `effort: optional BetaManagedAgentsEffortLow or BetaManagedAgentsEffortMedium or BetaManagedAgentsEffortHigh or 2 more`

          How hard Claude works on each inference call. One of `low`, `medium`, `high`, `xhigh`, `max`. Always present; resolved to the per-model default at save time when not supplied.

          - `BetaManagedAgentsEffortLow object`

            Low effort. Favors latency over reasoning depth.

            - `type: "low"`

          - `BetaManagedAgentsEffortMedium object`

            Medium effort. Balances latency and reasoning depth.

            - `type: "medium"`

          - `BetaManagedAgentsEffortHigh object`

            High effort. Favors reasoning depth.

            - `type: "high"`

          - `BetaManagedAgentsEffortXHigh object`

            Extra-high effort. Not all models accept this level.

            - `type: "xhigh"`

          - `BetaManagedAgentsEffortMax object`

            Maximum effort. Favors reasoning depth over latency.

            - `type: "max"`

        - `inference_geo: optional string`

          Geographic region for model inference. When unset, requests fall through to the workspace's default_inference_geo.

        - `speed: optional "standard" or "fast"`

          Inference speed mode. `fast` provides significantly faster output token generation at premium pricing. Defaults to `standard`. Not all models support `fast`; invalid combinations are rejected at create time.

          - `"standard"`

          - `"fast"`

      - `multiagent: BetaManagedAgentsSessionMultiagent or null`

        Resolved multiagent orchestration configuration. Null when the agent is single-threaded.

        - `BetaManagedAgentsSessionMultiagentCoordinator object`

          Resolved coordinator topology with full agent definitions for each roster member.

          - `type: "coordinator"`

          - `agents: array of BetaManagedAgentsSessionThreadAgent or BetaManagedAgentsAdvisor`

            Full `agent` definitions the coordinator may spawn as session threads.

            - `BetaManagedAgentsSessionThreadAgent object`

              Resolved `agent` definition for a single `session_thread`. Snapshot of the agent at thread creation time. The multiagent roster is not repeated here; read it from `Session.agent`.

              - `type: "agent"`

              - `id: string`

              - `description: string or null`

              - `execution_identity: BetaManagedAgentsExecutionIdentity`

                Execution principal snapshotted from the agent at session creation. Always present; `{"type": "service_account"}` when runs carry no customer-named principal.

              - `mcp_servers: array of BetaManagedAgentsMCPServerURLDefinition`

                - `type: "url"`

                - `name: string`

                - `url: string`

              - `model: BetaManagedAgentsModelConfig`

                Model identifier and configuration.

              - `name: string`

              - `skills: array of BetaManagedAgentsAnthropicSkill or BetaManagedAgentsCustomSkill`

                - `BetaManagedAgentsAnthropicSkill object`

                  A resolved Anthropic-managed skill.

                  - `type: "anthropic"`

                  - `skill_id: string`

                  - `version: string`

                - `BetaManagedAgentsCustomSkill object`

                  A resolved user-created custom skill.

                  - `type: "custom"`

                  - `skill_id: string`

                  - `version: string`

              - `system: string or null`

              - `tools: array of BetaManagedAgentsAgentToolset20260401 or BetaManagedAgentsMCPToolset or BetaManagedAgentsCustomTool`

                - `BetaManagedAgentsAgentToolset20260401 object`

                  - `type: "agent_toolset_20260401"`

                  - `configs: array of BetaManagedAgentsAgentToolConfig`

                    - `BetaManagedAgentsBashToolConfig object`

                      Configuration for the bash tool.

                      - `type: "bash"`

                      - `enabled: boolean`

                      - `name: "bash"`

                      - `permission_policy: BetaManagedAgentsAlwaysAllowPolicy or BetaManagedAgentsAlwaysAskPolicy or BetaManagedAgentsAutoPolicy`

                        Permission policy for tool execution.

                        - `BetaManagedAgentsAlwaysAllowPolicy object`

                          Tool calls are automatically approved without user confirmation.

                          - `type: "always_allow"`

                        - `BetaManagedAgentsAlwaysAskPolicy object`

                          Tool calls require user confirmation before execution.

                          - `type: "always_ask"`

                        - `BetaManagedAgentsAutoPolicy object`

                          The server decides each tool call individually: it judges, from the tool, its input, and the session content so far, whether the call is safe to execute or high-risk, and evaluates it to allow when judged safe and to deny when judged high-risk. A call the server cannot reach a judgement on evaluates to ask, or for some causes to deny, for example when the organization is out of credits or has reached a spend limit.

                          - `type: "auto"`

                    - `BetaManagedAgentsEditToolConfig object`

                      Configuration for the edit tool.

                      - `type: "edit"`

                      - `enabled: boolean`

                      - `name: "edit"`

                      - `permission_policy: BetaManagedAgentsAlwaysAllowPolicy or BetaManagedAgentsAlwaysAskPolicy or BetaManagedAgentsAutoPolicy`

                        Permission policy for tool execution.

                        - `BetaManagedAgentsAlwaysAllowPolicy object`

                          Tool calls are automatically approved without user confirmation.

                        - `BetaManagedAgentsAlwaysAskPolicy object`

                          Tool calls require user confirmation before execution.

                        - `BetaManagedAgentsAutoPolicy object`

                          The server decides each tool call individually: it judges, from the tool, its input, and the session content so far, whether the call is safe to execute or high-risk, and evaluates it to allow when judged safe and to deny when judged high-risk. A call the server cannot reach a judgement on evaluates to ask, or for some causes to deny, for example when the organization is out of credits or has reached a spend limit.

                    - `BetaManagedAgentsReadToolConfig object`

                      Configuration for the read tool.

                      - `type: "read"`

                      - `enabled: boolean`

                      - `name: "read"`

                      - `permission_policy: BetaManagedAgentsAlwaysAllowPolicy or BetaManagedAgentsAlwaysAskPolicy or BetaManagedAgentsAutoPolicy`

                        Permission policy for tool execution.

                        - `BetaManagedAgentsAlwaysAllowPolicy object`

                          Tool calls are automatically approved without user confirmation.

                        - `BetaManagedAgentsAlwaysAskPolicy object`

                          Tool calls require user confirmation before execution.

                        - `BetaManagedAgentsAutoPolicy object`

                          The server decides each tool call individually: it judges, from the tool, its input, and the session content so far, whether the call is safe to execute or high-risk, and evaluates it to allow when judged safe and to deny when judged high-risk. A call the server cannot reach a judgement on evaluates to ask, or for some causes to deny, for example when the organization is out of credits or has reached a spend limit.

                    - `BetaManagedAgentsWriteToolConfig object`

                      Configuration for the write tool.

                      - `type: "write"`

                      - `enabled: boolean`

                      - `name: "write"`

                      - `permission_policy: BetaManagedAgentsAlwaysAllowPolicy or BetaManagedAgentsAlwaysAskPolicy or BetaManagedAgentsAutoPolicy`

                        Permission policy for tool execution.

                        - `BetaManagedAgentsAlwaysAllowPolicy object`

                          Tool calls are automatically approved without user confirmation.

                        - `BetaManagedAgentsAlwaysAskPolicy object`

                          Tool calls require user confirmation before execution.

                        - `BetaManagedAgentsAutoPolicy object`

                          The server decides each tool call individually: it judges, from the tool, its input, and the session content so far, whether the call is safe to execute or high-risk, and evaluates it to allow when judged safe and to deny when judged high-risk. A call the server cannot reach a judgement on evaluates to ask, or for some causes to deny, for example when the organization is out of credits or has reached a spend limit.

                    - `BetaManagedAgentsGlobToolConfig object`

                      Configuration for the glob tool.

                      - `type: "glob"`

                      - `enabled: boolean`

                      - `name: "glob"`

                      - `permission_policy: BetaManagedAgentsAlwaysAllowPolicy or BetaManagedAgentsAlwaysAskPolicy or BetaManagedAgentsAutoPolicy`

                        Permission policy for tool execution.

                        - `BetaManagedAgentsAlwaysAllowPolicy object`

                          Tool calls are automatically approved without user confirmation.

                        - `BetaManagedAgentsAlwaysAskPolicy object`

                          Tool calls require user confirmation before execution.

                        - `BetaManagedAgentsAutoPolicy object`

                          The server decides each tool call individually: it judges, from the tool, its input, and the session content so far, whether the call is safe to execute or high-risk, and evaluates it to allow when judged safe and to deny when judged high-risk. A call the server cannot reach a judgement on evaluates to ask, or for some causes to deny, for example when the organization is out of credits or has reached a spend limit.

                    - `BetaManagedAgentsGrepToolConfig object`

                      Configuration for the grep tool.

                      - `type: "grep"`

                      - `enabled: boolean`

                      - `name: "grep"`

                      - `permission_policy: BetaManagedAgentsAlwaysAllowPolicy or BetaManagedAgentsAlwaysAskPolicy or BetaManagedAgentsAutoPolicy`

                        Permission policy for tool execution.

                        - `BetaManagedAgentsAlwaysAllowPolicy object`

                          Tool calls are automatically approved without user confirmation.

                        - `BetaManagedAgentsAlwaysAskPolicy object`

                          Tool calls require user confirmation before execution.

                        - `BetaManagedAgentsAutoPolicy object`

                          The server decides each tool call individually: it judges, from the tool, its input, and the session content so far, whether the call is safe to execute or high-risk, and evaluates it to allow when judged safe and to deny when judged high-risk. A call the server cannot reach a judgement on evaluates to ask, or for some causes to deny, for example when the organization is out of credits or has reached a spend limit.

                    - `BetaManagedAgentsWebFetchToolConfig object`

                      Configuration for the web_fetch tool.

                      - `type: "web_fetch"`

                      - `enabled: boolean`

                      - `name: "web_fetch"`

                      - `permission_policy: BetaManagedAgentsAlwaysAllowPolicy or BetaManagedAgentsAlwaysAskPolicy or BetaManagedAgentsAutoPolicy`

                        Permission policy for tool execution.

                        - `BetaManagedAgentsAlwaysAllowPolicy object`

                          Tool calls are automatically approved without user confirmation.

                        - `BetaManagedAgentsAlwaysAskPolicy object`

                          Tool calls require user confirmation before execution.

                        - `BetaManagedAgentsAutoPolicy object`

                          The server decides each tool call individually: it judges, from the tool, its input, and the session content so far, whether the call is safe to execute or high-risk, and evaluates it to allow when judged safe and to deny when judged high-risk. A call the server cannot reach a judgement on evaluates to ask, or for some causes to deny, for example when the organization is out of credits or has reached a spend limit.

                      - `url_sources: BetaManagedAgentsWebFetchURLSources or null`

                        Which sources contribute URLs the tool may fetch, always in the object form. Null when not set, which allows every source.

                        - `client_tool_results: BetaManagedAgentsWebFetchURLSourceToolFilter or null`

                          Which custom tools' results contribute URLs that may be fetched. Null when not set, which allows every custom tool's results.

                          - `BetaManagedAgentsWebFetchURLSourceAll object`

                            Every URL from this source may be fetched. This is the default.

                            - `type: "all"`

                          - `BetaManagedAgentsWebFetchURLSourceNone object`

                            This source contributes no URLs that may be fetched.

                            - `type: "none"`

                          - `BetaManagedAgentsWebFetchURLSourceOnly object`

                            Only the named tools' results contribute URLs that may be fetched.

                            - `type: "only"`

                            - `tools: array of BetaManagedAgentsWebFetchURLSourceToolReference`

                              The tools whose results contribute. Between 1 and 128 entries, each with a different name. An empty list is rejected; use "none" to allow no tool's results.

                              - `type: "tool_reference"`

                                Must be "tool_reference".

                              - `name: string`

                                Name of the tool. Compared exactly, so upper and lower case letters are different.

                                minLength: 1, maxLength: 128

                          - `BetaManagedAgentsWebFetchURLSourceExcept object`

                            Every tool's results contribute URLs that may be fetched, except the named tools' results.

                            - `type: "except"`

                            - `tools: array of BetaManagedAgentsWebFetchURLSourceToolReference`

                              The tools whose results do not contribute. Between 1 and 128 entries, each with a different name. An empty list is rejected; use "all" to leave out no tool's results.

                              - `type: "tool_reference"`

                                Must be "tool_reference".

                              - `name: string`

                                Name of the tool. Compared exactly, so upper and lower case letters are different.

                                minLength: 1, maxLength: 128

                        - `server_tool_results: BetaManagedAgentsWebFetchURLSourceToolFilter or null`

                          Which of the web_search and web_fetch tools' results contribute URLs that may be fetched. Null when not set, which allows both.

                        - `user_input: BetaManagedAgentsWebFetchURLSourceUserInput or null`

                          Whether URLs in the text of user messages may be fetched. Null when not set, which allows them.

                          - `BetaManagedAgentsWebFetchURLSourceAll object`

                            Every URL from this source may be fetched. This is the default.

                          - `BetaManagedAgentsWebFetchURLSourceNone object`

                            This source contributes no URLs that may be fetched.

                      - `allowed_domains: optional array of string`

                      - `blocked_domains: optional array of string`

                      - `max_content_tokens: optional number or null`

                        format: int32

                    - `BetaManagedAgentsWebSearchToolConfig object`

                      Configuration for the web_search tool.

                      - `type: "web_search"`

                      - `enabled: boolean`

                      - `name: "web_search"`

                      - `permission_policy: BetaManagedAgentsAlwaysAllowPolicy or BetaManagedAgentsAlwaysAskPolicy or BetaManagedAgentsAutoPolicy`

                        Permission policy for tool execution.

                        - `BetaManagedAgentsAlwaysAllowPolicy object`

                          Tool calls are automatically approved without user confirmation.

                        - `BetaManagedAgentsAlwaysAskPolicy object`

                          Tool calls require user confirmation before execution.

                        - `BetaManagedAgentsAutoPolicy object`

                          The server decides each tool call individually: it judges, from the tool, its input, and the session content so far, whether the call is safe to execute or high-risk, and evaluates it to allow when judged safe and to deny when judged high-risk. A call the server cannot reach a judgement on evaluates to ask, or for some causes to deny, for example when the organization is out of credits or has reached a spend limit.

                      - `allowed_domains: optional array of string`

                      - `blocked_domains: optional array of string`

                      - `user_location: optional BetaManagedAgentsUserLocation or null`

                        Approximate user location for search result localization.

                        - `type: "approximate"`

                          Location precision. Only "approximate" is supported.

                        - `city: optional string or null`

                          City name.

                          minLength: 1, maxLength: 255

                        - `country: optional string or null`

                          Two-letter ISO 3166-1 country code, uppercase.

                          pattern: ^[A-Z]{2}$

                        - `region: optional string or null`

                          Region or state name.

                          minLength: 1, maxLength: 255

                        - `timezone: optional string or null`

                          IANA timezone identifier, e.g. "America/Los_Angeles".

                          minLength: 1, maxLength: 255

                  - `default_config: BetaManagedAgentsAgentToolsetDefaultConfig`

                    Resolved default configuration for agent tools.

                    - `enabled: boolean`

                    - `permission_policy: BetaManagedAgentsAlwaysAllowPolicy or BetaManagedAgentsAlwaysAskPolicy or BetaManagedAgentsAutoPolicy`

                      Permission policy for tool execution.

                      - `BetaManagedAgentsAlwaysAllowPolicy object`

                        Tool calls are automatically approved without user confirmation.

                      - `BetaManagedAgentsAlwaysAskPolicy object`

                        Tool calls require user confirmation before execution.

                      - `BetaManagedAgentsAutoPolicy object`

                        The server decides each tool call individually: it judges, from the tool, its input, and the session content so far, whether the call is safe to execute or high-risk, and evaluates it to allow when judged safe and to deny when judged high-risk. A call the server cannot reach a judgement on evaluates to ask, or for some causes to deny, for example when the organization is out of credits or has reached a spend limit.

                - `BetaManagedAgentsMCPToolset object`

                  - `type: "mcp_toolset"`

                  - `configs: array of BetaManagedAgentsMCPToolConfig`

                    - `enabled: boolean`

                    - `name: string`

                    - `permission_policy: BetaManagedAgentsAlwaysAllowPolicy or BetaManagedAgentsAlwaysAskPolicy or BetaManagedAgentsAutoPolicy`

                      Permission policy for tool execution.

                      - `BetaManagedAgentsAlwaysAllowPolicy object`

                        Tool calls are automatically approved without user confirmation.

                      - `BetaManagedAgentsAlwaysAskPolicy object`

                        Tool calls require user confirmation before execution.

                      - `BetaManagedAgentsAutoPolicy object`

                        The server decides each tool call individually: it judges, from the tool, its input, and the session content so far, whether the call is safe to execute or high-risk, and evaluates it to allow when judged safe and to deny when judged high-risk. A call the server cannot reach a judgement on evaluates to ask, or for some causes to deny, for example when the organization is out of credits or has reached a spend limit.

                  - `default_config: BetaManagedAgentsMCPToolsetDefaultConfig`

                    Resolved default configuration for all tools from an MCP server.

                    - `enabled: boolean`

                    - `permission_policy: BetaManagedAgentsAlwaysAllowPolicy or BetaManagedAgentsAlwaysAskPolicy or BetaManagedAgentsAutoPolicy`

                      Permission policy for tool execution.

                      - `BetaManagedAgentsAlwaysAllowPolicy object`

                        Tool calls are automatically approved without user confirmation.

                      - `BetaManagedAgentsAlwaysAskPolicy object`

                        Tool calls require user confirmation before execution.

                      - `BetaManagedAgentsAutoPolicy object`

                        The server decides each tool call individually: it judges, from the tool, its input, and the session content so far, whether the call is safe to execute or high-risk, and evaluates it to allow when judged safe and to deny when judged high-risk. A call the server cannot reach a judgement on evaluates to ask, or for some causes to deny, for example when the organization is out of credits or has reached a spend limit.

                  - `mcp_server_name: string`

                - `BetaManagedAgentsCustomTool object`

                  A custom tool as returned in API responses.

                  - `type: "custom"`

                  - `description: string`

                  - `input_schema: BetaManagedAgentsCustomToolInputSchema`

                    JSON Schema for custom tool input parameters.

                    - `type: "object"`

                    - `properties: optional map[unknown] or null`

                    - `required: optional array of string or null`

                  - `name: string`

                  - `permission_policy: optional BetaManagedAgentsAlwaysAllowPolicy or BetaManagedAgentsAlwaysAskPolicy or BetaManagedAgentsAutoPolicy`

                    Permission policy for this tool. Can be absent when none was set, which means always_allow.

                    - `BetaManagedAgentsAlwaysAllowPolicy object`

                      Tool calls are automatically approved without user confirmation.

                    - `BetaManagedAgentsAlwaysAskPolicy object`

                      Tool calls require user confirmation before execution.

                    - `BetaManagedAgentsAutoPolicy object`

                      The server decides each tool call individually: it judges, from the tool, its input, and the session content so far, whether the call is safe to execute or high-risk, and evaluates it to allow when judged safe and to deny when judged high-risk. A call the server cannot reach a judgement on evaluates to ask, or for some causes to deny, for example when the organization is out of credits or has reached a spend limit.

              - `version: number`

                format: int32

            - `BetaManagedAgentsAdvisor object`

              Platform advisor roster entry: a model the session's primary thread may consult mid-turn.

              - `type: "advisor"`

              - `model: string`

                The advisor model id.

        - `BetaManagedAgentsSessionMultiagent20261001 object`

          Resolved multiagent configuration with three members, as copied to the `session` at creation.

          - `type: "multiagent_20261001"`

          - `advisor: BetaManagedAgentsMultiagentAdvisor`

            Whether the session's primary thread can consult an advisor model.

            - `BetaManagedAgentsMultiagentAdvisorEnabled object`

              The session's primary thread can consult `model` mid-turn.

              - `type: "enabled"`

              - `model: string`

                The advisor model id.

            - `BetaManagedAgentsMultiagentAdvisorDisabled object`

              The agent has no advisor.

              - `type: "disabled"`

          - `subagents: BetaManagedAgentsSessionMultiagentSubagents`

            Whether the agent can spawn session threads.

            - `BetaManagedAgentsSessionMultiagentSubagentsEnabled object`

              The agent can spawn session threads.

              - `type: "enabled"`

              - `inline_agents: BetaManagedAgentsMultiagentInlineAgents`

                Whether the agent can define inline agents, which are not saved, when it spawns session threads.

                - `BetaManagedAgentsMultiagentInlineAgentsEnabled object`

                  The agent can define inline agents.

                  - `type: "enabled"`

                - `BetaManagedAgentsMultiagentInlineAgentsDisabled object`

                  The agent cannot define inline agents.

                  - `type: "disabled"`

              - `predefined_agents: array of BetaManagedAgentsSessionThreadAgent`

                Full `agent` definitions of the predefined agents, which are saved agents that this agent can spawn as session threads.

                - `type: "agent"`

                - `id: string`

                - `description: string or null`

                - `execution_identity: BetaManagedAgentsExecutionIdentity`

                  Execution principal snapshotted from the agent at session creation. Always present; `{"type": "service_account"}` when runs carry no customer-named principal.

                - `mcp_servers: array of BetaManagedAgentsMCPServerURLDefinition`

                - `model: BetaManagedAgentsModelConfig`

                  Model identifier and configuration.

                - `name: string`

                - `skills: array of BetaManagedAgentsAnthropicSkill or BetaManagedAgentsCustomSkill`

                - `system: string or null`

                - `tools: array of BetaManagedAgentsAgentToolset20260401 or BetaManagedAgentsMCPToolset or BetaManagedAgentsCustomTool`

                - `version: number`

                  format: int32

            - `BetaManagedAgentsMultiagentSubagentsDisabled object`

              The agent cannot spawn session threads.

              - `type: "disabled"`

          - `workflows: BetaManagedAgentsSessionMultiagentWorkflows`

            Whether the agent can start workflow runs.

            - `BetaManagedAgentsSessionMultiagentWorkflowsEnabled object`

              The agent can start workflow runs.

              - `type: "enabled"`

              - `inline_agents: BetaManagedAgentsMultiagentInlineAgents`

                Whether a run's plan can define inline agents, which are not saved.

              - `predefined_agents: array of BetaManagedAgentsSessionThreadAgent`

                Full `agent` definitions of the predefined agents, which are saved agents that a run's plan can use.

                - `type: "agent"`

                - `id: string`

                - `description: string or null`

                - `execution_identity: BetaManagedAgentsExecutionIdentity`

                  Execution principal snapshotted from the agent at session creation. Always present; `{"type": "service_account"}` when runs carry no customer-named principal.

                - `mcp_servers: array of BetaManagedAgentsMCPServerURLDefinition`

                - `model: BetaManagedAgentsModelConfig`

                  Model identifier and configuration.

                - `name: string`

                - `skills: array of BetaManagedAgentsAnthropicSkill or BetaManagedAgentsCustomSkill`

                - `system: string or null`

                - `tools: array of BetaManagedAgentsAgentToolset20260401 or BetaManagedAgentsMCPToolset or BetaManagedAgentsCustomTool`

                - `version: number`

                  format: int32

            - `BetaManagedAgentsMultiagentWorkflowsDisabled object`

              The agent cannot start workflow runs.

              - `type: "disabled"`

      - `name: string`

      - `skills: array of BetaManagedAgentsAnthropicSkill or BetaManagedAgentsCustomSkill`

        - `BetaManagedAgentsAnthropicSkill object`

          A resolved Anthropic-managed skill.

        - `BetaManagedAgentsCustomSkill object`

          A resolved user-created custom skill.

      - `system: string or null`

      - `tools: array of BetaManagedAgentsAgentToolset20260401 or BetaManagedAgentsMCPToolset or BetaManagedAgentsCustomTool`

        - `BetaManagedAgentsAgentToolset20260401 object`

        - `BetaManagedAgentsMCPToolset object`

        - `BetaManagedAgentsCustomTool object`

          A custom tool as returned in API responses.

      - `version: number`

        format: int32

    - `budget: optional BetaManagedAgentsBudgetLimit or null`

      The session's budget after the update: the new budget when set or replaced, or null when the update removed it. Present only when the update changed the budget.

      - `type: "limit"`

      - `max_list_cost: BetaMonetaryAmount`

        Maximum list cost the session may accrue. List price is used regardless of any negotiated discount, so the cap fires at or before the actual charge.

        - `amount: string`

          Amount in minor units of the currency, as an integer decimal string with no leading zeros: "2500" is $25.00 and "50" is fifty cents. A string rather than a number so no float rounding is ever applied.

          maxLength: 19, pattern: ^(0|[1-9]\d*)$

        - `currency: BetaCurrency`

          Uppercase ISO-4217 currency code. `USD` is the only currency currently supported; the accepted set is closed and grows only when a new currency is priced.

    - `metadata: optional map[string]`

      The session's full metadata bag after the update. Present when the update set non-empty metadata; absent when metadata was unchanged or cleared to empty.

    - `title: optional string or null`

      The session's new title. Present only when the update changed it.

  - `BetaManagedAgentsStartEvent object`

    Opens a preview of a buffered event. Carries the previewed event's type and id only. Followed by zero or more event_delta events with the same event id, normally concluded by the buffered event carrying that id. If the producing model request ends without that event (an error or interrupt mid-stream), its terminal span.model_request_end closes the preview. Only sent on stream connections that opt in via event_deltas; never appears in event history.

    - `type: "event_start"`

    - `event: BetaManagedAgentsStartEventPreview`

      The previewed event's type and id. The event type determines which delta types the preview's event_delta events carry: agent.message events stream content_delta fragments; agent.thinking previews are start-only — no deltas follow, and the buffered agent.thinking with the same id concludes them.

      - `BetaManagedAgentsAgentMessagePreview object`

        - `type: "agent.message"`

        - `id: string`

          The id the buffered agent.message will carry if it is emitted. Matches the event_id on this preview's event_delta events.

      - `BetaManagedAgentsAgentThinkingPreview object`

        - `type: "agent.thinking"`

        - `id: string`

          The id the buffered agent.thinking will carry if it is emitted. Start-only — no event_delta events follow.

  - `BetaManagedAgentsDeltaEvent object`

    An incremental update to an event that is still being streamed. Deltas are best-effort and may stop early; when the buffered event with id == event_id is produced it carries the complete content. A model request that ends early (an error or interrupt) produces no buffered event — its terminal span.model_request_end closes the preview. Only sent on stream connections that opt in via event_deltas; never appears in event history.

    - `type: "event_delta"`

    - `delta: BetaManagedAgentsDeltaContent`

      One fragment of the previewed event. The delta type is named for the previewed event's field it streams into: agent.message events stream content_delta fragments, each a partial element of the content array.

      - `type: "content_delta"`

      - `content: BetaManagedAgentsTextBlock`

        A partial element of the content array at index, typed like the element itself — the same shape the buffered agent.message carries in content.

      - `index: optional number`

        Which entry in the previewed event's content array this fragment lands in. Insert content as that entry when the index is new; append to the existing entry otherwise.

    - `event_id: string`

      The id of the event being previewed. Matches event.id on the corresponding event_start and the buffered event that reconciles the preview.

  - `BetaManagedAgentsSystemMessageEvent object`

    A mid-conversation system message event. Carries system-role content that is appended to the session as a `role: "system"` turn.

    - `type: "system.message"`

    - `id: string`

      Unique identifier for this event.

    - `content: array of BetaManagedAgentsSystemContentBlock`

      System content blocks. Text-only.

      - `type: "text"`

      - `text: string`

        The text content.

        minLength: 1

    - `processed_at: optional string or null`

      Timestamp when this system message was processed.

      format: date-time

  - `BetaManagedAgentsSessionUsageEvent object`

    Periodic snapshot of the session's cumulative usage and tracked list cost.

    - `type: "session.usage"`

    - `id: string`

      Unique identifier for this event.

    - `processed_at: string`

      Timestamp when the snapshot was taken.

      format: date-time

    - `usage: BetaManagedAgentsSessionUsageSnapshot`

      The session's cumulative usage at the snapshot time.

      - `active_seconds: optional number`

        Cumulative time in seconds during which the session had at least one thread in running status. Overlapping activity from concurrent threads is counted once. This is the duration the session's runtime cost is priced on.

        format: double

      - `cache_creation: optional BetaManagedAgentsCacheCreationUsage`

        Tokens used to create prompt cache entries, broken down by cache TTL.

        - `ephemeral_1h_input_tokens: optional number`

          Tokens used to create 1-hour ephemeral cache entries.

          format: int64

        - `ephemeral_5m_input_tokens: optional number`

          Tokens used to create 5-minute ephemeral cache entries.

          format: int64

      - `cache_read_input_tokens: optional number`

        Total tokens read from prompt cache.

        format: int64

      - `input_tokens: optional number`

        Total input tokens consumed across all turns.

        format: int64

      - `list_cost: optional BetaMonetaryAmount`

        Cumulative list cost of the session across all turns, priced at public list rates.

      - `output_tokens: optional number`

        Total output tokens generated across all turns.

        format: int64

      - `server_tool_use: optional BetaManagedAgentsServerToolUsage`

        Cumulative server-executed tool usage across all turns.

        - `web_fetch_requests: optional number`

          Number of server-executed web fetch requests.

          format: int32

        - `web_search_requests: optional number`

          Number of server-executed web search requests.

          format: int32

    - `budget: optional BetaManagedAgentsBudgetLimit or null`

      The session's configured budget at the snapshot time, or null when the session has no budget.

  - `BetaManagedAgentsWorkflowRunCreatedEvent object`

    A workflow run was created. A workflow run is background work that the session's agent starts. Emitted once per run, before the run's other `workflow_run.*` events.

    - `type: "workflow_run.created"`

    - `id: string`

      Unique identifier for this event.

    - `description: string or null`

      Description that the agent gave the run, passed on as written, or `null` if it gave none.

    - `name: string`

      Name that the agent gave the run, passed on as written, or a name that the server assigned.

    - `phases: array of BetaManagedAgentsWorkflowRunPhase`

      The phases that the run's plan declares, in the plan's order. Can be empty.

      - `id: string`

        Unique identifier for the phase.

      - `description: string or null`

        Description that the agent gave the phase, passed on as written, or `null` if it gave none.

      - `name: string`

        Name that the agent gave the phase, passed on as written.

    - `processed_at: string`

      Timestamp when this event was processed.

      format: date-time

    - `workflow_run_id: string`

      Identifier of the run. The same value is on all of the run's `workflow_run.*` events.

  - `BetaManagedAgentsWorkflowRunStatusEndedEvent object`

    A workflow run ended. Emitted once per run, as the last of the run's `workflow_run.*` events.

    - `type: "workflow_run.status_ended"`

    - `id: string`

      Unique identifier for this event.

    - `processed_at: string`

      Timestamp when this event was processed.

      format: date-time

    - `result: BetaManagedAgentsWorkflowRunResult`

      How the run ended.

      - `BetaManagedAgentsWorkflowRunResultCompleted object`

        The run's plan, a program that the agent wrote, finished. This does not say whether the work succeeded.

        - `type: "completed"`

      - `BetaManagedAgentsWorkflowRunResultErrorObject object`

        The run failed or reached its time limit.

        - `type: "error"`

        - `error: BetaManagedAgentsWorkflowRunErrorObject`

          Why the run did not finish.

          - `BetaManagedAgentsTimeoutWorkflowRunErrorObject object`

            The run reached its time limit.

            - `type: "timeout_error"`

            - `message: string`

              Short explanation written by the server. It never contains content from the run or its agents.

          - `BetaManagedAgentsProgramWorkflowRunErrorObject object`

            The plan, a program that the agent wrote, failed, or the server refused it.

            - `type: "program_error"`

            - `message: string`

              Short explanation written by the server. It never contains content from the run or its agents.

          - `BetaManagedAgentsUnknownWorkflowRunErrorObject object`

            A failure that has no type of its own.

            - `type: "unknown_error"`

            - `message: string`

              Short explanation written by the server. It never contains content from the run or its agents.

          - `BetaManagedAgentsThreadLimitWorkflowRunErrorObject object`

            The run exceeded the limit on the number of threads that a run can create.

            - `type: "thread_limit_error"`

            - `message: string`

              Short explanation written by the server. It never contains content from the run or its agents.

          - `BetaManagedAgentsMaxWorkflowRunsWorkflowRunErrorObject object`

            No run was created, because the session was at its limit of open workflow runs, which are runs that have not ended. Only `workflow_run.error` carries this type.

            - `type: "max_workflow_runs_error"`

            - `message: string`

              Short explanation written by the server. It never contains content from the run or its agents.

      - `BetaManagedAgentsWorkflowRunResultStopped object`

        The agent stopped the run.

        - `type: "stopped"`

    - `workflow_run_id: string`

      Identifier of the run. The same value is on all of the run's `workflow_run.*` events.

  - `BetaManagedAgentsWorkflowRunPhaseStartedEvent object`

    A workflow run's plan entered a phase.

    - `type: "workflow_run.phase_started"`

    - `id: string`

      Unique identifier for this event.

    - `processed_at: string`

      Timestamp when this event was processed.

      format: date-time

    - `workflow_run_id: string`

      Identifier of the run. The same value is on all of the run's `workflow_run.*` events.

    - `workflow_run_phase_id: string`

      Identifier of the phase, as in `phases` on the run's `workflow_run.created` event.

  - `BetaManagedAgentsWorkflowRunPhaseEndedEvent object`

    A workflow run's plan left a phase, or the run's end closed it. Emitted once for every `workflow_run.phase_started` event, before the run's `workflow_run.status_ended` event. The event does not say whether the plan finished the phase's work, or why it left.

    - `type: "workflow_run.phase_ended"`

    - `id: string`

      Unique identifier for this event.

    - `phase_started_id: string`

      Identifier of the `workflow_run.phase_started` event that opened the phase.

    - `processed_at: string`

      Timestamp when this event was processed.

      format: date-time

    - `workflow_run_id: string`

      Identifier of the run. The same value is on all of the run's `workflow_run.*` events.

    - `workflow_run_phase_id: string`

      Identifier of the phase, as in `phases` on the run's `workflow_run.created` event.

  - `BetaManagedAgentsWorkflowRunStatusRunningEvent object`

    A workflow run is running. Emitted when the run starts to execute, and each time it resumes after being idle. A run that starts idle emits `workflow_run.status_idle` first.

    - `type: "workflow_run.status_running"`

    - `id: string`

      Unique identifier for this event.

    - `processed_at: string`

      Timestamp when this event was processed.

      format: date-time

    - `workflow_run_id: string`

      Identifier of the run. The same value is on all of the run's `workflow_run.*` events.

  - `BetaManagedAgentsWorkflowRunStatusIdleEvent object`

    A workflow run is idle. Emitted each time the run goes idle, whatever the cause. If the run ends while idle, no `workflow_run.status_running` comes between this event and its `workflow_run.status_ended`.

    - `type: "workflow_run.status_idle"`

    - `id: string`

      Unique identifier for this event.

    - `processed_at: string`

      Timestamp when this event was processed.

      format: date-time

    - `workflow_run_id: string`

      Identifier of the run. The same value is on all of the run's `workflow_run.*` events.

  - `BetaManagedAgentsWorkflowRunErrorEvent object`

    A workflow run met an error, or an error kept a run from being created. A run that ends with a `result.type` of `error` emits this event before its `workflow_run.status_ended`, with the same `error`.

    - `type: "workflow_run.error"`

    - `id: string`

      Unique identifier for this event.

    - `error: BetaManagedAgentsWorkflowRunErrorObject`

      Why the run did not finish, or was not created.

    - `processed_at: string`

      Timestamp when this event was processed.

      format: date-time

    - `workflow_run_id: string or null`

      Identifier of the run that met the error, or `null` when the error kept a run from being created.

#### Example

```bash
curl https://api.anthropic.com/v1/sessions/$SESSION_ID/events/stream \
    -H 'anthropic-version: 2026-10-21' \
    -H 'anthropic-beta: managed-agents-2026-04-01' \
    -H "Authorization: Bearer $ANTHROPIC_API_KEY"
```

##### Response (200)

```json
{
  "id": "sevt_011CZkZGPp1iBcp4kaQSihUm",
  "content": [
    {
      "text": "Where is my order #1234?",
      "type": "text"
    }
  ],
  "type": "user.message",
  "processed_at": "2026-03-15T10:00:00Z"
}
```

#### Example (Claude Platform on AWS)

```bash
curl https://aws-external-anthropic.$AWS_REGION.api.aws/v1/sessions/$SESSION_ID/events/stream \
    -H 'anthropic-version: 2026-10-21' \
    -H 'anthropic-beta: managed-agents-2026-04-01' \
    --aws-sigv4 "aws:amz:$AWS_REGION:aws-external-anthropic" \
    --user "$AWS_ACCESS_KEY_ID:$AWS_SECRET_ACCESS_KEY" \
    -H "x-amz-security-token: $AWS_SESSION_TOKEN" \
    -H "anthropic-workspace-id: $ANTHROPIC_AWS_WORKSPACE_ID"
```

#### Example (Google Cloud, Anthropic managed)

```bash
curl https://claude.googleapis.com/v1/projects/$ANTHROPIC_GOOGLE_CLOUD_PROJECT/locations/global/workspaces/$ANTHROPIC_GOOGLE_CLOUD_WORKSPACE_ID/invoke/v1/sessions/$SESSION_ID/events/stream \
    -H 'anthropic-version: 2026-10-21' \
    -H 'anthropic-beta: managed-agents-2026-04-01' \
    -H "Authorization: Bearer $(gcloud auth application-default print-access-token)"
```

## Beta › Sessions › Resources

### Add Session Resource

**POST** `/v1/sessions/{session_id}/resources`

Add Session Resource

#### Path parameters

- `session_id: string`

#### Headers

- `"anthropic-version": optional string`

  The version of the Claude API you want to use.

  Read more about versioning and our version history [here](https://platform.claude.com/docs/en/api/versioning?sdk=http).

- `"anthropic-beta": optional array of AnthropicBeta`

  This endpoint is in beta: requests must send `managed-agents-2026-04-01` in this header.

  - `string`

  - `"computer-use-2024-10-22"`

  - `"computer-use-2025-01-24"`

  - `"output-128k-2025-02-19"`

  - `"mcp-client-2025-04-04"`

  - `"mcp-client-2025-11-20"`

  - `"dev-full-thinking-2025-05-14"`

  - `"interleaved-thinking-2025-05-14"`

  - `"code-execution-2025-05-22"`

  - `"context-1m-2025-08-07"`

  - `"context-management-2025-06-27"`

  - `"model-context-window-exceeded-2025-08-26"`

  - `"fast-mode-2026-02-01"`

  - `"output-300k-2026-03-24"`

  - `"user-profiles-2026-03-24"`

  - `"user-profiles-2026-08-18"`

  - `"user-profiles-2026-09-04"`

  - `"advisor-tool-2026-03-01"`

  - `"managed-agents-2026-04-01"`

  - `"dreaming-2026-04-21"`

  - `"thinking-token-count-2026-05-13"`

  - `"server-side-fallback-2026-06-01"`

  - `"server-side-fallback-2026-07-01"`

  - `"fallback-credit-2026-06-01"`

  - `"fallback-credit-2026-07-01"`

  - `"agent-memory-2026-07-22"`

  - `"mid-conversation-tool-changes-2026-07-01"`

  - `"compact-2026-01-12"`

  - `"computer-use-2025-11-24"`

  - `"mcp-tunnels-2026-06-22"`

  - `"structured-outputs-2025-11-13"`

  - `"task-budgets-2026-03-13"`

  - `"thinking-display-updates-2026-08-18"`

  - `"mid-conversation-output-config-2026-07-01"`

  - `"thinking-binding-controls-2026-08-01"`

  - `"mid-conversation-system-clear-at-2026-08-21"`

  - `"compact-2026-09-04"`

  - `"inline-tools-2026-09-15"`

  - `"mcp-client-2026-09-15"`

  - `"ce-plugins-2026-09-01"`

  - `"spend-limit-reads-2026-09-26"`

  - `"telemetry-destinations-2026-08-11"`

  - `"webhooks-2026-10-07"`

  - `"admin-user-sign-out-2026-10-08"`

  - `"message-threads-2026-08-12"`

  - `"analytics-usage-cost-2026-08-24"`

  - `"experimental-claude-tag-2026-10-21"`

  - `"admin-ip-allowlist-2026-10-22"`

  - `"ce-claude-code-managed-settings-2026-10-06"`

  - `"ce-connectors-2026-09-16"`

  - `"ce-project-tags-2026-10-09"`

  - `"efs-2026-10-01"`

  - `"google-managed-data-controls-2026-09-01"`

  - `"mcp-client-2026-11-21"`

  - `"platform-efs-attestation-2026-11-05"`

  - `"resumption-2026-10-08"`

  - `"thinking-display-titles-2026-12-01"`

  - `"user-profiles-billing-2026-10-01"`

- `"anthropic-workspace-id": optional string`

  Optional header to select the Workspace for this request. The value is a Workspace ID (for example, `wrkspc_011CZkZaBF1tNoB5wlCeusgy`).

  Only needed for credentials that can act on more than one Workspace. A credential that belongs to a specific Workspace may omit it; if sent, it must match that Workspace.

#### Body parameters

- `file_id: string`

  ID of a previously uploaded file.

  minLength: 1, maxLength: 128

- `type: "file"`

- `mount_path: optional string or null`

  Mount path in the container. Defaults to `/mnt/session/uploads/<file_id>`.

  minLength: 1, maxLength: 4096

#### Returns

- `BetaManagedAgentsFileResource object`

  - `type: "file"`

  - `id: string`

  - `created_at: string`

    A timestamp in RFC 3339 format

    format: date-time

  - `file_id: string`

  - `mount_path: string`

  - `updated_at: string`

    A timestamp in RFC 3339 format

    format: date-time

#### Example

```bash
curl https://api.anthropic.com/v1/sessions/$SESSION_ID/resources \
    -H 'Content-Type: application/json' \
    -H 'anthropic-version: 2026-10-21' \
    -H 'anthropic-beta: managed-agents-2026-04-01' \
    -H "Authorization: Bearer $ANTHROPIC_API_KEY" \
    -d '{
          "file_id": "file_011CNha8iCJcU1wXNR6q4V8w",
          "type": "file",
          "mount_path": "/uploads/receipt.pdf"
        }'
```

##### Response (200)

```json
{
  "id": "sesrsc_011CZkZBJq5dWxk9fVLNcPht",
  "created_at": "2026-03-15T10:00:00Z",
  "file_id": "file_011CNha8iCJcU1wXNR6q4V8w",
  "mount_path": "/uploads/receipt.pdf",
  "type": "file",
  "updated_at": "2026-03-15T10:00:00Z"
}
```

#### Example (Claude Platform on AWS)

```bash
curl https://aws-external-anthropic.$AWS_REGION.api.aws/v1/sessions/$SESSION_ID/resources \
    -H 'Content-Type: application/json' \
    -H 'anthropic-version: 2026-10-21' \
    -H 'anthropic-beta: managed-agents-2026-04-01' \
    --aws-sigv4 "aws:amz:$AWS_REGION:aws-external-anthropic" \
    --user "$AWS_ACCESS_KEY_ID:$AWS_SECRET_ACCESS_KEY" \
    -H "x-amz-security-token: $AWS_SESSION_TOKEN" \
    -H "anthropic-workspace-id: $ANTHROPIC_AWS_WORKSPACE_ID" \
    -d '{
          "file_id": "file_011CNha8iCJcU1wXNR6q4V8w",
          "type": "file",
          "mount_path": "/uploads/receipt.pdf"
        }'
```

#### Example (Google Cloud, Anthropic managed)

```bash
curl https://claude.googleapis.com/v1/projects/$ANTHROPIC_GOOGLE_CLOUD_PROJECT/locations/global/workspaces/$ANTHROPIC_GOOGLE_CLOUD_WORKSPACE_ID/invoke/v1/sessions/$SESSION_ID/resources \
    -H 'Content-Type: application/json' \
    -H 'anthropic-version: 2026-10-21' \
    -H 'anthropic-beta: managed-agents-2026-04-01' \
    -H "Authorization: Bearer $(gcloud auth application-default print-access-token)" \
    -d '{
          "file_id": "file_011CNha8iCJcU1wXNR6q4V8w",
          "type": "file",
          "mount_path": "/uploads/receipt.pdf"
        }'
```

### List Session Resources

**GET** `/v1/sessions/{session_id}/resources`

List Session Resources

#### Path parameters

- `session_id: string`

#### Query parameters

- `limit: optional number`

  Maximum number of resources to return per page (max 1000). If omitted, returns all resources.

  format: int32, maximum: 1000

- `page: optional string`

  Opaque cursor from a previous response's `next_page` field.

#### Headers

- `"anthropic-version": optional string`

  The version of the Claude API you want to use.

  Read more about versioning and our version history [here](https://platform.claude.com/docs/en/api/versioning?sdk=http).

- `"anthropic-beta": optional array of AnthropicBeta`

  This endpoint is in beta: requests must send `managed-agents-2026-04-01` in this header.

  - `string`

  - `"computer-use-2024-10-22"`

  - `"computer-use-2025-01-24"`

  - `"output-128k-2025-02-19"`

  - `"mcp-client-2025-04-04"`

  - `"mcp-client-2025-11-20"`

  - `"dev-full-thinking-2025-05-14"`

  - `"interleaved-thinking-2025-05-14"`

  - `"code-execution-2025-05-22"`

  - `"context-1m-2025-08-07"`

  - `"context-management-2025-06-27"`

  - `"model-context-window-exceeded-2025-08-26"`

  - `"fast-mode-2026-02-01"`

  - `"output-300k-2026-03-24"`

  - `"user-profiles-2026-03-24"`

  - `"user-profiles-2026-08-18"`

  - `"user-profiles-2026-09-04"`

  - `"advisor-tool-2026-03-01"`

  - `"managed-agents-2026-04-01"`

  - `"dreaming-2026-04-21"`

  - `"thinking-token-count-2026-05-13"`

  - `"server-side-fallback-2026-06-01"`

  - `"server-side-fallback-2026-07-01"`

  - `"fallback-credit-2026-06-01"`

  - `"fallback-credit-2026-07-01"`

  - `"agent-memory-2026-07-22"`

  - `"mid-conversation-tool-changes-2026-07-01"`

  - `"compact-2026-01-12"`

  - `"computer-use-2025-11-24"`

  - `"mcp-tunnels-2026-06-22"`

  - `"structured-outputs-2025-11-13"`

  - `"task-budgets-2026-03-13"`

  - `"thinking-display-updates-2026-08-18"`

  - `"mid-conversation-output-config-2026-07-01"`

  - `"thinking-binding-controls-2026-08-01"`

  - `"mid-conversation-system-clear-at-2026-08-21"`

  - `"compact-2026-09-04"`

  - `"inline-tools-2026-09-15"`

  - `"mcp-client-2026-09-15"`

  - `"ce-plugins-2026-09-01"`

  - `"spend-limit-reads-2026-09-26"`

  - `"telemetry-destinations-2026-08-11"`

  - `"webhooks-2026-10-07"`

  - `"admin-user-sign-out-2026-10-08"`

  - `"message-threads-2026-08-12"`

  - `"analytics-usage-cost-2026-08-24"`

  - `"experimental-claude-tag-2026-10-21"`

  - `"admin-ip-allowlist-2026-10-22"`

  - `"ce-claude-code-managed-settings-2026-10-06"`

  - `"ce-connectors-2026-09-16"`

  - `"ce-project-tags-2026-10-09"`

  - `"efs-2026-10-01"`

  - `"google-managed-data-controls-2026-09-01"`

  - `"mcp-client-2026-11-21"`

  - `"platform-efs-attestation-2026-11-05"`

  - `"resumption-2026-10-08"`

  - `"thinking-display-titles-2026-12-01"`

  - `"user-profiles-billing-2026-10-01"`

- `"anthropic-workspace-id": optional string`

  Optional header to select the Workspace for this request. The value is a Workspace ID (for example, `wrkspc_011CZkZaBF1tNoB5wlCeusgy`).

  Only needed for credentials that can act on more than one Workspace. A credential that belongs to a specific Workspace may omit it; if sent, it must match that Workspace.

#### Returns

- `data: array of BetaManagedAgentsSessionResource`

  Resources for the session, ordered by `created_at`.

  - `BetaManagedAgentsGitHubRepositoryResource object`

    - `type: "github_repository"`

    - `id: string`

    - `created_at: string`

      A timestamp in RFC 3339 format

      format: date-time

    - `mount_path: string`

    - `updated_at: string`

      A timestamp in RFC 3339 format

      format: date-time

    - `url: string`

    - `checkout: optional BetaManagedAgentsBranchCheckout or BetaManagedAgentsCommitCheckout or null`

      - `BetaManagedAgentsBranchCheckout object`

        - `type: "branch"`

        - `name: string`

          Branch name to check out.

          minLength: 1, maxLength: 255

      - `BetaManagedAgentsCommitCheckout object`

        - `type: "commit"`

        - `sha: string`

          Full commit SHA to check out.

          minLength: 7, maxLength: 64, pattern: ^[0-9a-fA-F]+$

  - `BetaManagedAgentsFileResource object`

    - `type: "file"`

    - `id: string`

    - `created_at: string`

      A timestamp in RFC 3339 format

      format: date-time

    - `file_id: string`

    - `mount_path: string`

    - `updated_at: string`

      A timestamp in RFC 3339 format

      format: date-time

  - `BetaManagedAgentsMemoryStoreResource object`

    A memory store attached to an agent session.

    - `type: "memory_store"`

    - `memory_store_id: string`

      The memory store ID (memstore_...). Must belong to the caller's organization and workspace.

      pattern: ^memstore_[a-zA-Z0-9_]+$

    - `access: optional "read_write" or "read_only" or null`

      Access mode for the mounted store. Defaults to `read_write`. `read_only` mounts the store as a read-only filesystem.

      - `"read_write"`

      - `"read_only"`

    - `description: optional string`

      Description of the memory store, snapshotted at attach time. Rendered into the agent's system prompt. Empty string when the store has no description.

    - `instructions: optional string or null`

      Per-attachment guidance for the agent on how to use this store. Rendered into the memory section of the system prompt. Max 4096 chars.

      maxLength: 4096

    - `mount_path: optional string or null`

      Filesystem path where the store is mounted in the session container, e.g. /mnt/memory/user-preferences. Derived from the store's name. Output-only.

    - `name: optional string or null`

      Display name of the memory store, snapshotted at attach time. Later edits to the store's name do not propagate to this resource.

- `next_page: optional string or null`

  Opaque cursor for the next page. Null when no more results.

#### Example

```bash
curl https://api.anthropic.com/v1/sessions/$SESSION_ID/resources \
    -H 'anthropic-version: 2026-10-21' \
    -H 'anthropic-beta: managed-agents-2026-04-01' \
    -H "Authorization: Bearer $ANTHROPIC_API_KEY"
```

##### Response (200)

```json
{
  "data": [
    {
      "id": "sesrsc_011CZkZBJq5dWxk9fVLNcPht",
      "created_at": "2026-03-15T10:00:00Z",
      "file_id": "file_011CNha8iCJcU1wXNR6q4V8w",
      "mount_path": "/uploads/receipt.pdf",
      "type": "file",
      "updated_at": "2026-03-15T10:00:00Z"
    },
    {
      "id": "sesrsc_011CZkZCKr6eXym1gWMPdQiu",
      "created_at": "2026-03-15T10:00:00Z",
      "mount_path": "/workspace/example-repo",
      "type": "github_repository",
      "updated_at": "2026-03-15T10:00:00Z",
      "url": "https://github.com/example-org/example-repo",
      "checkout": {
        "name": "main",
        "type": "branch"
      }
    }
  ],
  "next_page": "page_MjAyNS0wNS0xNFQwMDowMDowMFo="
}
```

#### Example (Claude Platform on AWS)

```bash
curl https://aws-external-anthropic.$AWS_REGION.api.aws/v1/sessions/$SESSION_ID/resources \
    -H 'anthropic-version: 2026-10-21' \
    -H 'anthropic-beta: managed-agents-2026-04-01' \
    --aws-sigv4 "aws:amz:$AWS_REGION:aws-external-anthropic" \
    --user "$AWS_ACCESS_KEY_ID:$AWS_SECRET_ACCESS_KEY" \
    -H "x-amz-security-token: $AWS_SESSION_TOKEN" \
    -H "anthropic-workspace-id: $ANTHROPIC_AWS_WORKSPACE_ID"
```

#### Example (Google Cloud, Anthropic managed)

```bash
curl https://claude.googleapis.com/v1/projects/$ANTHROPIC_GOOGLE_CLOUD_PROJECT/locations/global/workspaces/$ANTHROPIC_GOOGLE_CLOUD_WORKSPACE_ID/invoke/v1/sessions/$SESSION_ID/resources \
    -H 'anthropic-version: 2026-10-21' \
    -H 'anthropic-beta: managed-agents-2026-04-01' \
    -H "Authorization: Bearer $(gcloud auth application-default print-access-token)"
```

### Get Session Resource

**GET** `/v1/sessions/{session_id}/resources/{resource_id}`

Get Session Resource

#### Path parameters

- `session_id: string`

- `resource_id: string`

#### Headers

- `"anthropic-version": optional string`

  The version of the Claude API you want to use.

  Read more about versioning and our version history [here](https://platform.claude.com/docs/en/api/versioning?sdk=http).

- `"anthropic-beta": optional array of AnthropicBeta`

  This endpoint is in beta: requests must send `managed-agents-2026-04-01` in this header.

  - `string`

  - `"computer-use-2024-10-22"`

  - `"computer-use-2025-01-24"`

  - `"output-128k-2025-02-19"`

  - `"mcp-client-2025-04-04"`

  - `"mcp-client-2025-11-20"`

  - `"dev-full-thinking-2025-05-14"`

  - `"interleaved-thinking-2025-05-14"`

  - `"code-execution-2025-05-22"`

  - `"context-1m-2025-08-07"`

  - `"context-management-2025-06-27"`

  - `"model-context-window-exceeded-2025-08-26"`

  - `"fast-mode-2026-02-01"`

  - `"output-300k-2026-03-24"`

  - `"user-profiles-2026-03-24"`

  - `"user-profiles-2026-08-18"`

  - `"user-profiles-2026-09-04"`

  - `"advisor-tool-2026-03-01"`

  - `"managed-agents-2026-04-01"`

  - `"dreaming-2026-04-21"`

  - `"thinking-token-count-2026-05-13"`

  - `"server-side-fallback-2026-06-01"`

  - `"server-side-fallback-2026-07-01"`

  - `"fallback-credit-2026-06-01"`

  - `"fallback-credit-2026-07-01"`

  - `"agent-memory-2026-07-22"`

  - `"mid-conversation-tool-changes-2026-07-01"`

  - `"compact-2026-01-12"`

  - `"computer-use-2025-11-24"`

  - `"mcp-tunnels-2026-06-22"`

  - `"structured-outputs-2025-11-13"`

  - `"task-budgets-2026-03-13"`

  - `"thinking-display-updates-2026-08-18"`

  - `"mid-conversation-output-config-2026-07-01"`

  - `"thinking-binding-controls-2026-08-01"`

  - `"mid-conversation-system-clear-at-2026-08-21"`

  - `"compact-2026-09-04"`

  - `"inline-tools-2026-09-15"`

  - `"mcp-client-2026-09-15"`

  - `"ce-plugins-2026-09-01"`

  - `"spend-limit-reads-2026-09-26"`

  - `"telemetry-destinations-2026-08-11"`

  - `"webhooks-2026-10-07"`

  - `"admin-user-sign-out-2026-10-08"`

  - `"message-threads-2026-08-12"`

  - `"analytics-usage-cost-2026-08-24"`

  - `"experimental-claude-tag-2026-10-21"`

  - `"admin-ip-allowlist-2026-10-22"`

  - `"ce-claude-code-managed-settings-2026-10-06"`

  - `"ce-connectors-2026-09-16"`

  - `"ce-project-tags-2026-10-09"`

  - `"efs-2026-10-01"`

  - `"google-managed-data-controls-2026-09-01"`

  - `"mcp-client-2026-11-21"`

  - `"platform-efs-attestation-2026-11-05"`

  - `"resumption-2026-10-08"`

  - `"thinking-display-titles-2026-12-01"`

  - `"user-profiles-billing-2026-10-01"`

- `"anthropic-workspace-id": optional string`

  Optional header to select the Workspace for this request. The value is a Workspace ID (for example, `wrkspc_011CZkZaBF1tNoB5wlCeusgy`).

  Only needed for credentials that can act on more than one Workspace. A credential that belongs to a specific Workspace may omit it; if sent, it must match that Workspace.

#### Returns

- `BetaManagedAgentsGitHubRepositoryResource object`

  - `type: "github_repository"`

  - `id: string`

  - `created_at: string`

    A timestamp in RFC 3339 format

    format: date-time

  - `mount_path: string`

  - `updated_at: string`

    A timestamp in RFC 3339 format

    format: date-time

  - `url: string`

  - `checkout: optional BetaManagedAgentsBranchCheckout or BetaManagedAgentsCommitCheckout or null`

    - `BetaManagedAgentsBranchCheckout object`

      - `type: "branch"`

      - `name: string`

        Branch name to check out.

        minLength: 1, maxLength: 255

    - `BetaManagedAgentsCommitCheckout object`

      - `type: "commit"`

      - `sha: string`

        Full commit SHA to check out.

        minLength: 7, maxLength: 64, pattern: ^[0-9a-fA-F]+$

- `BetaManagedAgentsFileResource object`

  - `type: "file"`

  - `id: string`

  - `created_at: string`

    A timestamp in RFC 3339 format

    format: date-time

  - `file_id: string`

  - `mount_path: string`

  - `updated_at: string`

    A timestamp in RFC 3339 format

    format: date-time

- `BetaManagedAgentsMemoryStoreResource object`

  A memory store attached to an agent session.

  - `type: "memory_store"`

  - `memory_store_id: string`

    The memory store ID (memstore_...). Must belong to the caller's organization and workspace.

    pattern: ^memstore_[a-zA-Z0-9_]+$

  - `access: optional "read_write" or "read_only" or null`

    Access mode for the mounted store. Defaults to `read_write`. `read_only` mounts the store as a read-only filesystem.

    - `"read_write"`

    - `"read_only"`

  - `description: optional string`

    Description of the memory store, snapshotted at attach time. Rendered into the agent's system prompt. Empty string when the store has no description.

  - `instructions: optional string or null`

    Per-attachment guidance for the agent on how to use this store. Rendered into the memory section of the system prompt. Max 4096 chars.

    maxLength: 4096

  - `mount_path: optional string or null`

    Filesystem path where the store is mounted in the session container, e.g. /mnt/memory/user-preferences. Derived from the store's name. Output-only.

  - `name: optional string or null`

    Display name of the memory store, snapshotted at attach time. Later edits to the store's name do not propagate to this resource.

#### Example

```bash
curl https://api.anthropic.com/v1/sessions/$SESSION_ID/resources/$RESOURCE_ID \
    -H 'anthropic-version: 2026-10-21' \
    -H 'anthropic-beta: managed-agents-2026-04-01' \
    -H "Authorization: Bearer $ANTHROPIC_API_KEY"
```

##### Response (200)

```json
{
  "id": "sesrsc_011CZkZCKr6eXym1gWMPdQiu",
  "created_at": "2026-03-15T10:00:00Z",
  "mount_path": "/workspace/example-repo",
  "type": "github_repository",
  "updated_at": "2026-03-15T10:00:00Z",
  "url": "https://github.com/example-org/example-repo",
  "checkout": {
    "name": "main",
    "type": "branch"
  }
}
```

#### Example (Claude Platform on AWS)

```bash
curl https://aws-external-anthropic.$AWS_REGION.api.aws/v1/sessions/$SESSION_ID/resources/$RESOURCE_ID \
    -H 'anthropic-version: 2026-10-21' \
    -H 'anthropic-beta: managed-agents-2026-04-01' \
    --aws-sigv4 "aws:amz:$AWS_REGION:aws-external-anthropic" \
    --user "$AWS_ACCESS_KEY_ID:$AWS_SECRET_ACCESS_KEY" \
    -H "x-amz-security-token: $AWS_SESSION_TOKEN" \
    -H "anthropic-workspace-id: $ANTHROPIC_AWS_WORKSPACE_ID"
```

#### Example (Google Cloud, Anthropic managed)

```bash
curl https://claude.googleapis.com/v1/projects/$ANTHROPIC_GOOGLE_CLOUD_PROJECT/locations/global/workspaces/$ANTHROPIC_GOOGLE_CLOUD_WORKSPACE_ID/invoke/v1/sessions/$SESSION_ID/resources/$RESOURCE_ID \
    -H 'anthropic-version: 2026-10-21' \
    -H 'anthropic-beta: managed-agents-2026-04-01' \
    -H "Authorization: Bearer $(gcloud auth application-default print-access-token)"
```

### Update Session Resource

**POST** `/v1/sessions/{session_id}/resources/{resource_id}`

Update Session Resource

#### Path parameters

- `session_id: string`

- `resource_id: string`

#### Headers

- `"anthropic-version": optional string`

  The version of the Claude API you want to use.

  Read more about versioning and our version history [here](https://platform.claude.com/docs/en/api/versioning?sdk=http).

- `"anthropic-beta": optional array of AnthropicBeta`

  This endpoint is in beta: requests must send `managed-agents-2026-04-01` in this header.

  - `string`

  - `"computer-use-2024-10-22"`

  - `"computer-use-2025-01-24"`

  - `"output-128k-2025-02-19"`

  - `"mcp-client-2025-04-04"`

  - `"mcp-client-2025-11-20"`

  - `"dev-full-thinking-2025-05-14"`

  - `"interleaved-thinking-2025-05-14"`

  - `"code-execution-2025-05-22"`

  - `"context-1m-2025-08-07"`

  - `"context-management-2025-06-27"`

  - `"model-context-window-exceeded-2025-08-26"`

  - `"fast-mode-2026-02-01"`

  - `"output-300k-2026-03-24"`

  - `"user-profiles-2026-03-24"`

  - `"user-profiles-2026-08-18"`

  - `"user-profiles-2026-09-04"`

  - `"advisor-tool-2026-03-01"`

  - `"managed-agents-2026-04-01"`

  - `"dreaming-2026-04-21"`

  - `"thinking-token-count-2026-05-13"`

  - `"server-side-fallback-2026-06-01"`

  - `"server-side-fallback-2026-07-01"`

  - `"fallback-credit-2026-06-01"`

  - `"fallback-credit-2026-07-01"`

  - `"agent-memory-2026-07-22"`

  - `"mid-conversation-tool-changes-2026-07-01"`

  - `"compact-2026-01-12"`

  - `"computer-use-2025-11-24"`

  - `"mcp-tunnels-2026-06-22"`

  - `"structured-outputs-2025-11-13"`

  - `"task-budgets-2026-03-13"`

  - `"thinking-display-updates-2026-08-18"`

  - `"mid-conversation-output-config-2026-07-01"`

  - `"thinking-binding-controls-2026-08-01"`

  - `"mid-conversation-system-clear-at-2026-08-21"`

  - `"compact-2026-09-04"`

  - `"inline-tools-2026-09-15"`

  - `"mcp-client-2026-09-15"`

  - `"ce-plugins-2026-09-01"`

  - `"spend-limit-reads-2026-09-26"`

  - `"telemetry-destinations-2026-08-11"`

  - `"webhooks-2026-10-07"`

  - `"admin-user-sign-out-2026-10-08"`

  - `"message-threads-2026-08-12"`

  - `"analytics-usage-cost-2026-08-24"`

  - `"experimental-claude-tag-2026-10-21"`

  - `"admin-ip-allowlist-2026-10-22"`

  - `"ce-claude-code-managed-settings-2026-10-06"`

  - `"ce-connectors-2026-09-16"`

  - `"ce-project-tags-2026-10-09"`

  - `"efs-2026-10-01"`

  - `"google-managed-data-controls-2026-09-01"`

  - `"mcp-client-2026-11-21"`

  - `"platform-efs-attestation-2026-11-05"`

  - `"resumption-2026-10-08"`

  - `"thinking-display-titles-2026-12-01"`

  - `"user-profiles-billing-2026-10-01"`

- `"anthropic-workspace-id": optional string`

  Optional header to select the Workspace for this request. The value is a Workspace ID (for example, `wrkspc_011CZkZaBF1tNoB5wlCeusgy`).

  Only needed for credentials that can act on more than one Workspace. A credential that belongs to a specific Workspace may omit it; if sent, it must match that Workspace.

#### Body parameters

- `authorization_token: string`

  New authorization token for the resource. Currently only `github_repository` resources support token rotation.

  minLength: 1, maxLength: 4096

#### Returns

- `BetaManagedAgentsGitHubRepositoryResource object`

  - `type: "github_repository"`

  - `id: string`

  - `created_at: string`

    A timestamp in RFC 3339 format

    format: date-time

  - `mount_path: string`

  - `updated_at: string`

    A timestamp in RFC 3339 format

    format: date-time

  - `url: string`

  - `checkout: optional BetaManagedAgentsBranchCheckout or BetaManagedAgentsCommitCheckout or null`

    - `BetaManagedAgentsBranchCheckout object`

      - `type: "branch"`

      - `name: string`

        Branch name to check out.

        minLength: 1, maxLength: 255

    - `BetaManagedAgentsCommitCheckout object`

      - `type: "commit"`

      - `sha: string`

        Full commit SHA to check out.

        minLength: 7, maxLength: 64, pattern: ^[0-9a-fA-F]+$

- `BetaManagedAgentsFileResource object`

  - `type: "file"`

  - `id: string`

  - `created_at: string`

    A timestamp in RFC 3339 format

    format: date-time

  - `file_id: string`

  - `mount_path: string`

  - `updated_at: string`

    A timestamp in RFC 3339 format

    format: date-time

- `BetaManagedAgentsMemoryStoreResource object`

  A memory store attached to an agent session.

  - `type: "memory_store"`

  - `memory_store_id: string`

    The memory store ID (memstore_...). Must belong to the caller's organization and workspace.

    pattern: ^memstore_[a-zA-Z0-9_]+$

  - `access: optional "read_write" or "read_only" or null`

    Access mode for the mounted store. Defaults to `read_write`. `read_only` mounts the store as a read-only filesystem.

    - `"read_write"`

    - `"read_only"`

  - `description: optional string`

    Description of the memory store, snapshotted at attach time. Rendered into the agent's system prompt. Empty string when the store has no description.

  - `instructions: optional string or null`

    Per-attachment guidance for the agent on how to use this store. Rendered into the memory section of the system prompt. Max 4096 chars.

    maxLength: 4096

  - `mount_path: optional string or null`

    Filesystem path where the store is mounted in the session container, e.g. /mnt/memory/user-preferences. Derived from the store's name. Output-only.

  - `name: optional string or null`

    Display name of the memory store, snapshotted at attach time. Later edits to the store's name do not propagate to this resource.

#### Example

```bash
curl https://api.anthropic.com/v1/sessions/$SESSION_ID/resources/$RESOURCE_ID \
    -H 'Content-Type: application/json' \
    -H 'anthropic-version: 2026-10-21' \
    -H 'anthropic-beta: managed-agents-2026-04-01' \
    -H "Authorization: Bearer $ANTHROPIC_API_KEY" \
    -d '{
          "authorization_token": "ghp_exampletoken"
        }'
```

##### Response (200)

```json
{
  "id": "sesrsc_011CZkZCKr6eXym1gWMPdQiu",
  "created_at": "2026-03-15T10:00:00Z",
  "mount_path": "/workspace/example-repo",
  "type": "github_repository",
  "updated_at": "2026-03-15T10:00:00Z",
  "url": "https://github.com/example-org/example-repo",
  "checkout": {
    "name": "main",
    "type": "branch"
  }
}
```

#### Example (Claude Platform on AWS)

```bash
curl https://aws-external-anthropic.$AWS_REGION.api.aws/v1/sessions/$SESSION_ID/resources/$RESOURCE_ID \
    -H 'Content-Type: application/json' \
    -H 'anthropic-version: 2026-10-21' \
    -H 'anthropic-beta: managed-agents-2026-04-01' \
    --aws-sigv4 "aws:amz:$AWS_REGION:aws-external-anthropic" \
    --user "$AWS_ACCESS_KEY_ID:$AWS_SECRET_ACCESS_KEY" \
    -H "x-amz-security-token: $AWS_SESSION_TOKEN" \
    -H "anthropic-workspace-id: $ANTHROPIC_AWS_WORKSPACE_ID" \
    -d '{
          "authorization_token": "ghp_exampletoken"
        }'
```

#### Example (Google Cloud, Anthropic managed)

```bash
curl https://claude.googleapis.com/v1/projects/$ANTHROPIC_GOOGLE_CLOUD_PROJECT/locations/global/workspaces/$ANTHROPIC_GOOGLE_CLOUD_WORKSPACE_ID/invoke/v1/sessions/$SESSION_ID/resources/$RESOURCE_ID \
    -H 'Content-Type: application/json' \
    -H 'anthropic-version: 2026-10-21' \
    -H 'anthropic-beta: managed-agents-2026-04-01' \
    -H "Authorization: Bearer $(gcloud auth application-default print-access-token)" \
    -d '{
          "authorization_token": "ghp_exampletoken"
        }'
```

### Delete Session Resource

**DELETE** `/v1/sessions/{session_id}/resources/{resource_id}`

Delete Session Resource

#### Path parameters

- `session_id: string`

- `resource_id: string`

#### Headers

- `"anthropic-version": optional string`

  The version of the Claude API you want to use.

  Read more about versioning and our version history [here](https://platform.claude.com/docs/en/api/versioning?sdk=http).

- `"anthropic-beta": optional array of AnthropicBeta`

  This endpoint is in beta: requests must send `managed-agents-2026-04-01` in this header.

  - `string`

  - `"computer-use-2024-10-22"`

  - `"computer-use-2025-01-24"`

  - `"output-128k-2025-02-19"`

  - `"mcp-client-2025-04-04"`

  - `"mcp-client-2025-11-20"`

  - `"dev-full-thinking-2025-05-14"`

  - `"interleaved-thinking-2025-05-14"`

  - `"code-execution-2025-05-22"`

  - `"context-1m-2025-08-07"`

  - `"context-management-2025-06-27"`

  - `"model-context-window-exceeded-2025-08-26"`

  - `"fast-mode-2026-02-01"`

  - `"output-300k-2026-03-24"`

  - `"user-profiles-2026-03-24"`

  - `"user-profiles-2026-08-18"`

  - `"user-profiles-2026-09-04"`

  - `"advisor-tool-2026-03-01"`

  - `"managed-agents-2026-04-01"`

  - `"dreaming-2026-04-21"`

  - `"thinking-token-count-2026-05-13"`

  - `"server-side-fallback-2026-06-01"`

  - `"server-side-fallback-2026-07-01"`

  - `"fallback-credit-2026-06-01"`

  - `"fallback-credit-2026-07-01"`

  - `"agent-memory-2026-07-22"`

  - `"mid-conversation-tool-changes-2026-07-01"`

  - `"compact-2026-01-12"`

  - `"computer-use-2025-11-24"`

  - `"mcp-tunnels-2026-06-22"`

  - `"structured-outputs-2025-11-13"`

  - `"task-budgets-2026-03-13"`

  - `"thinking-display-updates-2026-08-18"`

  - `"mid-conversation-output-config-2026-07-01"`

  - `"thinking-binding-controls-2026-08-01"`

  - `"mid-conversation-system-clear-at-2026-08-21"`

  - `"compact-2026-09-04"`

  - `"inline-tools-2026-09-15"`

  - `"mcp-client-2026-09-15"`

  - `"ce-plugins-2026-09-01"`

  - `"spend-limit-reads-2026-09-26"`

  - `"telemetry-destinations-2026-08-11"`

  - `"webhooks-2026-10-07"`

  - `"admin-user-sign-out-2026-10-08"`

  - `"message-threads-2026-08-12"`

  - `"analytics-usage-cost-2026-08-24"`

  - `"experimental-claude-tag-2026-10-21"`

  - `"admin-ip-allowlist-2026-10-22"`

  - `"ce-claude-code-managed-settings-2026-10-06"`

  - `"ce-connectors-2026-09-16"`

  - `"ce-project-tags-2026-10-09"`

  - `"efs-2026-10-01"`

  - `"google-managed-data-controls-2026-09-01"`

  - `"mcp-client-2026-11-21"`

  - `"platform-efs-attestation-2026-11-05"`

  - `"resumption-2026-10-08"`

  - `"thinking-display-titles-2026-12-01"`

  - `"user-profiles-billing-2026-10-01"`

- `"anthropic-workspace-id": optional string`

  Optional header to select the Workspace for this request. The value is a Workspace ID (for example, `wrkspc_011CZkZaBF1tNoB5wlCeusgy`).

  Only needed for credentials that can act on more than one Workspace. A credential that belongs to a specific Workspace may omit it; if sent, it must match that Workspace.

#### Returns

- `BetaManagedAgentsDeleteSessionResource object`

  Confirmation of resource deletion.

  - `type: "session_resource_deleted"`

  - `session_resource_id: string`

    ID of the deleted session resource.

  - `id: string`

    **Deprecated**: Use `session_resource_id` instead; `id` always has the same value.

#### Example

```bash
curl https://api.anthropic.com/v1/sessions/$SESSION_ID/resources/$RESOURCE_ID \
    -X DELETE \
    -H 'anthropic-version: 2026-10-21' \
    -H 'anthropic-beta: managed-agents-2026-04-01' \
    -H "Authorization: Bearer $ANTHROPIC_API_KEY"
```

##### Response (200)

```json
{
  "id": "sesrsc_011CZkZBJq5dWxk9fVLNcPht",
  "session_resource_id": "sesrsc_011CZkZBJq5dWxk9fVLNcPht",
  "type": "session_resource_deleted"
}
```

#### Example (Claude Platform on AWS)

```bash
curl https://aws-external-anthropic.$AWS_REGION.api.aws/v1/sessions/$SESSION_ID/resources/$RESOURCE_ID \
    -X DELETE \
    -H 'anthropic-version: 2026-10-21' \
    -H 'anthropic-beta: managed-agents-2026-04-01' \
    --aws-sigv4 "aws:amz:$AWS_REGION:aws-external-anthropic" \
    --user "$AWS_ACCESS_KEY_ID:$AWS_SECRET_ACCESS_KEY" \
    -H "x-amz-security-token: $AWS_SESSION_TOKEN" \
    -H "anthropic-workspace-id: $ANTHROPIC_AWS_WORKSPACE_ID"
```

#### Example (Google Cloud, Anthropic managed)

```bash
curl https://claude.googleapis.com/v1/projects/$ANTHROPIC_GOOGLE_CLOUD_PROJECT/locations/global/workspaces/$ANTHROPIC_GOOGLE_CLOUD_WORKSPACE_ID/invoke/v1/sessions/$SESSION_ID/resources/$RESOURCE_ID \
    -X DELETE \
    -H 'anthropic-version: 2026-10-21' \
    -H 'anthropic-beta: managed-agents-2026-04-01' \
    -H "Authorization: Bearer $(gcloud auth application-default print-access-token)"
```

## Beta › Sessions › Threads

### List Session Threads

**GET** `/v1/sessions/{session_id}/threads`

List Session Threads

#### Path parameters

- `session_id: string`

#### Query parameters

- `limit: optional number`

  Maximum results per page. Defaults to 1000.

  format: int32, maximum: 1000

- `page: optional string`

  Opaque pagination cursor from a previous response's `next_page`. Forward-only.

- `"statuses[]": optional array of BetaManagedAgentsSessionThreadStatus`

  Return only threads that have one of these statuses.

  Repeat the parameter to give more than one status. Leave it out to return threads of every status.

  - `"running"`

  - `"idle"`

  - `"rescheduling"`

  - `"terminated"`

#### Headers

- `"anthropic-version": optional string`

  The version of the Claude API you want to use.

  Read more about versioning and our version history [here](https://platform.claude.com/docs/en/api/versioning?sdk=http).

- `"anthropic-beta": optional array of AnthropicBeta`

  This endpoint is in beta: requests must send `managed-agents-2026-04-01` in this header.

  - `string`

  - `"computer-use-2024-10-22"`

  - `"computer-use-2025-01-24"`

  - `"output-128k-2025-02-19"`

  - `"mcp-client-2025-04-04"`

  - `"mcp-client-2025-11-20"`

  - `"dev-full-thinking-2025-05-14"`

  - `"interleaved-thinking-2025-05-14"`

  - `"code-execution-2025-05-22"`

  - `"context-1m-2025-08-07"`

  - `"context-management-2025-06-27"`

  - `"model-context-window-exceeded-2025-08-26"`

  - `"fast-mode-2026-02-01"`

  - `"output-300k-2026-03-24"`

  - `"user-profiles-2026-03-24"`

  - `"user-profiles-2026-08-18"`

  - `"user-profiles-2026-09-04"`

  - `"advisor-tool-2026-03-01"`

  - `"managed-agents-2026-04-01"`

  - `"dreaming-2026-04-21"`

  - `"thinking-token-count-2026-05-13"`

  - `"server-side-fallback-2026-06-01"`

  - `"server-side-fallback-2026-07-01"`

  - `"fallback-credit-2026-06-01"`

  - `"fallback-credit-2026-07-01"`

  - `"agent-memory-2026-07-22"`

  - `"mid-conversation-tool-changes-2026-07-01"`

  - `"compact-2026-01-12"`

  - `"computer-use-2025-11-24"`

  - `"mcp-tunnels-2026-06-22"`

  - `"structured-outputs-2025-11-13"`

  - `"task-budgets-2026-03-13"`

  - `"thinking-display-updates-2026-08-18"`

  - `"mid-conversation-output-config-2026-07-01"`

  - `"thinking-binding-controls-2026-08-01"`

  - `"mid-conversation-system-clear-at-2026-08-21"`

  - `"compact-2026-09-04"`

  - `"inline-tools-2026-09-15"`

  - `"mcp-client-2026-09-15"`

  - `"ce-plugins-2026-09-01"`

  - `"spend-limit-reads-2026-09-26"`

  - `"telemetry-destinations-2026-08-11"`

  - `"webhooks-2026-10-07"`

  - `"admin-user-sign-out-2026-10-08"`

  - `"message-threads-2026-08-12"`

  - `"analytics-usage-cost-2026-08-24"`

  - `"experimental-claude-tag-2026-10-21"`

  - `"admin-ip-allowlist-2026-10-22"`

  - `"ce-claude-code-managed-settings-2026-10-06"`

  - `"ce-connectors-2026-09-16"`

  - `"ce-project-tags-2026-10-09"`

  - `"efs-2026-10-01"`

  - `"google-managed-data-controls-2026-09-01"`

  - `"mcp-client-2026-11-21"`

  - `"platform-efs-attestation-2026-11-05"`

  - `"resumption-2026-10-08"`

  - `"thinking-display-titles-2026-12-01"`

  - `"user-profiles-billing-2026-10-01"`

- `"anthropic-workspace-id": optional string`

  Optional header to select the Workspace for this request. The value is a Workspace ID (for example, `wrkspc_011CZkZaBF1tNoB5wlCeusgy`).

  Only needed for credentials that can act on more than one Workspace. A credential that belongs to a specific Workspace may omit it; if sent, it must match that Workspace.

#### Returns

- `data: optional array of BetaManagedAgentsSessionThread`

  Threads in the session, primary first then children in spawn order.

  - `type: "session_thread"`

  - `id: string`

    Unique identifier for this thread.

  - `agent: BetaManagedAgentsSessionThreadAgent or BetaManagedAgentsAdvisor or BetaManagedAgentsInlineAgent`

    Resolved agent definition for this thread. Snapshot of the agent at thread creation time.

    - `BetaManagedAgentsSessionThreadAgent object`

      Resolved `agent` definition for a single `session_thread`. Snapshot of the agent at thread creation time. The multiagent roster is not repeated here; read it from `Session.agent`.

      - `type: "agent"`

      - `id: string`

      - `description: string or null`

      - `execution_identity: BetaManagedAgentsExecutionIdentity`

        Execution principal snapshotted from the agent at session creation. Always present; `{"type": "service_account"}` when runs carry no customer-named principal.

        - `BetaManagedAgentsAWSRoleExecutionIdentity object`

          An AWS IAM role principal as returned in API responses.

          - `type: "aws_role"`

          - `role_arn: string`

            The IAM role's ARN.

        - `BetaManagedAgentsServiceAccountExecutionIdentity object`

          The Anthropic-managed service account as returned in API responses.

          - `type: "service_account"`

      - `mcp_servers: array of BetaManagedAgentsMCPServerURLDefinition`

        - `type: "url"`

        - `name: string`

        - `url: string`

      - `model: BetaManagedAgentsModelConfig`

        Model identifier and configuration.

        - `id: BetaManagedAgentsModel`

          The model that will power your agent.

          See [models](https://docs.anthropic.com/en/docs/models-overview) for additional details and options.

          - `"claude-opus-5-6"`

            Powerful intelligence for coding, knowledge work, and long-running agents

          - `"claude-sonnet-5-6"`

            Efficient model for coding and agents

          - `"claude-fable-5-2"`

            Built for the most ambitious work in coding, enterprise workflows, and the sciences

          - `"claude-haiku-5-5"`

            Fastest model for high-volume, real-time tasks

          - `"claude-sonnet-5-5"`

            Efficient model for coding and agents

          - `"claude-opus-5-5"`

            Powerful intelligence for coding, knowledge work, and long-running agents

          - `"claude-fable-5-1"`

            Frontier intelligence for ambitious tasks across coding, scientific discovery, and enterprise workflows

          - `"claude-sonnet-5"`

            Efficient model for coding and agents

          - `"claude-fable-5"`

            Next generation of intelligence for the hardest knowledge work and coding problems

          - `"claude-opus-5"`

            Powerful intelligence for long-running agents and coding

          - `"claude-opus-4-8"`

            Powerful intelligence for long-running agents and coding

          - `"claude-opus-4-7"`

            Powerful intelligence for long-running agents and coding

          - `"claude-opus-4-6"`

            Powerful intelligence for long-running agents and coding

          - `"claude-sonnet-4-6"`

            Best combination of speed and intelligence

          - `"claude-haiku-4-5"`

          - `"claude-haiku-4-5-20251001"`

          - `"claude-opus-4-5"`

            **Deprecated**: Will reach end-of-life on January 22, 2027. Please migrate to claude-opus-5-5. Visit https://docs.anthropic.com/en/docs/resources/model-deprecations for more information.

            Powerful intelligence for long-running agents and coding

          - `"claude-opus-4-5-20251101"`

            **Deprecated**: Will reach end-of-life on January 22, 2027. Please migrate to claude-opus-5-5. Visit https://docs.anthropic.com/en/docs/resources/model-deprecations for more information.

            Powerful intelligence for long-running agents and coding

          - `string`

        - `effort: optional BetaManagedAgentsEffortLow or BetaManagedAgentsEffortMedium or BetaManagedAgentsEffortHigh or 2 more`

          How hard Claude works on each inference call. One of `low`, `medium`, `high`, `xhigh`, `max`. Always present; resolved to the per-model default at save time when not supplied.

          - `BetaManagedAgentsEffortLow object`

            Low effort. Favors latency over reasoning depth.

            - `type: "low"`

          - `BetaManagedAgentsEffortMedium object`

            Medium effort. Balances latency and reasoning depth.

            - `type: "medium"`

          - `BetaManagedAgentsEffortHigh object`

            High effort. Favors reasoning depth.

            - `type: "high"`

          - `BetaManagedAgentsEffortXHigh object`

            Extra-high effort. Not all models accept this level.

            - `type: "xhigh"`

          - `BetaManagedAgentsEffortMax object`

            Maximum effort. Favors reasoning depth over latency.

            - `type: "max"`

        - `inference_geo: optional string`

          Geographic region for model inference. When unset, requests fall through to the workspace's default_inference_geo.

        - `speed: optional "standard" or "fast"`

          Inference speed mode. `fast` provides significantly faster output token generation at premium pricing. Defaults to `standard`. Not all models support `fast`; invalid combinations are rejected at create time.

          - `"standard"`

          - `"fast"`

      - `name: string`

      - `skills: array of BetaManagedAgentsAnthropicSkill or BetaManagedAgentsCustomSkill`

        - `BetaManagedAgentsAnthropicSkill object`

          A resolved Anthropic-managed skill.

          - `type: "anthropic"`

          - `skill_id: string`

          - `version: string`

        - `BetaManagedAgentsCustomSkill object`

          A resolved user-created custom skill.

          - `type: "custom"`

          - `skill_id: string`

          - `version: string`

      - `system: string or null`

      - `tools: array of BetaManagedAgentsAgentToolset20260401 or BetaManagedAgentsMCPToolset or BetaManagedAgentsCustomTool`

        - `BetaManagedAgentsAgentToolset20260401 object`

          - `type: "agent_toolset_20260401"`

          - `configs: array of BetaManagedAgentsAgentToolConfig`

            - `BetaManagedAgentsBashToolConfig object`

              Configuration for the bash tool.

              - `type: "bash"`

              - `enabled: boolean`

              - `name: "bash"`

              - `permission_policy: BetaManagedAgentsAlwaysAllowPolicy or BetaManagedAgentsAlwaysAskPolicy or BetaManagedAgentsAutoPolicy`

                Permission policy for tool execution.

                - `BetaManagedAgentsAlwaysAllowPolicy object`

                  Tool calls are automatically approved without user confirmation.

                  - `type: "always_allow"`

                - `BetaManagedAgentsAlwaysAskPolicy object`

                  Tool calls require user confirmation before execution.

                  - `type: "always_ask"`

                - `BetaManagedAgentsAutoPolicy object`

                  The server decides each tool call individually: it judges, from the tool, its input, and the session content so far, whether the call is safe to execute or high-risk, and evaluates it to allow when judged safe and to deny when judged high-risk. A call the server cannot reach a judgement on evaluates to ask, or for some causes to deny, for example when the organization is out of credits or has reached a spend limit.

                  - `type: "auto"`

            - `BetaManagedAgentsEditToolConfig object`

              Configuration for the edit tool.

              - `type: "edit"`

              - `enabled: boolean`

              - `name: "edit"`

              - `permission_policy: BetaManagedAgentsAlwaysAllowPolicy or BetaManagedAgentsAlwaysAskPolicy or BetaManagedAgentsAutoPolicy`

                Permission policy for tool execution.

                - `BetaManagedAgentsAlwaysAllowPolicy object`

                  Tool calls are automatically approved without user confirmation.

                - `BetaManagedAgentsAlwaysAskPolicy object`

                  Tool calls require user confirmation before execution.

                - `BetaManagedAgentsAutoPolicy object`

                  The server decides each tool call individually: it judges, from the tool, its input, and the session content so far, whether the call is safe to execute or high-risk, and evaluates it to allow when judged safe and to deny when judged high-risk. A call the server cannot reach a judgement on evaluates to ask, or for some causes to deny, for example when the organization is out of credits or has reached a spend limit.

            - `BetaManagedAgentsReadToolConfig object`

              Configuration for the read tool.

              - `type: "read"`

              - `enabled: boolean`

              - `name: "read"`

              - `permission_policy: BetaManagedAgentsAlwaysAllowPolicy or BetaManagedAgentsAlwaysAskPolicy or BetaManagedAgentsAutoPolicy`

                Permission policy for tool execution.

                - `BetaManagedAgentsAlwaysAllowPolicy object`

                  Tool calls are automatically approved without user confirmation.

                - `BetaManagedAgentsAlwaysAskPolicy object`

                  Tool calls require user confirmation before execution.

                - `BetaManagedAgentsAutoPolicy object`

                  The server decides each tool call individually: it judges, from the tool, its input, and the session content so far, whether the call is safe to execute or high-risk, and evaluates it to allow when judged safe and to deny when judged high-risk. A call the server cannot reach a judgement on evaluates to ask, or for some causes to deny, for example when the organization is out of credits or has reached a spend limit.

            - `BetaManagedAgentsWriteToolConfig object`

              Configuration for the write tool.

              - `type: "write"`

              - `enabled: boolean`

              - `name: "write"`

              - `permission_policy: BetaManagedAgentsAlwaysAllowPolicy or BetaManagedAgentsAlwaysAskPolicy or BetaManagedAgentsAutoPolicy`

                Permission policy for tool execution.

                - `BetaManagedAgentsAlwaysAllowPolicy object`

                  Tool calls are automatically approved without user confirmation.

                - `BetaManagedAgentsAlwaysAskPolicy object`

                  Tool calls require user confirmation before execution.

                - `BetaManagedAgentsAutoPolicy object`

                  The server decides each tool call individually: it judges, from the tool, its input, and the session content so far, whether the call is safe to execute or high-risk, and evaluates it to allow when judged safe and to deny when judged high-risk. A call the server cannot reach a judgement on evaluates to ask, or for some causes to deny, for example when the organization is out of credits or has reached a spend limit.

            - `BetaManagedAgentsGlobToolConfig object`

              Configuration for the glob tool.

              - `type: "glob"`

              - `enabled: boolean`

              - `name: "glob"`

              - `permission_policy: BetaManagedAgentsAlwaysAllowPolicy or BetaManagedAgentsAlwaysAskPolicy or BetaManagedAgentsAutoPolicy`

                Permission policy for tool execution.

                - `BetaManagedAgentsAlwaysAllowPolicy object`

                  Tool calls are automatically approved without user confirmation.

                - `BetaManagedAgentsAlwaysAskPolicy object`

                  Tool calls require user confirmation before execution.

                - `BetaManagedAgentsAutoPolicy object`

                  The server decides each tool call individually: it judges, from the tool, its input, and the session content so far, whether the call is safe to execute or high-risk, and evaluates it to allow when judged safe and to deny when judged high-risk. A call the server cannot reach a judgement on evaluates to ask, or for some causes to deny, for example when the organization is out of credits or has reached a spend limit.

            - `BetaManagedAgentsGrepToolConfig object`

              Configuration for the grep tool.

              - `type: "grep"`

              - `enabled: boolean`

              - `name: "grep"`

              - `permission_policy: BetaManagedAgentsAlwaysAllowPolicy or BetaManagedAgentsAlwaysAskPolicy or BetaManagedAgentsAutoPolicy`

                Permission policy for tool execution.

                - `BetaManagedAgentsAlwaysAllowPolicy object`

                  Tool calls are automatically approved without user confirmation.

                - `BetaManagedAgentsAlwaysAskPolicy object`

                  Tool calls require user confirmation before execution.

                - `BetaManagedAgentsAutoPolicy object`

                  The server decides each tool call individually: it judges, from the tool, its input, and the session content so far, whether the call is safe to execute or high-risk, and evaluates it to allow when judged safe and to deny when judged high-risk. A call the server cannot reach a judgement on evaluates to ask, or for some causes to deny, for example when the organization is out of credits or has reached a spend limit.

            - `BetaManagedAgentsWebFetchToolConfig object`

              Configuration for the web_fetch tool.

              - `type: "web_fetch"`

              - `enabled: boolean`

              - `name: "web_fetch"`

              - `permission_policy: BetaManagedAgentsAlwaysAllowPolicy or BetaManagedAgentsAlwaysAskPolicy or BetaManagedAgentsAutoPolicy`

                Permission policy for tool execution.

                - `BetaManagedAgentsAlwaysAllowPolicy object`

                  Tool calls are automatically approved without user confirmation.

                - `BetaManagedAgentsAlwaysAskPolicy object`

                  Tool calls require user confirmation before execution.

                - `BetaManagedAgentsAutoPolicy object`

                  The server decides each tool call individually: it judges, from the tool, its input, and the session content so far, whether the call is safe to execute or high-risk, and evaluates it to allow when judged safe and to deny when judged high-risk. A call the server cannot reach a judgement on evaluates to ask, or for some causes to deny, for example when the organization is out of credits or has reached a spend limit.

              - `url_sources: BetaManagedAgentsWebFetchURLSources or null`

                Which sources contribute URLs the tool may fetch, always in the object form. Null when not set, which allows every source.

                - `client_tool_results: BetaManagedAgentsWebFetchURLSourceToolFilter or null`

                  Which custom tools' results contribute URLs that may be fetched. Null when not set, which allows every custom tool's results.

                  - `BetaManagedAgentsWebFetchURLSourceAll object`

                    Every URL from this source may be fetched. This is the default.

                    - `type: "all"`

                  - `BetaManagedAgentsWebFetchURLSourceNone object`

                    This source contributes no URLs that may be fetched.

                    - `type: "none"`

                  - `BetaManagedAgentsWebFetchURLSourceOnly object`

                    Only the named tools' results contribute URLs that may be fetched.

                    - `type: "only"`

                    - `tools: array of BetaManagedAgentsWebFetchURLSourceToolReference`

                      The tools whose results contribute. Between 1 and 128 entries, each with a different name. An empty list is rejected; use "none" to allow no tool's results.

                      - `type: "tool_reference"`

                        Must be "tool_reference".

                      - `name: string`

                        Name of the tool. Compared exactly, so upper and lower case letters are different.

                        minLength: 1, maxLength: 128

                  - `BetaManagedAgentsWebFetchURLSourceExcept object`

                    Every tool's results contribute URLs that may be fetched, except the named tools' results.

                    - `type: "except"`

                    - `tools: array of BetaManagedAgentsWebFetchURLSourceToolReference`

                      The tools whose results do not contribute. Between 1 and 128 entries, each with a different name. An empty list is rejected; use "all" to leave out no tool's results.

                      - `type: "tool_reference"`

                        Must be "tool_reference".

                      - `name: string`

                        Name of the tool. Compared exactly, so upper and lower case letters are different.

                        minLength: 1, maxLength: 128

                - `server_tool_results: BetaManagedAgentsWebFetchURLSourceToolFilter or null`

                  Which of the web_search and web_fetch tools' results contribute URLs that may be fetched. Null when not set, which allows both.

                - `user_input: BetaManagedAgentsWebFetchURLSourceUserInput or null`

                  Whether URLs in the text of user messages may be fetched. Null when not set, which allows them.

                  - `BetaManagedAgentsWebFetchURLSourceAll object`

                    Every URL from this source may be fetched. This is the default.

                  - `BetaManagedAgentsWebFetchURLSourceNone object`

                    This source contributes no URLs that may be fetched.

              - `allowed_domains: optional array of string`

              - `blocked_domains: optional array of string`

              - `max_content_tokens: optional number or null`

                format: int32

            - `BetaManagedAgentsWebSearchToolConfig object`

              Configuration for the web_search tool.

              - `type: "web_search"`

              - `enabled: boolean`

              - `name: "web_search"`

              - `permission_policy: BetaManagedAgentsAlwaysAllowPolicy or BetaManagedAgentsAlwaysAskPolicy or BetaManagedAgentsAutoPolicy`

                Permission policy for tool execution.

                - `BetaManagedAgentsAlwaysAllowPolicy object`

                  Tool calls are automatically approved without user confirmation.

                - `BetaManagedAgentsAlwaysAskPolicy object`

                  Tool calls require user confirmation before execution.

                - `BetaManagedAgentsAutoPolicy object`

                  The server decides each tool call individually: it judges, from the tool, its input, and the session content so far, whether the call is safe to execute or high-risk, and evaluates it to allow when judged safe and to deny when judged high-risk. A call the server cannot reach a judgement on evaluates to ask, or for some causes to deny, for example when the organization is out of credits or has reached a spend limit.

              - `allowed_domains: optional array of string`

              - `blocked_domains: optional array of string`

              - `user_location: optional BetaManagedAgentsUserLocation or null`

                Approximate user location for search result localization.

                - `type: "approximate"`

                  Location precision. Only "approximate" is supported.

                - `city: optional string or null`

                  City name.

                  minLength: 1, maxLength: 255

                - `country: optional string or null`

                  Two-letter ISO 3166-1 country code, uppercase.

                  pattern: ^[A-Z]{2}$

                - `region: optional string or null`

                  Region or state name.

                  minLength: 1, maxLength: 255

                - `timezone: optional string or null`

                  IANA timezone identifier, e.g. "America/Los_Angeles".

                  minLength: 1, maxLength: 255

          - `default_config: BetaManagedAgentsAgentToolsetDefaultConfig`

            Resolved default configuration for agent tools.

            - `enabled: boolean`

            - `permission_policy: BetaManagedAgentsAlwaysAllowPolicy or BetaManagedAgentsAlwaysAskPolicy or BetaManagedAgentsAutoPolicy`

              Permission policy for tool execution.

              - `BetaManagedAgentsAlwaysAllowPolicy object`

                Tool calls are automatically approved without user confirmation.

              - `BetaManagedAgentsAlwaysAskPolicy object`

                Tool calls require user confirmation before execution.

              - `BetaManagedAgentsAutoPolicy object`

                The server decides each tool call individually: it judges, from the tool, its input, and the session content so far, whether the call is safe to execute or high-risk, and evaluates it to allow when judged safe and to deny when judged high-risk. A call the server cannot reach a judgement on evaluates to ask, or for some causes to deny, for example when the organization is out of credits or has reached a spend limit.

        - `BetaManagedAgentsMCPToolset object`

          - `type: "mcp_toolset"`

          - `configs: array of BetaManagedAgentsMCPToolConfig`

            - `enabled: boolean`

            - `name: string`

            - `permission_policy: BetaManagedAgentsAlwaysAllowPolicy or BetaManagedAgentsAlwaysAskPolicy or BetaManagedAgentsAutoPolicy`

              Permission policy for tool execution.

              - `BetaManagedAgentsAlwaysAllowPolicy object`

                Tool calls are automatically approved without user confirmation.

              - `BetaManagedAgentsAlwaysAskPolicy object`

                Tool calls require user confirmation before execution.

              - `BetaManagedAgentsAutoPolicy object`

                The server decides each tool call individually: it judges, from the tool, its input, and the session content so far, whether the call is safe to execute or high-risk, and evaluates it to allow when judged safe and to deny when judged high-risk. A call the server cannot reach a judgement on evaluates to ask, or for some causes to deny, for example when the organization is out of credits or has reached a spend limit.

          - `default_config: BetaManagedAgentsMCPToolsetDefaultConfig`

            Resolved default configuration for all tools from an MCP server.

            - `enabled: boolean`

            - `permission_policy: BetaManagedAgentsAlwaysAllowPolicy or BetaManagedAgentsAlwaysAskPolicy or BetaManagedAgentsAutoPolicy`

              Permission policy for tool execution.

              - `BetaManagedAgentsAlwaysAllowPolicy object`

                Tool calls are automatically approved without user confirmation.

              - `BetaManagedAgentsAlwaysAskPolicy object`

                Tool calls require user confirmation before execution.

              - `BetaManagedAgentsAutoPolicy object`

                The server decides each tool call individually: it judges, from the tool, its input, and the session content so far, whether the call is safe to execute or high-risk, and evaluates it to allow when judged safe and to deny when judged high-risk. A call the server cannot reach a judgement on evaluates to ask, or for some causes to deny, for example when the organization is out of credits or has reached a spend limit.

          - `mcp_server_name: string`

        - `BetaManagedAgentsCustomTool object`

          A custom tool as returned in API responses.

          - `type: "custom"`

          - `description: string`

          - `input_schema: BetaManagedAgentsCustomToolInputSchema`

            JSON Schema for custom tool input parameters.

            - `type: "object"`

            - `properties: optional map[unknown] or null`

            - `required: optional array of string or null`

          - `name: string`

          - `permission_policy: optional BetaManagedAgentsAlwaysAllowPolicy or BetaManagedAgentsAlwaysAskPolicy or BetaManagedAgentsAutoPolicy`

            Permission policy for this tool. Can be absent when none was set, which means always_allow.

            - `BetaManagedAgentsAlwaysAllowPolicy object`

              Tool calls are automatically approved without user confirmation.

            - `BetaManagedAgentsAlwaysAskPolicy object`

              Tool calls require user confirmation before execution.

            - `BetaManagedAgentsAutoPolicy object`

              The server decides each tool call individually: it judges, from the tool, its input, and the session content so far, whether the call is safe to execute or high-risk, and evaluates it to allow when judged safe and to deny when judged high-risk. A call the server cannot reach a judgement on evaluates to ask, or for some causes to deny, for example when the organization is out of credits or has reached a spend limit.

      - `version: number`

        format: int32

    - `BetaManagedAgentsAdvisor object`

      Platform advisor roster entry: a model the session's primary thread may consult mid-turn.

      - `type: "advisor"`

      - `model: string`

        The advisor model id.

    - `BetaManagedAgentsInlineAgent object`

      An agent that has no Agent resource, and so no `id` or `version`. It is defined inline, in a workflow run's plan or when a session thread is spawned, and is not saved.

      - `type: "inline"`

      - `description: string or null`

      - `execution_identity: BetaManagedAgentsExecutionIdentity`

        The session's execution principal.

      - `mcp_servers: array of BetaManagedAgentsMCPServerURLDefinition`

        - `type: "url"`

        - `name: string`

        - `url: string`

      - `model: BetaManagedAgentsModelConfig`

        Model identifier and configuration.

      - `name: string`

        The name that the agent's definition gave, or one that the server assigned.

      - `skills: array of BetaManagedAgentsAnthropicSkill or BetaManagedAgentsCustomSkill`

        - `BetaManagedAgentsAnthropicSkill object`

          A resolved Anthropic-managed skill.

        - `BetaManagedAgentsCustomSkill object`

          A resolved user-created custom skill.

      - `system: string or null`

      - `tools: array of BetaManagedAgentsAgentToolset20260401 or BetaManagedAgentsMCPToolset or BetaManagedAgentsCustomTool`

        - `BetaManagedAgentsAgentToolset20260401 object`

        - `BetaManagedAgentsMCPToolset object`

        - `BetaManagedAgentsCustomTool object`

          A custom tool as returned in API responses.

  - `archived_at: string or null`

    When the thread was archived. Null if not archived.

    format: date-time

  - `created_at: string`

    When the thread was created.

    format: date-time

  - `parent_thread_id: string or null`

    Parent thread that spawned this thread. Null for the primary thread.

  - `session_id: string`

    The session this thread belongs to.

  - `stats: BetaManagedAgentsSessionThreadStats or null`

    Timing statistics for this thread. Null until the thread's first status transition.

    - `active_seconds: optional number`

      Cumulative time in seconds the thread spent actively running. Excludes idle time.

      format: double

    - `duration_seconds: optional number`

      Elapsed time since thread creation in seconds. For archived threads, frozen at the final update.

      format: double

    - `startup_seconds: optional number`

      Time in seconds for the thread to begin running. Zero for child threads, which start immediately.

      format: double

  - `status: BetaManagedAgentsSessionThreadStatus`

    Current execution status of the thread.

    - `"running"`

    - `"idle"`

    - `"rescheduling"`

    - `"terminated"`

  - `updated_at: string`

    When the thread was last updated.

    format: date-time

  - `usage: BetaManagedAgentsSessionThreadUsage or null`

    Cumulative token usage for this thread. Null until the thread's first idle transition.

    - `active_seconds: optional number`

      Cumulative time in seconds this thread spent in running status. Equal to `stats.active_seconds`; surfaced here so a thread's usage carries every quantity its cost is priced on.

      format: double

    - `cache_creation: optional BetaManagedAgentsCacheCreationUsage`

      Tokens used to create prompt cache entries, broken down by cache TTL.

      - `ephemeral_1h_input_tokens: optional number`

        Tokens used to create 1-hour ephemeral cache entries.

        format: int64

      - `ephemeral_5m_input_tokens: optional number`

        Tokens used to create 5-minute ephemeral cache entries.

        format: int64

    - `cache_read_input_tokens: optional number`

      Total tokens read from prompt cache.

      format: int64

    - `input_tokens: optional number`

      Total input tokens consumed across all turns.

      format: int64

    - `list_cost: optional BetaMonetaryAmount or null`

      Cumulative list cost of this thread across all turns, priced at public list rates. Absent until cost tracking is available for the thread. Each figure is rounded to the nearest cent independently and the session's aggregate `usage.list_cost` additionally includes session runtime, so per-thread costs do not sum exactly to the session figure; the session figure is authoritative and is what a budget is enforced against.

      - `amount: string`

        Amount in minor units of the currency, as an integer decimal string with no leading zeros: "2500" is $25.00 and "50" is fifty cents. A string rather than a number so no float rounding is ever applied.

        maxLength: 19, pattern: ^(0|[1-9]\d*)$

      - `currency: BetaCurrency`

        Uppercase ISO-4217 currency code. `USD` is the only currency currently supported; the accepted set is closed and grows only when a new currency is priced.

    - `output_tokens: optional number`

      Total output tokens generated across all turns.

      format: int64

    - `server_tool_use: optional BetaManagedAgentsServerToolUsage or null`

      Cumulative server-executed tool usage across all turns of this thread. Absent until server-tool tracking is available for the thread.

      - `web_fetch_requests: optional number`

        Number of server-executed web fetch requests.

        format: int32

      - `web_search_requests: optional number`

        Number of server-executed web search requests.

        format: int32

  - `workflow_run_id: string or null`

    Identifier of the workflow run that created the thread, or `null` for any other thread.

- `next_page: optional string or null`

  Opaque cursor for the next page. Null when no more results.

#### Example

```bash
curl https://api.anthropic.com/v1/sessions/$SESSION_ID/threads \
    -H 'anthropic-version: 2026-10-21' \
    -H 'anthropic-beta: managed-agents-2026-04-01' \
    -H "Authorization: Bearer $ANTHROPIC_API_KEY"
```

##### Response (200)

```json
{
  "data": [
    {
      "id": "sthr_011CZkZVWa6oJjw1rgXZpnBt",
      "agent": {
        "id": "agent_011CZkYqphY8vELVzwCUpqiQ",
        "description": "A focused research subagent.",
        "execution_identity": {
          "type": "service_account"
        },
        "mcp_servers": [],
        "model": {
          "id": "claude-opus-5-5",
          "effort": {
            "type": "low"
          },
          "inference_geo": "inference_geo",
          "speed": "standard"
        },
        "name": "Researcher",
        "skills": [],
        "system": "You are a research subagent that gathers and summarises sources for the coordinating agent.",
        "tools": [
          {
            "configs": [],
            "default_config": {
              "enabled": true,
              "permission_policy": {
                "type": "always_ask"
              }
            },
            "type": "agent_toolset_20260401"
          }
        ],
        "type": "agent",
        "version": 1
      },
      "archived_at": null,
      "created_at": "2026-03-15T10:00:00Z",
      "parent_thread_id": null,
      "session_id": "sesn_011CZkZAtmR3yMPDzynEDxu7",
      "stats": {
        "active_seconds": 0,
        "duration_seconds": 0,
        "startup_seconds": 0
      },
      "status": "idle",
      "type": "session_thread",
      "updated_at": "2026-03-15T10:00:00Z",
      "usage": {
        "active_seconds": 0,
        "cache_creation": {
          "ephemeral_1h_input_tokens": 0,
          "ephemeral_5m_input_tokens": 0
        },
        "cache_read_input_tokens": 0,
        "input_tokens": 0,
        "list_cost": {
          "amount": "2500",
          "currency": "USD"
        },
        "output_tokens": 0,
        "server_tool_use": {
          "web_fetch_requests": 0,
          "web_search_requests": 3
        }
      },
      "workflow_run_id": null
    }
  ],
  "next_page": "page_MjAyNS0wNS0xNFQwMDowMDowMFo="
}
```

#### Example (Claude Platform on AWS)

```bash
curl https://aws-external-anthropic.$AWS_REGION.api.aws/v1/sessions/$SESSION_ID/threads \
    -H 'anthropic-version: 2026-10-21' \
    -H 'anthropic-beta: managed-agents-2026-04-01' \
    --aws-sigv4 "aws:amz:$AWS_REGION:aws-external-anthropic" \
    --user "$AWS_ACCESS_KEY_ID:$AWS_SECRET_ACCESS_KEY" \
    -H "x-amz-security-token: $AWS_SESSION_TOKEN" \
    -H "anthropic-workspace-id: $ANTHROPIC_AWS_WORKSPACE_ID"
```

#### Example (Google Cloud, Anthropic managed)

```bash
curl https://claude.googleapis.com/v1/projects/$ANTHROPIC_GOOGLE_CLOUD_PROJECT/locations/global/workspaces/$ANTHROPIC_GOOGLE_CLOUD_WORKSPACE_ID/invoke/v1/sessions/$SESSION_ID/threads \
    -H 'anthropic-version: 2026-10-21' \
    -H 'anthropic-beta: managed-agents-2026-04-01' \
    -H "Authorization: Bearer $(gcloud auth application-default print-access-token)"
```

### Get Session Thread

**GET** `/v1/sessions/{session_id}/threads/{thread_id}`

Get Session Thread

#### Path parameters

- `session_id: string`

- `thread_id: string`

#### Headers

- `"anthropic-version": optional string`

  The version of the Claude API you want to use.

  Read more about versioning and our version history [here](https://platform.claude.com/docs/en/api/versioning?sdk=http).

- `"anthropic-beta": optional array of AnthropicBeta`

  This endpoint is in beta: requests must send `managed-agents-2026-04-01` in this header.

  - `string`

  - `"computer-use-2024-10-22"`

  - `"computer-use-2025-01-24"`

  - `"output-128k-2025-02-19"`

  - `"mcp-client-2025-04-04"`

  - `"mcp-client-2025-11-20"`

  - `"dev-full-thinking-2025-05-14"`

  - `"interleaved-thinking-2025-05-14"`

  - `"code-execution-2025-05-22"`

  - `"context-1m-2025-08-07"`

  - `"context-management-2025-06-27"`

  - `"model-context-window-exceeded-2025-08-26"`

  - `"fast-mode-2026-02-01"`

  - `"output-300k-2026-03-24"`

  - `"user-profiles-2026-03-24"`

  - `"user-profiles-2026-08-18"`

  - `"user-profiles-2026-09-04"`

  - `"advisor-tool-2026-03-01"`

  - `"managed-agents-2026-04-01"`

  - `"dreaming-2026-04-21"`

  - `"thinking-token-count-2026-05-13"`

  - `"server-side-fallback-2026-06-01"`

  - `"server-side-fallback-2026-07-01"`

  - `"fallback-credit-2026-06-01"`

  - `"fallback-credit-2026-07-01"`

  - `"agent-memory-2026-07-22"`

  - `"mid-conversation-tool-changes-2026-07-01"`

  - `"compact-2026-01-12"`

  - `"computer-use-2025-11-24"`

  - `"mcp-tunnels-2026-06-22"`

  - `"structured-outputs-2025-11-13"`

  - `"task-budgets-2026-03-13"`

  - `"thinking-display-updates-2026-08-18"`

  - `"mid-conversation-output-config-2026-07-01"`

  - `"thinking-binding-controls-2026-08-01"`

  - `"mid-conversation-system-clear-at-2026-08-21"`

  - `"compact-2026-09-04"`

  - `"inline-tools-2026-09-15"`

  - `"mcp-client-2026-09-15"`

  - `"ce-plugins-2026-09-01"`

  - `"spend-limit-reads-2026-09-26"`

  - `"telemetry-destinations-2026-08-11"`

  - `"webhooks-2026-10-07"`

  - `"admin-user-sign-out-2026-10-08"`

  - `"message-threads-2026-08-12"`

  - `"analytics-usage-cost-2026-08-24"`

  - `"experimental-claude-tag-2026-10-21"`

  - `"admin-ip-allowlist-2026-10-22"`

  - `"ce-claude-code-managed-settings-2026-10-06"`

  - `"ce-connectors-2026-09-16"`

  - `"ce-project-tags-2026-10-09"`

  - `"efs-2026-10-01"`

  - `"google-managed-data-controls-2026-09-01"`

  - `"mcp-client-2026-11-21"`

  - `"platform-efs-attestation-2026-11-05"`

  - `"resumption-2026-10-08"`

  - `"thinking-display-titles-2026-12-01"`

  - `"user-profiles-billing-2026-10-01"`

- `"anthropic-workspace-id": optional string`

  Optional header to select the Workspace for this request. The value is a Workspace ID (for example, `wrkspc_011CZkZaBF1tNoB5wlCeusgy`).

  Only needed for credentials that can act on more than one Workspace. A credential that belongs to a specific Workspace may omit it; if sent, it must match that Workspace.

#### Returns

- `BetaManagedAgentsSessionThread object`

  An execution thread within a `session`. Each session has one primary thread plus zero or more child threads.

  - `type: "session_thread"`

  - `id: string`

    Unique identifier for this thread.

  - `agent: BetaManagedAgentsSessionThreadAgent or BetaManagedAgentsAdvisor or BetaManagedAgentsInlineAgent`

    Resolved agent definition for this thread. Snapshot of the agent at thread creation time.

    - `BetaManagedAgentsSessionThreadAgent object`

      Resolved `agent` definition for a single `session_thread`. Snapshot of the agent at thread creation time. The multiagent roster is not repeated here; read it from `Session.agent`.

      - `type: "agent"`

      - `id: string`

      - `description: string or null`

      - `execution_identity: BetaManagedAgentsExecutionIdentity`

        Execution principal snapshotted from the agent at session creation. Always present; `{"type": "service_account"}` when runs carry no customer-named principal.

        - `BetaManagedAgentsAWSRoleExecutionIdentity object`

          An AWS IAM role principal as returned in API responses.

          - `type: "aws_role"`

          - `role_arn: string`

            The IAM role's ARN.

        - `BetaManagedAgentsServiceAccountExecutionIdentity object`

          The Anthropic-managed service account as returned in API responses.

          - `type: "service_account"`

      - `mcp_servers: array of BetaManagedAgentsMCPServerURLDefinition`

        - `type: "url"`

        - `name: string`

        - `url: string`

      - `model: BetaManagedAgentsModelConfig`

        Model identifier and configuration.

        - `id: BetaManagedAgentsModel`

          The model that will power your agent.

          See [models](https://docs.anthropic.com/en/docs/models-overview) for additional details and options.

          - `"claude-opus-5-6"`

            Powerful intelligence for coding, knowledge work, and long-running agents

          - `"claude-sonnet-5-6"`

            Efficient model for coding and agents

          - `"claude-fable-5-2"`

            Built for the most ambitious work in coding, enterprise workflows, and the sciences

          - `"claude-haiku-5-5"`

            Fastest model for high-volume, real-time tasks

          - `"claude-sonnet-5-5"`

            Efficient model for coding and agents

          - `"claude-opus-5-5"`

            Powerful intelligence for coding, knowledge work, and long-running agents

          - `"claude-fable-5-1"`

            Frontier intelligence for ambitious tasks across coding, scientific discovery, and enterprise workflows

          - `"claude-sonnet-5"`

            Efficient model for coding and agents

          - `"claude-fable-5"`

            Next generation of intelligence for the hardest knowledge work and coding problems

          - `"claude-opus-5"`

            Powerful intelligence for long-running agents and coding

          - `"claude-opus-4-8"`

            Powerful intelligence for long-running agents and coding

          - `"claude-opus-4-7"`

            Powerful intelligence for long-running agents and coding

          - `"claude-opus-4-6"`

            Powerful intelligence for long-running agents and coding

          - `"claude-sonnet-4-6"`

            Best combination of speed and intelligence

          - `"claude-haiku-4-5"`

          - `"claude-haiku-4-5-20251001"`

          - `"claude-opus-4-5"`

            **Deprecated**: Will reach end-of-life on January 22, 2027. Please migrate to claude-opus-5-5. Visit https://docs.anthropic.com/en/docs/resources/model-deprecations for more information.

            Powerful intelligence for long-running agents and coding

          - `"claude-opus-4-5-20251101"`

            **Deprecated**: Will reach end-of-life on January 22, 2027. Please migrate to claude-opus-5-5. Visit https://docs.anthropic.com/en/docs/resources/model-deprecations for more information.

            Powerful intelligence for long-running agents and coding

          - `string`

        - `effort: optional BetaManagedAgentsEffortLow or BetaManagedAgentsEffortMedium or BetaManagedAgentsEffortHigh or 2 more`

          How hard Claude works on each inference call. One of `low`, `medium`, `high`, `xhigh`, `max`. Always present; resolved to the per-model default at save time when not supplied.

          - `BetaManagedAgentsEffortLow object`

            Low effort. Favors latency over reasoning depth.

            - `type: "low"`

          - `BetaManagedAgentsEffortMedium object`

            Medium effort. Balances latency and reasoning depth.

            - `type: "medium"`

          - `BetaManagedAgentsEffortHigh object`

            High effort. Favors reasoning depth.

            - `type: "high"`

          - `BetaManagedAgentsEffortXHigh object`

            Extra-high effort. Not all models accept this level.

            - `type: "xhigh"`

          - `BetaManagedAgentsEffortMax object`

            Maximum effort. Favors reasoning depth over latency.

            - `type: "max"`

        - `inference_geo: optional string`

          Geographic region for model inference. When unset, requests fall through to the workspace's default_inference_geo.

        - `speed: optional "standard" or "fast"`

          Inference speed mode. `fast` provides significantly faster output token generation at premium pricing. Defaults to `standard`. Not all models support `fast`; invalid combinations are rejected at create time.

          - `"standard"`

          - `"fast"`

      - `name: string`

      - `skills: array of BetaManagedAgentsAnthropicSkill or BetaManagedAgentsCustomSkill`

        - `BetaManagedAgentsAnthropicSkill object`

          A resolved Anthropic-managed skill.

          - `type: "anthropic"`

          - `skill_id: string`

          - `version: string`

        - `BetaManagedAgentsCustomSkill object`

          A resolved user-created custom skill.

          - `type: "custom"`

          - `skill_id: string`

          - `version: string`

      - `system: string or null`

      - `tools: array of BetaManagedAgentsAgentToolset20260401 or BetaManagedAgentsMCPToolset or BetaManagedAgentsCustomTool`

        - `BetaManagedAgentsAgentToolset20260401 object`

          - `type: "agent_toolset_20260401"`

          - `configs: array of BetaManagedAgentsAgentToolConfig`

            - `BetaManagedAgentsBashToolConfig object`

              Configuration for the bash tool.

              - `type: "bash"`

              - `enabled: boolean`

              - `name: "bash"`

              - `permission_policy: BetaManagedAgentsAlwaysAllowPolicy or BetaManagedAgentsAlwaysAskPolicy or BetaManagedAgentsAutoPolicy`

                Permission policy for tool execution.

                - `BetaManagedAgentsAlwaysAllowPolicy object`

                  Tool calls are automatically approved without user confirmation.

                  - `type: "always_allow"`

                - `BetaManagedAgentsAlwaysAskPolicy object`

                  Tool calls require user confirmation before execution.

                  - `type: "always_ask"`

                - `BetaManagedAgentsAutoPolicy object`

                  The server decides each tool call individually: it judges, from the tool, its input, and the session content so far, whether the call is safe to execute or high-risk, and evaluates it to allow when judged safe and to deny when judged high-risk. A call the server cannot reach a judgement on evaluates to ask, or for some causes to deny, for example when the organization is out of credits or has reached a spend limit.

                  - `type: "auto"`

            - `BetaManagedAgentsEditToolConfig object`

              Configuration for the edit tool.

              - `type: "edit"`

              - `enabled: boolean`

              - `name: "edit"`

              - `permission_policy: BetaManagedAgentsAlwaysAllowPolicy or BetaManagedAgentsAlwaysAskPolicy or BetaManagedAgentsAutoPolicy`

                Permission policy for tool execution.

                - `BetaManagedAgentsAlwaysAllowPolicy object`

                  Tool calls are automatically approved without user confirmation.

                - `BetaManagedAgentsAlwaysAskPolicy object`

                  Tool calls require user confirmation before execution.

                - `BetaManagedAgentsAutoPolicy object`

                  The server decides each tool call individually: it judges, from the tool, its input, and the session content so far, whether the call is safe to execute or high-risk, and evaluates it to allow when judged safe and to deny when judged high-risk. A call the server cannot reach a judgement on evaluates to ask, or for some causes to deny, for example when the organization is out of credits or has reached a spend limit.

            - `BetaManagedAgentsReadToolConfig object`

              Configuration for the read tool.

              - `type: "read"`

              - `enabled: boolean`

              - `name: "read"`

              - `permission_policy: BetaManagedAgentsAlwaysAllowPolicy or BetaManagedAgentsAlwaysAskPolicy or BetaManagedAgentsAutoPolicy`

                Permission policy for tool execution.

                - `BetaManagedAgentsAlwaysAllowPolicy object`

                  Tool calls are automatically approved without user confirmation.

                - `BetaManagedAgentsAlwaysAskPolicy object`

                  Tool calls require user confirmation before execution.

                - `BetaManagedAgentsAutoPolicy object`

                  The server decides each tool call individually: it judges, from the tool, its input, and the session content so far, whether the call is safe to execute or high-risk, and evaluates it to allow when judged safe and to deny when judged high-risk. A call the server cannot reach a judgement on evaluates to ask, or for some causes to deny, for example when the organization is out of credits or has reached a spend limit.

            - `BetaManagedAgentsWriteToolConfig object`

              Configuration for the write tool.

              - `type: "write"`

              - `enabled: boolean`

              - `name: "write"`

              - `permission_policy: BetaManagedAgentsAlwaysAllowPolicy or BetaManagedAgentsAlwaysAskPolicy or BetaManagedAgentsAutoPolicy`

                Permission policy for tool execution.

                - `BetaManagedAgentsAlwaysAllowPolicy object`

                  Tool calls are automatically approved without user confirmation.

                - `BetaManagedAgentsAlwaysAskPolicy object`

                  Tool calls require user confirmation before execution.

                - `BetaManagedAgentsAutoPolicy object`

                  The server decides each tool call individually: it judges, from the tool, its input, and the session content so far, whether the call is safe to execute or high-risk, and evaluates it to allow when judged safe and to deny when judged high-risk. A call the server cannot reach a judgement on evaluates to ask, or for some causes to deny, for example when the organization is out of credits or has reached a spend limit.

            - `BetaManagedAgentsGlobToolConfig object`

              Configuration for the glob tool.

              - `type: "glob"`

              - `enabled: boolean`

              - `name: "glob"`

              - `permission_policy: BetaManagedAgentsAlwaysAllowPolicy or BetaManagedAgentsAlwaysAskPolicy or BetaManagedAgentsAutoPolicy`

                Permission policy for tool execution.

                - `BetaManagedAgentsAlwaysAllowPolicy object`

                  Tool calls are automatically approved without user confirmation.

                - `BetaManagedAgentsAlwaysAskPolicy object`

                  Tool calls require user confirmation before execution.

                - `BetaManagedAgentsAutoPolicy object`

                  The server decides each tool call individually: it judges, from the tool, its input, and the session content so far, whether the call is safe to execute or high-risk, and evaluates it to allow when judged safe and to deny when judged high-risk. A call the server cannot reach a judgement on evaluates to ask, or for some causes to deny, for example when the organization is out of credits or has reached a spend limit.

            - `BetaManagedAgentsGrepToolConfig object`

              Configuration for the grep tool.

              - `type: "grep"`

              - `enabled: boolean`

              - `name: "grep"`

              - `permission_policy: BetaManagedAgentsAlwaysAllowPolicy or BetaManagedAgentsAlwaysAskPolicy or BetaManagedAgentsAutoPolicy`

                Permission policy for tool execution.

                - `BetaManagedAgentsAlwaysAllowPolicy object`

                  Tool calls are automatically approved without user confirmation.

                - `BetaManagedAgentsAlwaysAskPolicy object`

                  Tool calls require user confirmation before execution.

                - `BetaManagedAgentsAutoPolicy object`

                  The server decides each tool call individually: it judges, from the tool, its input, and the session content so far, whether the call is safe to execute or high-risk, and evaluates it to allow when judged safe and to deny when judged high-risk. A call the server cannot reach a judgement on evaluates to ask, or for some causes to deny, for example when the organization is out of credits or has reached a spend limit.

            - `BetaManagedAgentsWebFetchToolConfig object`

              Configuration for the web_fetch tool.

              - `type: "web_fetch"`

              - `enabled: boolean`

              - `name: "web_fetch"`

              - `permission_policy: BetaManagedAgentsAlwaysAllowPolicy or BetaManagedAgentsAlwaysAskPolicy or BetaManagedAgentsAutoPolicy`

                Permission policy for tool execution.

                - `BetaManagedAgentsAlwaysAllowPolicy object`

                  Tool calls are automatically approved without user confirmation.

                - `BetaManagedAgentsAlwaysAskPolicy object`

                  Tool calls require user confirmation before execution.

                - `BetaManagedAgentsAutoPolicy object`

                  The server decides each tool call individually: it judges, from the tool, its input, and the session content so far, whether the call is safe to execute or high-risk, and evaluates it to allow when judged safe and to deny when judged high-risk. A call the server cannot reach a judgement on evaluates to ask, or for some causes to deny, for example when the organization is out of credits or has reached a spend limit.

              - `url_sources: BetaManagedAgentsWebFetchURLSources or null`

                Which sources contribute URLs the tool may fetch, always in the object form. Null when not set, which allows every source.

                - `client_tool_results: BetaManagedAgentsWebFetchURLSourceToolFilter or null`

                  Which custom tools' results contribute URLs that may be fetched. Null when not set, which allows every custom tool's results.

                  - `BetaManagedAgentsWebFetchURLSourceAll object`

                    Every URL from this source may be fetched. This is the default.

                    - `type: "all"`

                  - `BetaManagedAgentsWebFetchURLSourceNone object`

                    This source contributes no URLs that may be fetched.

                    - `type: "none"`

                  - `BetaManagedAgentsWebFetchURLSourceOnly object`

                    Only the named tools' results contribute URLs that may be fetched.

                    - `type: "only"`

                    - `tools: array of BetaManagedAgentsWebFetchURLSourceToolReference`

                      The tools whose results contribute. Between 1 and 128 entries, each with a different name. An empty list is rejected; use "none" to allow no tool's results.

                      - `type: "tool_reference"`

                        Must be "tool_reference".

                      - `name: string`

                        Name of the tool. Compared exactly, so upper and lower case letters are different.

                        minLength: 1, maxLength: 128

                  - `BetaManagedAgentsWebFetchURLSourceExcept object`

                    Every tool's results contribute URLs that may be fetched, except the named tools' results.

                    - `type: "except"`

                    - `tools: array of BetaManagedAgentsWebFetchURLSourceToolReference`

                      The tools whose results do not contribute. Between 1 and 128 entries, each with a different name. An empty list is rejected; use "all" to leave out no tool's results.

                      - `type: "tool_reference"`

                        Must be "tool_reference".

                      - `name: string`

                        Name of the tool. Compared exactly, so upper and lower case letters are different.

                        minLength: 1, maxLength: 128

                - `server_tool_results: BetaManagedAgentsWebFetchURLSourceToolFilter or null`

                  Which of the web_search and web_fetch tools' results contribute URLs that may be fetched. Null when not set, which allows both.

                - `user_input: BetaManagedAgentsWebFetchURLSourceUserInput or null`

                  Whether URLs in the text of user messages may be fetched. Null when not set, which allows them.

                  - `BetaManagedAgentsWebFetchURLSourceAll object`

                    Every URL from this source may be fetched. This is the default.

                  - `BetaManagedAgentsWebFetchURLSourceNone object`

                    This source contributes no URLs that may be fetched.

              - `allowed_domains: optional array of string`

              - `blocked_domains: optional array of string`

              - `max_content_tokens: optional number or null`

                format: int32

            - `BetaManagedAgentsWebSearchToolConfig object`

              Configuration for the web_search tool.

              - `type: "web_search"`

              - `enabled: boolean`

              - `name: "web_search"`

              - `permission_policy: BetaManagedAgentsAlwaysAllowPolicy or BetaManagedAgentsAlwaysAskPolicy or BetaManagedAgentsAutoPolicy`

                Permission policy for tool execution.

                - `BetaManagedAgentsAlwaysAllowPolicy object`

                  Tool calls are automatically approved without user confirmation.

                - `BetaManagedAgentsAlwaysAskPolicy object`

                  Tool calls require user confirmation before execution.

                - `BetaManagedAgentsAutoPolicy object`

                  The server decides each tool call individually: it judges, from the tool, its input, and the session content so far, whether the call is safe to execute or high-risk, and evaluates it to allow when judged safe and to deny when judged high-risk. A call the server cannot reach a judgement on evaluates to ask, or for some causes to deny, for example when the organization is out of credits or has reached a spend limit.

              - `allowed_domains: optional array of string`

              - `blocked_domains: optional array of string`

              - `user_location: optional BetaManagedAgentsUserLocation or null`

                Approximate user location for search result localization.

                - `type: "approximate"`

                  Location precision. Only "approximate" is supported.

                - `city: optional string or null`

                  City name.

                  minLength: 1, maxLength: 255

                - `country: optional string or null`

                  Two-letter ISO 3166-1 country code, uppercase.

                  pattern: ^[A-Z]{2}$

                - `region: optional string or null`

                  Region or state name.

                  minLength: 1, maxLength: 255

                - `timezone: optional string or null`

                  IANA timezone identifier, e.g. "America/Los_Angeles".

                  minLength: 1, maxLength: 255

          - `default_config: BetaManagedAgentsAgentToolsetDefaultConfig`

            Resolved default configuration for agent tools.

            - `enabled: boolean`

            - `permission_policy: BetaManagedAgentsAlwaysAllowPolicy or BetaManagedAgentsAlwaysAskPolicy or BetaManagedAgentsAutoPolicy`

              Permission policy for tool execution.

              - `BetaManagedAgentsAlwaysAllowPolicy object`

                Tool calls are automatically approved without user confirmation.

              - `BetaManagedAgentsAlwaysAskPolicy object`

                Tool calls require user confirmation before execution.

              - `BetaManagedAgentsAutoPolicy object`

                The server decides each tool call individually: it judges, from the tool, its input, and the session content so far, whether the call is safe to execute or high-risk, and evaluates it to allow when judged safe and to deny when judged high-risk. A call the server cannot reach a judgement on evaluates to ask, or for some causes to deny, for example when the organization is out of credits or has reached a spend limit.

        - `BetaManagedAgentsMCPToolset object`

          - `type: "mcp_toolset"`

          - `configs: array of BetaManagedAgentsMCPToolConfig`

            - `enabled: boolean`

            - `name: string`

            - `permission_policy: BetaManagedAgentsAlwaysAllowPolicy or BetaManagedAgentsAlwaysAskPolicy or BetaManagedAgentsAutoPolicy`

              Permission policy for tool execution.

              - `BetaManagedAgentsAlwaysAllowPolicy object`

                Tool calls are automatically approved without user confirmation.

              - `BetaManagedAgentsAlwaysAskPolicy object`

                Tool calls require user confirmation before execution.

              - `BetaManagedAgentsAutoPolicy object`

                The server decides each tool call individually: it judges, from the tool, its input, and the session content so far, whether the call is safe to execute or high-risk, and evaluates it to allow when judged safe and to deny when judged high-risk. A call the server cannot reach a judgement on evaluates to ask, or for some causes to deny, for example when the organization is out of credits or has reached a spend limit.

          - `default_config: BetaManagedAgentsMCPToolsetDefaultConfig`

            Resolved default configuration for all tools from an MCP server.

            - `enabled: boolean`

            - `permission_policy: BetaManagedAgentsAlwaysAllowPolicy or BetaManagedAgentsAlwaysAskPolicy or BetaManagedAgentsAutoPolicy`

              Permission policy for tool execution.

              - `BetaManagedAgentsAlwaysAllowPolicy object`

                Tool calls are automatically approved without user confirmation.

              - `BetaManagedAgentsAlwaysAskPolicy object`

                Tool calls require user confirmation before execution.

              - `BetaManagedAgentsAutoPolicy object`

                The server decides each tool call individually: it judges, from the tool, its input, and the session content so far, whether the call is safe to execute or high-risk, and evaluates it to allow when judged safe and to deny when judged high-risk. A call the server cannot reach a judgement on evaluates to ask, or for some causes to deny, for example when the organization is out of credits or has reached a spend limit.

          - `mcp_server_name: string`

        - `BetaManagedAgentsCustomTool object`

          A custom tool as returned in API responses.

          - `type: "custom"`

          - `description: string`

          - `input_schema: BetaManagedAgentsCustomToolInputSchema`

            JSON Schema for custom tool input parameters.

            - `type: "object"`

            - `properties: optional map[unknown] or null`

            - `required: optional array of string or null`

          - `name: string`

          - `permission_policy: optional BetaManagedAgentsAlwaysAllowPolicy or BetaManagedAgentsAlwaysAskPolicy or BetaManagedAgentsAutoPolicy`

            Permission policy for this tool. Can be absent when none was set, which means always_allow.

            - `BetaManagedAgentsAlwaysAllowPolicy object`

              Tool calls are automatically approved without user confirmation.

            - `BetaManagedAgentsAlwaysAskPolicy object`

              Tool calls require user confirmation before execution.

            - `BetaManagedAgentsAutoPolicy object`

              The server decides each tool call individually: it judges, from the tool, its input, and the session content so far, whether the call is safe to execute or high-risk, and evaluates it to allow when judged safe and to deny when judged high-risk. A call the server cannot reach a judgement on evaluates to ask, or for some causes to deny, for example when the organization is out of credits or has reached a spend limit.

      - `version: number`

        format: int32

    - `BetaManagedAgentsAdvisor object`

      Platform advisor roster entry: a model the session's primary thread may consult mid-turn.

      - `type: "advisor"`

      - `model: string`

        The advisor model id.

    - `BetaManagedAgentsInlineAgent object`

      An agent that has no Agent resource, and so no `id` or `version`. It is defined inline, in a workflow run's plan or when a session thread is spawned, and is not saved.

      - `type: "inline"`

      - `description: string or null`

      - `execution_identity: BetaManagedAgentsExecutionIdentity`

        The session's execution principal.

      - `mcp_servers: array of BetaManagedAgentsMCPServerURLDefinition`

        - `type: "url"`

        - `name: string`

        - `url: string`

      - `model: BetaManagedAgentsModelConfig`

        Model identifier and configuration.

      - `name: string`

        The name that the agent's definition gave, or one that the server assigned.

      - `skills: array of BetaManagedAgentsAnthropicSkill or BetaManagedAgentsCustomSkill`

        - `BetaManagedAgentsAnthropicSkill object`

          A resolved Anthropic-managed skill.

        - `BetaManagedAgentsCustomSkill object`

          A resolved user-created custom skill.

      - `system: string or null`

      - `tools: array of BetaManagedAgentsAgentToolset20260401 or BetaManagedAgentsMCPToolset or BetaManagedAgentsCustomTool`

        - `BetaManagedAgentsAgentToolset20260401 object`

        - `BetaManagedAgentsMCPToolset object`

        - `BetaManagedAgentsCustomTool object`

          A custom tool as returned in API responses.

  - `archived_at: string or null`

    When the thread was archived. Null if not archived.

    format: date-time

  - `created_at: string`

    When the thread was created.

    format: date-time

  - `parent_thread_id: string or null`

    Parent thread that spawned this thread. Null for the primary thread.

  - `session_id: string`

    The session this thread belongs to.

  - `stats: BetaManagedAgentsSessionThreadStats or null`

    Timing statistics for this thread. Null until the thread's first status transition.

    - `active_seconds: optional number`

      Cumulative time in seconds the thread spent actively running. Excludes idle time.

      format: double

    - `duration_seconds: optional number`

      Elapsed time since thread creation in seconds. For archived threads, frozen at the final update.

      format: double

    - `startup_seconds: optional number`

      Time in seconds for the thread to begin running. Zero for child threads, which start immediately.

      format: double

  - `status: BetaManagedAgentsSessionThreadStatus`

    Current execution status of the thread.

    - `"running"`

    - `"idle"`

    - `"rescheduling"`

    - `"terminated"`

  - `updated_at: string`

    When the thread was last updated.

    format: date-time

  - `usage: BetaManagedAgentsSessionThreadUsage or null`

    Cumulative token usage for this thread. Null until the thread's first idle transition.

    - `active_seconds: optional number`

      Cumulative time in seconds this thread spent in running status. Equal to `stats.active_seconds`; surfaced here so a thread's usage carries every quantity its cost is priced on.

      format: double

    - `cache_creation: optional BetaManagedAgentsCacheCreationUsage`

      Tokens used to create prompt cache entries, broken down by cache TTL.

      - `ephemeral_1h_input_tokens: optional number`

        Tokens used to create 1-hour ephemeral cache entries.

        format: int64

      - `ephemeral_5m_input_tokens: optional number`

        Tokens used to create 5-minute ephemeral cache entries.

        format: int64

    - `cache_read_input_tokens: optional number`

      Total tokens read from prompt cache.

      format: int64

    - `input_tokens: optional number`

      Total input tokens consumed across all turns.

      format: int64

    - `list_cost: optional BetaMonetaryAmount or null`

      Cumulative list cost of this thread across all turns, priced at public list rates. Absent until cost tracking is available for the thread. Each figure is rounded to the nearest cent independently and the session's aggregate `usage.list_cost` additionally includes session runtime, so per-thread costs do not sum exactly to the session figure; the session figure is authoritative and is what a budget is enforced against.

      - `amount: string`

        Amount in minor units of the currency, as an integer decimal string with no leading zeros: "2500" is $25.00 and "50" is fifty cents. A string rather than a number so no float rounding is ever applied.

        maxLength: 19, pattern: ^(0|[1-9]\d*)$

      - `currency: BetaCurrency`

        Uppercase ISO-4217 currency code. `USD` is the only currency currently supported; the accepted set is closed and grows only when a new currency is priced.

    - `output_tokens: optional number`

      Total output tokens generated across all turns.

      format: int64

    - `server_tool_use: optional BetaManagedAgentsServerToolUsage or null`

      Cumulative server-executed tool usage across all turns of this thread. Absent until server-tool tracking is available for the thread.

      - `web_fetch_requests: optional number`

        Number of server-executed web fetch requests.

        format: int32

      - `web_search_requests: optional number`

        Number of server-executed web search requests.

        format: int32

  - `workflow_run_id: string or null`

    Identifier of the workflow run that created the thread, or `null` for any other thread.

#### Example

```bash
curl https://api.anthropic.com/v1/sessions/$SESSION_ID/threads/$THREAD_ID \
    -H 'anthropic-version: 2026-10-21' \
    -H 'anthropic-beta: managed-agents-2026-04-01' \
    -H "Authorization: Bearer $ANTHROPIC_API_KEY"
```

##### Response (200)

```json
{
  "id": "sthr_011CZkZVWa6oJjw1rgXZpnBt",
  "agent": {
    "id": "agent_011CZkYqphY8vELVzwCUpqiQ",
    "description": "A focused research subagent.",
    "execution_identity": {
      "type": "service_account"
    },
    "mcp_servers": [],
    "model": {
      "id": "claude-opus-5-5",
      "effort": {
        "type": "low"
      },
      "inference_geo": "inference_geo",
      "speed": "standard"
    },
    "name": "Researcher",
    "skills": [],
    "system": "You are a research subagent that gathers and summarises sources for the coordinating agent.",
    "tools": [
      {
        "configs": [],
        "default_config": {
          "enabled": true,
          "permission_policy": {
            "type": "always_ask"
          }
        },
        "type": "agent_toolset_20260401"
      }
    ],
    "type": "agent",
    "version": 1
  },
  "archived_at": null,
  "created_at": "2026-03-15T10:00:00Z",
  "parent_thread_id": null,
  "session_id": "sesn_011CZkZAtmR3yMPDzynEDxu7",
  "stats": {
    "active_seconds": 0,
    "duration_seconds": 0,
    "startup_seconds": 0
  },
  "status": "idle",
  "type": "session_thread",
  "updated_at": "2026-03-15T10:00:00Z",
  "usage": {
    "active_seconds": 0,
    "cache_creation": {
      "ephemeral_1h_input_tokens": 0,
      "ephemeral_5m_input_tokens": 0
    },
    "cache_read_input_tokens": 0,
    "input_tokens": 0,
    "list_cost": {
      "amount": "2500",
      "currency": "USD"
    },
    "output_tokens": 0,
    "server_tool_use": {
      "web_fetch_requests": 0,
      "web_search_requests": 3
    }
  },
  "workflow_run_id": null
}
```

#### Example (Claude Platform on AWS)

```bash
curl https://aws-external-anthropic.$AWS_REGION.api.aws/v1/sessions/$SESSION_ID/threads/$THREAD_ID \
    -H 'anthropic-version: 2026-10-21' \
    -H 'anthropic-beta: managed-agents-2026-04-01' \
    --aws-sigv4 "aws:amz:$AWS_REGION:aws-external-anthropic" \
    --user "$AWS_ACCESS_KEY_ID:$AWS_SECRET_ACCESS_KEY" \
    -H "x-amz-security-token: $AWS_SESSION_TOKEN" \
    -H "anthropic-workspace-id: $ANTHROPIC_AWS_WORKSPACE_ID"
```

#### Example (Google Cloud, Anthropic managed)

```bash
curl https://claude.googleapis.com/v1/projects/$ANTHROPIC_GOOGLE_CLOUD_PROJECT/locations/global/workspaces/$ANTHROPIC_GOOGLE_CLOUD_WORKSPACE_ID/invoke/v1/sessions/$SESSION_ID/threads/$THREAD_ID \
    -H 'anthropic-version: 2026-10-21' \
    -H 'anthropic-beta: managed-agents-2026-04-01' \
    -H "Authorization: Bearer $(gcloud auth application-default print-access-token)"
```

### Archive Session Thread

**POST** `/v1/sessions/{session_id}/threads/{thread_id}/archive`

Archive Session Thread

#### Path parameters

- `session_id: string`

- `thread_id: string`

#### Headers

- `"anthropic-version": optional string`

  The version of the Claude API you want to use.

  Read more about versioning and our version history [here](https://platform.claude.com/docs/en/api/versioning?sdk=http).

- `"anthropic-beta": optional array of AnthropicBeta`

  This endpoint is in beta: requests must send `managed-agents-2026-04-01` in this header.

  - `string`

  - `"computer-use-2024-10-22"`

  - `"computer-use-2025-01-24"`

  - `"output-128k-2025-02-19"`

  - `"mcp-client-2025-04-04"`

  - `"mcp-client-2025-11-20"`

  - `"dev-full-thinking-2025-05-14"`

  - `"interleaved-thinking-2025-05-14"`

  - `"code-execution-2025-05-22"`

  - `"context-1m-2025-08-07"`

  - `"context-management-2025-06-27"`

  - `"model-context-window-exceeded-2025-08-26"`

  - `"fast-mode-2026-02-01"`

  - `"output-300k-2026-03-24"`

  - `"user-profiles-2026-03-24"`

  - `"user-profiles-2026-08-18"`

  - `"user-profiles-2026-09-04"`

  - `"advisor-tool-2026-03-01"`

  - `"managed-agents-2026-04-01"`

  - `"dreaming-2026-04-21"`

  - `"thinking-token-count-2026-05-13"`

  - `"server-side-fallback-2026-06-01"`

  - `"server-side-fallback-2026-07-01"`

  - `"fallback-credit-2026-06-01"`

  - `"fallback-credit-2026-07-01"`

  - `"agent-memory-2026-07-22"`

  - `"mid-conversation-tool-changes-2026-07-01"`

  - `"compact-2026-01-12"`

  - `"computer-use-2025-11-24"`

  - `"mcp-tunnels-2026-06-22"`

  - `"structured-outputs-2025-11-13"`

  - `"task-budgets-2026-03-13"`

  - `"thinking-display-updates-2026-08-18"`

  - `"mid-conversation-output-config-2026-07-01"`

  - `"thinking-binding-controls-2026-08-01"`

  - `"mid-conversation-system-clear-at-2026-08-21"`

  - `"compact-2026-09-04"`

  - `"inline-tools-2026-09-15"`

  - `"mcp-client-2026-09-15"`

  - `"ce-plugins-2026-09-01"`

  - `"spend-limit-reads-2026-09-26"`

  - `"telemetry-destinations-2026-08-11"`

  - `"webhooks-2026-10-07"`

  - `"admin-user-sign-out-2026-10-08"`

  - `"message-threads-2026-08-12"`

  - `"analytics-usage-cost-2026-08-24"`

  - `"experimental-claude-tag-2026-10-21"`

  - `"admin-ip-allowlist-2026-10-22"`

  - `"ce-claude-code-managed-settings-2026-10-06"`

  - `"ce-connectors-2026-09-16"`

  - `"ce-project-tags-2026-10-09"`

  - `"efs-2026-10-01"`

  - `"google-managed-data-controls-2026-09-01"`

  - `"mcp-client-2026-11-21"`

  - `"platform-efs-attestation-2026-11-05"`

  - `"resumption-2026-10-08"`

  - `"thinking-display-titles-2026-12-01"`

  - `"user-profiles-billing-2026-10-01"`

- `"anthropic-workspace-id": optional string`

  Optional header to select the Workspace for this request. The value is a Workspace ID (for example, `wrkspc_011CZkZaBF1tNoB5wlCeusgy`).

  Only needed for credentials that can act on more than one Workspace. A credential that belongs to a specific Workspace may omit it; if sent, it must match that Workspace.

#### Returns

- `BetaManagedAgentsSessionThread object`

  An execution thread within a `session`. Each session has one primary thread plus zero or more child threads.

  - `type: "session_thread"`

  - `id: string`

    Unique identifier for this thread.

  - `agent: BetaManagedAgentsSessionThreadAgent or BetaManagedAgentsAdvisor or BetaManagedAgentsInlineAgent`

    Resolved agent definition for this thread. Snapshot of the agent at thread creation time.

    - `BetaManagedAgentsSessionThreadAgent object`

      Resolved `agent` definition for a single `session_thread`. Snapshot of the agent at thread creation time. The multiagent roster is not repeated here; read it from `Session.agent`.

      - `type: "agent"`

      - `id: string`

      - `description: string or null`

      - `execution_identity: BetaManagedAgentsExecutionIdentity`

        Execution principal snapshotted from the agent at session creation. Always present; `{"type": "service_account"}` when runs carry no customer-named principal.

        - `BetaManagedAgentsAWSRoleExecutionIdentity object`

          An AWS IAM role principal as returned in API responses.

          - `type: "aws_role"`

          - `role_arn: string`

            The IAM role's ARN.

        - `BetaManagedAgentsServiceAccountExecutionIdentity object`

          The Anthropic-managed service account as returned in API responses.

          - `type: "service_account"`

      - `mcp_servers: array of BetaManagedAgentsMCPServerURLDefinition`

        - `type: "url"`

        - `name: string`

        - `url: string`

      - `model: BetaManagedAgentsModelConfig`

        Model identifier and configuration.

        - `id: BetaManagedAgentsModel`

          The model that will power your agent.

          See [models](https://docs.anthropic.com/en/docs/models-overview) for additional details and options.

          - `"claude-opus-5-6"`

            Powerful intelligence for coding, knowledge work, and long-running agents

          - `"claude-sonnet-5-6"`

            Efficient model for coding and agents

          - `"claude-fable-5-2"`

            Built for the most ambitious work in coding, enterprise workflows, and the sciences

          - `"claude-haiku-5-5"`

            Fastest model for high-volume, real-time tasks

          - `"claude-sonnet-5-5"`

            Efficient model for coding and agents

          - `"claude-opus-5-5"`

            Powerful intelligence for coding, knowledge work, and long-running agents

          - `"claude-fable-5-1"`

            Frontier intelligence for ambitious tasks across coding, scientific discovery, and enterprise workflows

          - `"claude-sonnet-5"`

            Efficient model for coding and agents

          - `"claude-fable-5"`

            Next generation of intelligence for the hardest knowledge work and coding problems

          - `"claude-opus-5"`

            Powerful intelligence for long-running agents and coding

          - `"claude-opus-4-8"`

            Powerful intelligence for long-running agents and coding

          - `"claude-opus-4-7"`

            Powerful intelligence for long-running agents and coding

          - `"claude-opus-4-6"`

            Powerful intelligence for long-running agents and coding

          - `"claude-sonnet-4-6"`

            Best combination of speed and intelligence

          - `"claude-haiku-4-5"`

          - `"claude-haiku-4-5-20251001"`

          - `"claude-opus-4-5"`

            **Deprecated**: Will reach end-of-life on January 22, 2027. Please migrate to claude-opus-5-5. Visit https://docs.anthropic.com/en/docs/resources/model-deprecations for more information.

            Powerful intelligence for long-running agents and coding

          - `"claude-opus-4-5-20251101"`

            **Deprecated**: Will reach end-of-life on January 22, 2027. Please migrate to claude-opus-5-5. Visit https://docs.anthropic.com/en/docs/resources/model-deprecations for more information.

            Powerful intelligence for long-running agents and coding

          - `string`

        - `effort: optional BetaManagedAgentsEffortLow or BetaManagedAgentsEffortMedium or BetaManagedAgentsEffortHigh or 2 more`

          How hard Claude works on each inference call. One of `low`, `medium`, `high`, `xhigh`, `max`. Always present; resolved to the per-model default at save time when not supplied.

          - `BetaManagedAgentsEffortLow object`

            Low effort. Favors latency over reasoning depth.

            - `type: "low"`

          - `BetaManagedAgentsEffortMedium object`

            Medium effort. Balances latency and reasoning depth.

            - `type: "medium"`

          - `BetaManagedAgentsEffortHigh object`

            High effort. Favors reasoning depth.

            - `type: "high"`

          - `BetaManagedAgentsEffortXHigh object`

            Extra-high effort. Not all models accept this level.

            - `type: "xhigh"`

          - `BetaManagedAgentsEffortMax object`

            Maximum effort. Favors reasoning depth over latency.

            - `type: "max"`

        - `inference_geo: optional string`

          Geographic region for model inference. When unset, requests fall through to the workspace's default_inference_geo.

        - `speed: optional "standard" or "fast"`

          Inference speed mode. `fast` provides significantly faster output token generation at premium pricing. Defaults to `standard`. Not all models support `fast`; invalid combinations are rejected at create time.

          - `"standard"`

          - `"fast"`

      - `name: string`

      - `skills: array of BetaManagedAgentsAnthropicSkill or BetaManagedAgentsCustomSkill`

        - `BetaManagedAgentsAnthropicSkill object`

          A resolved Anthropic-managed skill.

          - `type: "anthropic"`

          - `skill_id: string`

          - `version: string`

        - `BetaManagedAgentsCustomSkill object`

          A resolved user-created custom skill.

          - `type: "custom"`

          - `skill_id: string`

          - `version: string`

      - `system: string or null`

      - `tools: array of BetaManagedAgentsAgentToolset20260401 or BetaManagedAgentsMCPToolset or BetaManagedAgentsCustomTool`

        - `BetaManagedAgentsAgentToolset20260401 object`

          - `type: "agent_toolset_20260401"`

          - `configs: array of BetaManagedAgentsAgentToolConfig`

            - `BetaManagedAgentsBashToolConfig object`

              Configuration for the bash tool.

              - `type: "bash"`

              - `enabled: boolean`

              - `name: "bash"`

              - `permission_policy: BetaManagedAgentsAlwaysAllowPolicy or BetaManagedAgentsAlwaysAskPolicy or BetaManagedAgentsAutoPolicy`

                Permission policy for tool execution.

                - `BetaManagedAgentsAlwaysAllowPolicy object`

                  Tool calls are automatically approved without user confirmation.

                  - `type: "always_allow"`

                - `BetaManagedAgentsAlwaysAskPolicy object`

                  Tool calls require user confirmation before execution.

                  - `type: "always_ask"`

                - `BetaManagedAgentsAutoPolicy object`

                  The server decides each tool call individually: it judges, from the tool, its input, and the session content so far, whether the call is safe to execute or high-risk, and evaluates it to allow when judged safe and to deny when judged high-risk. A call the server cannot reach a judgement on evaluates to ask, or for some causes to deny, for example when the organization is out of credits or has reached a spend limit.

                  - `type: "auto"`

            - `BetaManagedAgentsEditToolConfig object`

              Configuration for the edit tool.

              - `type: "edit"`

              - `enabled: boolean`

              - `name: "edit"`

              - `permission_policy: BetaManagedAgentsAlwaysAllowPolicy or BetaManagedAgentsAlwaysAskPolicy or BetaManagedAgentsAutoPolicy`

                Permission policy for tool execution.

                - `BetaManagedAgentsAlwaysAllowPolicy object`

                  Tool calls are automatically approved without user confirmation.

                - `BetaManagedAgentsAlwaysAskPolicy object`

                  Tool calls require user confirmation before execution.

                - `BetaManagedAgentsAutoPolicy object`

                  The server decides each tool call individually: it judges, from the tool, its input, and the session content so far, whether the call is safe to execute or high-risk, and evaluates it to allow when judged safe and to deny when judged high-risk. A call the server cannot reach a judgement on evaluates to ask, or for some causes to deny, for example when the organization is out of credits or has reached a spend limit.

            - `BetaManagedAgentsReadToolConfig object`

              Configuration for the read tool.

              - `type: "read"`

              - `enabled: boolean`

              - `name: "read"`

              - `permission_policy: BetaManagedAgentsAlwaysAllowPolicy or BetaManagedAgentsAlwaysAskPolicy or BetaManagedAgentsAutoPolicy`

                Permission policy for tool execution.

                - `BetaManagedAgentsAlwaysAllowPolicy object`

                  Tool calls are automatically approved without user confirmation.

                - `BetaManagedAgentsAlwaysAskPolicy object`

                  Tool calls require user confirmation before execution.

                - `BetaManagedAgentsAutoPolicy object`

                  The server decides each tool call individually: it judges, from the tool, its input, and the session content so far, whether the call is safe to execute or high-risk, and evaluates it to allow when judged safe and to deny when judged high-risk. A call the server cannot reach a judgement on evaluates to ask, or for some causes to deny, for example when the organization is out of credits or has reached a spend limit.

            - `BetaManagedAgentsWriteToolConfig object`

              Configuration for the write tool.

              - `type: "write"`

              - `enabled: boolean`

              - `name: "write"`

              - `permission_policy: BetaManagedAgentsAlwaysAllowPolicy or BetaManagedAgentsAlwaysAskPolicy or BetaManagedAgentsAutoPolicy`

                Permission policy for tool execution.

                - `BetaManagedAgentsAlwaysAllowPolicy object`

                  Tool calls are automatically approved without user confirmation.

                - `BetaManagedAgentsAlwaysAskPolicy object`

                  Tool calls require user confirmation before execution.

                - `BetaManagedAgentsAutoPolicy object`

                  The server decides each tool call individually: it judges, from the tool, its input, and the session content so far, whether the call is safe to execute or high-risk, and evaluates it to allow when judged safe and to deny when judged high-risk. A call the server cannot reach a judgement on evaluates to ask, or for some causes to deny, for example when the organization is out of credits or has reached a spend limit.

            - `BetaManagedAgentsGlobToolConfig object`

              Configuration for the glob tool.

              - `type: "glob"`

              - `enabled: boolean`

              - `name: "glob"`

              - `permission_policy: BetaManagedAgentsAlwaysAllowPolicy or BetaManagedAgentsAlwaysAskPolicy or BetaManagedAgentsAutoPolicy`

                Permission policy for tool execution.

                - `BetaManagedAgentsAlwaysAllowPolicy object`

                  Tool calls are automatically approved without user confirmation.

                - `BetaManagedAgentsAlwaysAskPolicy object`

                  Tool calls require user confirmation before execution.

                - `BetaManagedAgentsAutoPolicy object`

                  The server decides each tool call individually: it judges, from the tool, its input, and the session content so far, whether the call is safe to execute or high-risk, and evaluates it to allow when judged safe and to deny when judged high-risk. A call the server cannot reach a judgement on evaluates to ask, or for some causes to deny, for example when the organization is out of credits or has reached a spend limit.

            - `BetaManagedAgentsGrepToolConfig object`

              Configuration for the grep tool.

              - `type: "grep"`

              - `enabled: boolean`

              - `name: "grep"`

              - `permission_policy: BetaManagedAgentsAlwaysAllowPolicy or BetaManagedAgentsAlwaysAskPolicy or BetaManagedAgentsAutoPolicy`

                Permission policy for tool execution.

                - `BetaManagedAgentsAlwaysAllowPolicy object`

                  Tool calls are automatically approved without user confirmation.

                - `BetaManagedAgentsAlwaysAskPolicy object`

                  Tool calls require user confirmation before execution.

                - `BetaManagedAgentsAutoPolicy object`

                  The server decides each tool call individually: it judges, from the tool, its input, and the session content so far, whether the call is safe to execute or high-risk, and evaluates it to allow when judged safe and to deny when judged high-risk. A call the server cannot reach a judgement on evaluates to ask, or for some causes to deny, for example when the organization is out of credits or has reached a spend limit.

            - `BetaManagedAgentsWebFetchToolConfig object`

              Configuration for the web_fetch tool.

              - `type: "web_fetch"`

              - `enabled: boolean`

              - `name: "web_fetch"`

              - `permission_policy: BetaManagedAgentsAlwaysAllowPolicy or BetaManagedAgentsAlwaysAskPolicy or BetaManagedAgentsAutoPolicy`

                Permission policy for tool execution.

                - `BetaManagedAgentsAlwaysAllowPolicy object`

                  Tool calls are automatically approved without user confirmation.

                - `BetaManagedAgentsAlwaysAskPolicy object`

                  Tool calls require user confirmation before execution.

                - `BetaManagedAgentsAutoPolicy object`

                  The server decides each tool call individually: it judges, from the tool, its input, and the session content so far, whether the call is safe to execute or high-risk, and evaluates it to allow when judged safe and to deny when judged high-risk. A call the server cannot reach a judgement on evaluates to ask, or for some causes to deny, for example when the organization is out of credits or has reached a spend limit.

              - `url_sources: BetaManagedAgentsWebFetchURLSources or null`

                Which sources contribute URLs the tool may fetch, always in the object form. Null when not set, which allows every source.

                - `client_tool_results: BetaManagedAgentsWebFetchURLSourceToolFilter or null`

                  Which custom tools' results contribute URLs that may be fetched. Null when not set, which allows every custom tool's results.

                  - `BetaManagedAgentsWebFetchURLSourceAll object`

                    Every URL from this source may be fetched. This is the default.

                    - `type: "all"`

                  - `BetaManagedAgentsWebFetchURLSourceNone object`

                    This source contributes no URLs that may be fetched.

                    - `type: "none"`

                  - `BetaManagedAgentsWebFetchURLSourceOnly object`

                    Only the named tools' results contribute URLs that may be fetched.

                    - `type: "only"`

                    - `tools: array of BetaManagedAgentsWebFetchURLSourceToolReference`

                      The tools whose results contribute. Between 1 and 128 entries, each with a different name. An empty list is rejected; use "none" to allow no tool's results.

                      - `type: "tool_reference"`

                        Must be "tool_reference".

                      - `name: string`

                        Name of the tool. Compared exactly, so upper and lower case letters are different.

                        minLength: 1, maxLength: 128

                  - `BetaManagedAgentsWebFetchURLSourceExcept object`

                    Every tool's results contribute URLs that may be fetched, except the named tools' results.

                    - `type: "except"`

                    - `tools: array of BetaManagedAgentsWebFetchURLSourceToolReference`

                      The tools whose results do not contribute. Between 1 and 128 entries, each with a different name. An empty list is rejected; use "all" to leave out no tool's results.

                      - `type: "tool_reference"`

                        Must be "tool_reference".

                      - `name: string`

                        Name of the tool. Compared exactly, so upper and lower case letters are different.

                        minLength: 1, maxLength: 128

                - `server_tool_results: BetaManagedAgentsWebFetchURLSourceToolFilter or null`

                  Which of the web_search and web_fetch tools' results contribute URLs that may be fetched. Null when not set, which allows both.

                - `user_input: BetaManagedAgentsWebFetchURLSourceUserInput or null`

                  Whether URLs in the text of user messages may be fetched. Null when not set, which allows them.

                  - `BetaManagedAgentsWebFetchURLSourceAll object`

                    Every URL from this source may be fetched. This is the default.

                  - `BetaManagedAgentsWebFetchURLSourceNone object`

                    This source contributes no URLs that may be fetched.

              - `allowed_domains: optional array of string`

              - `blocked_domains: optional array of string`

              - `max_content_tokens: optional number or null`

                format: int32

            - `BetaManagedAgentsWebSearchToolConfig object`

              Configuration for the web_search tool.

              - `type: "web_search"`

              - `enabled: boolean`

              - `name: "web_search"`

              - `permission_policy: BetaManagedAgentsAlwaysAllowPolicy or BetaManagedAgentsAlwaysAskPolicy or BetaManagedAgentsAutoPolicy`

                Permission policy for tool execution.

                - `BetaManagedAgentsAlwaysAllowPolicy object`

                  Tool calls are automatically approved without user confirmation.

                - `BetaManagedAgentsAlwaysAskPolicy object`

                  Tool calls require user confirmation before execution.

                - `BetaManagedAgentsAutoPolicy object`

                  The server decides each tool call individually: it judges, from the tool, its input, and the session content so far, whether the call is safe to execute or high-risk, and evaluates it to allow when judged safe and to deny when judged high-risk. A call the server cannot reach a judgement on evaluates to ask, or for some causes to deny, for example when the organization is out of credits or has reached a spend limit.

              - `allowed_domains: optional array of string`

              - `blocked_domains: optional array of string`

              - `user_location: optional BetaManagedAgentsUserLocation or null`

                Approximate user location for search result localization.

                - `type: "approximate"`

                  Location precision. Only "approximate" is supported.

                - `city: optional string or null`

                  City name.

                  minLength: 1, maxLength: 255

                - `country: optional string or null`

                  Two-letter ISO 3166-1 country code, uppercase.

                  pattern: ^[A-Z]{2}$

                - `region: optional string or null`

                  Region or state name.

                  minLength: 1, maxLength: 255

                - `timezone: optional string or null`

                  IANA timezone identifier, e.g. "America/Los_Angeles".

                  minLength: 1, maxLength: 255

          - `default_config: BetaManagedAgentsAgentToolsetDefaultConfig`

            Resolved default configuration for agent tools.

            - `enabled: boolean`

            - `permission_policy: BetaManagedAgentsAlwaysAllowPolicy or BetaManagedAgentsAlwaysAskPolicy or BetaManagedAgentsAutoPolicy`

              Permission policy for tool execution.

              - `BetaManagedAgentsAlwaysAllowPolicy object`

                Tool calls are automatically approved without user confirmation.

              - `BetaManagedAgentsAlwaysAskPolicy object`

                Tool calls require user confirmation before execution.

              - `BetaManagedAgentsAutoPolicy object`

                The server decides each tool call individually: it judges, from the tool, its input, and the session content so far, whether the call is safe to execute or high-risk, and evaluates it to allow when judged safe and to deny when judged high-risk. A call the server cannot reach a judgement on evaluates to ask, or for some causes to deny, for example when the organization is out of credits or has reached a spend limit.

        - `BetaManagedAgentsMCPToolset object`

          - `type: "mcp_toolset"`

          - `configs: array of BetaManagedAgentsMCPToolConfig`

            - `enabled: boolean`

            - `name: string`

            - `permission_policy: BetaManagedAgentsAlwaysAllowPolicy or BetaManagedAgentsAlwaysAskPolicy or BetaManagedAgentsAutoPolicy`

              Permission policy for tool execution.

              - `BetaManagedAgentsAlwaysAllowPolicy object`

                Tool calls are automatically approved without user confirmation.

              - `BetaManagedAgentsAlwaysAskPolicy object`

                Tool calls require user confirmation before execution.

              - `BetaManagedAgentsAutoPolicy object`

                The server decides each tool call individually: it judges, from the tool, its input, and the session content so far, whether the call is safe to execute or high-risk, and evaluates it to allow when judged safe and to deny when judged high-risk. A call the server cannot reach a judgement on evaluates to ask, or for some causes to deny, for example when the organization is out of credits or has reached a spend limit.

          - `default_config: BetaManagedAgentsMCPToolsetDefaultConfig`

            Resolved default configuration for all tools from an MCP server.

            - `enabled: boolean`

            - `permission_policy: BetaManagedAgentsAlwaysAllowPolicy or BetaManagedAgentsAlwaysAskPolicy or BetaManagedAgentsAutoPolicy`

              Permission policy for tool execution.

              - `BetaManagedAgentsAlwaysAllowPolicy object`

                Tool calls are automatically approved without user confirmation.

              - `BetaManagedAgentsAlwaysAskPolicy object`

                Tool calls require user confirmation before execution.

              - `BetaManagedAgentsAutoPolicy object`

                The server decides each tool call individually: it judges, from the tool, its input, and the session content so far, whether the call is safe to execute or high-risk, and evaluates it to allow when judged safe and to deny when judged high-risk. A call the server cannot reach a judgement on evaluates to ask, or for some causes to deny, for example when the organization is out of credits or has reached a spend limit.

          - `mcp_server_name: string`

        - `BetaManagedAgentsCustomTool object`

          A custom tool as returned in API responses.

          - `type: "custom"`

          - `description: string`

          - `input_schema: BetaManagedAgentsCustomToolInputSchema`

            JSON Schema for custom tool input parameters.

            - `type: "object"`

            - `properties: optional map[unknown] or null`

            - `required: optional array of string or null`

          - `name: string`

          - `permission_policy: optional BetaManagedAgentsAlwaysAllowPolicy or BetaManagedAgentsAlwaysAskPolicy or BetaManagedAgentsAutoPolicy`

            Permission policy for this tool. Can be absent when none was set, which means always_allow.

            - `BetaManagedAgentsAlwaysAllowPolicy object`

              Tool calls are automatically approved without user confirmation.

            - `BetaManagedAgentsAlwaysAskPolicy object`

              Tool calls require user confirmation before execution.

            - `BetaManagedAgentsAutoPolicy object`

              The server decides each tool call individually: it judges, from the tool, its input, and the session content so far, whether the call is safe to execute or high-risk, and evaluates it to allow when judged safe and to deny when judged high-risk. A call the server cannot reach a judgement on evaluates to ask, or for some causes to deny, for example when the organization is out of credits or has reached a spend limit.

      - `version: number`

        format: int32

    - `BetaManagedAgentsAdvisor object`

      Platform advisor roster entry: a model the session's primary thread may consult mid-turn.

      - `type: "advisor"`

      - `model: string`

        The advisor model id.

    - `BetaManagedAgentsInlineAgent object`

      An agent that has no Agent resource, and so no `id` or `version`. It is defined inline, in a workflow run's plan or when a session thread is spawned, and is not saved.

      - `type: "inline"`

      - `description: string or null`

      - `execution_identity: BetaManagedAgentsExecutionIdentity`

        The session's execution principal.

      - `mcp_servers: array of BetaManagedAgentsMCPServerURLDefinition`

        - `type: "url"`

        - `name: string`

        - `url: string`

      - `model: BetaManagedAgentsModelConfig`

        Model identifier and configuration.

      - `name: string`

        The name that the agent's definition gave, or one that the server assigned.

      - `skills: array of BetaManagedAgentsAnthropicSkill or BetaManagedAgentsCustomSkill`

        - `BetaManagedAgentsAnthropicSkill object`

          A resolved Anthropic-managed skill.

        - `BetaManagedAgentsCustomSkill object`

          A resolved user-created custom skill.

      - `system: string or null`

      - `tools: array of BetaManagedAgentsAgentToolset20260401 or BetaManagedAgentsMCPToolset or BetaManagedAgentsCustomTool`

        - `BetaManagedAgentsAgentToolset20260401 object`

        - `BetaManagedAgentsMCPToolset object`

        - `BetaManagedAgentsCustomTool object`

          A custom tool as returned in API responses.

  - `archived_at: string or null`

    When the thread was archived. Null if not archived.

    format: date-time

  - `created_at: string`

    When the thread was created.

    format: date-time

  - `parent_thread_id: string or null`

    Parent thread that spawned this thread. Null for the primary thread.

  - `session_id: string`

    The session this thread belongs to.

  - `stats: BetaManagedAgentsSessionThreadStats or null`

    Timing statistics for this thread. Null until the thread's first status transition.

    - `active_seconds: optional number`

      Cumulative time in seconds the thread spent actively running. Excludes idle time.

      format: double

    - `duration_seconds: optional number`

      Elapsed time since thread creation in seconds. For archived threads, frozen at the final update.

      format: double

    - `startup_seconds: optional number`

      Time in seconds for the thread to begin running. Zero for child threads, which start immediately.

      format: double

  - `status: BetaManagedAgentsSessionThreadStatus`

    Current execution status of the thread.

    - `"running"`

    - `"idle"`

    - `"rescheduling"`

    - `"terminated"`

  - `updated_at: string`

    When the thread was last updated.

    format: date-time

  - `usage: BetaManagedAgentsSessionThreadUsage or null`

    Cumulative token usage for this thread. Null until the thread's first idle transition.

    - `active_seconds: optional number`

      Cumulative time in seconds this thread spent in running status. Equal to `stats.active_seconds`; surfaced here so a thread's usage carries every quantity its cost is priced on.

      format: double

    - `cache_creation: optional BetaManagedAgentsCacheCreationUsage`

      Tokens used to create prompt cache entries, broken down by cache TTL.

      - `ephemeral_1h_input_tokens: optional number`

        Tokens used to create 1-hour ephemeral cache entries.

        format: int64

      - `ephemeral_5m_input_tokens: optional number`

        Tokens used to create 5-minute ephemeral cache entries.

        format: int64

    - `cache_read_input_tokens: optional number`

      Total tokens read from prompt cache.

      format: int64

    - `input_tokens: optional number`

      Total input tokens consumed across all turns.

      format: int64

    - `list_cost: optional BetaMonetaryAmount or null`

      Cumulative list cost of this thread across all turns, priced at public list rates. Absent until cost tracking is available for the thread. Each figure is rounded to the nearest cent independently and the session's aggregate `usage.list_cost` additionally includes session runtime, so per-thread costs do not sum exactly to the session figure; the session figure is authoritative and is what a budget is enforced against.

      - `amount: string`

        Amount in minor units of the currency, as an integer decimal string with no leading zeros: "2500" is $25.00 and "50" is fifty cents. A string rather than a number so no float rounding is ever applied.

        maxLength: 19, pattern: ^(0|[1-9]\d*)$

      - `currency: BetaCurrency`

        Uppercase ISO-4217 currency code. `USD` is the only currency currently supported; the accepted set is closed and grows only when a new currency is priced.

    - `output_tokens: optional number`

      Total output tokens generated across all turns.

      format: int64

    - `server_tool_use: optional BetaManagedAgentsServerToolUsage or null`

      Cumulative server-executed tool usage across all turns of this thread. Absent until server-tool tracking is available for the thread.

      - `web_fetch_requests: optional number`

        Number of server-executed web fetch requests.

        format: int32

      - `web_search_requests: optional number`

        Number of server-executed web search requests.

        format: int32

  - `workflow_run_id: string or null`

    Identifier of the workflow run that created the thread, or `null` for any other thread.

#### Example

```bash
curl https://api.anthropic.com/v1/sessions/$SESSION_ID/threads/$THREAD_ID/archive \
    -X POST \
    -H 'Content-Length: 0' \
    -H 'anthropic-version: 2026-10-21' \
    -H 'anthropic-beta: managed-agents-2026-04-01' \
    -H "Authorization: Bearer $ANTHROPIC_API_KEY"
```

##### Response (200)

```json
{
  "id": "sthr_011CZkZVWa6oJjw1rgXZpnBt",
  "agent": {
    "id": "agent_011CZkYqphY8vELVzwCUpqiQ",
    "description": "A focused research subagent.",
    "execution_identity": {
      "type": "service_account"
    },
    "mcp_servers": [],
    "model": {
      "id": "claude-opus-5-5",
      "effort": {
        "type": "low"
      },
      "inference_geo": "inference_geo",
      "speed": "standard"
    },
    "name": "Researcher",
    "skills": [],
    "system": "You are a research subagent that gathers and summarises sources for the coordinating agent.",
    "tools": [
      {
        "configs": [],
        "default_config": {
          "enabled": true,
          "permission_policy": {
            "type": "always_ask"
          }
        },
        "type": "agent_toolset_20260401"
      }
    ],
    "type": "agent",
    "version": 1
  },
  "archived_at": null,
  "created_at": "2026-03-15T10:00:00Z",
  "parent_thread_id": null,
  "session_id": "sesn_011CZkZAtmR3yMPDzynEDxu7",
  "stats": {
    "active_seconds": 0,
    "duration_seconds": 0,
    "startup_seconds": 0
  },
  "status": "idle",
  "type": "session_thread",
  "updated_at": "2026-03-15T10:00:00Z",
  "usage": {
    "active_seconds": 0,
    "cache_creation": {
      "ephemeral_1h_input_tokens": 0,
      "ephemeral_5m_input_tokens": 0
    },
    "cache_read_input_tokens": 0,
    "input_tokens": 0,
    "list_cost": {
      "amount": "2500",
      "currency": "USD"
    },
    "output_tokens": 0,
    "server_tool_use": {
      "web_fetch_requests": 0,
      "web_search_requests": 3
    }
  },
  "workflow_run_id": null
}
```

#### Example (Claude Platform on AWS)

```bash
curl https://aws-external-anthropic.$AWS_REGION.api.aws/v1/sessions/$SESSION_ID/threads/$THREAD_ID/archive \
    -X POST \
    -H 'anthropic-version: 2026-10-21' \
    -H 'anthropic-beta: managed-agents-2026-04-01' \
    --aws-sigv4 "aws:amz:$AWS_REGION:aws-external-anthropic" \
    --user "$AWS_ACCESS_KEY_ID:$AWS_SECRET_ACCESS_KEY" \
    -H "x-amz-security-token: $AWS_SESSION_TOKEN" \
    -H "anthropic-workspace-id: $ANTHROPIC_AWS_WORKSPACE_ID"
```

#### Example (Google Cloud, Anthropic managed)

```bash
curl https://claude.googleapis.com/v1/projects/$ANTHROPIC_GOOGLE_CLOUD_PROJECT/locations/global/workspaces/$ANTHROPIC_GOOGLE_CLOUD_WORKSPACE_ID/invoke/v1/sessions/$SESSION_ID/threads/$THREAD_ID/archive \
    -X POST \
    -H 'Content-Length: 0' \
    -H 'anthropic-version: 2026-10-21' \
    -H 'anthropic-beta: managed-agents-2026-04-01' \
    -H "Authorization: Bearer $(gcloud auth application-default print-access-token)"
```

## Beta › Sessions › Threads › Events

### List Session Thread Events

**GET** `/v1/sessions/{session_id}/threads/{thread_id}/events`

List Session Thread Events

#### Path parameters

- `session_id: string`

- `thread_id: string`

#### Query parameters

- `limit: optional number`

  format: int32, maximum: 1000

- `page: optional string`

#### Headers

- `"anthropic-version": optional string`

  The version of the Claude API you want to use.

  Read more about versioning and our version history [here](https://platform.claude.com/docs/en/api/versioning?sdk=http).

- `"anthropic-beta": optional array of AnthropicBeta`

  This endpoint is in beta: requests must send `managed-agents-2026-04-01` in this header.

  - `string`

  - `"computer-use-2024-10-22"`

  - `"computer-use-2025-01-24"`

  - `"output-128k-2025-02-19"`

  - `"mcp-client-2025-04-04"`

  - `"mcp-client-2025-11-20"`

  - `"dev-full-thinking-2025-05-14"`

  - `"interleaved-thinking-2025-05-14"`

  - `"code-execution-2025-05-22"`

  - `"context-1m-2025-08-07"`

  - `"context-management-2025-06-27"`

  - `"model-context-window-exceeded-2025-08-26"`

  - `"fast-mode-2026-02-01"`

  - `"output-300k-2026-03-24"`

  - `"user-profiles-2026-03-24"`

  - `"user-profiles-2026-08-18"`

  - `"user-profiles-2026-09-04"`

  - `"advisor-tool-2026-03-01"`

  - `"managed-agents-2026-04-01"`

  - `"dreaming-2026-04-21"`

  - `"thinking-token-count-2026-05-13"`

  - `"server-side-fallback-2026-06-01"`

  - `"server-side-fallback-2026-07-01"`

  - `"fallback-credit-2026-06-01"`

  - `"fallback-credit-2026-07-01"`

  - `"agent-memory-2026-07-22"`

  - `"mid-conversation-tool-changes-2026-07-01"`

  - `"compact-2026-01-12"`

  - `"computer-use-2025-11-24"`

  - `"mcp-tunnels-2026-06-22"`

  - `"structured-outputs-2025-11-13"`

  - `"task-budgets-2026-03-13"`

  - `"thinking-display-updates-2026-08-18"`

  - `"mid-conversation-output-config-2026-07-01"`

  - `"thinking-binding-controls-2026-08-01"`

  - `"mid-conversation-system-clear-at-2026-08-21"`

  - `"compact-2026-09-04"`

  - `"inline-tools-2026-09-15"`

  - `"mcp-client-2026-09-15"`

  - `"ce-plugins-2026-09-01"`

  - `"spend-limit-reads-2026-09-26"`

  - `"telemetry-destinations-2026-08-11"`

  - `"webhooks-2026-10-07"`

  - `"admin-user-sign-out-2026-10-08"`

  - `"message-threads-2026-08-12"`

  - `"analytics-usage-cost-2026-08-24"`

  - `"experimental-claude-tag-2026-10-21"`

  - `"admin-ip-allowlist-2026-10-22"`

  - `"ce-claude-code-managed-settings-2026-10-06"`

  - `"ce-connectors-2026-09-16"`

  - `"ce-project-tags-2026-10-09"`

  - `"efs-2026-10-01"`

  - `"google-managed-data-controls-2026-09-01"`

  - `"mcp-client-2026-11-21"`

  - `"platform-efs-attestation-2026-11-05"`

  - `"resumption-2026-10-08"`

  - `"thinking-display-titles-2026-12-01"`

  - `"user-profiles-billing-2026-10-01"`

- `"anthropic-workspace-id": optional string`

  Optional header to select the Workspace for this request. The value is a Workspace ID (for example, `wrkspc_011CZkZaBF1tNoB5wlCeusgy`).

  Only needed for credentials that can act on more than one Workspace. A credential that belongs to a specific Workspace may omit it; if sent, it must match that Workspace.

#### Returns

- `data: optional array of BetaManagedAgentsSessionEvent`

  Events for the thread, ordered by `processed_at`.

  - `BetaManagedAgentsUserMessageEvent object`

    A user message event in the session conversation.

    - `type: "user.message"`

    - `id: string`

      Unique identifier for this event.

    - `content: array of BetaManagedAgentsTextBlock or BetaManagedAgentsImageBlock or BetaManagedAgentsDocumentBlock or BetaManagedAgentsRedactedBlock`

      Array of content blocks comprising the user message.

      - `BetaManagedAgentsTextBlock object`

        Regular text content.

        - `type: "text"`

        - `text: string`

          The text content.

          minLength: 1

      - `BetaManagedAgentsImageBlock object`

        Image content specified directly as base64 data or as a reference via a URL.

        - `type: "image"`

        - `source: BetaManagedAgentsBase64ImageSource or BetaManagedAgentsURLImageSource or BetaManagedAgentsFileImageSource`

          The source of the image data.

          - `BetaManagedAgentsBase64ImageSource object`

            Base64-encoded image data.

            - `type: "base64"`

            - `data: string`

              Base64-encoded image data.

              minLength: 1

            - `media_type: string`

              MIME type of the image (e.g., "image/png", "image/jpeg", "image/gif", "image/webp").

              minLength: 1

          - `BetaManagedAgentsURLImageSource object`

            Image referenced by URL.

            - `type: "url"`

            - `url: string`

              URL of the image to fetch.

              minLength: 1

          - `BetaManagedAgentsFileImageSource object`

            Image referenced by file ID.

            - `type: "file"`

            - `file_id: string`

              ID of a previously uploaded file.

              minLength: 1

      - `BetaManagedAgentsDocumentBlock object`

        Document content, either specified directly as base64 data, as text, or as a reference via a URL.

        - `type: "document"`

        - `source: BetaManagedAgentsBase64DocumentSource or BetaManagedAgentsPlainTextDocumentSource or BetaManagedAgentsURLDocumentSource or BetaManagedAgentsFileDocumentSource`

          The source of the document data.

          - `BetaManagedAgentsBase64DocumentSource object`

            Base64-encoded document data.

            - `type: "base64"`

            - `data: string`

              Base64-encoded document data.

              minLength: 1

            - `media_type: string`

              MIME type of the document (e.g., "application/pdf").

              minLength: 1

          - `BetaManagedAgentsPlainTextDocumentSource object`

            Plain text document content.

            - `type: "text"`

            - `data: string`

              The plain text content.

              minLength: 1

            - `media_type: "text/plain"`

              MIME type of the text content. Must be "text/plain".

          - `BetaManagedAgentsURLDocumentSource object`

            Document referenced by URL.

            - `type: "url"`

            - `url: string`

              URL of the document to fetch.

              minLength: 1

          - `BetaManagedAgentsFileDocumentSource object`

            Document referenced by file ID.

            - `type: "file"`

            - `file_id: string`

              ID of a previously uploaded file.

              minLength: 1

        - `context: optional string or null`

          Additional context about the document for the model.

        - `title: optional string or null`

          The title of the document.

      - `BetaManagedAgentsRedactedBlock object`

        Placeholder for content withheld by Anthropic model policy.

        - `type: "redacted"`

    - `processed_at: optional string or null`

      Timestamp when the agent finished processing this message.

      format: date-time

  - `BetaManagedAgentsUserInterruptEvent object`

    An interrupt event that pauses agent execution and returns control to the user.

    - `type: "user.interrupt"`

    - `id: string`

      Unique identifier for this event.

    - `processed_at: optional string or null`

      Timestamp when the interrupt was processed.

      format: date-time

    - `session_thread_id: optional string or null`

      If absent, interrupts every non-archived thread in a multiagent session (or the primary alone in a single-agent session). If present, interrupts only the named thread.

  - `BetaManagedAgentsUserToolConfirmationEvent object`

    A tool confirmation event that approves or denies a pending tool execution.

    - `type: "user.tool_confirmation"`

    - `id: string`

      Unique identifier for this event.

    - `result: "allow" or "deny"`

      The confirmation result: 'allow' or 'deny'.

      - `"allow"`

      - `"deny"`

    - `tool_use_id: string`

      The id of the `agent.tool_use`, `agent.mcp_tool_use` or `agent.custom_tool_use` event this confirmation answers. That event has `evaluated_permission` `ask`. A `session.status_idle` [event's](https://platform.claude.com/docs/en/api/beta/sessions/events/list?sdk=http#beta_managed_agents_session_requires_action.event_ids) `stop_reason.event_ids` field can also list the id, but that event can come much later, or never.

    - `deny_message: optional string or null`

      Optional message providing context for a 'deny' decision. Only allowed when result is 'deny'.

      maxLength: 10000

    - `processed_at: optional string or null`

      Timestamp when the confirmation was processed.

      format: date-time

    - `session_thread_id: optional string or null`

      Set by the server to the subagent thread this confirmation was routed to. Omitted when it was routed to the primary thread.

  - `BetaManagedAgentsUserCustomToolResultEvent object`

    Event sent by the client providing the result of a custom tool execution.

    - `type: "user.custom_tool_result"`

    - `id: string`

      Unique identifier for this event.

    - `custom_tool_use_id: string`

      The id of the `agent.custom_tool_use` event this result corresponds to. A `session.status_idle` [event's](https://platform.claude.com/docs/en/api/beta/sessions/events/list?sdk=http#beta_managed_agents_session_requires_action.event_ids) `stop_reason.event_ids` field can also list the id, but that event can come much later, or never.

    - `content: optional array of BetaManagedAgentsTextBlock or BetaManagedAgentsImageBlock or BetaManagedAgentsDocumentBlock or BetaManagedAgentsSearchResultBlock`

      The result content returned by the tool.

      - `BetaManagedAgentsTextBlock object`

        Regular text content.

      - `BetaManagedAgentsImageBlock object`

        Image content specified directly as base64 data or as a reference via a URL.

      - `BetaManagedAgentsDocumentBlock object`

        Document content, either specified directly as base64 data, as text, or as a reference via a URL.

      - `BetaManagedAgentsSearchResultBlock object`

        A block containing a web search result.

        - `type: "search_result"`

        - `citations: BetaManagedAgentsSearchResultCitations`

          Citation settings for this search result.

          - `enabled: boolean`

            Whether citations are enabled for this search result.

        - `content: array of BetaManagedAgentsSearchResultContent`

          Array of text content blocks from the search result.

          - `type: "text"`

          - `text: string`

            The text content.

            minLength: 1

        - `source: string`

          The URL source of the search result.

          minLength: 1

        - `title: string`

          The title of the search result.

          minLength: 1

    - `is_error: optional boolean or null`

      Whether the tool execution resulted in an error.

    - `processed_at: optional string or null`

      Timestamp when this result was processed.

      format: date-time

    - `session_thread_id: optional string or null`

      Set by the server to the subagent thread this result was routed to. Omitted when it was routed to the primary thread.

  - `BetaManagedAgentsAgentCustomToolUseEvent object`

    Event emitted when the agent calls a custom tool. When `evaluated_permission` is present, act on it as soon as this event arrives, without waiting for `session.status_idle`: on `allow`, run the tool and send `user.custom_tool_result`; on `ask`, send `user.tool_confirmation`; on `deny`, do not run the tool. The session stays `running` while it has other work to do, so an idle event for this call can come much later, or never. When `evaluated_permission` is absent, no decision is shown and the server may have refused the call: run it only once a `session.status_idle` lists its id in `stop_reason.event_ids`, even if that takes a long time or never happens. In either case, the server can close a call before the client answers it, for example at an interrupt: a result for this event's id that the client did not send then appears on the thread that made the call. The call is then over: do not start the tool, stop it if it is running, and send nothing more for this id.

    - `type: "agent.custom_tool_use"`

    - `id: string`

      Unique identifier for this event.

    - `input: map[unknown]`

      Input parameters for the tool call.

    - `name: string`

      Name of the custom tool being called.

    - `processed_at: string`

      Timestamp when this tool use was processed.

      format: date-time

    - `evaluated_permission: optional BetaManagedAgentsAgentEvaluatedPermission`

      The server's permission decision for this call. allow: the call waits for the client to run the tool and send `user.custom_tool_result`. ask: the call waits for a `user.tool_confirmation` naming this event's id; if the client allows the call, it then runs the tool and sends `user.custom_tool_result` for the same id, and no new `agent.custom_tool_use` event comes for it. deny: the call is not for the client to run; the server closes it with an error result itself, and any result the client sends for this id has no effect. Can be absent, for example on events recorded before custom tools carried a permission policy. An absent value is not a decision, and the server may have refused the call: run such a call only once a `session.status_idle` lists its id in `stop_reason.event_ids`. If `evaluated_permission` is present, do not wait for an idle event.

      - `"allow"`

      - `"ask"`

      - `"deny"`

    - `evaluation: optional BetaManagedAgentsAgentToolEvaluation`

      Which resolved permission_policy produced evaluated_permission: always_allow, always_ask, or auto (with the server's per-invocation judgement). Absent when evaluated_permission is absent, and when the server refused the call before any policy applied (for example, the tool was removed from the session); such a refusal has evaluated_permission deny.

      - `BetaManagedAgentsAgentToolEvaluationAlwaysAllow object`

        The resolved permission_policy was always_allow; accompanies evaluated_permission "allow".

        - `type: "always_allow"`

      - `BetaManagedAgentsAgentToolEvaluationAlwaysAsk object`

        The resolved permission_policy was always_ask; accompanies evaluated_permission "ask".

        - `type: "always_ask"`

      - `BetaManagedAgentsAgentToolEvaluationAuto object`

        The resolved permission_policy was auto: the server judged this invocation individually.

        - `type: "auto"`

        - `evaluated_permission: BetaManagedAgentsAgentAutoEvaluatedPermission`

          The server's judgement for this invocation.

          - `BetaManagedAgentsAgentAutoEvaluatedPermissionAllow object`

            The server judged the invocation safe to execute without client approval.

            - `type: "allow"`

          - `BetaManagedAgentsAgentAutoEvaluatedPermissionAsk object`

            The server reached no judgement; the invocation is held for client approval.

            - `type: "ask"`

            - `reason_code: string`

              The judgement's grounds in registry-bound terms, for client branching and audit rather than end-user display. Open registry; currently "indeterminate" (no judgement was reached). Clients must tolerate values outside this set.

              maxLength: 64

          - `BetaManagedAgentsAgentAutoEvaluatedPermissionDeny object`

            The server judged the invocation high-risk, or reached no judgement and did not hold it for client approval (for example, because the organization is out of credits or has reached a spend limit): it is not executed, and an error tool result is appended in its place.

            - `type: "deny"`

            - `reason_code: string`

              The judgement's grounds in registry-bound terms. Open registry; currently "high_risk" (judged high-risk; the call does not run) and "indeterminate" (no judgement was reached; the call does not run). Clients must tolerate values outside this set.

              maxLength: 64

    - `session_thread_id: optional string or null`

      When set, this event was cross-posted from a subagent's thread to surface its custom tool use on the primary thread's stream. Empty on the thread's own events. Informational only: the server routes the matching `user.custom_tool_result` by `custom_tool_use_id`, so clients do not send it back.

  - `BetaManagedAgentsAgentMessageEvent object`

    An agent response event in the session conversation.

    - `type: "agent.message"`

    - `id: string`

      Unique identifier for this event.

    - `content: array of BetaManagedAgentsTextBlock or BetaManagedAgentsRedactedBlock`

      Array of text blocks comprising the agent response.

      - `BetaManagedAgentsTextBlock object`

        Regular text content.

      - `BetaManagedAgentsRedactedBlock object`

        Placeholder for content withheld by Anthropic model policy.

    - `processed_at: string`

      Timestamp when this response was generated.

      format: date-time

  - `BetaManagedAgentsAgentThinkingEvent object`

    Indicates the agent is making forward progress via extended thinking. A progress signal, not a content carrier.

    - `type: "agent.thinking"`

    - `id: string`

      Unique identifier for this event.

    - `processed_at: string`

      Timestamp when this thinking was produced.

      format: date-time

  - `BetaManagedAgentsAgentMCPToolUseEvent object`

    Event emitted when the agent invokes a tool provided by an MCP server.

    - `type: "agent.mcp_tool_use"`

    - `id: string`

      Unique identifier for this event.

    - `input: map[unknown]`

      Input parameters for the tool call.

    - `mcp_server_name: string`

      Name of the MCP server providing the tool.

    - `name: string`

      Name of the MCP tool being used.

    - `processed_at: string`

      Timestamp when this event was processed.

      format: date-time

    - `evaluated_permission: optional BetaManagedAgentsAgentEvaluatedPermission`

      The evaluated permission policy for this tool invocation.

    - `evaluation: optional BetaManagedAgentsAgentToolEvaluation`

      Which resolved permission_policy produced evaluated_permission: always_allow, always_ask, or auto (with the server's per-invocation judgement). Absent only when the server refused the call before any policy applied (for example, the named tool is not enabled in the session); such a refusal has evaluated_permission deny. An event recorded before this field existed reads as the arm its evaluated_permission implies (always_allow for allow, always_ask for ask).

    - `session_thread_id: optional string or null`

      When set, this event was cross-posted from a subagent's thread to surface its permission request on the primary thread's stream. Empty on the thread's own events. Informational only: the server routes the matching `user.tool_confirmation` by `tool_use_id`, so clients do not send it back.

  - `BetaManagedAgentsAgentMCPToolResultEvent object`

    Event representing the result of an MCP tool execution.

    - `type: "agent.mcp_tool_result"`

    - `id: string`

      Unique identifier for this event.

    - `mcp_tool_use_id: string`

      The id of the `agent.mcp_tool_use` event this result corresponds to.

    - `processed_at: string`

      Timestamp when this event was processed.

      format: date-time

    - `content: optional array of BetaManagedAgentsTextBlock or BetaManagedAgentsImageBlock or BetaManagedAgentsDocumentBlock or BetaManagedAgentsSearchResultBlock`

      The result content returned by the tool.

      - `BetaManagedAgentsTextBlock object`

        Regular text content.

      - `BetaManagedAgentsImageBlock object`

        Image content specified directly as base64 data or as a reference via a URL.

      - `BetaManagedAgentsDocumentBlock object`

        Document content, either specified directly as base64 data, as text, or as a reference via a URL.

      - `BetaManagedAgentsSearchResultBlock object`

        A block containing a web search result.

    - `is_error: optional boolean or null`

      Whether the tool execution resulted in an error.

  - `BetaManagedAgentsAgentToolUseEvent object`

    Event emitted when the agent invokes a built-in agent tool.

    - `type: "agent.tool_use"`

    - `id: string`

      Unique identifier for this event.

    - `input: map[unknown]`

      Input parameters for the tool call.

    - `name: string`

      Name of the agent tool being used.

    - `processed_at: string`

      Timestamp when this event was processed.

      format: date-time

    - `evaluated_permission: optional BetaManagedAgentsAgentEvaluatedPermission`

      The evaluated permission policy for this tool invocation.

    - `evaluation: optional BetaManagedAgentsAgentToolEvaluation`

      Which resolved permission_policy produced evaluated_permission: always_allow, always_ask, or auto (with the server's per-invocation judgement). Absent only when the server refused the call before any policy applied (for example, the named tool is not enabled in the session); such a refusal has evaluated_permission deny. An event recorded before this field existed reads as the arm its evaluated_permission implies (always_allow for allow, always_ask for ask).

    - `session_thread_id: optional string or null`

      When set, this event was cross-posted from a subagent's thread to surface its permission request on the primary thread's stream. Empty on the thread's own events. Informational only: the server routes the matching `user.tool_confirmation` or `user.tool_result` by `tool_use_id`, so clients do not send it back.

  - `BetaManagedAgentsAgentToolResultEvent object`

    Event representing the result of an agent tool execution.

    - `type: "agent.tool_result"`

    - `id: string`

      Unique identifier for this event.

    - `processed_at: string`

      Timestamp when this event was processed.

      format: date-time

    - `tool_use_id: string`

      The id of the `agent.tool_use` event this result corresponds to.

    - `content: optional array of BetaManagedAgentsTextBlock or BetaManagedAgentsImageBlock or BetaManagedAgentsDocumentBlock or BetaManagedAgentsSearchResultBlock`

      The result content returned by the tool.

      - `BetaManagedAgentsTextBlock object`

        Regular text content.

      - `BetaManagedAgentsImageBlock object`

        Image content specified directly as base64 data or as a reference via a URL.

      - `BetaManagedAgentsDocumentBlock object`

        Document content, either specified directly as base64 data, as text, or as a reference via a URL.

      - `BetaManagedAgentsSearchResultBlock object`

        A block containing a web search result.

    - `is_error: optional boolean or null`

      Whether the tool execution resulted in an error.

  - `BetaManagedAgentsAgentThreadMessageReceivedEvent object`

    Delivery event written to the target thread's input stream when an agent-to-agent message arrives.

    - `type: "agent.thread_message_received"`

    - `id: string`

      Unique identifier for this event.

    - `content: array of BetaManagedAgentsTextBlock or BetaManagedAgentsImageBlock or BetaManagedAgentsDocumentBlock or BetaManagedAgentsRedactedBlock`

      Message content blocks.

      - `BetaManagedAgentsTextBlock object`

        Regular text content.

      - `BetaManagedAgentsImageBlock object`

        Image content specified directly as base64 data or as a reference via a URL.

      - `BetaManagedAgentsDocumentBlock object`

        Document content, either specified directly as base64 data, as text, or as a reference via a URL.

      - `BetaManagedAgentsRedactedBlock object`

        Placeholder for content withheld by Anthropic model policy.

    - `from_session_thread_id: string`

      Public `sthr_` ID of the thread that sent the message.

    - `processed_at: string`

      Timestamp when the message was received.

      format: date-time

    - `from_agent_name: optional string or null`

      Name of the callable agent this message came from. Absent when received from the primary agent.

  - `BetaManagedAgentsAgentThreadMessageSentEvent object`

    Observability event emitted to the sender's output stream when an agent-to-agent message is sent.

    - `type: "agent.thread_message_sent"`

    - `id: string`

      Unique identifier for this event.

    - `content: array of BetaManagedAgentsTextBlock or BetaManagedAgentsImageBlock or BetaManagedAgentsDocumentBlock or BetaManagedAgentsRedactedBlock`

      Message content blocks.

      - `BetaManagedAgentsTextBlock object`

        Regular text content.

      - `BetaManagedAgentsImageBlock object`

        Image content specified directly as base64 data or as a reference via a URL.

      - `BetaManagedAgentsDocumentBlock object`

        Document content, either specified directly as base64 data, as text, or as a reference via a URL.

      - `BetaManagedAgentsRedactedBlock object`

        Placeholder for content withheld by Anthropic model policy.

    - `processed_at: string`

      Timestamp when the message was sent.

      format: date-time

    - `to_session_thread_id: string`

      Public `sthr_` ID of the thread the message was sent to.

    - `to_agent_name: optional string or null`

      Name of the callable agent this message was sent to. Absent when sent to the primary agent.

  - `BetaManagedAgentsAgentThreadContextCompactedEvent object`

    Indicates that context compaction (summarization) occurred during the session.

    - `type: "agent.thread_context_compacted"`

    - `id: string`

      Unique identifier for this event.

    - `processed_at: string`

      Timestamp when compaction was processed.

      format: date-time

  - `BetaManagedAgentsSessionErrorEvent object`

    An error event indicating a problem occurred during session execution.

    - `type: "session.error"`

    - `id: string`

      Unique identifier for this event.

    - `error: BetaManagedAgentsUnknownErrorObject or BetaManagedAgentsModelOverloadedErrorObject or BetaManagedAgentsModelRateLimitedErrorObject or 17 more`

      - `BetaManagedAgentsUnknownErrorObject object`

        An unknown or unexpected error occurred during session execution. A fallback variant; clients that don't recognize a new error code can match on `retry_status` and `message` alone.

        - `type: "unknown_error"`

        - `message: string`

          Human-readable error description.

        - `retry_status: BetaManagedAgentsRetryStatusRetrying or BetaManagedAgentsRetryStatusExhausted or BetaManagedAgentsRetryStatusTerminal`

          What the client should do next.

          - `BetaManagedAgentsRetryStatusRetrying object`

            The server is retrying automatically. Client should wait; the same error type may fire again as retrying, then once as exhausted when the retry budget runs out.

            - `type: "retrying"`

          - `BetaManagedAgentsRetryStatusExhausted object`

            This turn is dead and the session returns to idle. Client may send a new prompt. User messages that the agent has not yet read stay queued for a later turn. If the session has `async_tools` enabled, it can stay `running` with no time limit. The client can send a new prompt before it goes idle, which can end open tool calls. It can also go idle with `requires_action` if a tool call still waits on the client.

            - `type: "exhausted"`

          - `BetaManagedAgentsRetryStatusTerminal object`

            The session encountered a terminal error and will transition to `terminated` state.

            - `type: "terminal"`

      - `BetaManagedAgentsModelOverloadedErrorObject object`

        The model is currently overloaded. Emitted after automatic retries are exhausted.

        - `type: "model_overloaded_error"`

        - `message: string`

          Human-readable error description.

        - `retry_status: BetaManagedAgentsRetryStatusRetrying or BetaManagedAgentsRetryStatusExhausted or BetaManagedAgentsRetryStatusTerminal`

          What the client should do next.

          - `BetaManagedAgentsRetryStatusRetrying object`

            The server is retrying automatically. Client should wait; the same error type may fire again as retrying, then once as exhausted when the retry budget runs out.

          - `BetaManagedAgentsRetryStatusExhausted object`

            This turn is dead and the session returns to idle. Client may send a new prompt. User messages that the agent has not yet read stay queued for a later turn. If the session has `async_tools` enabled, it can stay `running` with no time limit. The client can send a new prompt before it goes idle, which can end open tool calls. It can also go idle with `requires_action` if a tool call still waits on the client.

          - `BetaManagedAgentsRetryStatusTerminal object`

            The session encountered a terminal error and will transition to `terminated` state.

      - `BetaManagedAgentsModelRateLimitedErrorObject object`

        The model request was rate-limited.

        - `type: "model_rate_limited_error"`

        - `message: string`

          Human-readable error description.

        - `retry_status: BetaManagedAgentsRetryStatusRetrying or BetaManagedAgentsRetryStatusExhausted or BetaManagedAgentsRetryStatusTerminal`

          What the client should do next.

          - `BetaManagedAgentsRetryStatusRetrying object`

            The server is retrying automatically. Client should wait; the same error type may fire again as retrying, then once as exhausted when the retry budget runs out.

          - `BetaManagedAgentsRetryStatusExhausted object`

            This turn is dead and the session returns to idle. Client may send a new prompt. User messages that the agent has not yet read stay queued for a later turn. If the session has `async_tools` enabled, it can stay `running` with no time limit. The client can send a new prompt before it goes idle, which can end open tool calls. It can also go idle with `requires_action` if a tool call still waits on the client.

          - `BetaManagedAgentsRetryStatusTerminal object`

            The session encountered a terminal error and will transition to `terminated` state.

      - `BetaManagedAgentsModelRequestFailedErrorObject object`

        A model request failed for a reason other than overload or rate-limiting.

        - `type: "model_request_failed_error"`

        - `message: string`

          Human-readable error description.

        - `retry_status: BetaManagedAgentsRetryStatusRetrying or BetaManagedAgentsRetryStatusExhausted or BetaManagedAgentsRetryStatusTerminal`

          What the client should do next.

          - `BetaManagedAgentsRetryStatusRetrying object`

            The server is retrying automatically. Client should wait; the same error type may fire again as retrying, then once as exhausted when the retry budget runs out.

          - `BetaManagedAgentsRetryStatusExhausted object`

            This turn is dead and the session returns to idle. Client may send a new prompt. User messages that the agent has not yet read stay queued for a later turn. If the session has `async_tools` enabled, it can stay `running` with no time limit. The client can send a new prompt before it goes idle, which can end open tool calls. It can also go idle with `requires_action` if a tool call still waits on the client.

          - `BetaManagedAgentsRetryStatusTerminal object`

            The session encountered a terminal error and will transition to `terminated` state.

      - `BetaManagedAgentsMCPConnectionFailedErrorObject object`

        Failed to connect to an MCP server.

        - `type: "mcp_connection_failed_error"`

        - `mcp_server_name: string`

          Name of the MCP server that failed to connect.

        - `message: string`

          Human-readable error description.

        - `retry_status: BetaManagedAgentsRetryStatusRetrying or BetaManagedAgentsRetryStatusExhausted or BetaManagedAgentsRetryStatusTerminal`

          What the client should do next.

          - `BetaManagedAgentsRetryStatusRetrying object`

            The server is retrying automatically. Client should wait; the same error type may fire again as retrying, then once as exhausted when the retry budget runs out.

          - `BetaManagedAgentsRetryStatusExhausted object`

            This turn is dead and the session returns to idle. Client may send a new prompt. User messages that the agent has not yet read stay queued for a later turn. If the session has `async_tools` enabled, it can stay `running` with no time limit. The client can send a new prompt before it goes idle, which can end open tool calls. It can also go idle with `requires_action` if a tool call still waits on the client.

          - `BetaManagedAgentsRetryStatusTerminal object`

            The session encountered a terminal error and will transition to `terminated` state.

      - `BetaManagedAgentsMCPAuthenticationFailedErrorObject object`

        Authentication to an MCP server failed.

        - `type: "mcp_authentication_failed_error"`

        - `mcp_server_name: string`

          Name of the MCP server that failed authentication.

        - `message: string`

          Human-readable error description.

        - `retry_status: BetaManagedAgentsRetryStatusRetrying or BetaManagedAgentsRetryStatusExhausted or BetaManagedAgentsRetryStatusTerminal`

          What the client should do next.

          - `BetaManagedAgentsRetryStatusRetrying object`

            The server is retrying automatically. Client should wait; the same error type may fire again as retrying, then once as exhausted when the retry budget runs out.

          - `BetaManagedAgentsRetryStatusExhausted object`

            This turn is dead and the session returns to idle. Client may send a new prompt. User messages that the agent has not yet read stay queued for a later turn. If the session has `async_tools` enabled, it can stay `running` with no time limit. The client can send a new prompt before it goes idle, which can end open tool calls. It can also go idle with `requires_action` if a tool call still waits on the client.

          - `BetaManagedAgentsRetryStatusTerminal object`

            The session encountered a terminal error and will transition to `terminated` state.

      - `BetaManagedAgentsBillingErrorObject object`

        The caller's organization or workspace cannot make model requests — out of credits or spend limit reached. Retrying with the same credentials will not succeed; the caller must resolve the billing state.

        - `type: "billing_error"`

        - `message: string`

          Human-readable error description.

        - `retry_status: BetaManagedAgentsRetryStatusRetrying or BetaManagedAgentsRetryStatusExhausted or BetaManagedAgentsRetryStatusTerminal`

          What the client should do next.

          - `BetaManagedAgentsRetryStatusRetrying object`

            The server is retrying automatically. Client should wait; the same error type may fire again as retrying, then once as exhausted when the retry budget runs out.

          - `BetaManagedAgentsRetryStatusExhausted object`

            This turn is dead and the session returns to idle. Client may send a new prompt. User messages that the agent has not yet read stay queued for a later turn. If the session has `async_tools` enabled, it can stay `running` with no time limit. The client can send a new prompt before it goes idle, which can end open tool calls. It can also go idle with `requires_action` if a tool call still waits on the client.

          - `BetaManagedAgentsRetryStatusTerminal object`

            The session encountered a terminal error and will transition to `terminated` state.

      - `BetaManagedAgentsCredentialHostUnreachableErrorObject object`

        An `environment_variable` credential's `auth.networking.allowed_hosts` includes a host the environment's network policy does not permit.

        - `type: "credential_host_unreachable_error"`

        - `credential_id: string`

          ID of the affected credential.

        - `message: string`

          Human-readable error description.

        - `retry_status: BetaManagedAgentsRetryStatusRetrying or BetaManagedAgentsRetryStatusExhausted or BetaManagedAgentsRetryStatusTerminal`

          What the client should do next.

          - `BetaManagedAgentsRetryStatusRetrying object`

            The server is retrying automatically. Client should wait; the same error type may fire again as retrying, then once as exhausted when the retry budget runs out.

          - `BetaManagedAgentsRetryStatusExhausted object`

            This turn is dead and the session returns to idle. Client may send a new prompt. User messages that the agent has not yet read stay queued for a later turn. If the session has `async_tools` enabled, it can stay `running` with no time limit. The client can send a new prompt before it goes idle, which can end open tool calls. It can also go idle with `requires_action` if a tool call still waits on the client.

          - `BetaManagedAgentsRetryStatusTerminal object`

            The session encountered a terminal error and will transition to `terminated` state.

        - `vault_id: string`

          ID of the vault containing the affected credential.

      - `BetaManagedAgentsToolUseLimitReachedErrorObject object`

        The turn stopped at one of two limits on tool use, not because a request failed. One limit is on tool-use rounds (one model response that calls tools, plus running those tools, is one round). The other is on model responses in a row that each request a single tool call and are cut off by the model's output or context limit before the call is complete. None of those calls runs. `message` states the limit that applied. The thread goes idle with `stop_reason: retries_exhausted` (a child thread then terminates); the next `user.message` starts a new turn. If the session has `async_tools` enabled, the thread can stay `running` first. It can also go idle with `requires_action`, without terminating, if a tool call still waits on the client.

        - `type: "tool_use_limit_reached_error"`

        - `message: string`

          Human-readable error description.

        - `retry_status: BetaManagedAgentsRetryStatusRetrying or BetaManagedAgentsRetryStatusExhausted or BetaManagedAgentsRetryStatusTerminal`

          What the client should do next.

          - `BetaManagedAgentsRetryStatusRetrying object`

            The server is retrying automatically. Client should wait; the same error type may fire again as retrying, then once as exhausted when the retry budget runs out.

          - `BetaManagedAgentsRetryStatusExhausted object`

            This turn is dead and the session returns to idle. Client may send a new prompt. User messages that the agent has not yet read stay queued for a later turn. If the session has `async_tools` enabled, it can stay `running` with no time limit. The client can send a new prompt before it goes idle, which can end open tool calls. It can also go idle with `requires_action` if a tool call still waits on the client.

          - `BetaManagedAgentsRetryStatusTerminal object`

            The session encountered a terminal error and will transition to `terminated` state.

      - `BetaManagedAgentsCompactionLimitReachedErrorObject object`

        The turn stopped because the context was compacted the maximum number of times in a row without the model producing a message or a tool call, not because a request failed. The thread goes idle with `stop_reason: retries_exhausted` (a child thread then terminates); the next `user.message` starts a new turn. If the session has `async_tools` enabled, the thread can stay `running` first. It can also go idle with `requires_action`, without terminating, if a tool call still waits on the client.

        - `type: "compaction_limit_reached_error"`

        - `message: string`

          Human-readable error description.

        - `retry_status: BetaManagedAgentsRetryStatusRetrying or BetaManagedAgentsRetryStatusExhausted or BetaManagedAgentsRetryStatusTerminal`

          What the client should do next.

          - `BetaManagedAgentsRetryStatusRetrying object`

            The server is retrying automatically. Client should wait; the same error type may fire again as retrying, then once as exhausted when the retry budget runs out.

          - `BetaManagedAgentsRetryStatusExhausted object`

            This turn is dead and the session returns to idle. Client may send a new prompt. User messages that the agent has not yet read stay queued for a later turn. If the session has `async_tools` enabled, it can stay `running` with no time limit. The client can send a new prompt before it goes idle, which can end open tool calls. It can also go idle with `requires_action` if a tool call still waits on the client.

          - `BetaManagedAgentsRetryStatusTerminal object`

            The session encountered a terminal error and will transition to `terminated` state.

      - `BetaManagedAgentsRepositoryAuthenticationErrorObject object`

        The repository host rejected the credentials, or required credentials and received none.

        - `type: "repository_authentication_error"`

        - `message: string`

          Human-readable error description.

        - `repository_url: string or null`

          URL of the repository that could not be cloned. Null when it could not be identified.

        - `retry_status: BetaManagedAgentsRetryStatusRetrying or BetaManagedAgentsRetryStatusExhausted or BetaManagedAgentsRetryStatusTerminal`

          What the client should do next. Always `retrying`: the session keeps running without the repository.

          - `BetaManagedAgentsRetryStatusRetrying object`

            The server is retrying automatically. Client should wait; the same error type may fire again as retrying, then once as exhausted when the retry budget runs out.

          - `BetaManagedAgentsRetryStatusExhausted object`

            This turn is dead and the session returns to idle. Client may send a new prompt. User messages that the agent has not yet read stay queued for a later turn. If the session has `async_tools` enabled, it can stay `running` with no time limit. The client can send a new prompt before it goes idle, which can end open tool calls. It can also go idle with `requires_action` if a tool call still waits on the client.

          - `BetaManagedAgentsRetryStatusTerminal object`

            The session encountered a terminal error and will transition to `terminated` state.

      - `BetaManagedAgentsRepositoryForbiddenErrorObject object`

        The repository host refused access to the repository.

        - `type: "repository_forbidden_error"`

        - `message: string`

          Human-readable error description.

        - `repository_url: string or null`

          URL of the repository that could not be cloned. Null when it could not be identified.

        - `retry_status: BetaManagedAgentsRetryStatusRetrying or BetaManagedAgentsRetryStatusExhausted or BetaManagedAgentsRetryStatusTerminal`

          What the client should do next. Always `retrying`: the session keeps running without the repository.

          - `BetaManagedAgentsRetryStatusRetrying object`

            The server is retrying automatically. Client should wait; the same error type may fire again as retrying, then once as exhausted when the retry budget runs out.

          - `BetaManagedAgentsRetryStatusExhausted object`

            This turn is dead and the session returns to idle. Client may send a new prompt. User messages that the agent has not yet read stay queued for a later turn. If the session has `async_tools` enabled, it can stay `running` with no time limit. The client can send a new prompt before it goes idle, which can end open tool calls. It can also go idle with `requires_action` if a tool call still waits on the client.

          - `BetaManagedAgentsRetryStatusTerminal object`

            The session encountered a terminal error and will transition to `terminated` state.

      - `BetaManagedAgentsRepositoryNotFoundErrorObject object`

        The repository host reported the repository as not found.

        - `type: "repository_not_found_error"`

        - `message: string`

          Human-readable error description.

        - `repository_url: string or null`

          URL of the repository that could not be cloned. Null when it could not be identified.

        - `retry_status: BetaManagedAgentsRetryStatusRetrying or BetaManagedAgentsRetryStatusExhausted or BetaManagedAgentsRetryStatusTerminal`

          What the client should do next. Always `retrying`: the session keeps running without the repository.

          - `BetaManagedAgentsRetryStatusRetrying object`

            The server is retrying automatically. Client should wait; the same error type may fire again as retrying, then once as exhausted when the retry budget runs out.

          - `BetaManagedAgentsRetryStatusExhausted object`

            This turn is dead and the session returns to idle. Client may send a new prompt. User messages that the agent has not yet read stay queued for a later turn. If the session has `async_tools` enabled, it can stay `running` with no time limit. The client can send a new prompt before it goes idle, which can end open tool calls. It can also go idle with `requires_action` if a tool call still waits on the client.

          - `BetaManagedAgentsRetryStatusTerminal object`

            The session encountered a terminal error and will transition to `terminated` state.

      - `BetaManagedAgentsRepositoryCheckoutErrorObject object`

        The requested branch or commit does not exist in the repository.

        - `type: "repository_checkout_error"`

        - `message: string`

          Human-readable error description.

        - `repository_url: string or null`

          URL of the repository that could not be cloned. Null when it could not be identified.

        - `retry_status: BetaManagedAgentsRetryStatusRetrying or BetaManagedAgentsRetryStatusExhausted or BetaManagedAgentsRetryStatusTerminal`

          What the client should do next. Always `retrying`: the session keeps running without the repository.

          - `BetaManagedAgentsRetryStatusRetrying object`

            The server is retrying automatically. Client should wait; the same error type may fire again as retrying, then once as exhausted when the retry budget runs out.

          - `BetaManagedAgentsRetryStatusExhausted object`

            This turn is dead and the session returns to idle. Client may send a new prompt. User messages that the agent has not yet read stay queued for a later turn. If the session has `async_tools` enabled, it can stay `running` with no time limit. The client can send a new prompt before it goes idle, which can end open tool calls. It can also go idle with `requires_action` if a tool call still waits on the client.

          - `BetaManagedAgentsRetryStatusTerminal object`

            The session encountered a terminal error and will transition to `terminated` state.

      - `BetaManagedAgentsRepositoryCloneErrorObject object`

        The repository could not be cloned.

        - `type: "repository_clone_error"`

        - `message: string`

          Human-readable error description.

        - `repository_url: string or null`

          URL of the repository that could not be cloned. Null when it could not be identified.

        - `retry_status: BetaManagedAgentsRetryStatusRetrying or BetaManagedAgentsRetryStatusExhausted or BetaManagedAgentsRetryStatusTerminal`

          What the client should do next. Always `retrying`: the session keeps running without the repository.

          - `BetaManagedAgentsRetryStatusRetrying object`

            The server is retrying automatically. Client should wait; the same error type may fire again as retrying, then once as exhausted when the retry budget runs out.

          - `BetaManagedAgentsRetryStatusExhausted object`

            This turn is dead and the session returns to idle. Client may send a new prompt. User messages that the agent has not yet read stay queued for a later turn. If the session has `async_tools` enabled, it can stay `running` with no time limit. The client can send a new prompt before it goes idle, which can end open tool calls. It can also go idle with `requires_action` if a tool call still waits on the client.

          - `BetaManagedAgentsRetryStatusTerminal object`

            The session encountered a terminal error and will transition to `terminated` state.

      - `BetaManagedAgentsMediaDownloadFailedErrorObject object`

        The agent went on without an image or document, because its URL could not be downloaded.

        - `type: "media_download_failed_error"`

        - `content_index: number or null`

          The block's zero-based position in that event's `content`. Null when the position is not known.

          format: int32

        - `event_id: string or null`

          The `id` of the event whose `content` holds the block. Null when the event is not known.

        - `message: string`

          Human-readable error description.

        - `retry_status: BetaManagedAgentsRetryStatusRetrying or BetaManagedAgentsRetryStatusExhausted or BetaManagedAgentsRetryStatusTerminal`

          What the client should do next. Always `retrying`: the session keeps running without the content block.

          - `BetaManagedAgentsRetryStatusRetrying object`

            The server is retrying automatically. Client should wait; the same error type may fire again as retrying, then once as exhausted when the retry budget runs out.

          - `BetaManagedAgentsRetryStatusExhausted object`

            This turn is dead and the session returns to idle. Client may send a new prompt. User messages that the agent has not yet read stay queued for a later turn. If the session has `async_tools` enabled, it can stay `running` with no time limit. The client can send a new prompt before it goes idle, which can end open tool calls. It can also go idle with `requires_action` if a tool call still waits on the client.

          - `BetaManagedAgentsRetryStatusTerminal object`

            The session encountered a terminal error and will transition to `terminated` state.

      - `BetaManagedAgentsMediaProcessingFailedErrorObject object`

        The agent went on without an image or document, because its content could not be read.

        - `type: "media_processing_failed_error"`

        - `content_index: number or null`

          The block's zero-based position in that event's `content`. Null when the position is not known.

          format: int32

        - `event_id: string or null`

          The `id` of the event whose `content` holds the block. Null when the event is not known.

        - `message: string`

          Human-readable error description.

        - `retry_status: BetaManagedAgentsRetryStatusRetrying or BetaManagedAgentsRetryStatusExhausted or BetaManagedAgentsRetryStatusTerminal`

          What the client should do next. Always `retrying`: the session keeps running without the content block.

          - `BetaManagedAgentsRetryStatusRetrying object`

            The server is retrying automatically. Client should wait; the same error type may fire again as retrying, then once as exhausted when the retry budget runs out.

          - `BetaManagedAgentsRetryStatusExhausted object`

            This turn is dead and the session returns to idle. Client may send a new prompt. User messages that the agent has not yet read stay queued for a later turn. If the session has `async_tools` enabled, it can stay `running` with no time limit. The client can send a new prompt before it goes idle, which can end open tool calls. It can also go idle with `requires_action` if a tool call still waits on the client.

          - `BetaManagedAgentsRetryStatusTerminal object`

            The session encountered a terminal error and will transition to `terminated` state.

      - `BetaManagedAgentsImageDimensionsTooLargeErrorObject object`

        The agent went on without an image, because its width or height is over the limit. The limit is lower on a model request with many images.

        - `type: "image_dimensions_too_large_error"`

        - `content_index: number or null`

          The block's zero-based position in that event's `content`. Null when the position is not known.

          format: int32

        - `event_id: string or null`

          The `id` of the event whose `content` holds the block. Null when the event is not known.

        - `message: string`

          Human-readable error description.

        - `retry_status: BetaManagedAgentsRetryStatusRetrying or BetaManagedAgentsRetryStatusExhausted or BetaManagedAgentsRetryStatusTerminal`

          What the client should do next. Always `retrying`: the session keeps running without the content block.

          - `BetaManagedAgentsRetryStatusRetrying object`

            The server is retrying automatically. Client should wait; the same error type may fire again as retrying, then once as exhausted when the retry budget runs out.

          - `BetaManagedAgentsRetryStatusExhausted object`

            This turn is dead and the session returns to idle. Client may send a new prompt. User messages that the agent has not yet read stay queued for a later turn. If the session has `async_tools` enabled, it can stay `running` with no time limit. The client can send a new prompt before it goes idle, which can end open tool calls. It can also go idle with `requires_action` if a tool call still waits on the client.

          - `BetaManagedAgentsRetryStatusTerminal object`

            The session encountered a terminal error and will transition to `terminated` state.

      - `BetaManagedAgentsFileNotFoundErrorObject object`

        The agent went on without an image or document, because its File no longer exists or the session cannot access it.

        - `type: "file_not_found_error"`

        - `content_index: number or null`

          The block's zero-based position in that event's `content`. Null when the position is not known.

          format: int32

        - `event_id: string or null`

          The `id` of the event whose `content` holds the block. Null when the event is not known.

        - `message: string`

          Human-readable error description.

        - `retry_status: BetaManagedAgentsRetryStatusRetrying or BetaManagedAgentsRetryStatusExhausted or BetaManagedAgentsRetryStatusTerminal`

          What the client should do next. Always `retrying`: the session keeps running without the content block.

          - `BetaManagedAgentsRetryStatusRetrying object`

            The server is retrying automatically. Client should wait; the same error type may fire again as retrying, then once as exhausted when the retry budget runs out.

          - `BetaManagedAgentsRetryStatusExhausted object`

            This turn is dead and the session returns to idle. Client may send a new prompt. User messages that the agent has not yet read stay queued for a later turn. If the session has `async_tools` enabled, it can stay `running` with no time limit. The client can send a new prompt before it goes idle, which can end open tool calls. It can also go idle with `requires_action` if a tool call still waits on the client.

          - `BetaManagedAgentsRetryStatusTerminal object`

            The session encountered a terminal error and will transition to `terminated` state.

      - `BetaManagedAgentsMediaRejectedErrorObject object`

        The agent went on without an image or document, because a model request was rejected for a cause that has no type of its own. The image or document may be fine.

        - `type: "media_rejected_error"`

        - `content_index: number or null`

          The block's zero-based position in that event's `content`. Null when the position is not known.

          format: int32

        - `event_id: string or null`

          The `id` of the event whose `content` holds the block. Null when the event is not known.

        - `message: string`

          Human-readable error description.

        - `retry_status: BetaManagedAgentsRetryStatusRetrying or BetaManagedAgentsRetryStatusExhausted or BetaManagedAgentsRetryStatusTerminal`

          What the client should do next. Always `retrying`: the session keeps running without the content block.

          - `BetaManagedAgentsRetryStatusRetrying object`

            The server is retrying automatically. Client should wait; the same error type may fire again as retrying, then once as exhausted when the retry budget runs out.

          - `BetaManagedAgentsRetryStatusExhausted object`

            This turn is dead and the session returns to idle. Client may send a new prompt. User messages that the agent has not yet read stay queued for a later turn. If the session has `async_tools` enabled, it can stay `running` with no time limit. The client can send a new prompt before it goes idle, which can end open tool calls. It can also go idle with `requires_action` if a tool call still waits on the client.

          - `BetaManagedAgentsRetryStatusTerminal object`

            The session encountered a terminal error and will transition to `terminated` state.

    - `processed_at: string`

      Timestamp when the error occurred.

      format: date-time

  - `BetaManagedAgentsSessionStatusRescheduledEvent object`

    Indicates the session is recovering from an error state and is rescheduled for execution.

    - `type: "session.status_rescheduled"`

    - `id: string`

      Unique identifier for this event.

    - `processed_at: string`

      Timestamp of status change.

      format: date-time

  - `BetaManagedAgentsSessionStatusRunningEvent object`

    Indicates the session is actively running and the agent is working.

    - `type: "session.status_running"`

    - `id: string`

      Unique identifier for this event.

    - `processed_at: string`

      Timestamp of status change.

      format: date-time

  - `BetaManagedAgentsSessionStatusIdleEvent object`

    Indicates the agent has paused and is awaiting user input.

    - `type: "session.status_idle"`

    - `id: string`

      Unique identifier for this event.

    - `processed_at: string`

      Timestamp of status change.

      format: date-time

    - `stop_details: BetaManagedAgentsSessionRefusalStopDetails or null`

      Structured information about why the session stopped. `null` when there is nothing more to report.

      - `type: "refusal"`

      - `category: "cyber" or "bio" or "frontier_llm" or 3 more or null`

        The policy category that triggered the refusal, or `null` when there is no named category. New values can be added over time.

        - `"cyber"`

        - `"bio"`

        - `"frontier_llm"`

        - `"reasoning_extraction"`

        - `"general_harms"`

        - `"cryptanalysis"`

      - `explanation: string or null`

        Human-readable explanation of the refusal, or `null` when none is available. The wording can change, so do not parse it.

    - `stop_reason: BetaManagedAgentsSessionEndTurn or BetaManagedAgentsSessionRequiresAction or BetaManagedAgentsSessionRetriesExhausted or 2 more`

      - `BetaManagedAgentsSessionEndTurn object`

        The agent completed its turn naturally and is ready for the next user message.

        - `type: "end_turn"`

      - `BetaManagedAgentsSessionRequiresAction object`

        The agent is idle waiting on one or more blocking user-input events (tool confirmation, custom tool result, etc.). Resolving all of them transitions the session back to running. If the session has `async_tools` enabled, it can also go back to running after some of them are resolved, after an accepted `user.message`, or with no input from the client.

        - `type: "requires_action"`

        - `event_ids: array of string`

          The ids of events the agent is blocked on. Resolving fewer than all re-emits `session.status_idle` with the remainder. If the session has `async_tools` enabled, it can go to `running` first, and the next idle event can list other ids. Several idle events can list the same id, so execute each call only once.

      - `BetaManagedAgentsSessionRetriesExhausted object`

        The turn ended because repeated errors exhausted the retry budget or an error escalated to `retry_status: 'exhausted'`.

        - `type: "retries_exhausted"`

      - `BetaManagedAgentsSessionBudgetReached object`

        The agent stopped because the session's tracked list cost reached its budget, or because its usage includes a model with no list price (which the budget cannot measure). Raise the budget to continue — or, if raising is rejected because a model has no list price, remove the budget.

        - `type: "budget_reached"`

      - `BetaManagedAgentsSessionRefusal object`

        The turn ended because the model's response was refused, for example by a safety classifier.

        - `type: "refusal"`

  - `BetaManagedAgentsSessionStatusTerminatedEvent object`

    Indicates the session has terminated, either due to an error or completion.

    - `type: "session.status_terminated"`

    - `id: string`

      Unique identifier for this event.

    - `processed_at: string`

      Timestamp of status change.

      format: date-time

  - `BetaManagedAgentsSessionThreadCreatedEvent object`

    Emitted when a child thread is created. Written to the parent thread's output stream so clients observing the session see child creation.

    - `type: "session.thread_created"`

    - `id: string`

      Unique identifier for this event.

    - `agent_name: string`

      Name of the callable agent the thread runs.

    - `processed_at: string`

      Timestamp when the thread was created.

      format: date-time

    - `session_thread_id: string`

      Public `sthr_` ID of the newly created thread.

    - `workflow_run_id: string or null`

      Identifier of the workflow run that created the thread, or `null` for any other thread.

  - `BetaManagedAgentsSpanOutcomeEvaluationStartEvent object`

    Emitted when an outcome evaluation cycle begins.

    - `type: "span.outcome_evaluation_start"`

    - `id: string`

      Unique identifier for this event.

    - `iteration: number`

      0-indexed revision cycle. 0 is the first evaluation; 1 is the re-evaluation after the first revision; etc.

      format: int32

    - `outcome_id: string`

      The `outc_` ID of the outcome being evaluated.

    - `processed_at: string`

      Timestamp when outcome evaluation started.

      format: date-time

  - `BetaManagedAgentsSpanOutcomeEvaluationEndEvent object`

    Emitted when an outcome evaluation cycle completes. Carries the verdict and aggregate token usage. A verdict of `needs_revision` means another evaluation cycle follows; `satisfied`, `max_iterations_reached`, `failed`, or `interrupted` are terminal — no further evaluation cycles follow.

    - `type: "span.outcome_evaluation_end"`

    - `id: string`

      Unique identifier for this event.

    - `explanation: string`

      Human-readable explanation of the verdict. For `needs_revision`, describes which criteria failed and why.

    - `iteration: number`

      0-indexed revision cycle, matching the corresponding `span.outcome_evaluation_start`.

      format: int32

    - `outcome_evaluation_start_id: string`

      The id of the corresponding `span.outcome_evaluation_start` event.

    - `outcome_id: string`

      The `outc_` ID of the outcome being evaluated.

    - `processed_at: string`

      Timestamp when outcome evaluation ended.

      format: date-time

    - `result: string`

      Evaluation verdict. 'satisfied': criteria met, session goes idle. 'needs_revision': criteria not met, another revision cycle follows. 'max_iterations_reached': evaluation budget exhausted with criteria still unmet — one final acknowledgment turn follows before the session goes idle, but no further evaluation runs. 'failed': grader determined the rubric does not apply to the deliverables. 'interrupted': user sent an interrupt while evaluation was in progress.

    - `usage: BetaManagedAgentsSpanModelUsage`

      Aggregate token usage for this evaluation cycle. Sums across all grader model requests within the cycle.

      - `cache_creation_input_tokens: number`

        Tokens used to create prompt cache in this request.

        format: int32

      - `cache_read_input_tokens: number`

        Tokens read from prompt cache in this request.

        format: int32

      - `input_tokens: number`

        Input tokens consumed by this request.

        format: int32

      - `output_tokens: number`

        Output tokens generated by this request.

        format: int32

      - `speed: optional "standard" or "fast" or null`

        Inference speed tier this request actually ran at. Mirrors `usage.speed` on /v1/messages. Only present when the fast-mode beta is active.

        - `"standard"`

        - `"fast"`

  - `BetaManagedAgentsSpanModelRequestStartEvent object`

    Emitted when a model request is initiated by the agent.

    - `type: "span.model_request_start"`

    - `id: string`

      Unique identifier for this event.

    - `processed_at: string`

      Timestamp when the model request started.

      format: date-time

  - `BetaManagedAgentsSpanModelRequestEndEvent object`

    Emitted when a model request completes.

    - `type: "span.model_request_end"`

    - `id: string`

      Unique identifier for this event.

    - `is_error: boolean or null`

      Whether the model request resulted in an error.

    - `model_request_start_id: string`

      The id of the corresponding `span.model_request_start` event.

    - `model_usage: BetaManagedAgentsSpanModelUsage`

      Token usage for this model request.

    - `processed_at: string`

      Timestamp when the model request completed.

      format: date-time

  - `BetaManagedAgentsSpanOutcomeEvaluationOngoingEvent object`

    Periodic heartbeat emitted while an outcome evaluation cycle is in progress. Distinguishes 'evaluation is actively running' from 'evaluation is stuck' between the corresponding `span.outcome_evaluation_start` and `span.outcome_evaluation_end` events.

    - `type: "span.outcome_evaluation_ongoing"`

    - `id: string`

      Unique identifier for this event.

    - `iteration: number`

      0-indexed revision cycle, matching the corresponding `span.outcome_evaluation_start`.

      format: int32

    - `outcome_id: string`

      The `outc_` ID of the outcome being evaluated.

    - `processed_at: string`

      Timestamp when this heartbeat was emitted.

      format: date-time

  - `BetaManagedAgentsUserDefineOutcomeEvent object`

    Echo of a `user.define_outcome` input event. Carries the server-generated `outcome_id` that subsequent `span.outcome_evaluation_*` events reference.

    - `type: "user.define_outcome"`

    - `id: string`

      Unique identifier for this event.

    - `description: string`

      What the agent should produce. Copied from the input event.

    - `max_iterations: number or null`

      Evaluate-then-revise cycles before giving up. Default 3, max 20.

      format: int32

    - `outcome_id: string`

      Server-generated `outc_` ID for this outcome. Referenced by `span.outcome_evaluation_*` events and the session's `outcome_evaluations` list.

    - `processed_at: string`

      Timestamp when the outcome was accepted.

      format: date-time

    - `rubric: BetaManagedAgentsFileRubric or BetaManagedAgentsTextRubric`

      How to grade the outcome. File rubrics are currently resolved to their text content; clients should handle both variants.

      - `BetaManagedAgentsFileRubric object`

        Rubric referenced by a file uploaded via the Files API.

        - `type: "file"`

        - `file_id: string`

          ID of the rubric file.

      - `BetaManagedAgentsTextRubric object`

        Rubric content provided inline as text.

        - `type: "text"`

        - `content: string`

          Rubric content. Plain text or markdown — the grader treats it as freeform text.

  - `BetaManagedAgentsSessionDeletedEvent object`

    Emitted when a session has been deleted. Terminates any active event stream — no further events will be emitted for this session.

    - `type: "session.deleted"`

    - `id: string`

      Unique identifier for this event.

    - `processed_at: string`

      Timestamp when the session was deleted.

      format: date-time

  - `BetaManagedAgentsSessionThreadStatusRunningEvent object`

    A session thread has begun executing. Emitted on the thread's own stream and cross-posted to the primary stream for child threads.

    - `type: "session.thread_status_running"`

    - `id: string`

      Unique identifier for this event.

    - `agent_name: string`

      Name of the agent the thread runs.

    - `processed_at: string`

      Timestamp of the status transition.

      format: date-time

    - `session_thread_id: string`

      Public sthr_ ID of the thread that started running.

  - `BetaManagedAgentsSessionThreadStatusIdleEvent object`

    A session thread has yielded and is awaiting input. Emitted on the thread's own stream and cross-posted to the primary stream for child threads.

    - `type: "session.thread_status_idle"`

    - `id: string`

      Unique identifier for this event.

    - `agent_name: string`

      Name of the agent the thread runs.

    - `processed_at: string`

      Timestamp of the status transition.

      format: date-time

    - `session_thread_id: string`

      Public sthr_ ID of the thread that went idle.

    - `stop_details: BetaManagedAgentsSessionRefusalStopDetails or null`

      Structured information about why the thread stopped. `null` when there is nothing more to report.

    - `stop_reason: BetaManagedAgentsSessionEndTurn or BetaManagedAgentsSessionRequiresAction or BetaManagedAgentsSessionRetriesExhausted or 2 more`

      - `BetaManagedAgentsSessionEndTurn object`

        The agent completed its turn naturally and is ready for the next user message.

      - `BetaManagedAgentsSessionRequiresAction object`

        The agent is idle waiting on one or more blocking user-input events (tool confirmation, custom tool result, etc.). Resolving all of them transitions the session back to running. If the session has `async_tools` enabled, it can also go back to running after some of them are resolved, after an accepted `user.message`, or with no input from the client.

      - `BetaManagedAgentsSessionRetriesExhausted object`

        The turn ended because repeated errors exhausted the retry budget or an error escalated to `retry_status: 'exhausted'`.

      - `BetaManagedAgentsSessionBudgetReached object`

        The agent stopped because the session's tracked list cost reached its budget, or because its usage includes a model with no list price (which the budget cannot measure). Raise the budget to continue — or, if raising is rejected because a model has no list price, remove the budget.

      - `BetaManagedAgentsSessionRefusal object`

        The turn ended because the model's response was refused, for example by a safety classifier.

  - `BetaManagedAgentsSessionThreadStatusTerminatedEvent object`

    A session thread has terminated and will accept no further input. Emitted on the thread's own stream and cross-posted to the primary stream for child threads.

    - `type: "session.thread_status_terminated"`

    - `id: string`

      Unique identifier for this event.

    - `agent_name: string`

      Name of the agent the thread runs.

    - `processed_at: string`

      Timestamp of the status transition.

      format: date-time

    - `session_thread_id: string`

      Public sthr_ ID of the thread that terminated.

  - `BetaManagedAgentsUserToolResultEvent object`

    Event sent by the client providing the result of an agent-toolset tool execution. Only valid on `self_hosted` environments, where sandbox-routed tools are executed by the client rather than the server.

    - `type: "user.tool_result"`

    - `id: string`

      Unique identifier for this event.

    - `tool_use_id: string`

      The id of the `agent.tool_use` event this result corresponds to, which can be found in the last `session.status_idle` [event's](https://platform.claude.com/docs/en/api/beta/sessions/events/list?sdk=http#beta_managed_agents_session_requires_action.event_ids) `stop_reason.event_ids` field. If the session has `async_tools` enabled, the session may never enter the idle state, so watch for `agent.tool_use` events and not session status. Run a call only if its `evaluated_permission` is `allow`, or after a `user.tool_confirmation` allows it.

    - `content: optional array of BetaManagedAgentsTextBlock or BetaManagedAgentsImageBlock or BetaManagedAgentsDocumentBlock or BetaManagedAgentsSearchResultBlock`

      The result content returned by the tool.

      - `BetaManagedAgentsTextBlock object`

        Regular text content.

      - `BetaManagedAgentsImageBlock object`

        Image content specified directly as base64 data or as a reference via a URL.

      - `BetaManagedAgentsDocumentBlock object`

        Document content, either specified directly as base64 data, as text, or as a reference via a URL.

      - `BetaManagedAgentsSearchResultBlock object`

        A block containing a web search result.

    - `is_error: optional boolean or null`

      Whether the tool execution resulted in an error.

    - `processed_at: optional string or null`

      Timestamp when this result was processed.

      format: date-time

    - `session_thread_id: optional string or null`

      Set by the server to the subagent thread this result was routed to. Omitted when it was routed to the primary thread.

  - `BetaManagedAgentsSessionThreadStatusRescheduledEvent object`

    A session thread hit a transient error and is retrying automatically. Emitted on the thread's own stream and cross-posted to the primary stream for child threads.

    - `type: "session.thread_status_rescheduled"`

    - `id: string`

      Unique identifier for this event.

    - `agent_name: string`

      Name of the agent the thread runs.

    - `processed_at: string`

      Timestamp of the status transition.

      format: date-time

    - `session_thread_id: string`

      Public sthr_ ID of the thread that is retrying.

  - `BetaManagedAgentsSessionUpdatedEvent object`

    Emitted when an UpdateSession request changed at least one field. Carries only the fields that changed; absent fields were not part of the update. The new configuration applies from the next turn.

    - `type: "session.updated"`

    - `id: string`

      Unique identifier for this event.

    - `processed_at: string`

      Timestamp when the update was applied.

      format: date-time

    - `agent: optional BetaManagedAgentsSessionAgent or null`

      The session's effective agent configuration after the update. Present only when the update changed `agent` (tools or mcp_servers); when present it is the full materialised snapshot, not a diff.

      - `type: "agent"`

      - `id: string`

      - `description: string or null`

      - `execution_identity: BetaManagedAgentsExecutionIdentity`

        Execution principal snapshotted from the agent at session creation. Always present; `{"type": "service_account"}` when runs carry no customer-named principal.

        - `BetaManagedAgentsAWSRoleExecutionIdentity object`

          An AWS IAM role principal as returned in API responses.

          - `type: "aws_role"`

          - `role_arn: string`

            The IAM role's ARN.

        - `BetaManagedAgentsServiceAccountExecutionIdentity object`

          The Anthropic-managed service account as returned in API responses.

          - `type: "service_account"`

      - `mcp_servers: array of BetaManagedAgentsMCPServerURLDefinition`

        - `type: "url"`

        - `name: string`

        - `url: string`

      - `model: BetaManagedAgentsModelConfig`

        Model identifier and configuration.

        - `id: BetaManagedAgentsModel`

          The model that will power your agent.

          See [models](https://docs.anthropic.com/en/docs/models-overview) for additional details and options.

          - `"claude-opus-5-6"`

            Powerful intelligence for coding, knowledge work, and long-running agents

          - `"claude-sonnet-5-6"`

            Efficient model for coding and agents

          - `"claude-fable-5-2"`

            Built for the most ambitious work in coding, enterprise workflows, and the sciences

          - `"claude-haiku-5-5"`

            Fastest model for high-volume, real-time tasks

          - `"claude-sonnet-5-5"`

            Efficient model for coding and agents

          - `"claude-opus-5-5"`

            Powerful intelligence for coding, knowledge work, and long-running agents

          - `"claude-fable-5-1"`

            Frontier intelligence for ambitious tasks across coding, scientific discovery, and enterprise workflows

          - `"claude-sonnet-5"`

            Efficient model for coding and agents

          - `"claude-fable-5"`

            Next generation of intelligence for the hardest knowledge work and coding problems

          - `"claude-opus-5"`

            Powerful intelligence for long-running agents and coding

          - `"claude-opus-4-8"`

            Powerful intelligence for long-running agents and coding

          - `"claude-opus-4-7"`

            Powerful intelligence for long-running agents and coding

          - `"claude-opus-4-6"`

            Powerful intelligence for long-running agents and coding

          - `"claude-sonnet-4-6"`

            Best combination of speed and intelligence

          - `"claude-haiku-4-5"`

          - `"claude-haiku-4-5-20251001"`

          - `"claude-opus-4-5"`

            **Deprecated**: Will reach end-of-life on January 22, 2027. Please migrate to claude-opus-5-5. Visit https://docs.anthropic.com/en/docs/resources/model-deprecations for more information.

            Powerful intelligence for long-running agents and coding

          - `"claude-opus-4-5-20251101"`

            **Deprecated**: Will reach end-of-life on January 22, 2027. Please migrate to claude-opus-5-5. Visit https://docs.anthropic.com/en/docs/resources/model-deprecations for more information.

            Powerful intelligence for long-running agents and coding

          - `string`

        - `effort: optional BetaManagedAgentsEffortLow or BetaManagedAgentsEffortMedium or BetaManagedAgentsEffortHigh or 2 more`

          How hard Claude works on each inference call. One of `low`, `medium`, `high`, `xhigh`, `max`. Always present; resolved to the per-model default at save time when not supplied.

          - `BetaManagedAgentsEffortLow object`

            Low effort. Favors latency over reasoning depth.

            - `type: "low"`

          - `BetaManagedAgentsEffortMedium object`

            Medium effort. Balances latency and reasoning depth.

            - `type: "medium"`

          - `BetaManagedAgentsEffortHigh object`

            High effort. Favors reasoning depth.

            - `type: "high"`

          - `BetaManagedAgentsEffortXHigh object`

            Extra-high effort. Not all models accept this level.

            - `type: "xhigh"`

          - `BetaManagedAgentsEffortMax object`

            Maximum effort. Favors reasoning depth over latency.

            - `type: "max"`

        - `inference_geo: optional string`

          Geographic region for model inference. When unset, requests fall through to the workspace's default_inference_geo.

        - `speed: optional "standard" or "fast"`

          Inference speed mode. `fast` provides significantly faster output token generation at premium pricing. Defaults to `standard`. Not all models support `fast`; invalid combinations are rejected at create time.

          - `"standard"`

          - `"fast"`

      - `multiagent: BetaManagedAgentsSessionMultiagent or null`

        Resolved multiagent orchestration configuration. Null when the agent is single-threaded.

        - `BetaManagedAgentsSessionMultiagentCoordinator object`

          Resolved coordinator topology with full agent definitions for each roster member.

          - `type: "coordinator"`

          - `agents: array of BetaManagedAgentsSessionThreadAgent or BetaManagedAgentsAdvisor`

            Full `agent` definitions the coordinator may spawn as session threads.

            - `BetaManagedAgentsSessionThreadAgent object`

              Resolved `agent` definition for a single `session_thread`. Snapshot of the agent at thread creation time. The multiagent roster is not repeated here; read it from `Session.agent`.

              - `type: "agent"`

              - `id: string`

              - `description: string or null`

              - `execution_identity: BetaManagedAgentsExecutionIdentity`

                Execution principal snapshotted from the agent at session creation. Always present; `{"type": "service_account"}` when runs carry no customer-named principal.

              - `mcp_servers: array of BetaManagedAgentsMCPServerURLDefinition`

                - `type: "url"`

                - `name: string`

                - `url: string`

              - `model: BetaManagedAgentsModelConfig`

                Model identifier and configuration.

              - `name: string`

              - `skills: array of BetaManagedAgentsAnthropicSkill or BetaManagedAgentsCustomSkill`

                - `BetaManagedAgentsAnthropicSkill object`

                  A resolved Anthropic-managed skill.

                  - `type: "anthropic"`

                  - `skill_id: string`

                  - `version: string`

                - `BetaManagedAgentsCustomSkill object`

                  A resolved user-created custom skill.

                  - `type: "custom"`

                  - `skill_id: string`

                  - `version: string`

              - `system: string or null`

              - `tools: array of BetaManagedAgentsAgentToolset20260401 or BetaManagedAgentsMCPToolset or BetaManagedAgentsCustomTool`

                - `BetaManagedAgentsAgentToolset20260401 object`

                  - `type: "agent_toolset_20260401"`

                  - `configs: array of BetaManagedAgentsAgentToolConfig`

                    - `BetaManagedAgentsBashToolConfig object`

                      Configuration for the bash tool.

                      - `type: "bash"`

                      - `enabled: boolean`

                      - `name: "bash"`

                      - `permission_policy: BetaManagedAgentsAlwaysAllowPolicy or BetaManagedAgentsAlwaysAskPolicy or BetaManagedAgentsAutoPolicy`

                        Permission policy for tool execution.

                        - `BetaManagedAgentsAlwaysAllowPolicy object`

                          Tool calls are automatically approved without user confirmation.

                          - `type: "always_allow"`

                        - `BetaManagedAgentsAlwaysAskPolicy object`

                          Tool calls require user confirmation before execution.

                          - `type: "always_ask"`

                        - `BetaManagedAgentsAutoPolicy object`

                          The server decides each tool call individually: it judges, from the tool, its input, and the session content so far, whether the call is safe to execute or high-risk, and evaluates it to allow when judged safe and to deny when judged high-risk. A call the server cannot reach a judgement on evaluates to ask, or for some causes to deny, for example when the organization is out of credits or has reached a spend limit.

                          - `type: "auto"`

                    - `BetaManagedAgentsEditToolConfig object`

                      Configuration for the edit tool.

                      - `type: "edit"`

                      - `enabled: boolean`

                      - `name: "edit"`

                      - `permission_policy: BetaManagedAgentsAlwaysAllowPolicy or BetaManagedAgentsAlwaysAskPolicy or BetaManagedAgentsAutoPolicy`

                        Permission policy for tool execution.

                        - `BetaManagedAgentsAlwaysAllowPolicy object`

                          Tool calls are automatically approved without user confirmation.

                        - `BetaManagedAgentsAlwaysAskPolicy object`

                          Tool calls require user confirmation before execution.

                        - `BetaManagedAgentsAutoPolicy object`

                          The server decides each tool call individually: it judges, from the tool, its input, and the session content so far, whether the call is safe to execute or high-risk, and evaluates it to allow when judged safe and to deny when judged high-risk. A call the server cannot reach a judgement on evaluates to ask, or for some causes to deny, for example when the organization is out of credits or has reached a spend limit.

                    - `BetaManagedAgentsReadToolConfig object`

                      Configuration for the read tool.

                      - `type: "read"`

                      - `enabled: boolean`

                      - `name: "read"`

                      - `permission_policy: BetaManagedAgentsAlwaysAllowPolicy or BetaManagedAgentsAlwaysAskPolicy or BetaManagedAgentsAutoPolicy`

                        Permission policy for tool execution.

                        - `BetaManagedAgentsAlwaysAllowPolicy object`

                          Tool calls are automatically approved without user confirmation.

                        - `BetaManagedAgentsAlwaysAskPolicy object`

                          Tool calls require user confirmation before execution.

                        - `BetaManagedAgentsAutoPolicy object`

                          The server decides each tool call individually: it judges, from the tool, its input, and the session content so far, whether the call is safe to execute or high-risk, and evaluates it to allow when judged safe and to deny when judged high-risk. A call the server cannot reach a judgement on evaluates to ask, or for some causes to deny, for example when the organization is out of credits or has reached a spend limit.

                    - `BetaManagedAgentsWriteToolConfig object`

                      Configuration for the write tool.

                      - `type: "write"`

                      - `enabled: boolean`

                      - `name: "write"`

                      - `permission_policy: BetaManagedAgentsAlwaysAllowPolicy or BetaManagedAgentsAlwaysAskPolicy or BetaManagedAgentsAutoPolicy`

                        Permission policy for tool execution.

                        - `BetaManagedAgentsAlwaysAllowPolicy object`

                          Tool calls are automatically approved without user confirmation.

                        - `BetaManagedAgentsAlwaysAskPolicy object`

                          Tool calls require user confirmation before execution.

                        - `BetaManagedAgentsAutoPolicy object`

                          The server decides each tool call individually: it judges, from the tool, its input, and the session content so far, whether the call is safe to execute or high-risk, and evaluates it to allow when judged safe and to deny when judged high-risk. A call the server cannot reach a judgement on evaluates to ask, or for some causes to deny, for example when the organization is out of credits or has reached a spend limit.

                    - `BetaManagedAgentsGlobToolConfig object`

                      Configuration for the glob tool.

                      - `type: "glob"`

                      - `enabled: boolean`

                      - `name: "glob"`

                      - `permission_policy: BetaManagedAgentsAlwaysAllowPolicy or BetaManagedAgentsAlwaysAskPolicy or BetaManagedAgentsAutoPolicy`

                        Permission policy for tool execution.

                        - `BetaManagedAgentsAlwaysAllowPolicy object`

                          Tool calls are automatically approved without user confirmation.

                        - `BetaManagedAgentsAlwaysAskPolicy object`

                          Tool calls require user confirmation before execution.

                        - `BetaManagedAgentsAutoPolicy object`

                          The server decides each tool call individually: it judges, from the tool, its input, and the session content so far, whether the call is safe to execute or high-risk, and evaluates it to allow when judged safe and to deny when judged high-risk. A call the server cannot reach a judgement on evaluates to ask, or for some causes to deny, for example when the organization is out of credits or has reached a spend limit.

                    - `BetaManagedAgentsGrepToolConfig object`

                      Configuration for the grep tool.

                      - `type: "grep"`

                      - `enabled: boolean`

                      - `name: "grep"`

                      - `permission_policy: BetaManagedAgentsAlwaysAllowPolicy or BetaManagedAgentsAlwaysAskPolicy or BetaManagedAgentsAutoPolicy`

                        Permission policy for tool execution.

                        - `BetaManagedAgentsAlwaysAllowPolicy object`

                          Tool calls are automatically approved without user confirmation.

                        - `BetaManagedAgentsAlwaysAskPolicy object`

                          Tool calls require user confirmation before execution.

                        - `BetaManagedAgentsAutoPolicy object`

                          The server decides each tool call individually: it judges, from the tool, its input, and the session content so far, whether the call is safe to execute or high-risk, and evaluates it to allow when judged safe and to deny when judged high-risk. A call the server cannot reach a judgement on evaluates to ask, or for some causes to deny, for example when the organization is out of credits or has reached a spend limit.

                    - `BetaManagedAgentsWebFetchToolConfig object`

                      Configuration for the web_fetch tool.

                      - `type: "web_fetch"`

                      - `enabled: boolean`

                      - `name: "web_fetch"`

                      - `permission_policy: BetaManagedAgentsAlwaysAllowPolicy or BetaManagedAgentsAlwaysAskPolicy or BetaManagedAgentsAutoPolicy`

                        Permission policy for tool execution.

                        - `BetaManagedAgentsAlwaysAllowPolicy object`

                          Tool calls are automatically approved without user confirmation.

                        - `BetaManagedAgentsAlwaysAskPolicy object`

                          Tool calls require user confirmation before execution.

                        - `BetaManagedAgentsAutoPolicy object`

                          The server decides each tool call individually: it judges, from the tool, its input, and the session content so far, whether the call is safe to execute or high-risk, and evaluates it to allow when judged safe and to deny when judged high-risk. A call the server cannot reach a judgement on evaluates to ask, or for some causes to deny, for example when the organization is out of credits or has reached a spend limit.

                      - `url_sources: BetaManagedAgentsWebFetchURLSources or null`

                        Which sources contribute URLs the tool may fetch, always in the object form. Null when not set, which allows every source.

                        - `client_tool_results: BetaManagedAgentsWebFetchURLSourceToolFilter or null`

                          Which custom tools' results contribute URLs that may be fetched. Null when not set, which allows every custom tool's results.

                          - `BetaManagedAgentsWebFetchURLSourceAll object`

                            Every URL from this source may be fetched. This is the default.

                            - `type: "all"`

                          - `BetaManagedAgentsWebFetchURLSourceNone object`

                            This source contributes no URLs that may be fetched.

                            - `type: "none"`

                          - `BetaManagedAgentsWebFetchURLSourceOnly object`

                            Only the named tools' results contribute URLs that may be fetched.

                            - `type: "only"`

                            - `tools: array of BetaManagedAgentsWebFetchURLSourceToolReference`

                              The tools whose results contribute. Between 1 and 128 entries, each with a different name. An empty list is rejected; use "none" to allow no tool's results.

                              - `type: "tool_reference"`

                                Must be "tool_reference".

                              - `name: string`

                                Name of the tool. Compared exactly, so upper and lower case letters are different.

                                minLength: 1, maxLength: 128

                          - `BetaManagedAgentsWebFetchURLSourceExcept object`

                            Every tool's results contribute URLs that may be fetched, except the named tools' results.

                            - `type: "except"`

                            - `tools: array of BetaManagedAgentsWebFetchURLSourceToolReference`

                              The tools whose results do not contribute. Between 1 and 128 entries, each with a different name. An empty list is rejected; use "all" to leave out no tool's results.

                              - `type: "tool_reference"`

                                Must be "tool_reference".

                              - `name: string`

                                Name of the tool. Compared exactly, so upper and lower case letters are different.

                                minLength: 1, maxLength: 128

                        - `server_tool_results: BetaManagedAgentsWebFetchURLSourceToolFilter or null`

                          Which of the web_search and web_fetch tools' results contribute URLs that may be fetched. Null when not set, which allows both.

                        - `user_input: BetaManagedAgentsWebFetchURLSourceUserInput or null`

                          Whether URLs in the text of user messages may be fetched. Null when not set, which allows them.

                          - `BetaManagedAgentsWebFetchURLSourceAll object`

                            Every URL from this source may be fetched. This is the default.

                          - `BetaManagedAgentsWebFetchURLSourceNone object`

                            This source contributes no URLs that may be fetched.

                      - `allowed_domains: optional array of string`

                      - `blocked_domains: optional array of string`

                      - `max_content_tokens: optional number or null`

                        format: int32

                    - `BetaManagedAgentsWebSearchToolConfig object`

                      Configuration for the web_search tool.

                      - `type: "web_search"`

                      - `enabled: boolean`

                      - `name: "web_search"`

                      - `permission_policy: BetaManagedAgentsAlwaysAllowPolicy or BetaManagedAgentsAlwaysAskPolicy or BetaManagedAgentsAutoPolicy`

                        Permission policy for tool execution.

                        - `BetaManagedAgentsAlwaysAllowPolicy object`

                          Tool calls are automatically approved without user confirmation.

                        - `BetaManagedAgentsAlwaysAskPolicy object`

                          Tool calls require user confirmation before execution.

                        - `BetaManagedAgentsAutoPolicy object`

                          The server decides each tool call individually: it judges, from the tool, its input, and the session content so far, whether the call is safe to execute or high-risk, and evaluates it to allow when judged safe and to deny when judged high-risk. A call the server cannot reach a judgement on evaluates to ask, or for some causes to deny, for example when the organization is out of credits or has reached a spend limit.

                      - `allowed_domains: optional array of string`

                      - `blocked_domains: optional array of string`

                      - `user_location: optional BetaManagedAgentsUserLocation or null`

                        Approximate user location for search result localization.

                        - `type: "approximate"`

                          Location precision. Only "approximate" is supported.

                        - `city: optional string or null`

                          City name.

                          minLength: 1, maxLength: 255

                        - `country: optional string or null`

                          Two-letter ISO 3166-1 country code, uppercase.

                          pattern: ^[A-Z]{2}$

                        - `region: optional string or null`

                          Region or state name.

                          minLength: 1, maxLength: 255

                        - `timezone: optional string or null`

                          IANA timezone identifier, e.g. "America/Los_Angeles".

                          minLength: 1, maxLength: 255

                  - `default_config: BetaManagedAgentsAgentToolsetDefaultConfig`

                    Resolved default configuration for agent tools.

                    - `enabled: boolean`

                    - `permission_policy: BetaManagedAgentsAlwaysAllowPolicy or BetaManagedAgentsAlwaysAskPolicy or BetaManagedAgentsAutoPolicy`

                      Permission policy for tool execution.

                      - `BetaManagedAgentsAlwaysAllowPolicy object`

                        Tool calls are automatically approved without user confirmation.

                      - `BetaManagedAgentsAlwaysAskPolicy object`

                        Tool calls require user confirmation before execution.

                      - `BetaManagedAgentsAutoPolicy object`

                        The server decides each tool call individually: it judges, from the tool, its input, and the session content so far, whether the call is safe to execute or high-risk, and evaluates it to allow when judged safe and to deny when judged high-risk. A call the server cannot reach a judgement on evaluates to ask, or for some causes to deny, for example when the organization is out of credits or has reached a spend limit.

                - `BetaManagedAgentsMCPToolset object`

                  - `type: "mcp_toolset"`

                  - `configs: array of BetaManagedAgentsMCPToolConfig`

                    - `enabled: boolean`

                    - `name: string`

                    - `permission_policy: BetaManagedAgentsAlwaysAllowPolicy or BetaManagedAgentsAlwaysAskPolicy or BetaManagedAgentsAutoPolicy`

                      Permission policy for tool execution.

                      - `BetaManagedAgentsAlwaysAllowPolicy object`

                        Tool calls are automatically approved without user confirmation.

                      - `BetaManagedAgentsAlwaysAskPolicy object`

                        Tool calls require user confirmation before execution.

                      - `BetaManagedAgentsAutoPolicy object`

                        The server decides each tool call individually: it judges, from the tool, its input, and the session content so far, whether the call is safe to execute or high-risk, and evaluates it to allow when judged safe and to deny when judged high-risk. A call the server cannot reach a judgement on evaluates to ask, or for some causes to deny, for example when the organization is out of credits or has reached a spend limit.

                  - `default_config: BetaManagedAgentsMCPToolsetDefaultConfig`

                    Resolved default configuration for all tools from an MCP server.

                    - `enabled: boolean`

                    - `permission_policy: BetaManagedAgentsAlwaysAllowPolicy or BetaManagedAgentsAlwaysAskPolicy or BetaManagedAgentsAutoPolicy`

                      Permission policy for tool execution.

                      - `BetaManagedAgentsAlwaysAllowPolicy object`

                        Tool calls are automatically approved without user confirmation.

                      - `BetaManagedAgentsAlwaysAskPolicy object`

                        Tool calls require user confirmation before execution.

                      - `BetaManagedAgentsAutoPolicy object`

                        The server decides each tool call individually: it judges, from the tool, its input, and the session content so far, whether the call is safe to execute or high-risk, and evaluates it to allow when judged safe and to deny when judged high-risk. A call the server cannot reach a judgement on evaluates to ask, or for some causes to deny, for example when the organization is out of credits or has reached a spend limit.

                  - `mcp_server_name: string`

                - `BetaManagedAgentsCustomTool object`

                  A custom tool as returned in API responses.

                  - `type: "custom"`

                  - `description: string`

                  - `input_schema: BetaManagedAgentsCustomToolInputSchema`

                    JSON Schema for custom tool input parameters.

                    - `type: "object"`

                    - `properties: optional map[unknown] or null`

                    - `required: optional array of string or null`

                  - `name: string`

                  - `permission_policy: optional BetaManagedAgentsAlwaysAllowPolicy or BetaManagedAgentsAlwaysAskPolicy or BetaManagedAgentsAutoPolicy`

                    Permission policy for this tool. Can be absent when none was set, which means always_allow.

                    - `BetaManagedAgentsAlwaysAllowPolicy object`

                      Tool calls are automatically approved without user confirmation.

                    - `BetaManagedAgentsAlwaysAskPolicy object`

                      Tool calls require user confirmation before execution.

                    - `BetaManagedAgentsAutoPolicy object`

                      The server decides each tool call individually: it judges, from the tool, its input, and the session content so far, whether the call is safe to execute or high-risk, and evaluates it to allow when judged safe and to deny when judged high-risk. A call the server cannot reach a judgement on evaluates to ask, or for some causes to deny, for example when the organization is out of credits or has reached a spend limit.

              - `version: number`

                format: int32

            - `BetaManagedAgentsAdvisor object`

              Platform advisor roster entry: a model the session's primary thread may consult mid-turn.

              - `type: "advisor"`

              - `model: string`

                The advisor model id.

        - `BetaManagedAgentsSessionMultiagent20261001 object`

          Resolved multiagent configuration with three members, as copied to the `session` at creation.

          - `type: "multiagent_20261001"`

          - `advisor: BetaManagedAgentsMultiagentAdvisor`

            Whether the session's primary thread can consult an advisor model.

            - `BetaManagedAgentsMultiagentAdvisorEnabled object`

              The session's primary thread can consult `model` mid-turn.

              - `type: "enabled"`

              - `model: string`

                The advisor model id.

            - `BetaManagedAgentsMultiagentAdvisorDisabled object`

              The agent has no advisor.

              - `type: "disabled"`

          - `subagents: BetaManagedAgentsSessionMultiagentSubagents`

            Whether the agent can spawn session threads.

            - `BetaManagedAgentsSessionMultiagentSubagentsEnabled object`

              The agent can spawn session threads.

              - `type: "enabled"`

              - `inline_agents: BetaManagedAgentsMultiagentInlineAgents`

                Whether the agent can define inline agents, which are not saved, when it spawns session threads.

                - `BetaManagedAgentsMultiagentInlineAgentsEnabled object`

                  The agent can define inline agents.

                  - `type: "enabled"`

                - `BetaManagedAgentsMultiagentInlineAgentsDisabled object`

                  The agent cannot define inline agents.

                  - `type: "disabled"`

              - `predefined_agents: array of BetaManagedAgentsSessionThreadAgent`

                Full `agent` definitions of the predefined agents, which are saved agents that this agent can spawn as session threads.

                - `type: "agent"`

                - `id: string`

                - `description: string or null`

                - `execution_identity: BetaManagedAgentsExecutionIdentity`

                  Execution principal snapshotted from the agent at session creation. Always present; `{"type": "service_account"}` when runs carry no customer-named principal.

                - `mcp_servers: array of BetaManagedAgentsMCPServerURLDefinition`

                - `model: BetaManagedAgentsModelConfig`

                  Model identifier and configuration.

                - `name: string`

                - `skills: array of BetaManagedAgentsAnthropicSkill or BetaManagedAgentsCustomSkill`

                - `system: string or null`

                - `tools: array of BetaManagedAgentsAgentToolset20260401 or BetaManagedAgentsMCPToolset or BetaManagedAgentsCustomTool`

                - `version: number`

                  format: int32

            - `BetaManagedAgentsMultiagentSubagentsDisabled object`

              The agent cannot spawn session threads.

              - `type: "disabled"`

          - `workflows: BetaManagedAgentsSessionMultiagentWorkflows`

            Whether the agent can start workflow runs.

            - `BetaManagedAgentsSessionMultiagentWorkflowsEnabled object`

              The agent can start workflow runs.

              - `type: "enabled"`

              - `inline_agents: BetaManagedAgentsMultiagentInlineAgents`

                Whether a run's plan can define inline agents, which are not saved.

              - `predefined_agents: array of BetaManagedAgentsSessionThreadAgent`

                Full `agent` definitions of the predefined agents, which are saved agents that a run's plan can use.

                - `type: "agent"`

                - `id: string`

                - `description: string or null`

                - `execution_identity: BetaManagedAgentsExecutionIdentity`

                  Execution principal snapshotted from the agent at session creation. Always present; `{"type": "service_account"}` when runs carry no customer-named principal.

                - `mcp_servers: array of BetaManagedAgentsMCPServerURLDefinition`

                - `model: BetaManagedAgentsModelConfig`

                  Model identifier and configuration.

                - `name: string`

                - `skills: array of BetaManagedAgentsAnthropicSkill or BetaManagedAgentsCustomSkill`

                - `system: string or null`

                - `tools: array of BetaManagedAgentsAgentToolset20260401 or BetaManagedAgentsMCPToolset or BetaManagedAgentsCustomTool`

                - `version: number`

                  format: int32

            - `BetaManagedAgentsMultiagentWorkflowsDisabled object`

              The agent cannot start workflow runs.

              - `type: "disabled"`

      - `name: string`

      - `skills: array of BetaManagedAgentsAnthropicSkill or BetaManagedAgentsCustomSkill`

        - `BetaManagedAgentsAnthropicSkill object`

          A resolved Anthropic-managed skill.

        - `BetaManagedAgentsCustomSkill object`

          A resolved user-created custom skill.

      - `system: string or null`

      - `tools: array of BetaManagedAgentsAgentToolset20260401 or BetaManagedAgentsMCPToolset or BetaManagedAgentsCustomTool`

        - `BetaManagedAgentsAgentToolset20260401 object`

        - `BetaManagedAgentsMCPToolset object`

        - `BetaManagedAgentsCustomTool object`

          A custom tool as returned in API responses.

      - `version: number`

        format: int32

    - `budget: optional BetaManagedAgentsBudgetLimit or null`

      The session's budget after the update: the new budget when set or replaced, or null when the update removed it. Present only when the update changed the budget.

      - `type: "limit"`

      - `max_list_cost: BetaMonetaryAmount`

        Maximum list cost the session may accrue. List price is used regardless of any negotiated discount, so the cap fires at or before the actual charge.

        - `amount: string`

          Amount in minor units of the currency, as an integer decimal string with no leading zeros: "2500" is $25.00 and "50" is fifty cents. A string rather than a number so no float rounding is ever applied.

          maxLength: 19, pattern: ^(0|[1-9]\d*)$

        - `currency: BetaCurrency`

          Uppercase ISO-4217 currency code. `USD` is the only currency currently supported; the accepted set is closed and grows only when a new currency is priced.

    - `metadata: optional map[string]`

      The session's full metadata bag after the update. Present when the update set non-empty metadata; absent when metadata was unchanged or cleared to empty.

    - `title: optional string or null`

      The session's new title. Present only when the update changed it.

  - `BetaManagedAgentsSystemMessageEvent object`

    A mid-conversation system message event. Carries system-role content that is appended to the session as a `role: "system"` turn.

    - `type: "system.message"`

    - `id: string`

      Unique identifier for this event.

    - `content: array of BetaManagedAgentsSystemContentBlock`

      System content blocks. Text-only.

      - `type: "text"`

      - `text: string`

        The text content.

        minLength: 1

    - `processed_at: optional string or null`

      Timestamp when this system message was processed.

      format: date-time

  - `BetaManagedAgentsSessionUsageEvent object`

    Periodic snapshot of the session's cumulative usage and tracked list cost.

    - `type: "session.usage"`

    - `id: string`

      Unique identifier for this event.

    - `processed_at: string`

      Timestamp when the snapshot was taken.

      format: date-time

    - `usage: BetaManagedAgentsSessionUsageSnapshot`

      The session's cumulative usage at the snapshot time.

      - `active_seconds: optional number`

        Cumulative time in seconds during which the session had at least one thread in running status. Overlapping activity from concurrent threads is counted once. This is the duration the session's runtime cost is priced on.

        format: double

      - `cache_creation: optional BetaManagedAgentsCacheCreationUsage`

        Tokens used to create prompt cache entries, broken down by cache TTL.

        - `ephemeral_1h_input_tokens: optional number`

          Tokens used to create 1-hour ephemeral cache entries.

          format: int64

        - `ephemeral_5m_input_tokens: optional number`

          Tokens used to create 5-minute ephemeral cache entries.

          format: int64

      - `cache_read_input_tokens: optional number`

        Total tokens read from prompt cache.

        format: int64

      - `input_tokens: optional number`

        Total input tokens consumed across all turns.

        format: int64

      - `list_cost: optional BetaMonetaryAmount`

        Cumulative list cost of the session across all turns, priced at public list rates.

      - `output_tokens: optional number`

        Total output tokens generated across all turns.

        format: int64

      - `server_tool_use: optional BetaManagedAgentsServerToolUsage`

        Cumulative server-executed tool usage across all turns.

        - `web_fetch_requests: optional number`

          Number of server-executed web fetch requests.

          format: int32

        - `web_search_requests: optional number`

          Number of server-executed web search requests.

          format: int32

    - `budget: optional BetaManagedAgentsBudgetLimit or null`

      The session's configured budget at the snapshot time, or null when the session has no budget.

  - `BetaManagedAgentsWorkflowRunCreatedEvent object`

    A workflow run was created. A workflow run is background work that the session's agent starts. Emitted once per run, before the run's other `workflow_run.*` events.

    - `type: "workflow_run.created"`

    - `id: string`

      Unique identifier for this event.

    - `description: string or null`

      Description that the agent gave the run, passed on as written, or `null` if it gave none.

    - `name: string`

      Name that the agent gave the run, passed on as written, or a name that the server assigned.

    - `phases: array of BetaManagedAgentsWorkflowRunPhase`

      The phases that the run's plan declares, in the plan's order. Can be empty.

      - `id: string`

        Unique identifier for the phase.

      - `description: string or null`

        Description that the agent gave the phase, passed on as written, or `null` if it gave none.

      - `name: string`

        Name that the agent gave the phase, passed on as written.

    - `processed_at: string`

      Timestamp when this event was processed.

      format: date-time

    - `workflow_run_id: string`

      Identifier of the run. The same value is on all of the run's `workflow_run.*` events.

  - `BetaManagedAgentsWorkflowRunStatusEndedEvent object`

    A workflow run ended. Emitted once per run, as the last of the run's `workflow_run.*` events.

    - `type: "workflow_run.status_ended"`

    - `id: string`

      Unique identifier for this event.

    - `processed_at: string`

      Timestamp when this event was processed.

      format: date-time

    - `result: BetaManagedAgentsWorkflowRunResult`

      How the run ended.

      - `BetaManagedAgentsWorkflowRunResultCompleted object`

        The run's plan, a program that the agent wrote, finished. This does not say whether the work succeeded.

        - `type: "completed"`

      - `BetaManagedAgentsWorkflowRunResultErrorObject object`

        The run failed or reached its time limit.

        - `type: "error"`

        - `error: BetaManagedAgentsWorkflowRunErrorObject`

          Why the run did not finish.

          - `BetaManagedAgentsTimeoutWorkflowRunErrorObject object`

            The run reached its time limit.

            - `type: "timeout_error"`

            - `message: string`

              Short explanation written by the server. It never contains content from the run or its agents.

          - `BetaManagedAgentsProgramWorkflowRunErrorObject object`

            The plan, a program that the agent wrote, failed, or the server refused it.

            - `type: "program_error"`

            - `message: string`

              Short explanation written by the server. It never contains content from the run or its agents.

          - `BetaManagedAgentsUnknownWorkflowRunErrorObject object`

            A failure that has no type of its own.

            - `type: "unknown_error"`

            - `message: string`

              Short explanation written by the server. It never contains content from the run or its agents.

          - `BetaManagedAgentsThreadLimitWorkflowRunErrorObject object`

            The run exceeded the limit on the number of threads that a run can create.

            - `type: "thread_limit_error"`

            - `message: string`

              Short explanation written by the server. It never contains content from the run or its agents.

          - `BetaManagedAgentsMaxWorkflowRunsWorkflowRunErrorObject object`

            No run was created, because the session was at its limit of open workflow runs, which are runs that have not ended. Only `workflow_run.error` carries this type.

            - `type: "max_workflow_runs_error"`

            - `message: string`

              Short explanation written by the server. It never contains content from the run or its agents.

      - `BetaManagedAgentsWorkflowRunResultStopped object`

        The agent stopped the run.

        - `type: "stopped"`

    - `workflow_run_id: string`

      Identifier of the run. The same value is on all of the run's `workflow_run.*` events.

  - `BetaManagedAgentsWorkflowRunPhaseStartedEvent object`

    A workflow run's plan entered a phase.

    - `type: "workflow_run.phase_started"`

    - `id: string`

      Unique identifier for this event.

    - `processed_at: string`

      Timestamp when this event was processed.

      format: date-time

    - `workflow_run_id: string`

      Identifier of the run. The same value is on all of the run's `workflow_run.*` events.

    - `workflow_run_phase_id: string`

      Identifier of the phase, as in `phases` on the run's `workflow_run.created` event.

  - `BetaManagedAgentsWorkflowRunPhaseEndedEvent object`

    A workflow run's plan left a phase, or the run's end closed it. Emitted once for every `workflow_run.phase_started` event, before the run's `workflow_run.status_ended` event. The event does not say whether the plan finished the phase's work, or why it left.

    - `type: "workflow_run.phase_ended"`

    - `id: string`

      Unique identifier for this event.

    - `phase_started_id: string`

      Identifier of the `workflow_run.phase_started` event that opened the phase.

    - `processed_at: string`

      Timestamp when this event was processed.

      format: date-time

    - `workflow_run_id: string`

      Identifier of the run. The same value is on all of the run's `workflow_run.*` events.

    - `workflow_run_phase_id: string`

      Identifier of the phase, as in `phases` on the run's `workflow_run.created` event.

  - `BetaManagedAgentsWorkflowRunStatusRunningEvent object`

    A workflow run is running. Emitted when the run starts to execute, and each time it resumes after being idle. A run that starts idle emits `workflow_run.status_idle` first.

    - `type: "workflow_run.status_running"`

    - `id: string`

      Unique identifier for this event.

    - `processed_at: string`

      Timestamp when this event was processed.

      format: date-time

    - `workflow_run_id: string`

      Identifier of the run. The same value is on all of the run's `workflow_run.*` events.

  - `BetaManagedAgentsWorkflowRunStatusIdleEvent object`

    A workflow run is idle. Emitted each time the run goes idle, whatever the cause. If the run ends while idle, no `workflow_run.status_running` comes between this event and its `workflow_run.status_ended`.

    - `type: "workflow_run.status_idle"`

    - `id: string`

      Unique identifier for this event.

    - `processed_at: string`

      Timestamp when this event was processed.

      format: date-time

    - `workflow_run_id: string`

      Identifier of the run. The same value is on all of the run's `workflow_run.*` events.

  - `BetaManagedAgentsWorkflowRunErrorEvent object`

    A workflow run met an error, or an error kept a run from being created. A run that ends with a `result.type` of `error` emits this event before its `workflow_run.status_ended`, with the same `error`.

    - `type: "workflow_run.error"`

    - `id: string`

      Unique identifier for this event.

    - `error: BetaManagedAgentsWorkflowRunErrorObject`

      Why the run did not finish, or was not created.

    - `processed_at: string`

      Timestamp when this event was processed.

      format: date-time

    - `workflow_run_id: string or null`

      Identifier of the run that met the error, or `null` when the error kept a run from being created.

- `next_page: optional string or null`

  Opaque cursor for the next page. Null when no more results.

#### Example

```bash
curl https://api.anthropic.com/v1/sessions/$SESSION_ID/threads/$THREAD_ID/events \
    -H 'anthropic-version: 2026-10-21' \
    -H 'anthropic-beta: managed-agents-2026-04-01' \
    -H "Authorization: Bearer $ANTHROPIC_API_KEY"
```

##### Response (200)

```json
{
  "data": [
    {
      "id": "sevt_011CZkZGPp1iBcp4kaQSihUm",
      "content": [
        {
          "text": "Where is my order #1234?",
          "type": "text"
        }
      ],
      "type": "user.message",
      "processed_at": "2026-03-15T10:00:00Z"
    },
    {
      "id": "sevt_011CZkZHPq1jCdq5mbRTjiVn",
      "content": [
        {
          "text": "Let me look up order #1234 for you.",
          "type": "text"
        }
      ],
      "processed_at": "2026-03-15T10:00:00Z",
      "type": "agent.message"
    }
  ],
  "next_page": "page_MjAyNS0wNS0xNFQwMDowMDowMFo="
}
```

#### Example (Claude Platform on AWS)

```bash
curl https://aws-external-anthropic.$AWS_REGION.api.aws/v1/sessions/$SESSION_ID/threads/$THREAD_ID/events \
    -H 'anthropic-version: 2026-10-21' \
    -H 'anthropic-beta: managed-agents-2026-04-01' \
    --aws-sigv4 "aws:amz:$AWS_REGION:aws-external-anthropic" \
    --user "$AWS_ACCESS_KEY_ID:$AWS_SECRET_ACCESS_KEY" \
    -H "x-amz-security-token: $AWS_SESSION_TOKEN" \
    -H "anthropic-workspace-id: $ANTHROPIC_AWS_WORKSPACE_ID"
```

#### Example (Google Cloud, Anthropic managed)

```bash
curl https://claude.googleapis.com/v1/projects/$ANTHROPIC_GOOGLE_CLOUD_PROJECT/locations/global/workspaces/$ANTHROPIC_GOOGLE_CLOUD_WORKSPACE_ID/invoke/v1/sessions/$SESSION_ID/threads/$THREAD_ID/events \
    -H 'anthropic-version: 2026-10-21' \
    -H 'anthropic-beta: managed-agents-2026-04-01' \
    -H "Authorization: Bearer $(gcloud auth application-default print-access-token)"
```

### Stream Session Thread Events

**GET** `/v1/sessions/{session_id}/threads/{thread_id}/stream`

Stream Session Thread Events

#### Path parameters

- `session_id: string`

- `thread_id: string`

#### Query parameters

- `"event_deltas[]": optional array of BetaManagedAgentsDeltaType`

  When set, this connection also receives streaming deltas (`event_start`, `event_delta`) while an event is being produced, before the event itself arrives. Deltas are best-effort; when the final event is produced it carries the complete content. A model request that ends early (an error or interrupt) produces no final event — its terminal `span.model_request_end` closes the preview. Accepts one or more event types to preview and may be repeated: `agent.message` streams `content_delta` fragments; `agent.thinking` is start-only — a signal that the agent has begun extended thinking, concluded by the `agent.thinking` event itself. Only previews of the requested event types are sent.

  - `"agent.message"`

  - `"agent.thinking"`

#### Headers

- `"anthropic-version": optional string`

  The version of the Claude API you want to use.

  Read more about versioning and our version history [here](https://platform.claude.com/docs/en/api/versioning?sdk=http).

- `"anthropic-beta": optional array of AnthropicBeta`

  This endpoint is in beta: requests must send `managed-agents-2026-04-01` in this header.

  - `string`

  - `"computer-use-2024-10-22"`

  - `"computer-use-2025-01-24"`

  - `"output-128k-2025-02-19"`

  - `"mcp-client-2025-04-04"`

  - `"mcp-client-2025-11-20"`

  - `"dev-full-thinking-2025-05-14"`

  - `"interleaved-thinking-2025-05-14"`

  - `"code-execution-2025-05-22"`

  - `"context-1m-2025-08-07"`

  - `"context-management-2025-06-27"`

  - `"model-context-window-exceeded-2025-08-26"`

  - `"fast-mode-2026-02-01"`

  - `"output-300k-2026-03-24"`

  - `"user-profiles-2026-03-24"`

  - `"user-profiles-2026-08-18"`

  - `"user-profiles-2026-09-04"`

  - `"advisor-tool-2026-03-01"`

  - `"managed-agents-2026-04-01"`

  - `"dreaming-2026-04-21"`

  - `"thinking-token-count-2026-05-13"`

  - `"server-side-fallback-2026-06-01"`

  - `"server-side-fallback-2026-07-01"`

  - `"fallback-credit-2026-06-01"`

  - `"fallback-credit-2026-07-01"`

  - `"agent-memory-2026-07-22"`

  - `"mid-conversation-tool-changes-2026-07-01"`

  - `"compact-2026-01-12"`

  - `"computer-use-2025-11-24"`

  - `"mcp-tunnels-2026-06-22"`

  - `"structured-outputs-2025-11-13"`

  - `"task-budgets-2026-03-13"`

  - `"thinking-display-updates-2026-08-18"`

  - `"mid-conversation-output-config-2026-07-01"`

  - `"thinking-binding-controls-2026-08-01"`

  - `"mid-conversation-system-clear-at-2026-08-21"`

  - `"compact-2026-09-04"`

  - `"inline-tools-2026-09-15"`

  - `"mcp-client-2026-09-15"`

  - `"ce-plugins-2026-09-01"`

  - `"spend-limit-reads-2026-09-26"`

  - `"telemetry-destinations-2026-08-11"`

  - `"webhooks-2026-10-07"`

  - `"admin-user-sign-out-2026-10-08"`

  - `"message-threads-2026-08-12"`

  - `"analytics-usage-cost-2026-08-24"`

  - `"experimental-claude-tag-2026-10-21"`

  - `"admin-ip-allowlist-2026-10-22"`

  - `"ce-claude-code-managed-settings-2026-10-06"`

  - `"ce-connectors-2026-09-16"`

  - `"ce-project-tags-2026-10-09"`

  - `"efs-2026-10-01"`

  - `"google-managed-data-controls-2026-09-01"`

  - `"mcp-client-2026-11-21"`

  - `"platform-efs-attestation-2026-11-05"`

  - `"resumption-2026-10-08"`

  - `"thinking-display-titles-2026-12-01"`

  - `"user-profiles-billing-2026-10-01"`

- `"anthropic-workspace-id": optional string`

  Optional header to select the Workspace for this request. The value is a Workspace ID (for example, `wrkspc_011CZkZaBF1tNoB5wlCeusgy`).

  Only needed for credentials that can act on more than one Workspace. A credential that belongs to a specific Workspace may omit it; if sent, it must match that Workspace.

#### Returns

- `BetaManagedAgentsStreamSessionThreadEvents = BetaManagedAgentsUserMessageEvent or BetaManagedAgentsUserInterruptEvent or BetaManagedAgentsUserToolConfirmationEvent or 41 more`

  Server-sent event in a single thread's stream.

  - `BetaManagedAgentsUserMessageEvent object`

    A user message event in the session conversation.

    - `type: "user.message"`

    - `id: string`

      Unique identifier for this event.

    - `content: array of BetaManagedAgentsTextBlock or BetaManagedAgentsImageBlock or BetaManagedAgentsDocumentBlock or BetaManagedAgentsRedactedBlock`

      Array of content blocks comprising the user message.

      - `BetaManagedAgentsTextBlock object`

        Regular text content.

        - `type: "text"`

        - `text: string`

          The text content.

          minLength: 1

      - `BetaManagedAgentsImageBlock object`

        Image content specified directly as base64 data or as a reference via a URL.

        - `type: "image"`

        - `source: BetaManagedAgentsBase64ImageSource or BetaManagedAgentsURLImageSource or BetaManagedAgentsFileImageSource`

          The source of the image data.

          - `BetaManagedAgentsBase64ImageSource object`

            Base64-encoded image data.

            - `type: "base64"`

            - `data: string`

              Base64-encoded image data.

              minLength: 1

            - `media_type: string`

              MIME type of the image (e.g., "image/png", "image/jpeg", "image/gif", "image/webp").

              minLength: 1

          - `BetaManagedAgentsURLImageSource object`

            Image referenced by URL.

            - `type: "url"`

            - `url: string`

              URL of the image to fetch.

              minLength: 1

          - `BetaManagedAgentsFileImageSource object`

            Image referenced by file ID.

            - `type: "file"`

            - `file_id: string`

              ID of a previously uploaded file.

              minLength: 1

      - `BetaManagedAgentsDocumentBlock object`

        Document content, either specified directly as base64 data, as text, or as a reference via a URL.

        - `type: "document"`

        - `source: BetaManagedAgentsBase64DocumentSource or BetaManagedAgentsPlainTextDocumentSource or BetaManagedAgentsURLDocumentSource or BetaManagedAgentsFileDocumentSource`

          The source of the document data.

          - `BetaManagedAgentsBase64DocumentSource object`

            Base64-encoded document data.

            - `type: "base64"`

            - `data: string`

              Base64-encoded document data.

              minLength: 1

            - `media_type: string`

              MIME type of the document (e.g., "application/pdf").

              minLength: 1

          - `BetaManagedAgentsPlainTextDocumentSource object`

            Plain text document content.

            - `type: "text"`

            - `data: string`

              The plain text content.

              minLength: 1

            - `media_type: "text/plain"`

              MIME type of the text content. Must be "text/plain".

          - `BetaManagedAgentsURLDocumentSource object`

            Document referenced by URL.

            - `type: "url"`

            - `url: string`

              URL of the document to fetch.

              minLength: 1

          - `BetaManagedAgentsFileDocumentSource object`

            Document referenced by file ID.

            - `type: "file"`

            - `file_id: string`

              ID of a previously uploaded file.

              minLength: 1

        - `context: optional string or null`

          Additional context about the document for the model.

        - `title: optional string or null`

          The title of the document.

      - `BetaManagedAgentsRedactedBlock object`

        Placeholder for content withheld by Anthropic model policy.

        - `type: "redacted"`

    - `processed_at: optional string or null`

      Timestamp when the agent finished processing this message.

      format: date-time

  - `BetaManagedAgentsUserInterruptEvent object`

    An interrupt event that pauses agent execution and returns control to the user.

    - `type: "user.interrupt"`

    - `id: string`

      Unique identifier for this event.

    - `processed_at: optional string or null`

      Timestamp when the interrupt was processed.

      format: date-time

    - `session_thread_id: optional string or null`

      If absent, interrupts every non-archived thread in a multiagent session (or the primary alone in a single-agent session). If present, interrupts only the named thread.

  - `BetaManagedAgentsUserToolConfirmationEvent object`

    A tool confirmation event that approves or denies a pending tool execution.

    - `type: "user.tool_confirmation"`

    - `id: string`

      Unique identifier for this event.

    - `result: "allow" or "deny"`

      The confirmation result: 'allow' or 'deny'.

      - `"allow"`

      - `"deny"`

    - `tool_use_id: string`

      The id of the `agent.tool_use`, `agent.mcp_tool_use` or `agent.custom_tool_use` event this confirmation answers. That event has `evaluated_permission` `ask`. A `session.status_idle` [event's](https://platform.claude.com/docs/en/api/beta/sessions/events/list?sdk=http#beta_managed_agents_session_requires_action.event_ids) `stop_reason.event_ids` field can also list the id, but that event can come much later, or never.

    - `deny_message: optional string or null`

      Optional message providing context for a 'deny' decision. Only allowed when result is 'deny'.

      maxLength: 10000

    - `processed_at: optional string or null`

      Timestamp when the confirmation was processed.

      format: date-time

    - `session_thread_id: optional string or null`

      Set by the server to the subagent thread this confirmation was routed to. Omitted when it was routed to the primary thread.

  - `BetaManagedAgentsUserCustomToolResultEvent object`

    Event sent by the client providing the result of a custom tool execution.

    - `type: "user.custom_tool_result"`

    - `id: string`

      Unique identifier for this event.

    - `custom_tool_use_id: string`

      The id of the `agent.custom_tool_use` event this result corresponds to. A `session.status_idle` [event's](https://platform.claude.com/docs/en/api/beta/sessions/events/list?sdk=http#beta_managed_agents_session_requires_action.event_ids) `stop_reason.event_ids` field can also list the id, but that event can come much later, or never.

    - `content: optional array of BetaManagedAgentsTextBlock or BetaManagedAgentsImageBlock or BetaManagedAgentsDocumentBlock or BetaManagedAgentsSearchResultBlock`

      The result content returned by the tool.

      - `BetaManagedAgentsTextBlock object`

        Regular text content.

      - `BetaManagedAgentsImageBlock object`

        Image content specified directly as base64 data or as a reference via a URL.

      - `BetaManagedAgentsDocumentBlock object`

        Document content, either specified directly as base64 data, as text, or as a reference via a URL.

      - `BetaManagedAgentsSearchResultBlock object`

        A block containing a web search result.

        - `type: "search_result"`

        - `citations: BetaManagedAgentsSearchResultCitations`

          Citation settings for this search result.

          - `enabled: boolean`

            Whether citations are enabled for this search result.

        - `content: array of BetaManagedAgentsSearchResultContent`

          Array of text content blocks from the search result.

          - `type: "text"`

          - `text: string`

            The text content.

            minLength: 1

        - `source: string`

          The URL source of the search result.

          minLength: 1

        - `title: string`

          The title of the search result.

          minLength: 1

    - `is_error: optional boolean or null`

      Whether the tool execution resulted in an error.

    - `processed_at: optional string or null`

      Timestamp when this result was processed.

      format: date-time

    - `session_thread_id: optional string or null`

      Set by the server to the subagent thread this result was routed to. Omitted when it was routed to the primary thread.

  - `BetaManagedAgentsAgentCustomToolUseEvent object`

    Event emitted when the agent calls a custom tool. When `evaluated_permission` is present, act on it as soon as this event arrives, without waiting for `session.status_idle`: on `allow`, run the tool and send `user.custom_tool_result`; on `ask`, send `user.tool_confirmation`; on `deny`, do not run the tool. The session stays `running` while it has other work to do, so an idle event for this call can come much later, or never. When `evaluated_permission` is absent, no decision is shown and the server may have refused the call: run it only once a `session.status_idle` lists its id in `stop_reason.event_ids`, even if that takes a long time or never happens. In either case, the server can close a call before the client answers it, for example at an interrupt: a result for this event's id that the client did not send then appears on the thread that made the call. The call is then over: do not start the tool, stop it if it is running, and send nothing more for this id.

    - `type: "agent.custom_tool_use"`

    - `id: string`

      Unique identifier for this event.

    - `input: map[unknown]`

      Input parameters for the tool call.

    - `name: string`

      Name of the custom tool being called.

    - `processed_at: string`

      Timestamp when this tool use was processed.

      format: date-time

    - `evaluated_permission: optional BetaManagedAgentsAgentEvaluatedPermission`

      The server's permission decision for this call. allow: the call waits for the client to run the tool and send `user.custom_tool_result`. ask: the call waits for a `user.tool_confirmation` naming this event's id; if the client allows the call, it then runs the tool and sends `user.custom_tool_result` for the same id, and no new `agent.custom_tool_use` event comes for it. deny: the call is not for the client to run; the server closes it with an error result itself, and any result the client sends for this id has no effect. Can be absent, for example on events recorded before custom tools carried a permission policy. An absent value is not a decision, and the server may have refused the call: run such a call only once a `session.status_idle` lists its id in `stop_reason.event_ids`. If `evaluated_permission` is present, do not wait for an idle event.

      - `"allow"`

      - `"ask"`

      - `"deny"`

    - `evaluation: optional BetaManagedAgentsAgentToolEvaluation`

      Which resolved permission_policy produced evaluated_permission: always_allow, always_ask, or auto (with the server's per-invocation judgement). Absent when evaluated_permission is absent, and when the server refused the call before any policy applied (for example, the tool was removed from the session); such a refusal has evaluated_permission deny.

      - `BetaManagedAgentsAgentToolEvaluationAlwaysAllow object`

        The resolved permission_policy was always_allow; accompanies evaluated_permission "allow".

        - `type: "always_allow"`

      - `BetaManagedAgentsAgentToolEvaluationAlwaysAsk object`

        The resolved permission_policy was always_ask; accompanies evaluated_permission "ask".

        - `type: "always_ask"`

      - `BetaManagedAgentsAgentToolEvaluationAuto object`

        The resolved permission_policy was auto: the server judged this invocation individually.

        - `type: "auto"`

        - `evaluated_permission: BetaManagedAgentsAgentAutoEvaluatedPermission`

          The server's judgement for this invocation.

          - `BetaManagedAgentsAgentAutoEvaluatedPermissionAllow object`

            The server judged the invocation safe to execute without client approval.

            - `type: "allow"`

          - `BetaManagedAgentsAgentAutoEvaluatedPermissionAsk object`

            The server reached no judgement; the invocation is held for client approval.

            - `type: "ask"`

            - `reason_code: string`

              The judgement's grounds in registry-bound terms, for client branching and audit rather than end-user display. Open registry; currently "indeterminate" (no judgement was reached). Clients must tolerate values outside this set.

              maxLength: 64

          - `BetaManagedAgentsAgentAutoEvaluatedPermissionDeny object`

            The server judged the invocation high-risk, or reached no judgement and did not hold it for client approval (for example, because the organization is out of credits or has reached a spend limit): it is not executed, and an error tool result is appended in its place.

            - `type: "deny"`

            - `reason_code: string`

              The judgement's grounds in registry-bound terms. Open registry; currently "high_risk" (judged high-risk; the call does not run) and "indeterminate" (no judgement was reached; the call does not run). Clients must tolerate values outside this set.

              maxLength: 64

    - `session_thread_id: optional string or null`

      When set, this event was cross-posted from a subagent's thread to surface its custom tool use on the primary thread's stream. Empty on the thread's own events. Informational only: the server routes the matching `user.custom_tool_result` by `custom_tool_use_id`, so clients do not send it back.

  - `BetaManagedAgentsAgentMessageEvent object`

    An agent response event in the session conversation.

    - `type: "agent.message"`

    - `id: string`

      Unique identifier for this event.

    - `content: array of BetaManagedAgentsTextBlock or BetaManagedAgentsRedactedBlock`

      Array of text blocks comprising the agent response.

      - `BetaManagedAgentsTextBlock object`

        Regular text content.

      - `BetaManagedAgentsRedactedBlock object`

        Placeholder for content withheld by Anthropic model policy.

    - `processed_at: string`

      Timestamp when this response was generated.

      format: date-time

  - `BetaManagedAgentsAgentThinkingEvent object`

    Indicates the agent is making forward progress via extended thinking. A progress signal, not a content carrier.

    - `type: "agent.thinking"`

    - `id: string`

      Unique identifier for this event.

    - `processed_at: string`

      Timestamp when this thinking was produced.

      format: date-time

  - `BetaManagedAgentsAgentMCPToolUseEvent object`

    Event emitted when the agent invokes a tool provided by an MCP server.

    - `type: "agent.mcp_tool_use"`

    - `id: string`

      Unique identifier for this event.

    - `input: map[unknown]`

      Input parameters for the tool call.

    - `mcp_server_name: string`

      Name of the MCP server providing the tool.

    - `name: string`

      Name of the MCP tool being used.

    - `processed_at: string`

      Timestamp when this event was processed.

      format: date-time

    - `evaluated_permission: optional BetaManagedAgentsAgentEvaluatedPermission`

      The evaluated permission policy for this tool invocation.

    - `evaluation: optional BetaManagedAgentsAgentToolEvaluation`

      Which resolved permission_policy produced evaluated_permission: always_allow, always_ask, or auto (with the server's per-invocation judgement). Absent only when the server refused the call before any policy applied (for example, the named tool is not enabled in the session); such a refusal has evaluated_permission deny. An event recorded before this field existed reads as the arm its evaluated_permission implies (always_allow for allow, always_ask for ask).

    - `session_thread_id: optional string or null`

      When set, this event was cross-posted from a subagent's thread to surface its permission request on the primary thread's stream. Empty on the thread's own events. Informational only: the server routes the matching `user.tool_confirmation` by `tool_use_id`, so clients do not send it back.

  - `BetaManagedAgentsAgentMCPToolResultEvent object`

    Event representing the result of an MCP tool execution.

    - `type: "agent.mcp_tool_result"`

    - `id: string`

      Unique identifier for this event.

    - `mcp_tool_use_id: string`

      The id of the `agent.mcp_tool_use` event this result corresponds to.

    - `processed_at: string`

      Timestamp when this event was processed.

      format: date-time

    - `content: optional array of BetaManagedAgentsTextBlock or BetaManagedAgentsImageBlock or BetaManagedAgentsDocumentBlock or BetaManagedAgentsSearchResultBlock`

      The result content returned by the tool.

      - `BetaManagedAgentsTextBlock object`

        Regular text content.

      - `BetaManagedAgentsImageBlock object`

        Image content specified directly as base64 data or as a reference via a URL.

      - `BetaManagedAgentsDocumentBlock object`

        Document content, either specified directly as base64 data, as text, or as a reference via a URL.

      - `BetaManagedAgentsSearchResultBlock object`

        A block containing a web search result.

    - `is_error: optional boolean or null`

      Whether the tool execution resulted in an error.

  - `BetaManagedAgentsAgentToolUseEvent object`

    Event emitted when the agent invokes a built-in agent tool.

    - `type: "agent.tool_use"`

    - `id: string`

      Unique identifier for this event.

    - `input: map[unknown]`

      Input parameters for the tool call.

    - `name: string`

      Name of the agent tool being used.

    - `processed_at: string`

      Timestamp when this event was processed.

      format: date-time

    - `evaluated_permission: optional BetaManagedAgentsAgentEvaluatedPermission`

      The evaluated permission policy for this tool invocation.

    - `evaluation: optional BetaManagedAgentsAgentToolEvaluation`

      Which resolved permission_policy produced evaluated_permission: always_allow, always_ask, or auto (with the server's per-invocation judgement). Absent only when the server refused the call before any policy applied (for example, the named tool is not enabled in the session); such a refusal has evaluated_permission deny. An event recorded before this field existed reads as the arm its evaluated_permission implies (always_allow for allow, always_ask for ask).

    - `session_thread_id: optional string or null`

      When set, this event was cross-posted from a subagent's thread to surface its permission request on the primary thread's stream. Empty on the thread's own events. Informational only: the server routes the matching `user.tool_confirmation` or `user.tool_result` by `tool_use_id`, so clients do not send it back.

  - `BetaManagedAgentsAgentToolResultEvent object`

    Event representing the result of an agent tool execution.

    - `type: "agent.tool_result"`

    - `id: string`

      Unique identifier for this event.

    - `processed_at: string`

      Timestamp when this event was processed.

      format: date-time

    - `tool_use_id: string`

      The id of the `agent.tool_use` event this result corresponds to.

    - `content: optional array of BetaManagedAgentsTextBlock or BetaManagedAgentsImageBlock or BetaManagedAgentsDocumentBlock or BetaManagedAgentsSearchResultBlock`

      The result content returned by the tool.

      - `BetaManagedAgentsTextBlock object`

        Regular text content.

      - `BetaManagedAgentsImageBlock object`

        Image content specified directly as base64 data or as a reference via a URL.

      - `BetaManagedAgentsDocumentBlock object`

        Document content, either specified directly as base64 data, as text, or as a reference via a URL.

      - `BetaManagedAgentsSearchResultBlock object`

        A block containing a web search result.

    - `is_error: optional boolean or null`

      Whether the tool execution resulted in an error.

  - `BetaManagedAgentsAgentThreadMessageReceivedEvent object`

    Delivery event written to the target thread's input stream when an agent-to-agent message arrives.

    - `type: "agent.thread_message_received"`

    - `id: string`

      Unique identifier for this event.

    - `content: array of BetaManagedAgentsTextBlock or BetaManagedAgentsImageBlock or BetaManagedAgentsDocumentBlock or BetaManagedAgentsRedactedBlock`

      Message content blocks.

      - `BetaManagedAgentsTextBlock object`

        Regular text content.

      - `BetaManagedAgentsImageBlock object`

        Image content specified directly as base64 data or as a reference via a URL.

      - `BetaManagedAgentsDocumentBlock object`

        Document content, either specified directly as base64 data, as text, or as a reference via a URL.

      - `BetaManagedAgentsRedactedBlock object`

        Placeholder for content withheld by Anthropic model policy.

    - `from_session_thread_id: string`

      Public `sthr_` ID of the thread that sent the message.

    - `processed_at: string`

      Timestamp when the message was received.

      format: date-time

    - `from_agent_name: optional string or null`

      Name of the callable agent this message came from. Absent when received from the primary agent.

  - `BetaManagedAgentsAgentThreadMessageSentEvent object`

    Observability event emitted to the sender's output stream when an agent-to-agent message is sent.

    - `type: "agent.thread_message_sent"`

    - `id: string`

      Unique identifier for this event.

    - `content: array of BetaManagedAgentsTextBlock or BetaManagedAgentsImageBlock or BetaManagedAgentsDocumentBlock or BetaManagedAgentsRedactedBlock`

      Message content blocks.

      - `BetaManagedAgentsTextBlock object`

        Regular text content.

      - `BetaManagedAgentsImageBlock object`

        Image content specified directly as base64 data or as a reference via a URL.

      - `BetaManagedAgentsDocumentBlock object`

        Document content, either specified directly as base64 data, as text, or as a reference via a URL.

      - `BetaManagedAgentsRedactedBlock object`

        Placeholder for content withheld by Anthropic model policy.

    - `processed_at: string`

      Timestamp when the message was sent.

      format: date-time

    - `to_session_thread_id: string`

      Public `sthr_` ID of the thread the message was sent to.

    - `to_agent_name: optional string or null`

      Name of the callable agent this message was sent to. Absent when sent to the primary agent.

  - `BetaManagedAgentsAgentThreadContextCompactedEvent object`

    Indicates that context compaction (summarization) occurred during the session.

    - `type: "agent.thread_context_compacted"`

    - `id: string`

      Unique identifier for this event.

    - `processed_at: string`

      Timestamp when compaction was processed.

      format: date-time

  - `BetaManagedAgentsSessionErrorEvent object`

    An error event indicating a problem occurred during session execution.

    - `type: "session.error"`

    - `id: string`

      Unique identifier for this event.

    - `error: BetaManagedAgentsUnknownErrorObject or BetaManagedAgentsModelOverloadedErrorObject or BetaManagedAgentsModelRateLimitedErrorObject or 17 more`

      - `BetaManagedAgentsUnknownErrorObject object`

        An unknown or unexpected error occurred during session execution. A fallback variant; clients that don't recognize a new error code can match on `retry_status` and `message` alone.

        - `type: "unknown_error"`

        - `message: string`

          Human-readable error description.

        - `retry_status: BetaManagedAgentsRetryStatusRetrying or BetaManagedAgentsRetryStatusExhausted or BetaManagedAgentsRetryStatusTerminal`

          What the client should do next.

          - `BetaManagedAgentsRetryStatusRetrying object`

            The server is retrying automatically. Client should wait; the same error type may fire again as retrying, then once as exhausted when the retry budget runs out.

            - `type: "retrying"`

          - `BetaManagedAgentsRetryStatusExhausted object`

            This turn is dead and the session returns to idle. Client may send a new prompt. User messages that the agent has not yet read stay queued for a later turn. If the session has `async_tools` enabled, it can stay `running` with no time limit. The client can send a new prompt before it goes idle, which can end open tool calls. It can also go idle with `requires_action` if a tool call still waits on the client.

            - `type: "exhausted"`

          - `BetaManagedAgentsRetryStatusTerminal object`

            The session encountered a terminal error and will transition to `terminated` state.

            - `type: "terminal"`

      - `BetaManagedAgentsModelOverloadedErrorObject object`

        The model is currently overloaded. Emitted after automatic retries are exhausted.

        - `type: "model_overloaded_error"`

        - `message: string`

          Human-readable error description.

        - `retry_status: BetaManagedAgentsRetryStatusRetrying or BetaManagedAgentsRetryStatusExhausted or BetaManagedAgentsRetryStatusTerminal`

          What the client should do next.

          - `BetaManagedAgentsRetryStatusRetrying object`

            The server is retrying automatically. Client should wait; the same error type may fire again as retrying, then once as exhausted when the retry budget runs out.

          - `BetaManagedAgentsRetryStatusExhausted object`

            This turn is dead and the session returns to idle. Client may send a new prompt. User messages that the agent has not yet read stay queued for a later turn. If the session has `async_tools` enabled, it can stay `running` with no time limit. The client can send a new prompt before it goes idle, which can end open tool calls. It can also go idle with `requires_action` if a tool call still waits on the client.

          - `BetaManagedAgentsRetryStatusTerminal object`

            The session encountered a terminal error and will transition to `terminated` state.

      - `BetaManagedAgentsModelRateLimitedErrorObject object`

        The model request was rate-limited.

        - `type: "model_rate_limited_error"`

        - `message: string`

          Human-readable error description.

        - `retry_status: BetaManagedAgentsRetryStatusRetrying or BetaManagedAgentsRetryStatusExhausted or BetaManagedAgentsRetryStatusTerminal`

          What the client should do next.

          - `BetaManagedAgentsRetryStatusRetrying object`

            The server is retrying automatically. Client should wait; the same error type may fire again as retrying, then once as exhausted when the retry budget runs out.

          - `BetaManagedAgentsRetryStatusExhausted object`

            This turn is dead and the session returns to idle. Client may send a new prompt. User messages that the agent has not yet read stay queued for a later turn. If the session has `async_tools` enabled, it can stay `running` with no time limit. The client can send a new prompt before it goes idle, which can end open tool calls. It can also go idle with `requires_action` if a tool call still waits on the client.

          - `BetaManagedAgentsRetryStatusTerminal object`

            The session encountered a terminal error and will transition to `terminated` state.

      - `BetaManagedAgentsModelRequestFailedErrorObject object`

        A model request failed for a reason other than overload or rate-limiting.

        - `type: "model_request_failed_error"`

        - `message: string`

          Human-readable error description.

        - `retry_status: BetaManagedAgentsRetryStatusRetrying or BetaManagedAgentsRetryStatusExhausted or BetaManagedAgentsRetryStatusTerminal`

          What the client should do next.

          - `BetaManagedAgentsRetryStatusRetrying object`

            The server is retrying automatically. Client should wait; the same error type may fire again as retrying, then once as exhausted when the retry budget runs out.

          - `BetaManagedAgentsRetryStatusExhausted object`

            This turn is dead and the session returns to idle. Client may send a new prompt. User messages that the agent has not yet read stay queued for a later turn. If the session has `async_tools` enabled, it can stay `running` with no time limit. The client can send a new prompt before it goes idle, which can end open tool calls. It can also go idle with `requires_action` if a tool call still waits on the client.

          - `BetaManagedAgentsRetryStatusTerminal object`

            The session encountered a terminal error and will transition to `terminated` state.

      - `BetaManagedAgentsMCPConnectionFailedErrorObject object`

        Failed to connect to an MCP server.

        - `type: "mcp_connection_failed_error"`

        - `mcp_server_name: string`

          Name of the MCP server that failed to connect.

        - `message: string`

          Human-readable error description.

        - `retry_status: BetaManagedAgentsRetryStatusRetrying or BetaManagedAgentsRetryStatusExhausted or BetaManagedAgentsRetryStatusTerminal`

          What the client should do next.

          - `BetaManagedAgentsRetryStatusRetrying object`

            The server is retrying automatically. Client should wait; the same error type may fire again as retrying, then once as exhausted when the retry budget runs out.

          - `BetaManagedAgentsRetryStatusExhausted object`

            This turn is dead and the session returns to idle. Client may send a new prompt. User messages that the agent has not yet read stay queued for a later turn. If the session has `async_tools` enabled, it can stay `running` with no time limit. The client can send a new prompt before it goes idle, which can end open tool calls. It can also go idle with `requires_action` if a tool call still waits on the client.

          - `BetaManagedAgentsRetryStatusTerminal object`

            The session encountered a terminal error and will transition to `terminated` state.

      - `BetaManagedAgentsMCPAuthenticationFailedErrorObject object`

        Authentication to an MCP server failed.

        - `type: "mcp_authentication_failed_error"`

        - `mcp_server_name: string`

          Name of the MCP server that failed authentication.

        - `message: string`

          Human-readable error description.

        - `retry_status: BetaManagedAgentsRetryStatusRetrying or BetaManagedAgentsRetryStatusExhausted or BetaManagedAgentsRetryStatusTerminal`

          What the client should do next.

          - `BetaManagedAgentsRetryStatusRetrying object`

            The server is retrying automatically. Client should wait; the same error type may fire again as retrying, then once as exhausted when the retry budget runs out.

          - `BetaManagedAgentsRetryStatusExhausted object`

            This turn is dead and the session returns to idle. Client may send a new prompt. User messages that the agent has not yet read stay queued for a later turn. If the session has `async_tools` enabled, it can stay `running` with no time limit. The client can send a new prompt before it goes idle, which can end open tool calls. It can also go idle with `requires_action` if a tool call still waits on the client.

          - `BetaManagedAgentsRetryStatusTerminal object`

            The session encountered a terminal error and will transition to `terminated` state.

      - `BetaManagedAgentsBillingErrorObject object`

        The caller's organization or workspace cannot make model requests — out of credits or spend limit reached. Retrying with the same credentials will not succeed; the caller must resolve the billing state.

        - `type: "billing_error"`

        - `message: string`

          Human-readable error description.

        - `retry_status: BetaManagedAgentsRetryStatusRetrying or BetaManagedAgentsRetryStatusExhausted or BetaManagedAgentsRetryStatusTerminal`

          What the client should do next.

          - `BetaManagedAgentsRetryStatusRetrying object`

            The server is retrying automatically. Client should wait; the same error type may fire again as retrying, then once as exhausted when the retry budget runs out.

          - `BetaManagedAgentsRetryStatusExhausted object`

            This turn is dead and the session returns to idle. Client may send a new prompt. User messages that the agent has not yet read stay queued for a later turn. If the session has `async_tools` enabled, it can stay `running` with no time limit. The client can send a new prompt before it goes idle, which can end open tool calls. It can also go idle with `requires_action` if a tool call still waits on the client.

          - `BetaManagedAgentsRetryStatusTerminal object`

            The session encountered a terminal error and will transition to `terminated` state.

      - `BetaManagedAgentsCredentialHostUnreachableErrorObject object`

        An `environment_variable` credential's `auth.networking.allowed_hosts` includes a host the environment's network policy does not permit.

        - `type: "credential_host_unreachable_error"`

        - `credential_id: string`

          ID of the affected credential.

        - `message: string`

          Human-readable error description.

        - `retry_status: BetaManagedAgentsRetryStatusRetrying or BetaManagedAgentsRetryStatusExhausted or BetaManagedAgentsRetryStatusTerminal`

          What the client should do next.

          - `BetaManagedAgentsRetryStatusRetrying object`

            The server is retrying automatically. Client should wait; the same error type may fire again as retrying, then once as exhausted when the retry budget runs out.

          - `BetaManagedAgentsRetryStatusExhausted object`

            This turn is dead and the session returns to idle. Client may send a new prompt. User messages that the agent has not yet read stay queued for a later turn. If the session has `async_tools` enabled, it can stay `running` with no time limit. The client can send a new prompt before it goes idle, which can end open tool calls. It can also go idle with `requires_action` if a tool call still waits on the client.

          - `BetaManagedAgentsRetryStatusTerminal object`

            The session encountered a terminal error and will transition to `terminated` state.

        - `vault_id: string`

          ID of the vault containing the affected credential.

      - `BetaManagedAgentsToolUseLimitReachedErrorObject object`

        The turn stopped at one of two limits on tool use, not because a request failed. One limit is on tool-use rounds (one model response that calls tools, plus running those tools, is one round). The other is on model responses in a row that each request a single tool call and are cut off by the model's output or context limit before the call is complete. None of those calls runs. `message` states the limit that applied. The thread goes idle with `stop_reason: retries_exhausted` (a child thread then terminates); the next `user.message` starts a new turn. If the session has `async_tools` enabled, the thread can stay `running` first. It can also go idle with `requires_action`, without terminating, if a tool call still waits on the client.

        - `type: "tool_use_limit_reached_error"`

        - `message: string`

          Human-readable error description.

        - `retry_status: BetaManagedAgentsRetryStatusRetrying or BetaManagedAgentsRetryStatusExhausted or BetaManagedAgentsRetryStatusTerminal`

          What the client should do next.

          - `BetaManagedAgentsRetryStatusRetrying object`

            The server is retrying automatically. Client should wait; the same error type may fire again as retrying, then once as exhausted when the retry budget runs out.

          - `BetaManagedAgentsRetryStatusExhausted object`

            This turn is dead and the session returns to idle. Client may send a new prompt. User messages that the agent has not yet read stay queued for a later turn. If the session has `async_tools` enabled, it can stay `running` with no time limit. The client can send a new prompt before it goes idle, which can end open tool calls. It can also go idle with `requires_action` if a tool call still waits on the client.

          - `BetaManagedAgentsRetryStatusTerminal object`

            The session encountered a terminal error and will transition to `terminated` state.

      - `BetaManagedAgentsCompactionLimitReachedErrorObject object`

        The turn stopped because the context was compacted the maximum number of times in a row without the model producing a message or a tool call, not because a request failed. The thread goes idle with `stop_reason: retries_exhausted` (a child thread then terminates); the next `user.message` starts a new turn. If the session has `async_tools` enabled, the thread can stay `running` first. It can also go idle with `requires_action`, without terminating, if a tool call still waits on the client.

        - `type: "compaction_limit_reached_error"`

        - `message: string`

          Human-readable error description.

        - `retry_status: BetaManagedAgentsRetryStatusRetrying or BetaManagedAgentsRetryStatusExhausted or BetaManagedAgentsRetryStatusTerminal`

          What the client should do next.

          - `BetaManagedAgentsRetryStatusRetrying object`

            The server is retrying automatically. Client should wait; the same error type may fire again as retrying, then once as exhausted when the retry budget runs out.

          - `BetaManagedAgentsRetryStatusExhausted object`

            This turn is dead and the session returns to idle. Client may send a new prompt. User messages that the agent has not yet read stay queued for a later turn. If the session has `async_tools` enabled, it can stay `running` with no time limit. The client can send a new prompt before it goes idle, which can end open tool calls. It can also go idle with `requires_action` if a tool call still waits on the client.

          - `BetaManagedAgentsRetryStatusTerminal object`

            The session encountered a terminal error and will transition to `terminated` state.

      - `BetaManagedAgentsRepositoryAuthenticationErrorObject object`

        The repository host rejected the credentials, or required credentials and received none.

        - `type: "repository_authentication_error"`

        - `message: string`

          Human-readable error description.

        - `repository_url: string or null`

          URL of the repository that could not be cloned. Null when it could not be identified.

        - `retry_status: BetaManagedAgentsRetryStatusRetrying or BetaManagedAgentsRetryStatusExhausted or BetaManagedAgentsRetryStatusTerminal`

          What the client should do next. Always `retrying`: the session keeps running without the repository.

          - `BetaManagedAgentsRetryStatusRetrying object`

            The server is retrying automatically. Client should wait; the same error type may fire again as retrying, then once as exhausted when the retry budget runs out.

          - `BetaManagedAgentsRetryStatusExhausted object`

            This turn is dead and the session returns to idle. Client may send a new prompt. User messages that the agent has not yet read stay queued for a later turn. If the session has `async_tools` enabled, it can stay `running` with no time limit. The client can send a new prompt before it goes idle, which can end open tool calls. It can also go idle with `requires_action` if a tool call still waits on the client.

          - `BetaManagedAgentsRetryStatusTerminal object`

            The session encountered a terminal error and will transition to `terminated` state.

      - `BetaManagedAgentsRepositoryForbiddenErrorObject object`

        The repository host refused access to the repository.

        - `type: "repository_forbidden_error"`

        - `message: string`

          Human-readable error description.

        - `repository_url: string or null`

          URL of the repository that could not be cloned. Null when it could not be identified.

        - `retry_status: BetaManagedAgentsRetryStatusRetrying or BetaManagedAgentsRetryStatusExhausted or BetaManagedAgentsRetryStatusTerminal`

          What the client should do next. Always `retrying`: the session keeps running without the repository.

          - `BetaManagedAgentsRetryStatusRetrying object`

            The server is retrying automatically. Client should wait; the same error type may fire again as retrying, then once as exhausted when the retry budget runs out.

          - `BetaManagedAgentsRetryStatusExhausted object`

            This turn is dead and the session returns to idle. Client may send a new prompt. User messages that the agent has not yet read stay queued for a later turn. If the session has `async_tools` enabled, it can stay `running` with no time limit. The client can send a new prompt before it goes idle, which can end open tool calls. It can also go idle with `requires_action` if a tool call still waits on the client.

          - `BetaManagedAgentsRetryStatusTerminal object`

            The session encountered a terminal error and will transition to `terminated` state.

      - `BetaManagedAgentsRepositoryNotFoundErrorObject object`

        The repository host reported the repository as not found.

        - `type: "repository_not_found_error"`

        - `message: string`

          Human-readable error description.

        - `repository_url: string or null`

          URL of the repository that could not be cloned. Null when it could not be identified.

        - `retry_status: BetaManagedAgentsRetryStatusRetrying or BetaManagedAgentsRetryStatusExhausted or BetaManagedAgentsRetryStatusTerminal`

          What the client should do next. Always `retrying`: the session keeps running without the repository.

          - `BetaManagedAgentsRetryStatusRetrying object`

            The server is retrying automatically. Client should wait; the same error type may fire again as retrying, then once as exhausted when the retry budget runs out.

          - `BetaManagedAgentsRetryStatusExhausted object`

            This turn is dead and the session returns to idle. Client may send a new prompt. User messages that the agent has not yet read stay queued for a later turn. If the session has `async_tools` enabled, it can stay `running` with no time limit. The client can send a new prompt before it goes idle, which can end open tool calls. It can also go idle with `requires_action` if a tool call still waits on the client.

          - `BetaManagedAgentsRetryStatusTerminal object`

            The session encountered a terminal error and will transition to `terminated` state.

      - `BetaManagedAgentsRepositoryCheckoutErrorObject object`

        The requested branch or commit does not exist in the repository.

        - `type: "repository_checkout_error"`

        - `message: string`

          Human-readable error description.

        - `repository_url: string or null`

          URL of the repository that could not be cloned. Null when it could not be identified.

        - `retry_status: BetaManagedAgentsRetryStatusRetrying or BetaManagedAgentsRetryStatusExhausted or BetaManagedAgentsRetryStatusTerminal`

          What the client should do next. Always `retrying`: the session keeps running without the repository.

          - `BetaManagedAgentsRetryStatusRetrying object`

            The server is retrying automatically. Client should wait; the same error type may fire again as retrying, then once as exhausted when the retry budget runs out.

          - `BetaManagedAgentsRetryStatusExhausted object`

            This turn is dead and the session returns to idle. Client may send a new prompt. User messages that the agent has not yet read stay queued for a later turn. If the session has `async_tools` enabled, it can stay `running` with no time limit. The client can send a new prompt before it goes idle, which can end open tool calls. It can also go idle with `requires_action` if a tool call still waits on the client.

          - `BetaManagedAgentsRetryStatusTerminal object`

            The session encountered a terminal error and will transition to `terminated` state.

      - `BetaManagedAgentsRepositoryCloneErrorObject object`

        The repository could not be cloned.

        - `type: "repository_clone_error"`

        - `message: string`

          Human-readable error description.

        - `repository_url: string or null`

          URL of the repository that could not be cloned. Null when it could not be identified.

        - `retry_status: BetaManagedAgentsRetryStatusRetrying or BetaManagedAgentsRetryStatusExhausted or BetaManagedAgentsRetryStatusTerminal`

          What the client should do next. Always `retrying`: the session keeps running without the repository.

          - `BetaManagedAgentsRetryStatusRetrying object`

            The server is retrying automatically. Client should wait; the same error type may fire again as retrying, then once as exhausted when the retry budget runs out.

          - `BetaManagedAgentsRetryStatusExhausted object`

            This turn is dead and the session returns to idle. Client may send a new prompt. User messages that the agent has not yet read stay queued for a later turn. If the session has `async_tools` enabled, it can stay `running` with no time limit. The client can send a new prompt before it goes idle, which can end open tool calls. It can also go idle with `requires_action` if a tool call still waits on the client.

          - `BetaManagedAgentsRetryStatusTerminal object`

            The session encountered a terminal error and will transition to `terminated` state.

      - `BetaManagedAgentsMediaDownloadFailedErrorObject object`

        The agent went on without an image or document, because its URL could not be downloaded.

        - `type: "media_download_failed_error"`

        - `content_index: number or null`

          The block's zero-based position in that event's `content`. Null when the position is not known.

          format: int32

        - `event_id: string or null`

          The `id` of the event whose `content` holds the block. Null when the event is not known.

        - `message: string`

          Human-readable error description.

        - `retry_status: BetaManagedAgentsRetryStatusRetrying or BetaManagedAgentsRetryStatusExhausted or BetaManagedAgentsRetryStatusTerminal`

          What the client should do next. Always `retrying`: the session keeps running without the content block.

          - `BetaManagedAgentsRetryStatusRetrying object`

            The server is retrying automatically. Client should wait; the same error type may fire again as retrying, then once as exhausted when the retry budget runs out.

          - `BetaManagedAgentsRetryStatusExhausted object`

            This turn is dead and the session returns to idle. Client may send a new prompt. User messages that the agent has not yet read stay queued for a later turn. If the session has `async_tools` enabled, it can stay `running` with no time limit. The client can send a new prompt before it goes idle, which can end open tool calls. It can also go idle with `requires_action` if a tool call still waits on the client.

          - `BetaManagedAgentsRetryStatusTerminal object`

            The session encountered a terminal error and will transition to `terminated` state.

      - `BetaManagedAgentsMediaProcessingFailedErrorObject object`

        The agent went on without an image or document, because its content could not be read.

        - `type: "media_processing_failed_error"`

        - `content_index: number or null`

          The block's zero-based position in that event's `content`. Null when the position is not known.

          format: int32

        - `event_id: string or null`

          The `id` of the event whose `content` holds the block. Null when the event is not known.

        - `message: string`

          Human-readable error description.

        - `retry_status: BetaManagedAgentsRetryStatusRetrying or BetaManagedAgentsRetryStatusExhausted or BetaManagedAgentsRetryStatusTerminal`

          What the client should do next. Always `retrying`: the session keeps running without the content block.

          - `BetaManagedAgentsRetryStatusRetrying object`

            The server is retrying automatically. Client should wait; the same error type may fire again as retrying, then once as exhausted when the retry budget runs out.

          - `BetaManagedAgentsRetryStatusExhausted object`

            This turn is dead and the session returns to idle. Client may send a new prompt. User messages that the agent has not yet read stay queued for a later turn. If the session has `async_tools` enabled, it can stay `running` with no time limit. The client can send a new prompt before it goes idle, which can end open tool calls. It can also go idle with `requires_action` if a tool call still waits on the client.

          - `BetaManagedAgentsRetryStatusTerminal object`

            The session encountered a terminal error and will transition to `terminated` state.

      - `BetaManagedAgentsImageDimensionsTooLargeErrorObject object`

        The agent went on without an image, because its width or height is over the limit. The limit is lower on a model request with many images.

        - `type: "image_dimensions_too_large_error"`

        - `content_index: number or null`

          The block's zero-based position in that event's `content`. Null when the position is not known.

          format: int32

        - `event_id: string or null`

          The `id` of the event whose `content` holds the block. Null when the event is not known.

        - `message: string`

          Human-readable error description.

        - `retry_status: BetaManagedAgentsRetryStatusRetrying or BetaManagedAgentsRetryStatusExhausted or BetaManagedAgentsRetryStatusTerminal`

          What the client should do next. Always `retrying`: the session keeps running without the content block.

          - `BetaManagedAgentsRetryStatusRetrying object`

            The server is retrying automatically. Client should wait; the same error type may fire again as retrying, then once as exhausted when the retry budget runs out.

          - `BetaManagedAgentsRetryStatusExhausted object`

            This turn is dead and the session returns to idle. Client may send a new prompt. User messages that the agent has not yet read stay queued for a later turn. If the session has `async_tools` enabled, it can stay `running` with no time limit. The client can send a new prompt before it goes idle, which can end open tool calls. It can also go idle with `requires_action` if a tool call still waits on the client.

          - `BetaManagedAgentsRetryStatusTerminal object`

            The session encountered a terminal error and will transition to `terminated` state.

      - `BetaManagedAgentsFileNotFoundErrorObject object`

        The agent went on without an image or document, because its File no longer exists or the session cannot access it.

        - `type: "file_not_found_error"`

        - `content_index: number or null`

          The block's zero-based position in that event's `content`. Null when the position is not known.

          format: int32

        - `event_id: string or null`

          The `id` of the event whose `content` holds the block. Null when the event is not known.

        - `message: string`

          Human-readable error description.

        - `retry_status: BetaManagedAgentsRetryStatusRetrying or BetaManagedAgentsRetryStatusExhausted or BetaManagedAgentsRetryStatusTerminal`

          What the client should do next. Always `retrying`: the session keeps running without the content block.

          - `BetaManagedAgentsRetryStatusRetrying object`

            The server is retrying automatically. Client should wait; the same error type may fire again as retrying, then once as exhausted when the retry budget runs out.

          - `BetaManagedAgentsRetryStatusExhausted object`

            This turn is dead and the session returns to idle. Client may send a new prompt. User messages that the agent has not yet read stay queued for a later turn. If the session has `async_tools` enabled, it can stay `running` with no time limit. The client can send a new prompt before it goes idle, which can end open tool calls. It can also go idle with `requires_action` if a tool call still waits on the client.

          - `BetaManagedAgentsRetryStatusTerminal object`

            The session encountered a terminal error and will transition to `terminated` state.

      - `BetaManagedAgentsMediaRejectedErrorObject object`

        The agent went on without an image or document, because a model request was rejected for a cause that has no type of its own. The image or document may be fine.

        - `type: "media_rejected_error"`

        - `content_index: number or null`

          The block's zero-based position in that event's `content`. Null when the position is not known.

          format: int32

        - `event_id: string or null`

          The `id` of the event whose `content` holds the block. Null when the event is not known.

        - `message: string`

          Human-readable error description.

        - `retry_status: BetaManagedAgentsRetryStatusRetrying or BetaManagedAgentsRetryStatusExhausted or BetaManagedAgentsRetryStatusTerminal`

          What the client should do next. Always `retrying`: the session keeps running without the content block.

          - `BetaManagedAgentsRetryStatusRetrying object`

            The server is retrying automatically. Client should wait; the same error type may fire again as retrying, then once as exhausted when the retry budget runs out.

          - `BetaManagedAgentsRetryStatusExhausted object`

            This turn is dead and the session returns to idle. Client may send a new prompt. User messages that the agent has not yet read stay queued for a later turn. If the session has `async_tools` enabled, it can stay `running` with no time limit. The client can send a new prompt before it goes idle, which can end open tool calls. It can also go idle with `requires_action` if a tool call still waits on the client.

          - `BetaManagedAgentsRetryStatusTerminal object`

            The session encountered a terminal error and will transition to `terminated` state.

    - `processed_at: string`

      Timestamp when the error occurred.

      format: date-time

  - `BetaManagedAgentsSessionStatusRescheduledEvent object`

    Indicates the session is recovering from an error state and is rescheduled for execution.

    - `type: "session.status_rescheduled"`

    - `id: string`

      Unique identifier for this event.

    - `processed_at: string`

      Timestamp of status change.

      format: date-time

  - `BetaManagedAgentsSessionStatusRunningEvent object`

    Indicates the session is actively running and the agent is working.

    - `type: "session.status_running"`

    - `id: string`

      Unique identifier for this event.

    - `processed_at: string`

      Timestamp of status change.

      format: date-time

  - `BetaManagedAgentsSessionStatusIdleEvent object`

    Indicates the agent has paused and is awaiting user input.

    - `type: "session.status_idle"`

    - `id: string`

      Unique identifier for this event.

    - `processed_at: string`

      Timestamp of status change.

      format: date-time

    - `stop_details: BetaManagedAgentsSessionRefusalStopDetails or null`

      Structured information about why the session stopped. `null` when there is nothing more to report.

      - `type: "refusal"`

      - `category: "cyber" or "bio" or "frontier_llm" or 3 more or null`

        The policy category that triggered the refusal, or `null` when there is no named category. New values can be added over time.

        - `"cyber"`

        - `"bio"`

        - `"frontier_llm"`

        - `"reasoning_extraction"`

        - `"general_harms"`

        - `"cryptanalysis"`

      - `explanation: string or null`

        Human-readable explanation of the refusal, or `null` when none is available. The wording can change, so do not parse it.

    - `stop_reason: BetaManagedAgentsSessionEndTurn or BetaManagedAgentsSessionRequiresAction or BetaManagedAgentsSessionRetriesExhausted or 2 more`

      - `BetaManagedAgentsSessionEndTurn object`

        The agent completed its turn naturally and is ready for the next user message.

        - `type: "end_turn"`

      - `BetaManagedAgentsSessionRequiresAction object`

        The agent is idle waiting on one or more blocking user-input events (tool confirmation, custom tool result, etc.). Resolving all of them transitions the session back to running. If the session has `async_tools` enabled, it can also go back to running after some of them are resolved, after an accepted `user.message`, or with no input from the client.

        - `type: "requires_action"`

        - `event_ids: array of string`

          The ids of events the agent is blocked on. Resolving fewer than all re-emits `session.status_idle` with the remainder. If the session has `async_tools` enabled, it can go to `running` first, and the next idle event can list other ids. Several idle events can list the same id, so execute each call only once.

      - `BetaManagedAgentsSessionRetriesExhausted object`

        The turn ended because repeated errors exhausted the retry budget or an error escalated to `retry_status: 'exhausted'`.

        - `type: "retries_exhausted"`

      - `BetaManagedAgentsSessionBudgetReached object`

        The agent stopped because the session's tracked list cost reached its budget, or because its usage includes a model with no list price (which the budget cannot measure). Raise the budget to continue — or, if raising is rejected because a model has no list price, remove the budget.

        - `type: "budget_reached"`

      - `BetaManagedAgentsSessionRefusal object`

        The turn ended because the model's response was refused, for example by a safety classifier.

        - `type: "refusal"`

  - `BetaManagedAgentsSessionStatusTerminatedEvent object`

    Indicates the session has terminated, either due to an error or completion.

    - `type: "session.status_terminated"`

    - `id: string`

      Unique identifier for this event.

    - `processed_at: string`

      Timestamp of status change.

      format: date-time

  - `BetaManagedAgentsSessionThreadCreatedEvent object`

    Emitted when a child thread is created. Written to the parent thread's output stream so clients observing the session see child creation.

    - `type: "session.thread_created"`

    - `id: string`

      Unique identifier for this event.

    - `agent_name: string`

      Name of the callable agent the thread runs.

    - `processed_at: string`

      Timestamp when the thread was created.

      format: date-time

    - `session_thread_id: string`

      Public `sthr_` ID of the newly created thread.

    - `workflow_run_id: string or null`

      Identifier of the workflow run that created the thread, or `null` for any other thread.

  - `BetaManagedAgentsSpanOutcomeEvaluationStartEvent object`

    Emitted when an outcome evaluation cycle begins.

    - `type: "span.outcome_evaluation_start"`

    - `id: string`

      Unique identifier for this event.

    - `iteration: number`

      0-indexed revision cycle. 0 is the first evaluation; 1 is the re-evaluation after the first revision; etc.

      format: int32

    - `outcome_id: string`

      The `outc_` ID of the outcome being evaluated.

    - `processed_at: string`

      Timestamp when outcome evaluation started.

      format: date-time

  - `BetaManagedAgentsSpanOutcomeEvaluationEndEvent object`

    Emitted when an outcome evaluation cycle completes. Carries the verdict and aggregate token usage. A verdict of `needs_revision` means another evaluation cycle follows; `satisfied`, `max_iterations_reached`, `failed`, or `interrupted` are terminal — no further evaluation cycles follow.

    - `type: "span.outcome_evaluation_end"`

    - `id: string`

      Unique identifier for this event.

    - `explanation: string`

      Human-readable explanation of the verdict. For `needs_revision`, describes which criteria failed and why.

    - `iteration: number`

      0-indexed revision cycle, matching the corresponding `span.outcome_evaluation_start`.

      format: int32

    - `outcome_evaluation_start_id: string`

      The id of the corresponding `span.outcome_evaluation_start` event.

    - `outcome_id: string`

      The `outc_` ID of the outcome being evaluated.

    - `processed_at: string`

      Timestamp when outcome evaluation ended.

      format: date-time

    - `result: string`

      Evaluation verdict. 'satisfied': criteria met, session goes idle. 'needs_revision': criteria not met, another revision cycle follows. 'max_iterations_reached': evaluation budget exhausted with criteria still unmet — one final acknowledgment turn follows before the session goes idle, but no further evaluation runs. 'failed': grader determined the rubric does not apply to the deliverables. 'interrupted': user sent an interrupt while evaluation was in progress.

    - `usage: BetaManagedAgentsSpanModelUsage`

      Aggregate token usage for this evaluation cycle. Sums across all grader model requests within the cycle.

      - `cache_creation_input_tokens: number`

        Tokens used to create prompt cache in this request.

        format: int32

      - `cache_read_input_tokens: number`

        Tokens read from prompt cache in this request.

        format: int32

      - `input_tokens: number`

        Input tokens consumed by this request.

        format: int32

      - `output_tokens: number`

        Output tokens generated by this request.

        format: int32

      - `speed: optional "standard" or "fast" or null`

        Inference speed tier this request actually ran at. Mirrors `usage.speed` on /v1/messages. Only present when the fast-mode beta is active.

        - `"standard"`

        - `"fast"`

  - `BetaManagedAgentsSpanModelRequestStartEvent object`

    Emitted when a model request is initiated by the agent.

    - `type: "span.model_request_start"`

    - `id: string`

      Unique identifier for this event.

    - `processed_at: string`

      Timestamp when the model request started.

      format: date-time

  - `BetaManagedAgentsSpanModelRequestEndEvent object`

    Emitted when a model request completes.

    - `type: "span.model_request_end"`

    - `id: string`

      Unique identifier for this event.

    - `is_error: boolean or null`

      Whether the model request resulted in an error.

    - `model_request_start_id: string`

      The id of the corresponding `span.model_request_start` event.

    - `model_usage: BetaManagedAgentsSpanModelUsage`

      Token usage for this model request.

    - `processed_at: string`

      Timestamp when the model request completed.

      format: date-time

  - `BetaManagedAgentsSpanOutcomeEvaluationOngoingEvent object`

    Periodic heartbeat emitted while an outcome evaluation cycle is in progress. Distinguishes 'evaluation is actively running' from 'evaluation is stuck' between the corresponding `span.outcome_evaluation_start` and `span.outcome_evaluation_end` events.

    - `type: "span.outcome_evaluation_ongoing"`

    - `id: string`

      Unique identifier for this event.

    - `iteration: number`

      0-indexed revision cycle, matching the corresponding `span.outcome_evaluation_start`.

      format: int32

    - `outcome_id: string`

      The `outc_` ID of the outcome being evaluated.

    - `processed_at: string`

      Timestamp when this heartbeat was emitted.

      format: date-time

  - `BetaManagedAgentsUserDefineOutcomeEvent object`

    Echo of a `user.define_outcome` input event. Carries the server-generated `outcome_id` that subsequent `span.outcome_evaluation_*` events reference.

    - `type: "user.define_outcome"`

    - `id: string`

      Unique identifier for this event.

    - `description: string`

      What the agent should produce. Copied from the input event.

    - `max_iterations: number or null`

      Evaluate-then-revise cycles before giving up. Default 3, max 20.

      format: int32

    - `outcome_id: string`

      Server-generated `outc_` ID for this outcome. Referenced by `span.outcome_evaluation_*` events and the session's `outcome_evaluations` list.

    - `processed_at: string`

      Timestamp when the outcome was accepted.

      format: date-time

    - `rubric: BetaManagedAgentsFileRubric or BetaManagedAgentsTextRubric`

      How to grade the outcome. File rubrics are currently resolved to their text content; clients should handle both variants.

      - `BetaManagedAgentsFileRubric object`

        Rubric referenced by a file uploaded via the Files API.

        - `type: "file"`

        - `file_id: string`

          ID of the rubric file.

      - `BetaManagedAgentsTextRubric object`

        Rubric content provided inline as text.

        - `type: "text"`

        - `content: string`

          Rubric content. Plain text or markdown — the grader treats it as freeform text.

  - `BetaManagedAgentsSessionDeletedEvent object`

    Emitted when a session has been deleted. Terminates any active event stream — no further events will be emitted for this session.

    - `type: "session.deleted"`

    - `id: string`

      Unique identifier for this event.

    - `processed_at: string`

      Timestamp when the session was deleted.

      format: date-time

  - `BetaManagedAgentsSessionThreadStatusRunningEvent object`

    A session thread has begun executing. Emitted on the thread's own stream and cross-posted to the primary stream for child threads.

    - `type: "session.thread_status_running"`

    - `id: string`

      Unique identifier for this event.

    - `agent_name: string`

      Name of the agent the thread runs.

    - `processed_at: string`

      Timestamp of the status transition.

      format: date-time

    - `session_thread_id: string`

      Public sthr_ ID of the thread that started running.

  - `BetaManagedAgentsSessionThreadStatusIdleEvent object`

    A session thread has yielded and is awaiting input. Emitted on the thread's own stream and cross-posted to the primary stream for child threads.

    - `type: "session.thread_status_idle"`

    - `id: string`

      Unique identifier for this event.

    - `agent_name: string`

      Name of the agent the thread runs.

    - `processed_at: string`

      Timestamp of the status transition.

      format: date-time

    - `session_thread_id: string`

      Public sthr_ ID of the thread that went idle.

    - `stop_details: BetaManagedAgentsSessionRefusalStopDetails or null`

      Structured information about why the thread stopped. `null` when there is nothing more to report.

    - `stop_reason: BetaManagedAgentsSessionEndTurn or BetaManagedAgentsSessionRequiresAction or BetaManagedAgentsSessionRetriesExhausted or 2 more`

      - `BetaManagedAgentsSessionEndTurn object`

        The agent completed its turn naturally and is ready for the next user message.

      - `BetaManagedAgentsSessionRequiresAction object`

        The agent is idle waiting on one or more blocking user-input events (tool confirmation, custom tool result, etc.). Resolving all of them transitions the session back to running. If the session has `async_tools` enabled, it can also go back to running after some of them are resolved, after an accepted `user.message`, or with no input from the client.

      - `BetaManagedAgentsSessionRetriesExhausted object`

        The turn ended because repeated errors exhausted the retry budget or an error escalated to `retry_status: 'exhausted'`.

      - `BetaManagedAgentsSessionBudgetReached object`

        The agent stopped because the session's tracked list cost reached its budget, or because its usage includes a model with no list price (which the budget cannot measure). Raise the budget to continue — or, if raising is rejected because a model has no list price, remove the budget.

      - `BetaManagedAgentsSessionRefusal object`

        The turn ended because the model's response was refused, for example by a safety classifier.

  - `BetaManagedAgentsSessionThreadStatusTerminatedEvent object`

    A session thread has terminated and will accept no further input. Emitted on the thread's own stream and cross-posted to the primary stream for child threads.

    - `type: "session.thread_status_terminated"`

    - `id: string`

      Unique identifier for this event.

    - `agent_name: string`

      Name of the agent the thread runs.

    - `processed_at: string`

      Timestamp of the status transition.

      format: date-time

    - `session_thread_id: string`

      Public sthr_ ID of the thread that terminated.

  - `BetaManagedAgentsUserToolResultEvent object`

    Event sent by the client providing the result of an agent-toolset tool execution. Only valid on `self_hosted` environments, where sandbox-routed tools are executed by the client rather than the server.

    - `type: "user.tool_result"`

    - `id: string`

      Unique identifier for this event.

    - `tool_use_id: string`

      The id of the `agent.tool_use` event this result corresponds to, which can be found in the last `session.status_idle` [event's](https://platform.claude.com/docs/en/api/beta/sessions/events/list?sdk=http#beta_managed_agents_session_requires_action.event_ids) `stop_reason.event_ids` field. If the session has `async_tools` enabled, the session may never enter the idle state, so watch for `agent.tool_use` events and not session status. Run a call only if its `evaluated_permission` is `allow`, or after a `user.tool_confirmation` allows it.

    - `content: optional array of BetaManagedAgentsTextBlock or BetaManagedAgentsImageBlock or BetaManagedAgentsDocumentBlock or BetaManagedAgentsSearchResultBlock`

      The result content returned by the tool.

      - `BetaManagedAgentsTextBlock object`

        Regular text content.

      - `BetaManagedAgentsImageBlock object`

        Image content specified directly as base64 data or as a reference via a URL.

      - `BetaManagedAgentsDocumentBlock object`

        Document content, either specified directly as base64 data, as text, or as a reference via a URL.

      - `BetaManagedAgentsSearchResultBlock object`

        A block containing a web search result.

    - `is_error: optional boolean or null`

      Whether the tool execution resulted in an error.

    - `processed_at: optional string or null`

      Timestamp when this result was processed.

      format: date-time

    - `session_thread_id: optional string or null`

      Set by the server to the subagent thread this result was routed to. Omitted when it was routed to the primary thread.

  - `BetaManagedAgentsSessionThreadStatusRescheduledEvent object`

    A session thread hit a transient error and is retrying automatically. Emitted on the thread's own stream and cross-posted to the primary stream for child threads.

    - `type: "session.thread_status_rescheduled"`

    - `id: string`

      Unique identifier for this event.

    - `agent_name: string`

      Name of the agent the thread runs.

    - `processed_at: string`

      Timestamp of the status transition.

      format: date-time

    - `session_thread_id: string`

      Public sthr_ ID of the thread that is retrying.

  - `BetaManagedAgentsSessionUpdatedEvent object`

    Emitted when an UpdateSession request changed at least one field. Carries only the fields that changed; absent fields were not part of the update. The new configuration applies from the next turn.

    - `type: "session.updated"`

    - `id: string`

      Unique identifier for this event.

    - `processed_at: string`

      Timestamp when the update was applied.

      format: date-time

    - `agent: optional BetaManagedAgentsSessionAgent or null`

      The session's effective agent configuration after the update. Present only when the update changed `agent` (tools or mcp_servers); when present it is the full materialised snapshot, not a diff.

      - `type: "agent"`

      - `id: string`

      - `description: string or null`

      - `execution_identity: BetaManagedAgentsExecutionIdentity`

        Execution principal snapshotted from the agent at session creation. Always present; `{"type": "service_account"}` when runs carry no customer-named principal.

        - `BetaManagedAgentsAWSRoleExecutionIdentity object`

          An AWS IAM role principal as returned in API responses.

          - `type: "aws_role"`

          - `role_arn: string`

            The IAM role's ARN.

        - `BetaManagedAgentsServiceAccountExecutionIdentity object`

          The Anthropic-managed service account as returned in API responses.

          - `type: "service_account"`

      - `mcp_servers: array of BetaManagedAgentsMCPServerURLDefinition`

        - `type: "url"`

        - `name: string`

        - `url: string`

      - `model: BetaManagedAgentsModelConfig`

        Model identifier and configuration.

        - `id: BetaManagedAgentsModel`

          The model that will power your agent.

          See [models](https://docs.anthropic.com/en/docs/models-overview) for additional details and options.

          - `"claude-opus-5-6"`

            Powerful intelligence for coding, knowledge work, and long-running agents

          - `"claude-sonnet-5-6"`

            Efficient model for coding and agents

          - `"claude-fable-5-2"`

            Built for the most ambitious work in coding, enterprise workflows, and the sciences

          - `"claude-haiku-5-5"`

            Fastest model for high-volume, real-time tasks

          - `"claude-sonnet-5-5"`

            Efficient model for coding and agents

          - `"claude-opus-5-5"`

            Powerful intelligence for coding, knowledge work, and long-running agents

          - `"claude-fable-5-1"`

            Frontier intelligence for ambitious tasks across coding, scientific discovery, and enterprise workflows

          - `"claude-sonnet-5"`

            Efficient model for coding and agents

          - `"claude-fable-5"`

            Next generation of intelligence for the hardest knowledge work and coding problems

          - `"claude-opus-5"`

            Powerful intelligence for long-running agents and coding

          - `"claude-opus-4-8"`

            Powerful intelligence for long-running agents and coding

          - `"claude-opus-4-7"`

            Powerful intelligence for long-running agents and coding

          - `"claude-opus-4-6"`

            Powerful intelligence for long-running agents and coding

          - `"claude-sonnet-4-6"`

            Best combination of speed and intelligence

          - `"claude-haiku-4-5"`

          - `"claude-haiku-4-5-20251001"`

          - `"claude-opus-4-5"`

            **Deprecated**: Will reach end-of-life on January 22, 2027. Please migrate to claude-opus-5-5. Visit https://docs.anthropic.com/en/docs/resources/model-deprecations for more information.

            Powerful intelligence for long-running agents and coding

          - `"claude-opus-4-5-20251101"`

            **Deprecated**: Will reach end-of-life on January 22, 2027. Please migrate to claude-opus-5-5. Visit https://docs.anthropic.com/en/docs/resources/model-deprecations for more information.

            Powerful intelligence for long-running agents and coding

          - `string`

        - `effort: optional BetaManagedAgentsEffortLow or BetaManagedAgentsEffortMedium or BetaManagedAgentsEffortHigh or 2 more`

          How hard Claude works on each inference call. One of `low`, `medium`, `high`, `xhigh`, `max`. Always present; resolved to the per-model default at save time when not supplied.

          - `BetaManagedAgentsEffortLow object`

            Low effort. Favors latency over reasoning depth.

            - `type: "low"`

          - `BetaManagedAgentsEffortMedium object`

            Medium effort. Balances latency and reasoning depth.

            - `type: "medium"`

          - `BetaManagedAgentsEffortHigh object`

            High effort. Favors reasoning depth.

            - `type: "high"`

          - `BetaManagedAgentsEffortXHigh object`

            Extra-high effort. Not all models accept this level.

            - `type: "xhigh"`

          - `BetaManagedAgentsEffortMax object`

            Maximum effort. Favors reasoning depth over latency.

            - `type: "max"`

        - `inference_geo: optional string`

          Geographic region for model inference. When unset, requests fall through to the workspace's default_inference_geo.

        - `speed: optional "standard" or "fast"`

          Inference speed mode. `fast` provides significantly faster output token generation at premium pricing. Defaults to `standard`. Not all models support `fast`; invalid combinations are rejected at create time.

          - `"standard"`

          - `"fast"`

      - `multiagent: BetaManagedAgentsSessionMultiagent or null`

        Resolved multiagent orchestration configuration. Null when the agent is single-threaded.

        - `BetaManagedAgentsSessionMultiagentCoordinator object`

          Resolved coordinator topology with full agent definitions for each roster member.

          - `type: "coordinator"`

          - `agents: array of BetaManagedAgentsSessionThreadAgent or BetaManagedAgentsAdvisor`

            Full `agent` definitions the coordinator may spawn as session threads.

            - `BetaManagedAgentsSessionThreadAgent object`

              Resolved `agent` definition for a single `session_thread`. Snapshot of the agent at thread creation time. The multiagent roster is not repeated here; read it from `Session.agent`.

              - `type: "agent"`

              - `id: string`

              - `description: string or null`

              - `execution_identity: BetaManagedAgentsExecutionIdentity`

                Execution principal snapshotted from the agent at session creation. Always present; `{"type": "service_account"}` when runs carry no customer-named principal.

              - `mcp_servers: array of BetaManagedAgentsMCPServerURLDefinition`

                - `type: "url"`

                - `name: string`

                - `url: string`

              - `model: BetaManagedAgentsModelConfig`

                Model identifier and configuration.

              - `name: string`

              - `skills: array of BetaManagedAgentsAnthropicSkill or BetaManagedAgentsCustomSkill`

                - `BetaManagedAgentsAnthropicSkill object`

                  A resolved Anthropic-managed skill.

                  - `type: "anthropic"`

                  - `skill_id: string`

                  - `version: string`

                - `BetaManagedAgentsCustomSkill object`

                  A resolved user-created custom skill.

                  - `type: "custom"`

                  - `skill_id: string`

                  - `version: string`

              - `system: string or null`

              - `tools: array of BetaManagedAgentsAgentToolset20260401 or BetaManagedAgentsMCPToolset or BetaManagedAgentsCustomTool`

                - `BetaManagedAgentsAgentToolset20260401 object`

                  - `type: "agent_toolset_20260401"`

                  - `configs: array of BetaManagedAgentsAgentToolConfig`

                    - `BetaManagedAgentsBashToolConfig object`

                      Configuration for the bash tool.

                      - `type: "bash"`

                      - `enabled: boolean`

                      - `name: "bash"`

                      - `permission_policy: BetaManagedAgentsAlwaysAllowPolicy or BetaManagedAgentsAlwaysAskPolicy or BetaManagedAgentsAutoPolicy`

                        Permission policy for tool execution.

                        - `BetaManagedAgentsAlwaysAllowPolicy object`

                          Tool calls are automatically approved without user confirmation.

                          - `type: "always_allow"`

                        - `BetaManagedAgentsAlwaysAskPolicy object`

                          Tool calls require user confirmation before execution.

                          - `type: "always_ask"`

                        - `BetaManagedAgentsAutoPolicy object`

                          The server decides each tool call individually: it judges, from the tool, its input, and the session content so far, whether the call is safe to execute or high-risk, and evaluates it to allow when judged safe and to deny when judged high-risk. A call the server cannot reach a judgement on evaluates to ask, or for some causes to deny, for example when the organization is out of credits or has reached a spend limit.

                          - `type: "auto"`

                    - `BetaManagedAgentsEditToolConfig object`

                      Configuration for the edit tool.

                      - `type: "edit"`

                      - `enabled: boolean`

                      - `name: "edit"`

                      - `permission_policy: BetaManagedAgentsAlwaysAllowPolicy or BetaManagedAgentsAlwaysAskPolicy or BetaManagedAgentsAutoPolicy`

                        Permission policy for tool execution.

                        - `BetaManagedAgentsAlwaysAllowPolicy object`

                          Tool calls are automatically approved without user confirmation.

                        - `BetaManagedAgentsAlwaysAskPolicy object`

                          Tool calls require user confirmation before execution.

                        - `BetaManagedAgentsAutoPolicy object`

                          The server decides each tool call individually: it judges, from the tool, its input, and the session content so far, whether the call is safe to execute or high-risk, and evaluates it to allow when judged safe and to deny when judged high-risk. A call the server cannot reach a judgement on evaluates to ask, or for some causes to deny, for example when the organization is out of credits or has reached a spend limit.

                    - `BetaManagedAgentsReadToolConfig object`

                      Configuration for the read tool.

                      - `type: "read"`

                      - `enabled: boolean`

                      - `name: "read"`

                      - `permission_policy: BetaManagedAgentsAlwaysAllowPolicy or BetaManagedAgentsAlwaysAskPolicy or BetaManagedAgentsAutoPolicy`

                        Permission policy for tool execution.

                        - `BetaManagedAgentsAlwaysAllowPolicy object`

                          Tool calls are automatically approved without user confirmation.

                        - `BetaManagedAgentsAlwaysAskPolicy object`

                          Tool calls require user confirmation before execution.

                        - `BetaManagedAgentsAutoPolicy object`

                          The server decides each tool call individually: it judges, from the tool, its input, and the session content so far, whether the call is safe to execute or high-risk, and evaluates it to allow when judged safe and to deny when judged high-risk. A call the server cannot reach a judgement on evaluates to ask, or for some causes to deny, for example when the organization is out of credits or has reached a spend limit.

                    - `BetaManagedAgentsWriteToolConfig object`

                      Configuration for the write tool.

                      - `type: "write"`

                      - `enabled: boolean`

                      - `name: "write"`

                      - `permission_policy: BetaManagedAgentsAlwaysAllowPolicy or BetaManagedAgentsAlwaysAskPolicy or BetaManagedAgentsAutoPolicy`

                        Permission policy for tool execution.

                        - `BetaManagedAgentsAlwaysAllowPolicy object`

                          Tool calls are automatically approved without user confirmation.

                        - `BetaManagedAgentsAlwaysAskPolicy object`

                          Tool calls require user confirmation before execution.

                        - `BetaManagedAgentsAutoPolicy object`

                          The server decides each tool call individually: it judges, from the tool, its input, and the session content so far, whether the call is safe to execute or high-risk, and evaluates it to allow when judged safe and to deny when judged high-risk. A call the server cannot reach a judgement on evaluates to ask, or for some causes to deny, for example when the organization is out of credits or has reached a spend limit.

                    - `BetaManagedAgentsGlobToolConfig object`

                      Configuration for the glob tool.

                      - `type: "glob"`

                      - `enabled: boolean`

                      - `name: "glob"`

                      - `permission_policy: BetaManagedAgentsAlwaysAllowPolicy or BetaManagedAgentsAlwaysAskPolicy or BetaManagedAgentsAutoPolicy`

                        Permission policy for tool execution.

                        - `BetaManagedAgentsAlwaysAllowPolicy object`

                          Tool calls are automatically approved without user confirmation.

                        - `BetaManagedAgentsAlwaysAskPolicy object`

                          Tool calls require user confirmation before execution.

                        - `BetaManagedAgentsAutoPolicy object`

                          The server decides each tool call individually: it judges, from the tool, its input, and the session content so far, whether the call is safe to execute or high-risk, and evaluates it to allow when judged safe and to deny when judged high-risk. A call the server cannot reach a judgement on evaluates to ask, or for some causes to deny, for example when the organization is out of credits or has reached a spend limit.

                    - `BetaManagedAgentsGrepToolConfig object`

                      Configuration for the grep tool.

                      - `type: "grep"`

                      - `enabled: boolean`

                      - `name: "grep"`

                      - `permission_policy: BetaManagedAgentsAlwaysAllowPolicy or BetaManagedAgentsAlwaysAskPolicy or BetaManagedAgentsAutoPolicy`

                        Permission policy for tool execution.

                        - `BetaManagedAgentsAlwaysAllowPolicy object`

                          Tool calls are automatically approved without user confirmation.

                        - `BetaManagedAgentsAlwaysAskPolicy object`

                          Tool calls require user confirmation before execution.

                        - `BetaManagedAgentsAutoPolicy object`

                          The server decides each tool call individually: it judges, from the tool, its input, and the session content so far, whether the call is safe to execute or high-risk, and evaluates it to allow when judged safe and to deny when judged high-risk. A call the server cannot reach a judgement on evaluates to ask, or for some causes to deny, for example when the organization is out of credits or has reached a spend limit.

                    - `BetaManagedAgentsWebFetchToolConfig object`

                      Configuration for the web_fetch tool.

                      - `type: "web_fetch"`

                      - `enabled: boolean`

                      - `name: "web_fetch"`

                      - `permission_policy: BetaManagedAgentsAlwaysAllowPolicy or BetaManagedAgentsAlwaysAskPolicy or BetaManagedAgentsAutoPolicy`

                        Permission policy for tool execution.

                        - `BetaManagedAgentsAlwaysAllowPolicy object`

                          Tool calls are automatically approved without user confirmation.

                        - `BetaManagedAgentsAlwaysAskPolicy object`

                          Tool calls require user confirmation before execution.

                        - `BetaManagedAgentsAutoPolicy object`

                          The server decides each tool call individually: it judges, from the tool, its input, and the session content so far, whether the call is safe to execute or high-risk, and evaluates it to allow when judged safe and to deny when judged high-risk. A call the server cannot reach a judgement on evaluates to ask, or for some causes to deny, for example when the organization is out of credits or has reached a spend limit.

                      - `url_sources: BetaManagedAgentsWebFetchURLSources or null`

                        Which sources contribute URLs the tool may fetch, always in the object form. Null when not set, which allows every source.

                        - `client_tool_results: BetaManagedAgentsWebFetchURLSourceToolFilter or null`

                          Which custom tools' results contribute URLs that may be fetched. Null when not set, which allows every custom tool's results.

                          - `BetaManagedAgentsWebFetchURLSourceAll object`

                            Every URL from this source may be fetched. This is the default.

                            - `type: "all"`

                          - `BetaManagedAgentsWebFetchURLSourceNone object`

                            This source contributes no URLs that may be fetched.

                            - `type: "none"`

                          - `BetaManagedAgentsWebFetchURLSourceOnly object`

                            Only the named tools' results contribute URLs that may be fetched.

                            - `type: "only"`

                            - `tools: array of BetaManagedAgentsWebFetchURLSourceToolReference`

                              The tools whose results contribute. Between 1 and 128 entries, each with a different name. An empty list is rejected; use "none" to allow no tool's results.

                              - `type: "tool_reference"`

                                Must be "tool_reference".

                              - `name: string`

                                Name of the tool. Compared exactly, so upper and lower case letters are different.

                                minLength: 1, maxLength: 128

                          - `BetaManagedAgentsWebFetchURLSourceExcept object`

                            Every tool's results contribute URLs that may be fetched, except the named tools' results.

                            - `type: "except"`

                            - `tools: array of BetaManagedAgentsWebFetchURLSourceToolReference`

                              The tools whose results do not contribute. Between 1 and 128 entries, each with a different name. An empty list is rejected; use "all" to leave out no tool's results.

                              - `type: "tool_reference"`

                                Must be "tool_reference".

                              - `name: string`

                                Name of the tool. Compared exactly, so upper and lower case letters are different.

                                minLength: 1, maxLength: 128

                        - `server_tool_results: BetaManagedAgentsWebFetchURLSourceToolFilter or null`

                          Which of the web_search and web_fetch tools' results contribute URLs that may be fetched. Null when not set, which allows both.

                        - `user_input: BetaManagedAgentsWebFetchURLSourceUserInput or null`

                          Whether URLs in the text of user messages may be fetched. Null when not set, which allows them.

                          - `BetaManagedAgentsWebFetchURLSourceAll object`

                            Every URL from this source may be fetched. This is the default.

                          - `BetaManagedAgentsWebFetchURLSourceNone object`

                            This source contributes no URLs that may be fetched.

                      - `allowed_domains: optional array of string`

                      - `blocked_domains: optional array of string`

                      - `max_content_tokens: optional number or null`

                        format: int32

                    - `BetaManagedAgentsWebSearchToolConfig object`

                      Configuration for the web_search tool.

                      - `type: "web_search"`

                      - `enabled: boolean`

                      - `name: "web_search"`

                      - `permission_policy: BetaManagedAgentsAlwaysAllowPolicy or BetaManagedAgentsAlwaysAskPolicy or BetaManagedAgentsAutoPolicy`

                        Permission policy for tool execution.

                        - `BetaManagedAgentsAlwaysAllowPolicy object`

                          Tool calls are automatically approved without user confirmation.

                        - `BetaManagedAgentsAlwaysAskPolicy object`

                          Tool calls require user confirmation before execution.

                        - `BetaManagedAgentsAutoPolicy object`

                          The server decides each tool call individually: it judges, from the tool, its input, and the session content so far, whether the call is safe to execute or high-risk, and evaluates it to allow when judged safe and to deny when judged high-risk. A call the server cannot reach a judgement on evaluates to ask, or for some causes to deny, for example when the organization is out of credits or has reached a spend limit.

                      - `allowed_domains: optional array of string`

                      - `blocked_domains: optional array of string`

                      - `user_location: optional BetaManagedAgentsUserLocation or null`

                        Approximate user location for search result localization.

                        - `type: "approximate"`

                          Location precision. Only "approximate" is supported.

                        - `city: optional string or null`

                          City name.

                          minLength: 1, maxLength: 255

                        - `country: optional string or null`

                          Two-letter ISO 3166-1 country code, uppercase.

                          pattern: ^[A-Z]{2}$

                        - `region: optional string or null`

                          Region or state name.

                          minLength: 1, maxLength: 255

                        - `timezone: optional string or null`

                          IANA timezone identifier, e.g. "America/Los_Angeles".

                          minLength: 1, maxLength: 255

                  - `default_config: BetaManagedAgentsAgentToolsetDefaultConfig`

                    Resolved default configuration for agent tools.

                    - `enabled: boolean`

                    - `permission_policy: BetaManagedAgentsAlwaysAllowPolicy or BetaManagedAgentsAlwaysAskPolicy or BetaManagedAgentsAutoPolicy`

                      Permission policy for tool execution.

                      - `BetaManagedAgentsAlwaysAllowPolicy object`

                        Tool calls are automatically approved without user confirmation.

                      - `BetaManagedAgentsAlwaysAskPolicy object`

                        Tool calls require user confirmation before execution.

                      - `BetaManagedAgentsAutoPolicy object`

                        The server decides each tool call individually: it judges, from the tool, its input, and the session content so far, whether the call is safe to execute or high-risk, and evaluates it to allow when judged safe and to deny when judged high-risk. A call the server cannot reach a judgement on evaluates to ask, or for some causes to deny, for example when the organization is out of credits or has reached a spend limit.

                - `BetaManagedAgentsMCPToolset object`

                  - `type: "mcp_toolset"`

                  - `configs: array of BetaManagedAgentsMCPToolConfig`

                    - `enabled: boolean`

                    - `name: string`

                    - `permission_policy: BetaManagedAgentsAlwaysAllowPolicy or BetaManagedAgentsAlwaysAskPolicy or BetaManagedAgentsAutoPolicy`

                      Permission policy for tool execution.

                      - `BetaManagedAgentsAlwaysAllowPolicy object`

                        Tool calls are automatically approved without user confirmation.

                      - `BetaManagedAgentsAlwaysAskPolicy object`

                        Tool calls require user confirmation before execution.

                      - `BetaManagedAgentsAutoPolicy object`

                        The server decides each tool call individually: it judges, from the tool, its input, and the session content so far, whether the call is safe to execute or high-risk, and evaluates it to allow when judged safe and to deny when judged high-risk. A call the server cannot reach a judgement on evaluates to ask, or for some causes to deny, for example when the organization is out of credits or has reached a spend limit.

                  - `default_config: BetaManagedAgentsMCPToolsetDefaultConfig`

                    Resolved default configuration for all tools from an MCP server.

                    - `enabled: boolean`

                    - `permission_policy: BetaManagedAgentsAlwaysAllowPolicy or BetaManagedAgentsAlwaysAskPolicy or BetaManagedAgentsAutoPolicy`

                      Permission policy for tool execution.

                      - `BetaManagedAgentsAlwaysAllowPolicy object`

                        Tool calls are automatically approved without user confirmation.

                      - `BetaManagedAgentsAlwaysAskPolicy object`

                        Tool calls require user confirmation before execution.

                      - `BetaManagedAgentsAutoPolicy object`

                        The server decides each tool call individually: it judges, from the tool, its input, and the session content so far, whether the call is safe to execute or high-risk, and evaluates it to allow when judged safe and to deny when judged high-risk. A call the server cannot reach a judgement on evaluates to ask, or for some causes to deny, for example when the organization is out of credits or has reached a spend limit.

                  - `mcp_server_name: string`

                - `BetaManagedAgentsCustomTool object`

                  A custom tool as returned in API responses.

                  - `type: "custom"`

                  - `description: string`

                  - `input_schema: BetaManagedAgentsCustomToolInputSchema`

                    JSON Schema for custom tool input parameters.

                    - `type: "object"`

                    - `properties: optional map[unknown] or null`

                    - `required: optional array of string or null`

                  - `name: string`

                  - `permission_policy: optional BetaManagedAgentsAlwaysAllowPolicy or BetaManagedAgentsAlwaysAskPolicy or BetaManagedAgentsAutoPolicy`

                    Permission policy for this tool. Can be absent when none was set, which means always_allow.

                    - `BetaManagedAgentsAlwaysAllowPolicy object`

                      Tool calls are automatically approved without user confirmation.

                    - `BetaManagedAgentsAlwaysAskPolicy object`

                      Tool calls require user confirmation before execution.

                    - `BetaManagedAgentsAutoPolicy object`

                      The server decides each tool call individually: it judges, from the tool, its input, and the session content so far, whether the call is safe to execute or high-risk, and evaluates it to allow when judged safe and to deny when judged high-risk. A call the server cannot reach a judgement on evaluates to ask, or for some causes to deny, for example when the organization is out of credits or has reached a spend limit.

              - `version: number`

                format: int32

            - `BetaManagedAgentsAdvisor object`

              Platform advisor roster entry: a model the session's primary thread may consult mid-turn.

              - `type: "advisor"`

              - `model: string`

                The advisor model id.

        - `BetaManagedAgentsSessionMultiagent20261001 object`

          Resolved multiagent configuration with three members, as copied to the `session` at creation.

          - `type: "multiagent_20261001"`

          - `advisor: BetaManagedAgentsMultiagentAdvisor`

            Whether the session's primary thread can consult an advisor model.

            - `BetaManagedAgentsMultiagentAdvisorEnabled object`

              The session's primary thread can consult `model` mid-turn.

              - `type: "enabled"`

              - `model: string`

                The advisor model id.

            - `BetaManagedAgentsMultiagentAdvisorDisabled object`

              The agent has no advisor.

              - `type: "disabled"`

          - `subagents: BetaManagedAgentsSessionMultiagentSubagents`

            Whether the agent can spawn session threads.

            - `BetaManagedAgentsSessionMultiagentSubagentsEnabled object`

              The agent can spawn session threads.

              - `type: "enabled"`

              - `inline_agents: BetaManagedAgentsMultiagentInlineAgents`

                Whether the agent can define inline agents, which are not saved, when it spawns session threads.

                - `BetaManagedAgentsMultiagentInlineAgentsEnabled object`

                  The agent can define inline agents.

                  - `type: "enabled"`

                - `BetaManagedAgentsMultiagentInlineAgentsDisabled object`

                  The agent cannot define inline agents.

                  - `type: "disabled"`

              - `predefined_agents: array of BetaManagedAgentsSessionThreadAgent`

                Full `agent` definitions of the predefined agents, which are saved agents that this agent can spawn as session threads.

                - `type: "agent"`

                - `id: string`

                - `description: string or null`

                - `execution_identity: BetaManagedAgentsExecutionIdentity`

                  Execution principal snapshotted from the agent at session creation. Always present; `{"type": "service_account"}` when runs carry no customer-named principal.

                - `mcp_servers: array of BetaManagedAgentsMCPServerURLDefinition`

                - `model: BetaManagedAgentsModelConfig`

                  Model identifier and configuration.

                - `name: string`

                - `skills: array of BetaManagedAgentsAnthropicSkill or BetaManagedAgentsCustomSkill`

                - `system: string or null`

                - `tools: array of BetaManagedAgentsAgentToolset20260401 or BetaManagedAgentsMCPToolset or BetaManagedAgentsCustomTool`

                - `version: number`

                  format: int32

            - `BetaManagedAgentsMultiagentSubagentsDisabled object`

              The agent cannot spawn session threads.

              - `type: "disabled"`

          - `workflows: BetaManagedAgentsSessionMultiagentWorkflows`

            Whether the agent can start workflow runs.

            - `BetaManagedAgentsSessionMultiagentWorkflowsEnabled object`

              The agent can start workflow runs.

              - `type: "enabled"`

              - `inline_agents: BetaManagedAgentsMultiagentInlineAgents`

                Whether a run's plan can define inline agents, which are not saved.

              - `predefined_agents: array of BetaManagedAgentsSessionThreadAgent`

                Full `agent` definitions of the predefined agents, which are saved agents that a run's plan can use.

                - `type: "agent"`

                - `id: string`

                - `description: string or null`

                - `execution_identity: BetaManagedAgentsExecutionIdentity`

                  Execution principal snapshotted from the agent at session creation. Always present; `{"type": "service_account"}` when runs carry no customer-named principal.

                - `mcp_servers: array of BetaManagedAgentsMCPServerURLDefinition`

                - `model: BetaManagedAgentsModelConfig`

                  Model identifier and configuration.

                - `name: string`

                - `skills: array of BetaManagedAgentsAnthropicSkill or BetaManagedAgentsCustomSkill`

                - `system: string or null`

                - `tools: array of BetaManagedAgentsAgentToolset20260401 or BetaManagedAgentsMCPToolset or BetaManagedAgentsCustomTool`

                - `version: number`

                  format: int32

            - `BetaManagedAgentsMultiagentWorkflowsDisabled object`

              The agent cannot start workflow runs.

              - `type: "disabled"`

      - `name: string`

      - `skills: array of BetaManagedAgentsAnthropicSkill or BetaManagedAgentsCustomSkill`

        - `BetaManagedAgentsAnthropicSkill object`

          A resolved Anthropic-managed skill.

        - `BetaManagedAgentsCustomSkill object`

          A resolved user-created custom skill.

      - `system: string or null`

      - `tools: array of BetaManagedAgentsAgentToolset20260401 or BetaManagedAgentsMCPToolset or BetaManagedAgentsCustomTool`

        - `BetaManagedAgentsAgentToolset20260401 object`

        - `BetaManagedAgentsMCPToolset object`

        - `BetaManagedAgentsCustomTool object`

          A custom tool as returned in API responses.

      - `version: number`

        format: int32

    - `budget: optional BetaManagedAgentsBudgetLimit or null`

      The session's budget after the update: the new budget when set or replaced, or null when the update removed it. Present only when the update changed the budget.

      - `type: "limit"`

      - `max_list_cost: BetaMonetaryAmount`

        Maximum list cost the session may accrue. List price is used regardless of any negotiated discount, so the cap fires at or before the actual charge.

        - `amount: string`

          Amount in minor units of the currency, as an integer decimal string with no leading zeros: "2500" is $25.00 and "50" is fifty cents. A string rather than a number so no float rounding is ever applied.

          maxLength: 19, pattern: ^(0|[1-9]\d*)$

        - `currency: BetaCurrency`

          Uppercase ISO-4217 currency code. `USD` is the only currency currently supported; the accepted set is closed and grows only when a new currency is priced.

    - `metadata: optional map[string]`

      The session's full metadata bag after the update. Present when the update set non-empty metadata; absent when metadata was unchanged or cleared to empty.

    - `title: optional string or null`

      The session's new title. Present only when the update changed it.

  - `BetaManagedAgentsStartEvent object`

    Opens a preview of a buffered event. Carries the previewed event's type and id only. Followed by zero or more event_delta events with the same event id, normally concluded by the buffered event carrying that id. If the producing model request ends without that event (an error or interrupt mid-stream), its terminal span.model_request_end closes the preview. Only sent on stream connections that opt in via event_deltas; never appears in event history.

    - `type: "event_start"`

    - `event: BetaManagedAgentsStartEventPreview`

      The previewed event's type and id. The event type determines which delta types the preview's event_delta events carry: agent.message events stream content_delta fragments; agent.thinking previews are start-only — no deltas follow, and the buffered agent.thinking with the same id concludes them.

      - `BetaManagedAgentsAgentMessagePreview object`

        - `type: "agent.message"`

        - `id: string`

          The id the buffered agent.message will carry if it is emitted. Matches the event_id on this preview's event_delta events.

      - `BetaManagedAgentsAgentThinkingPreview object`

        - `type: "agent.thinking"`

        - `id: string`

          The id the buffered agent.thinking will carry if it is emitted. Start-only — no event_delta events follow.

  - `BetaManagedAgentsDeltaEvent object`

    An incremental update to an event that is still being streamed. Deltas are best-effort and may stop early; when the buffered event with id == event_id is produced it carries the complete content. A model request that ends early (an error or interrupt) produces no buffered event — its terminal span.model_request_end closes the preview. Only sent on stream connections that opt in via event_deltas; never appears in event history.

    - `type: "event_delta"`

    - `delta: BetaManagedAgentsDeltaContent`

      One fragment of the previewed event. The delta type is named for the previewed event's field it streams into: agent.message events stream content_delta fragments, each a partial element of the content array.

      - `type: "content_delta"`

      - `content: BetaManagedAgentsTextBlock`

        A partial element of the content array at index, typed like the element itself — the same shape the buffered agent.message carries in content.

      - `index: optional number`

        Which entry in the previewed event's content array this fragment lands in. Insert content as that entry when the index is new; append to the existing entry otherwise.

    - `event_id: string`

      The id of the event being previewed. Matches event.id on the corresponding event_start and the buffered event that reconciles the preview.

  - `BetaManagedAgentsSystemMessageEvent object`

    A mid-conversation system message event. Carries system-role content that is appended to the session as a `role: "system"` turn.

    - `type: "system.message"`

    - `id: string`

      Unique identifier for this event.

    - `content: array of BetaManagedAgentsSystemContentBlock`

      System content blocks. Text-only.

      - `type: "text"`

      - `text: string`

        The text content.

        minLength: 1

    - `processed_at: optional string or null`

      Timestamp when this system message was processed.

      format: date-time

  - `BetaManagedAgentsSessionUsageEvent object`

    Periodic snapshot of the session's cumulative usage and tracked list cost.

    - `type: "session.usage"`

    - `id: string`

      Unique identifier for this event.

    - `processed_at: string`

      Timestamp when the snapshot was taken.

      format: date-time

    - `usage: BetaManagedAgentsSessionUsageSnapshot`

      The session's cumulative usage at the snapshot time.

      - `active_seconds: optional number`

        Cumulative time in seconds during which the session had at least one thread in running status. Overlapping activity from concurrent threads is counted once. This is the duration the session's runtime cost is priced on.

        format: double

      - `cache_creation: optional BetaManagedAgentsCacheCreationUsage`

        Tokens used to create prompt cache entries, broken down by cache TTL.

        - `ephemeral_1h_input_tokens: optional number`

          Tokens used to create 1-hour ephemeral cache entries.

          format: int64

        - `ephemeral_5m_input_tokens: optional number`

          Tokens used to create 5-minute ephemeral cache entries.

          format: int64

      - `cache_read_input_tokens: optional number`

        Total tokens read from prompt cache.

        format: int64

      - `input_tokens: optional number`

        Total input tokens consumed across all turns.

        format: int64

      - `list_cost: optional BetaMonetaryAmount`

        Cumulative list cost of the session across all turns, priced at public list rates.

      - `output_tokens: optional number`

        Total output tokens generated across all turns.

        format: int64

      - `server_tool_use: optional BetaManagedAgentsServerToolUsage`

        Cumulative server-executed tool usage across all turns.

        - `web_fetch_requests: optional number`

          Number of server-executed web fetch requests.

          format: int32

        - `web_search_requests: optional number`

          Number of server-executed web search requests.

          format: int32

    - `budget: optional BetaManagedAgentsBudgetLimit or null`

      The session's configured budget at the snapshot time, or null when the session has no budget.

  - `BetaManagedAgentsWorkflowRunCreatedEvent object`

    A workflow run was created. A workflow run is background work that the session's agent starts. Emitted once per run, before the run's other `workflow_run.*` events.

    - `type: "workflow_run.created"`

    - `id: string`

      Unique identifier for this event.

    - `description: string or null`

      Description that the agent gave the run, passed on as written, or `null` if it gave none.

    - `name: string`

      Name that the agent gave the run, passed on as written, or a name that the server assigned.

    - `phases: array of BetaManagedAgentsWorkflowRunPhase`

      The phases that the run's plan declares, in the plan's order. Can be empty.

      - `id: string`

        Unique identifier for the phase.

      - `description: string or null`

        Description that the agent gave the phase, passed on as written, or `null` if it gave none.

      - `name: string`

        Name that the agent gave the phase, passed on as written.

    - `processed_at: string`

      Timestamp when this event was processed.

      format: date-time

    - `workflow_run_id: string`

      Identifier of the run. The same value is on all of the run's `workflow_run.*` events.

  - `BetaManagedAgentsWorkflowRunStatusEndedEvent object`

    A workflow run ended. Emitted once per run, as the last of the run's `workflow_run.*` events.

    - `type: "workflow_run.status_ended"`

    - `id: string`

      Unique identifier for this event.

    - `processed_at: string`

      Timestamp when this event was processed.

      format: date-time

    - `result: BetaManagedAgentsWorkflowRunResult`

      How the run ended.

      - `BetaManagedAgentsWorkflowRunResultCompleted object`

        The run's plan, a program that the agent wrote, finished. This does not say whether the work succeeded.

        - `type: "completed"`

      - `BetaManagedAgentsWorkflowRunResultErrorObject object`

        The run failed or reached its time limit.

        - `type: "error"`

        - `error: BetaManagedAgentsWorkflowRunErrorObject`

          Why the run did not finish.

          - `BetaManagedAgentsTimeoutWorkflowRunErrorObject object`

            The run reached its time limit.

            - `type: "timeout_error"`

            - `message: string`

              Short explanation written by the server. It never contains content from the run or its agents.

          - `BetaManagedAgentsProgramWorkflowRunErrorObject object`

            The plan, a program that the agent wrote, failed, or the server refused it.

            - `type: "program_error"`

            - `message: string`

              Short explanation written by the server. It never contains content from the run or its agents.

          - `BetaManagedAgentsUnknownWorkflowRunErrorObject object`

            A failure that has no type of its own.

            - `type: "unknown_error"`

            - `message: string`

              Short explanation written by the server. It never contains content from the run or its agents.

          - `BetaManagedAgentsThreadLimitWorkflowRunErrorObject object`

            The run exceeded the limit on the number of threads that a run can create.

            - `type: "thread_limit_error"`

            - `message: string`

              Short explanation written by the server. It never contains content from the run or its agents.

          - `BetaManagedAgentsMaxWorkflowRunsWorkflowRunErrorObject object`

            No run was created, because the session was at its limit of open workflow runs, which are runs that have not ended. Only `workflow_run.error` carries this type.

            - `type: "max_workflow_runs_error"`

            - `message: string`

              Short explanation written by the server. It never contains content from the run or its agents.

      - `BetaManagedAgentsWorkflowRunResultStopped object`

        The agent stopped the run.

        - `type: "stopped"`

    - `workflow_run_id: string`

      Identifier of the run. The same value is on all of the run's `workflow_run.*` events.

  - `BetaManagedAgentsWorkflowRunPhaseStartedEvent object`

    A workflow run's plan entered a phase.

    - `type: "workflow_run.phase_started"`

    - `id: string`

      Unique identifier for this event.

    - `processed_at: string`

      Timestamp when this event was processed.

      format: date-time

    - `workflow_run_id: string`

      Identifier of the run. The same value is on all of the run's `workflow_run.*` events.

    - `workflow_run_phase_id: string`

      Identifier of the phase, as in `phases` on the run's `workflow_run.created` event.

  - `BetaManagedAgentsWorkflowRunPhaseEndedEvent object`

    A workflow run's plan left a phase, or the run's end closed it. Emitted once for every `workflow_run.phase_started` event, before the run's `workflow_run.status_ended` event. The event does not say whether the plan finished the phase's work, or why it left.

    - `type: "workflow_run.phase_ended"`

    - `id: string`

      Unique identifier for this event.

    - `phase_started_id: string`

      Identifier of the `workflow_run.phase_started` event that opened the phase.

    - `processed_at: string`

      Timestamp when this event was processed.

      format: date-time

    - `workflow_run_id: string`

      Identifier of the run. The same value is on all of the run's `workflow_run.*` events.

    - `workflow_run_phase_id: string`

      Identifier of the phase, as in `phases` on the run's `workflow_run.created` event.

  - `BetaManagedAgentsWorkflowRunStatusRunningEvent object`

    A workflow run is running. Emitted when the run starts to execute, and each time it resumes after being idle. A run that starts idle emits `workflow_run.status_idle` first.

    - `type: "workflow_run.status_running"`

    - `id: string`

      Unique identifier for this event.

    - `processed_at: string`

      Timestamp when this event was processed.

      format: date-time

    - `workflow_run_id: string`

      Identifier of the run. The same value is on all of the run's `workflow_run.*` events.

  - `BetaManagedAgentsWorkflowRunStatusIdleEvent object`

    A workflow run is idle. Emitted each time the run goes idle, whatever the cause. If the run ends while idle, no `workflow_run.status_running` comes between this event and its `workflow_run.status_ended`.

    - `type: "workflow_run.status_idle"`

    - `id: string`

      Unique identifier for this event.

    - `processed_at: string`

      Timestamp when this event was processed.

      format: date-time

    - `workflow_run_id: string`

      Identifier of the run. The same value is on all of the run's `workflow_run.*` events.

  - `BetaManagedAgentsWorkflowRunErrorEvent object`

    A workflow run met an error, or an error kept a run from being created. A run that ends with a `result.type` of `error` emits this event before its `workflow_run.status_ended`, with the same `error`.

    - `type: "workflow_run.error"`

    - `id: string`

      Unique identifier for this event.

    - `error: BetaManagedAgentsWorkflowRunErrorObject`

      Why the run did not finish, or was not created.

    - `processed_at: string`

      Timestamp when this event was processed.

      format: date-time

    - `workflow_run_id: string or null`

      Identifier of the run that met the error, or `null` when the error kept a run from being created.

#### Example

```bash
curl https://api.anthropic.com/v1/sessions/$SESSION_ID/threads/$THREAD_ID/stream \
    -H 'anthropic-version: 2026-10-21' \
    -H 'anthropic-beta: managed-agents-2026-04-01' \
    -H "Authorization: Bearer $ANTHROPIC_API_KEY"
```

##### Response (200)

```json
{
  "id": "sevt_011CZkZGPp1iBcp4kaQSihUm",
  "content": [
    {
      "text": "Where is my order #1234?",
      "type": "text"
    }
  ],
  "type": "user.message",
  "processed_at": "2026-03-15T10:00:00Z"
}
```

#### Example (Claude Platform on AWS)

```bash
curl https://aws-external-anthropic.$AWS_REGION.api.aws/v1/sessions/$SESSION_ID/threads/$THREAD_ID/stream \
    -H 'anthropic-version: 2026-10-21' \
    -H 'anthropic-beta: managed-agents-2026-04-01' \
    --aws-sigv4 "aws:amz:$AWS_REGION:aws-external-anthropic" \
    --user "$AWS_ACCESS_KEY_ID:$AWS_SECRET_ACCESS_KEY" \
    -H "x-amz-security-token: $AWS_SESSION_TOKEN" \
    -H "anthropic-workspace-id: $ANTHROPIC_AWS_WORKSPACE_ID"
```

#### Example (Google Cloud, Anthropic managed)

```bash
curl https://claude.googleapis.com/v1/projects/$ANTHROPIC_GOOGLE_CLOUD_PROJECT/locations/global/workspaces/$ANTHROPIC_GOOGLE_CLOUD_WORKSPACE_ID/invoke/v1/sessions/$SESSION_ID/threads/$THREAD_ID/stream \
    -H 'anthropic-version: 2026-10-21' \
    -H 'anthropic-beta: managed-agents-2026-04-01' \
    -H "Authorization: Bearer $(gcloud auth application-default print-access-token)"
```

## Beta › Deployments

### Create Deployment

**POST** `/v1/deployments`

Create Deployment

#### Headers

- `"anthropic-version": optional string`

  The version of the Claude API you want to use.

  Read more about versioning and our version history [here](https://platform.claude.com/docs/en/api/versioning?sdk=http).

- `"anthropic-beta": optional array of AnthropicBeta`

  This endpoint is in beta: requests must send `managed-agents-2026-04-01` in this header.

  - `string`

  - `"computer-use-2024-10-22"`

  - `"computer-use-2025-01-24"`

  - `"output-128k-2025-02-19"`

  - `"mcp-client-2025-04-04"`

  - `"mcp-client-2025-11-20"`

  - `"dev-full-thinking-2025-05-14"`

  - `"interleaved-thinking-2025-05-14"`

  - `"code-execution-2025-05-22"`

  - `"context-1m-2025-08-07"`

  - `"context-management-2025-06-27"`

  - `"model-context-window-exceeded-2025-08-26"`

  - `"fast-mode-2026-02-01"`

  - `"output-300k-2026-03-24"`

  - `"user-profiles-2026-03-24"`

  - `"user-profiles-2026-08-18"`

  - `"user-profiles-2026-09-04"`

  - `"advisor-tool-2026-03-01"`

  - `"managed-agents-2026-04-01"`

  - `"dreaming-2026-04-21"`

  - `"thinking-token-count-2026-05-13"`

  - `"server-side-fallback-2026-06-01"`

  - `"server-side-fallback-2026-07-01"`

  - `"fallback-credit-2026-06-01"`

  - `"fallback-credit-2026-07-01"`

  - `"agent-memory-2026-07-22"`

  - `"mid-conversation-tool-changes-2026-07-01"`

  - `"compact-2026-01-12"`

  - `"computer-use-2025-11-24"`

  - `"mcp-tunnels-2026-06-22"`

  - `"structured-outputs-2025-11-13"`

  - `"task-budgets-2026-03-13"`

  - `"thinking-display-updates-2026-08-18"`

  - `"mid-conversation-output-config-2026-07-01"`

  - `"thinking-binding-controls-2026-08-01"`

  - `"mid-conversation-system-clear-at-2026-08-21"`

  - `"compact-2026-09-04"`

  - `"inline-tools-2026-09-15"`

  - `"mcp-client-2026-09-15"`

  - `"ce-plugins-2026-09-01"`

  - `"spend-limit-reads-2026-09-26"`

  - `"telemetry-destinations-2026-08-11"`

  - `"webhooks-2026-10-07"`

  - `"admin-user-sign-out-2026-10-08"`

  - `"message-threads-2026-08-12"`

  - `"analytics-usage-cost-2026-08-24"`

  - `"experimental-claude-tag-2026-10-21"`

  - `"admin-ip-allowlist-2026-10-22"`

  - `"ce-claude-code-managed-settings-2026-10-06"`

  - `"ce-connectors-2026-09-16"`

  - `"ce-project-tags-2026-10-09"`

  - `"efs-2026-10-01"`

  - `"google-managed-data-controls-2026-09-01"`

  - `"mcp-client-2026-11-21"`

  - `"platform-efs-attestation-2026-11-05"`

  - `"resumption-2026-10-08"`

  - `"thinking-display-titles-2026-12-01"`

  - `"user-profiles-billing-2026-10-01"`

- `"anthropic-workspace-id": optional string`

  Optional header to select the Workspace for this request. The value is a Workspace ID (for example, `wrkspc_011CZkZaBF1tNoB5wlCeusgy`).

  Only needed for credentials that can act on more than one Workspace. A credential that belongs to a specific Workspace may omit it; if sent, it must match that Workspace.

#### Body parameters

- `agent: string or BetaManagedAgentsAgentParams`

  Agent to deploy. Accepts the `agent` ID string, which pins the latest version, or an `agent` object with both id and version specified. The agent must exist and not be archived.

  - `string`

  - `BetaManagedAgentsAgentParams object`

    Specification for an Agent. Provide a specific `version` or use the short-form `agent="agent_id"` for the most recent version

    - `type: "agent"`

    - `id: string`

      The `agent` ID.

      minLength: 1, maxLength: 128

    - `version: optional number`

      The specific `agent` version to use. Omit to use the latest version. Must be at least 1 if specified.

      format: int32

- `environment_id: string`

  ID of the `environment` defining the container configuration for sessions created from this deployment.

  minLength: 1, maxLength: 128

- `initial_events: array of BetaManagedAgentsDeploymentInitialEventParams`

  Events to send to each session immediately after creation. At least 1, maximum 50.

  - `BetaManagedAgentsUserMessageEventParams object`

    Parameters for sending a user message to the session.

    - `type: "user.message"`

    - `content: array of BetaManagedAgentsTextBlock or BetaManagedAgentsImageBlock or BetaManagedAgentsDocumentBlock or BetaManagedAgentsRedactedBlock`

      Array of content blocks for the user message.

      - `BetaManagedAgentsTextBlock object`

        Regular text content.

        - `type: "text"`

        - `text: string`

          The text content.

          minLength: 1

      - `BetaManagedAgentsImageBlock object`

        Image content specified directly as base64 data or as a reference via a URL.

        - `type: "image"`

        - `source: BetaManagedAgentsBase64ImageSource or BetaManagedAgentsURLImageSource or BetaManagedAgentsFileImageSource`

          The source of the image data.

          - `BetaManagedAgentsBase64ImageSource object`

            Base64-encoded image data.

            - `type: "base64"`

            - `data: string`

              Base64-encoded image data.

              minLength: 1

            - `media_type: string`

              MIME type of the image (e.g., "image/png", "image/jpeg", "image/gif", "image/webp").

              minLength: 1

          - `BetaManagedAgentsURLImageSource object`

            Image referenced by URL.

            - `type: "url"`

            - `url: string`

              URL of the image to fetch.

              minLength: 1

          - `BetaManagedAgentsFileImageSource object`

            Image referenced by file ID.

            - `type: "file"`

            - `file_id: string`

              ID of a previously uploaded file.

              minLength: 1

      - `BetaManagedAgentsDocumentBlock object`

        Document content, either specified directly as base64 data, as text, or as a reference via a URL.

        - `type: "document"`

        - `source: BetaManagedAgentsBase64DocumentSource or BetaManagedAgentsPlainTextDocumentSource or BetaManagedAgentsURLDocumentSource or BetaManagedAgentsFileDocumentSource`

          The source of the document data.

          - `BetaManagedAgentsBase64DocumentSource object`

            Base64-encoded document data.

            - `type: "base64"`

            - `data: string`

              Base64-encoded document data.

              minLength: 1

            - `media_type: string`

              MIME type of the document (e.g., "application/pdf").

              minLength: 1

          - `BetaManagedAgentsPlainTextDocumentSource object`

            Plain text document content.

            - `type: "text"`

            - `data: string`

              The plain text content.

              minLength: 1

            - `media_type: "text/plain"`

              MIME type of the text content. Must be "text/plain".

          - `BetaManagedAgentsURLDocumentSource object`

            Document referenced by URL.

            - `type: "url"`

            - `url: string`

              URL of the document to fetch.

              minLength: 1

          - `BetaManagedAgentsFileDocumentSource object`

            Document referenced by file ID.

            - `type: "file"`

            - `file_id: string`

              ID of a previously uploaded file.

              minLength: 1

        - `context: optional string or null`

          Additional context about the document for the model.

        - `title: optional string or null`

          The title of the document.

      - `BetaManagedAgentsRedactedBlock object`

        Placeholder for content withheld by Anthropic model policy.

        - `type: "redacted"`

  - `BetaManagedAgentsUserDefineOutcomeEventParams object`

    Parameters for defining an outcome the agent should work toward. The agent begins work on receipt.

    - `type: "user.define_outcome"`

    - `description: string`

      What the agent should produce. This is the task specification.

    - `rubric: BetaManagedAgentsFileRubricParams or BetaManagedAgentsTextRubricParams`

      How to grade the outcome. Text or file reference.

      - `BetaManagedAgentsFileRubricParams object`

        Rubric referenced by a file uploaded via the Files API.

        - `type: "file"`

        - `file_id: string`

          ID of the rubric file.

      - `BetaManagedAgentsTextRubricParams object`

        Rubric content provided inline as text.

        - `type: "text"`

        - `content: string`

          Rubric content. Plain text or markdown — the grader treats it as freeform text. Maximum 262144 characters.

          maxLength: 262144

    - `max_iterations: optional number or null`

      Eval→revision cycles before giving up. Default 3, max 20.

      format: int32

  - `BetaManagedAgentsSystemMessageEventParams object`

    Privileged context for the accompanying turn and all subsequent turns, appended to the session's system context as a `role: "system"` turn rather than replacing the top-level system prompt. At most one per request: it must be the final event and immediately follow the `user.message`, `user.tool_result`, or `user.custom_tool_result` it accompanies. Only supported on models that accept mid-conversation system messages.

    - `type: "system.message"`

    - `content: array of BetaManagedAgentsSystemContentBlock`

      System content blocks to append. Text-only.

      - `type: "text"`

      - `text: string`

        The text content.

        minLength: 1

- `name: string`

  Human-readable name for the deployment.

  minLength: 1, maxLength: 256

- `async_tools: optional BetaManagedAgentsSessionAsyncToolsParams`

  Whether the agent can keep working and respond to messages while its tool calls run. Applies to each session created from this deployment. With `enabled`, the request gets a 400 if a model that the agent can use does not support async tools. Defaults to `{"type": "disabled"}`.

  - `BetaManagedAgentsSessionAsyncToolsEnabledParams object`

    The agent can keep working while its tool calls run.

    - `type: "enabled"`

  - `BetaManagedAgentsSessionAsyncToolsDisabledParams object`

    The agent waits for the results of its tool calls before resuming work.

    - `type: "disabled"`

- `budget: optional BetaManagedAgentsBudgetLimit or null`

  Enforced spend ceiling stamped onto each session created from this deployment, copied at session-creation time. Omit to leave sessions uncapped. The deployment agent's model must have a public list price, or the request is rejected; a multiagent roster is re-validated in full when each fire copies the cap, which fails closed the same way.

  - `type: "limit"`

  - `max_list_cost: BetaMonetaryAmount`

    Maximum list cost the session may accrue. List price is used regardless of any negotiated discount, so the cap fires at or before the actual charge.

    - `amount: string`

      Amount in minor units of the currency, as an integer decimal string with no leading zeros: "2500" is $25.00 and "50" is fifty cents. A string rather than a number so no float rounding is ever applied.

      maxLength: 19, pattern: ^(0|[1-9]\d*)$

    - `currency: BetaCurrency`

      Uppercase ISO-4217 currency code. `USD` is the only currency currently supported; the accepted set is closed and grows only when a new currency is priced.

- `description: optional string or null`

  Description of what the deployment does.

  maxLength: 2048

- `metadata: optional map[string]`

  Arbitrary key-value metadata. Maximum 16 pairs, keys up to 64 chars, values up to 512 chars.

- `resources: optional array of BetaManagedAgentsGitHubRepositoryResourceParams or BetaManagedAgentsFileResourceParams or BetaManagedAgentsMemoryStoreResourceParam`

  Resources (e.g. repositories, files) to mount into each session's container. Maximum 500.

  - `BetaManagedAgentsGitHubRepositoryResourceParams object`

    Mount a GitHub repository into the session's container.

    - `type: "github_repository"`

    - `url: string`

      Github URL of the repository

      minLength: 1, maxLength: 2048

    - `authorization_token: optional string`

      GitHub authorization token used to clone the repository. Required for private repositories; optional for public ones.

      minLength: 1, maxLength: 4096

    - `checkout: optional BetaManagedAgentsBranchCheckout or BetaManagedAgentsCommitCheckout or null`

      Branch or commit to check out. Defaults to the repository's default branch.

      - `BetaManagedAgentsBranchCheckout object`

        - `type: "branch"`

        - `name: string`

          Branch name to check out.

          minLength: 1, maxLength: 255

      - `BetaManagedAgentsCommitCheckout object`

        - `type: "commit"`

        - `sha: string`

          Full commit SHA to check out.

          minLength: 7, maxLength: 64, pattern: ^[0-9a-fA-F]+$

    - `mount_path: optional string or null`

      Mount path in the container. Defaults to `/workspace/<repo-name>`.

      minLength: 1, maxLength: 4096

  - `BetaManagedAgentsFileResourceParams object`

    Mount a file uploaded via the Files API into the session.

    - `type: "file"`

    - `file_id: string`

      ID of a previously uploaded file.

      minLength: 1, maxLength: 128

    - `mount_path: optional string or null`

      Mount path in the container. Defaults to `/mnt/session/uploads/<file_id>`.

      minLength: 1, maxLength: 4096

  - `BetaManagedAgentsMemoryStoreResourceParam object`

    Parameters for attaching a memory store to an agent session.

    - `type: "memory_store"`

    - `memory_store_id: string`

      The memory store ID (memstore_...). Must belong to the caller's organization and workspace.

      pattern: ^memstore_[a-zA-Z0-9_]+$

    - `access: optional "read_write" or "read_only" or null`

      Access mode for the mounted store. Defaults to read_write. read_only mounts the store as a read-only filesystem.

      - `"read_write"`

      - `"read_only"`

    - `instructions: optional string or null`

      Per-attachment guidance for the agent on how to use this store. Rendered into the memory section of the system prompt. Max 4096 chars.

      maxLength: 4096

- `schedule: optional BetaManagedAgentsScheduleParams or null`

  Optional recurring cron schedule. When present, the deployment fires automatically. Both expression and timezone are required when schedule is set.

  - `type: "cron"`

  - `expression: string`

    5-field POSIX cron expression: minute hour day-of-month month day-of-week (e.g., "0 9 * * 1-5" for weekdays at 9am). Day-of-week is 0-7 where 0 and 7 both mean Sunday. Extended cron syntax - seconds or year fields, and the special characters L, W, #, and ? - is not supported, nor are predefined shortcuts (@daily).

    minLength: 1, maxLength: 256

  - `timezone: string`

    Required. IANA timezone identifier (e.g., "America/Los_Angeles", "UTC"). Validated against the IANA timezone database.

    minLength: 1

- `vault_ids: optional array of string`

  Vault IDs for stored credentials the agent can use during sessions created from this deployment. Maximum 50.

#### Returns

- `BetaManagedAgentsDeployment object`

  A deployment is a configured instance of an agent — it binds the agent to everything needed to run it autonomously: an environment, credentials, initial events, and an optional schedule.

  - `type: "deployment"`

  - `id: string`

    Unique identifier for this deployment.

  - `agent: BetaManagedAgentsAgentReference`

    Reference to the agent this deployment runs, resolved to a concrete version.

    - `type: "agent"`

    - `id: string`

    - `version: number`

      format: int32

  - `archived_at: string or null`

    Time the deployment was archived. Null if not archived.

    format: date-time

  - `async_tools: BetaManagedAgentsSessionAsyncTools`

    Whether the agent can keep working and respond to messages while its tool calls run. Applies to each session created from this deployment.

    - `BetaManagedAgentsSessionAsyncToolsEnabled object`

      The agent can keep working while its tool calls run.

      - `type: "enabled"`

    - `BetaManagedAgentsSessionAsyncToolsDisabled object`

      The agent waits for the results of its tool calls before resuming work.

      - `type: "disabled"`

  - `created_at: string`

    Time the deployment was created.

    format: date-time

  - `description: string or null`

    Description of what the deployment does.

  - `environment_id: string`

    ID of the `environment` where sessions run.

  - `initial_events: array of BetaManagedAgentsDeploymentInitialEvent`

    Events sent to each session immediately after creation.

    - `BetaManagedAgentsDeploymentUserMessageEvent object`

      A user message sent to the session.

      - `type: "user.message"`

      - `content: array of BetaManagedAgentsTextBlock or BetaManagedAgentsImageBlock or BetaManagedAgentsDocumentBlock or BetaManagedAgentsRedactedBlock`

        Array of content blocks for the user message.

        - `BetaManagedAgentsTextBlock object`

          Regular text content.

          - `type: "text"`

          - `text: string`

            The text content.

            minLength: 1

        - `BetaManagedAgentsImageBlock object`

          Image content specified directly as base64 data or as a reference via a URL.

          - `type: "image"`

          - `source: BetaManagedAgentsBase64ImageSource or BetaManagedAgentsURLImageSource or BetaManagedAgentsFileImageSource`

            The source of the image data.

            - `BetaManagedAgentsBase64ImageSource object`

              Base64-encoded image data.

              - `type: "base64"`

              - `data: string`

                Base64-encoded image data.

                minLength: 1

              - `media_type: string`

                MIME type of the image (e.g., "image/png", "image/jpeg", "image/gif", "image/webp").

                minLength: 1

            - `BetaManagedAgentsURLImageSource object`

              Image referenced by URL.

              - `type: "url"`

              - `url: string`

                URL of the image to fetch.

                minLength: 1

            - `BetaManagedAgentsFileImageSource object`

              Image referenced by file ID.

              - `type: "file"`

              - `file_id: string`

                ID of a previously uploaded file.

                minLength: 1

        - `BetaManagedAgentsDocumentBlock object`

          Document content, either specified directly as base64 data, as text, or as a reference via a URL.

          - `type: "document"`

          - `source: BetaManagedAgentsBase64DocumentSource or BetaManagedAgentsPlainTextDocumentSource or BetaManagedAgentsURLDocumentSource or BetaManagedAgentsFileDocumentSource`

            The source of the document data.

            - `BetaManagedAgentsBase64DocumentSource object`

              Base64-encoded document data.

              - `type: "base64"`

              - `data: string`

                Base64-encoded document data.

                minLength: 1

              - `media_type: string`

                MIME type of the document (e.g., "application/pdf").

                minLength: 1

            - `BetaManagedAgentsPlainTextDocumentSource object`

              Plain text document content.

              - `type: "text"`

              - `data: string`

                The plain text content.

                minLength: 1

              - `media_type: "text/plain"`

                MIME type of the text content. Must be "text/plain".

            - `BetaManagedAgentsURLDocumentSource object`

              Document referenced by URL.

              - `type: "url"`

              - `url: string`

                URL of the document to fetch.

                minLength: 1

            - `BetaManagedAgentsFileDocumentSource object`

              Document referenced by file ID.

              - `type: "file"`

              - `file_id: string`

                ID of a previously uploaded file.

                minLength: 1

          - `context: optional string or null`

            Additional context about the document for the model.

          - `title: optional string or null`

            The title of the document.

        - `BetaManagedAgentsRedactedBlock object`

          Placeholder for content withheld by Anthropic model policy.

          - `type: "redacted"`

    - `BetaManagedAgentsDeploymentUserDefineOutcomeEvent object`

      An outcome the agent should work toward. The agent begins work on receipt.

      - `type: "user.define_outcome"`

      - `description: string`

        What the agent should produce. This is the task specification.

      - `rubric: BetaManagedAgentsFileRubric or BetaManagedAgentsTextRubric`

        How to grade the outcome. Text or file reference.

        - `BetaManagedAgentsFileRubric object`

          Rubric referenced by a file uploaded via the Files API.

          - `type: "file"`

          - `file_id: string`

            ID of the rubric file.

        - `BetaManagedAgentsTextRubric object`

          Rubric content provided inline as text.

          - `type: "text"`

          - `content: string`

            Rubric content. Plain text or markdown — the grader treats it as freeform text.

      - `max_iterations: optional number or null`

        Eval→revision cycles before giving up. Default 3, max 20.

        format: int32

    - `BetaManagedAgentsDeploymentSystemMessageEvent object`

      Privileged context for the accompanying turn and all subsequent turns, appended to the session's system context as a `role: "system"` turn rather than replacing the top-level system prompt.

      - `type: "system.message"`

      - `content: array of BetaManagedAgentsSystemContentBlock`

        System content blocks to append. Text-only.

        - `type: "text"`

        - `text: string`

          The text content.

          minLength: 1

  - `metadata: map[string]`

    Arbitrary key-value metadata. Maximum 16 pairs.

  - `name: string`

    Human-readable name.

  - `paused_reason: BetaManagedAgentsDeploymentPausedReason or null`

    Why the deployment is `paused`. Non-null exactly when `status` is `paused`; null otherwise.

    - `BetaManagedAgentsManualDeploymentPausedReason object`

      The caller invoked the pause endpoint on the deployment.

      - `type: "manual"`

    - `BetaManagedAgentsErrorDeploymentPausedReason object`

      A scheduled fire recorded a failed run whose error auto-pauses the deployment.

      - `type: "error"`

      - `error: BetaManagedAgentsDeploymentPausedReasonErrorObject`

        The failed run's error.

        - `BetaManagedAgentsEnvironmentArchivedDeploymentPausedReasonErrorObject object`

          The deployment's environment was archived.

          - `type: "environment_archived_error"`

        - `BetaManagedAgentsAgentArchivedDeploymentPausedReasonErrorObject object`

          The deployment's agent was archived.

          - `type: "agent_archived_error"`

        - `BetaManagedAgentsEnvironmentNotFoundDeploymentPausedReasonErrorObject object`

          The deployment's environment no longer exists.

          - `type: "environment_not_found_error"`

        - `BetaManagedAgentsVaultNotFoundDeploymentPausedReasonErrorObject object`

          A vault referenced by the deployment no longer exists.

          - `type: "vault_not_found_error"`

        - `BetaManagedAgentsFileNotFoundDeploymentPausedReasonErrorObject object`

          A file resource referenced by the deployment no longer exists.

          - `type: "file_not_found_error"`

        - `BetaManagedAgentsSessionResourceNotFoundDeploymentPausedReasonErrorObject object`

          A referenced resource no longer exists and its kind was not reported.

          - `type: "session_resource_not_found_error"`

        - `BetaManagedAgentsWorkspaceArchivedDeploymentPausedReasonErrorObject object`

          The deployment's workspace was archived.

          - `type: "workspace_archived_error"`

        - `BetaManagedAgentsOrganizationDisabledDeploymentPausedReasonErrorObject object`

          The deployment's organization is disabled.

          - `type: "organization_disabled_error"`

        - `BetaManagedAgentsMemoryStoreArchivedDeploymentPausedReasonErrorObject object`

          A memory store referenced by the deployment is archived.

          - `type: "memory_store_archived_error"`

        - `BetaManagedAgentsSkillNotFoundDeploymentPausedReasonErrorObject object`

          A skill referenced by the deployment's agent no longer exists.

          - `type: "skill_not_found_error"`

        - `BetaManagedAgentsVaultArchivedDeploymentPausedReasonErrorObject object`

          A vault referenced by the deployment is archived.

          - `type: "vault_archived_error"`

        - `BetaManagedAgentsUnknownDeploymentPausedReasonErrorObject object`

          An unrecognized error auto-paused the deployment. A fallback variant; matches a run whose `error.type` is `unknown_error`.

          - `type: "unknown_error"`

        - `BetaManagedAgentsSelfHostedResourcesUnsupportedDeploymentPausedReasonErrorObject object`

          The deployment configures resources, but its environment is self-hosted and cannot mount them.

          - `type: "self_hosted_resources_unsupported_error"`

        - `BetaManagedAgentsMCPEgressBlockedDeploymentPausedReasonErrorObject object`

          An MCP server host used by the deployment's agent is blocked by the environment's network policy.

          - `type: "mcp_egress_blocked_error"`

  - `resources: array of BetaManagedAgentsSessionResourceConfig`

    Resources attached to sessions created from this deployment. Echoes the input minus write-only credentials.

    - `BetaManagedAgentsGitHubRepositoryResourceConfig object`

      A GitHub repository mounted into each session's container. The authorization token is write-only and never returned.

      - `type: "github_repository"`

      - `url: string`

        Github URL of the repository

      - `checkout: optional BetaManagedAgentsBranchCheckout or BetaManagedAgentsCommitCheckout or null`

        Branch or commit to check out. Defaults to the repository's default branch.

        - `BetaManagedAgentsBranchCheckout object`

          - `type: "branch"`

          - `name: string`

            Branch name to check out.

            minLength: 1, maxLength: 255

        - `BetaManagedAgentsCommitCheckout object`

          - `type: "commit"`

          - `sha: string`

            Full commit SHA to check out.

            minLength: 7, maxLength: 64, pattern: ^[0-9a-fA-F]+$

      - `mount_path: optional string or null`

        Mount path in the container. Defaults to `/workspace/<repo-name>`.

    - `BetaManagedAgentsFileResourceConfig object`

      A file mounted into each session's container.

      - `type: "file"`

      - `file_id: string`

        ID of a previously uploaded file.

      - `mount_path: optional string or null`

        Mount path in the container. Defaults to `/mnt/session/uploads/<file_id>`.

    - `BetaManagedAgentsMemoryStoreResourceConfig object`

      A memory store attached to each session created from this deployment.

      - `type: "memory_store"`

      - `memory_store_id: string`

        The memory store ID (memstore_...). Must belong to the caller's organization and workspace.

      - `access: optional "read_write" or "read_only" or null`

        Access mode for the mounted store. Defaults to `read_write`. `read_only` mounts the store as a read-only filesystem.

        - `"read_write"`

        - `"read_only"`

      - `instructions: optional string or null`

        Per-attachment guidance for the agent on how to use this store. Rendered into the memory section of the system prompt. Max 4096 chars.

  - `schedule: BetaManagedAgentsSchedule or null`

    Recurring cron schedule. Presence enables scheduled execution; null means manual-only. Includes computed timestamps (next fire times, last run) on the cron variant.

    - `type: "cron"`

    - `expression: string`

      5-field POSIX cron expression: minute hour day-of-month month day-of-week (e.g., "0 9 * * 1-5" for weekdays at 9am). Day-of-week is 0-7 where 0 and 7 both mean Sunday. Extended cron syntax - seconds or year fields, and the special characters L, W, #, and ? - is not supported, nor are predefined shortcuts (@daily).

      minLength: 1, maxLength: 256

    - `timezone: string`

      IANA timezone identifier (e.g., "America/Los_Angeles", "UTC").

      minLength: 1

    - `last_run_at: optional string or null`

      Time the most recent scheduled run actually started. Null until one completes; preserved after the deployment is archived. Manual runs do not update this.

      format: date-time

    - `upcoming_runs_at: optional array of string`

      Up to 5 timestamps of upcoming cron occurrences. Non-empty for active and paused deployments (reflects what the schedule would do if unpaused); empty once the deployment is archived (`archived_at` set). Each fire is offset by a small per-schedule jitter, so a run will actually start at or shortly after its listed time.

  - `status: BetaManagedAgentsDeploymentStatus`

    Computed status of the deployment: `active` or `paused`. Archived deployments report `active` with `archived_at` set.

    - `"active"`

      The deployment is active and can run sessions. Archived deployments also report this status; check `archived_at` to distinguish them.

    - `"paused"`

      The deployment is paused. Autonomous triggers are suppressed; manual runs are still permitted.

  - `updated_at: string`

    Time the deployment was last updated.

    format: date-time

  - `vault_ids: array of string`

    Vault IDs supplying stored credentials for sessions created from this deployment.

  - `budget: optional BetaManagedAgentsBudgetLimit or null`

    Spend ceiling stamped onto each session created from this deployment. Absent when no budget is set.

    - `type: "limit"`

    - `max_list_cost: BetaMonetaryAmount`

      Maximum list cost the session may accrue. List price is used regardless of any negotiated discount, so the cap fires at or before the actual charge.

      - `amount: string`

        Amount in minor units of the currency, as an integer decimal string with no leading zeros: "2500" is $25.00 and "50" is fifty cents. A string rather than a number so no float rounding is ever applied.

        maxLength: 19, pattern: ^(0|[1-9]\d*)$

      - `currency: BetaCurrency`

        Uppercase ISO-4217 currency code. `USD` is the only currency currently supported; the accepted set is closed and grows only when a new currency is priced.

#### Example

```bash
curl https://api.anthropic.com/v1/deployments \
    -H 'Content-Type: application/json' \
    -H 'anthropic-version: 2026-10-21' \
    -H 'anthropic-beta: managed-agents-2026-04-01' \
    -H "Authorization: Bearer $ANTHROPIC_API_KEY" \
    -d '{
          "agent": {
            "id": "agent_011CZkYpogX7uDKUyvBTophP",
            "type": "agent"
          },
          "environment_id": "env_011CZkZ9X2dpNyB7HsEFoRfW",
          "initial_events": [
            {
              "content": [
                {
                  "text": "Compile yesterday'\''s orders into report.md.",
                  "type": "text"
                }
              ],
              "type": "user.message"
            }
          ],
          "name": "Daily order report",
          "schedule": {
            "expression": "0 9 * * 1-5",
            "timezone": "America/Los_Angeles",
            "type": "cron"
          }
        }'
```

##### Response (200)

```json
{
  "id": "depl_011CZkZcDH3vPqd7xnEfwTai",
  "agent": {
    "id": "agent_011CZkYpogX7uDKUyvBTophP",
    "type": "agent",
    "version": 1
  },
  "archived_at": null,
  "async_tools": {
    "type": "disabled"
  },
  "created_at": "2026-03-15T10:00:00Z",
  "description": "Compiles yesterday's orders into a report every weekday morning.",
  "environment_id": "env_011CZkZ9X2dpNyB7HsEFoRfW",
  "initial_events": [
    {
      "content": [
        {
          "text": "Compile yesterday's orders into report.md.",
          "type": "text"
        }
      ],
      "type": "user.message"
    }
  ],
  "metadata": {},
  "name": "Daily order report",
  "paused_reason": null,
  "resources": [],
  "schedule": {
    "expression": "0 9 * * 1-5",
    "timezone": "America/Los_Angeles",
    "type": "cron",
    "last_run_at": "2026-03-16T16:00:09Z",
    "upcoming_runs_at": [
      "2026-03-17T16:00:00Z",
      "2026-03-18T16:00:00Z"
    ]
  },
  "status": "active",
  "type": "deployment",
  "updated_at": "2026-03-15T10:00:00Z",
  "vault_ids": [
    "vlt_011CZkZDLs7fYzm1hXNPeRjv"
  ],
  "budget": {
    "max_list_cost": {
      "amount": "2500",
      "currency": "USD"
    },
    "type": "limit"
  }
}
```

#### Example (Claude Platform on AWS)

```bash
curl https://aws-external-anthropic.$AWS_REGION.api.aws/v1/deployments \
    -H 'Content-Type: application/json' \
    -H 'anthropic-version: 2026-10-21' \
    -H 'anthropic-beta: managed-agents-2026-04-01' \
    --aws-sigv4 "aws:amz:$AWS_REGION:aws-external-anthropic" \
    --user "$AWS_ACCESS_KEY_ID:$AWS_SECRET_ACCESS_KEY" \
    -H "x-amz-security-token: $AWS_SESSION_TOKEN" \
    -H "anthropic-workspace-id: $ANTHROPIC_AWS_WORKSPACE_ID" \
    -d '{
          "agent": {
            "id": "agent_011CZkYpogX7uDKUyvBTophP",
            "type": "agent"
          },
          "environment_id": "env_011CZkZ9X2dpNyB7HsEFoRfW",
          "initial_events": [
            {
              "content": [
                {
                  "text": "Compile yesterday'\''s orders into report.md.",
                  "type": "text"
                }
              ],
              "type": "user.message"
            }
          ],
          "name": "Daily order report",
          "schedule": {
            "expression": "0 9 * * 1-5",
            "timezone": "America/Los_Angeles",
            "type": "cron"
          }
        }'
```

#### Example (Google Cloud, Anthropic managed)

```bash
curl https://claude.googleapis.com/v1/projects/$ANTHROPIC_GOOGLE_CLOUD_PROJECT/locations/global/workspaces/$ANTHROPIC_GOOGLE_CLOUD_WORKSPACE_ID/invoke/v1/deployments \
    -H 'Content-Type: application/json' \
    -H 'anthropic-version: 2026-10-21' \
    -H 'anthropic-beta: managed-agents-2026-04-01' \
    -H "Authorization: Bearer $(gcloud auth application-default print-access-token)" \
    -d '{
          "agent": {
            "id": "agent_011CZkYpogX7uDKUyvBTophP",
            "type": "agent"
          },
          "environment_id": "env_011CZkZ9X2dpNyB7HsEFoRfW",
          "initial_events": [
            {
              "content": [
                {
                  "text": "Compile yesterday'\''s orders into report.md.",
                  "type": "text"
                }
              ],
              "type": "user.message"
            }
          ],
          "name": "Daily order report",
          "schedule": {
            "expression": "0 9 * * 1-5",
            "timezone": "America/Los_Angeles",
            "type": "cron"
          }
        }'
```

### List Deployments

**GET** `/v1/deployments`

List Deployments

#### Query parameters

- `agent_id: optional string`

  Filter by agent ID.

- `"created_at[gte]": optional string`

  Return deployments created at or after this time (inclusive).

  format: date-time

- `"created_at[lte]": optional string`

  Return deployments created at or before this time (inclusive).

  format: date-time

- `include_archived: optional boolean`

  When true, includes archived deployments. Default: false (exclude archived).

- `limit: optional number`

  Maximum results per page. Default 20, maximum 100.

  format: int32, maximum: 100

- `page: optional string`

  Opaque pagination cursor.

- `status: optional BetaManagedAgentsDeploymentStatus`

  Filter by status: `active` or `paused`. Omit for both. To include archived deployments, use `include_archived` instead; the two cannot be combined.

  - `"active"`

    The deployment is active and can run sessions. Archived deployments also report this status; check `archived_at` to distinguish them.

  - `"paused"`

    The deployment is paused. Autonomous triggers are suppressed; manual runs are still permitted.

#### Headers

- `"anthropic-version": optional string`

  The version of the Claude API you want to use.

  Read more about versioning and our version history [here](https://platform.claude.com/docs/en/api/versioning?sdk=http).

- `"anthropic-beta": optional array of AnthropicBeta`

  This endpoint is in beta: requests must send `managed-agents-2026-04-01` in this header.

  - `string`

  - `"computer-use-2024-10-22"`

  - `"computer-use-2025-01-24"`

  - `"output-128k-2025-02-19"`

  - `"mcp-client-2025-04-04"`

  - `"mcp-client-2025-11-20"`

  - `"dev-full-thinking-2025-05-14"`

  - `"interleaved-thinking-2025-05-14"`

  - `"code-execution-2025-05-22"`

  - `"context-1m-2025-08-07"`

  - `"context-management-2025-06-27"`

  - `"model-context-window-exceeded-2025-08-26"`

  - `"fast-mode-2026-02-01"`

  - `"output-300k-2026-03-24"`

  - `"user-profiles-2026-03-24"`

  - `"user-profiles-2026-08-18"`

  - `"user-profiles-2026-09-04"`

  - `"advisor-tool-2026-03-01"`

  - `"managed-agents-2026-04-01"`

  - `"dreaming-2026-04-21"`

  - `"thinking-token-count-2026-05-13"`

  - `"server-side-fallback-2026-06-01"`

  - `"server-side-fallback-2026-07-01"`

  - `"fallback-credit-2026-06-01"`

  - `"fallback-credit-2026-07-01"`

  - `"agent-memory-2026-07-22"`

  - `"mid-conversation-tool-changes-2026-07-01"`

  - `"compact-2026-01-12"`

  - `"computer-use-2025-11-24"`

  - `"mcp-tunnels-2026-06-22"`

  - `"structured-outputs-2025-11-13"`

  - `"task-budgets-2026-03-13"`

  - `"thinking-display-updates-2026-08-18"`

  - `"mid-conversation-output-config-2026-07-01"`

  - `"thinking-binding-controls-2026-08-01"`

  - `"mid-conversation-system-clear-at-2026-08-21"`

  - `"compact-2026-09-04"`

  - `"inline-tools-2026-09-15"`

  - `"mcp-client-2026-09-15"`

  - `"ce-plugins-2026-09-01"`

  - `"spend-limit-reads-2026-09-26"`

  - `"telemetry-destinations-2026-08-11"`

  - `"webhooks-2026-10-07"`

  - `"admin-user-sign-out-2026-10-08"`

  - `"message-threads-2026-08-12"`

  - `"analytics-usage-cost-2026-08-24"`

  - `"experimental-claude-tag-2026-10-21"`

  - `"admin-ip-allowlist-2026-10-22"`

  - `"ce-claude-code-managed-settings-2026-10-06"`

  - `"ce-connectors-2026-09-16"`

  - `"ce-project-tags-2026-10-09"`

  - `"efs-2026-10-01"`

  - `"google-managed-data-controls-2026-09-01"`

  - `"mcp-client-2026-11-21"`

  - `"platform-efs-attestation-2026-11-05"`

  - `"resumption-2026-10-08"`

  - `"thinking-display-titles-2026-12-01"`

  - `"user-profiles-billing-2026-10-01"`

- `"anthropic-workspace-id": optional string`

  Optional header to select the Workspace for this request. The value is a Workspace ID (for example, `wrkspc_011CZkZaBF1tNoB5wlCeusgy`).

  Only needed for credentials that can act on more than one Workspace. A credential that belongs to a specific Workspace may omit it; if sent, it must match that Workspace.

#### Returns

- `data: array of BetaManagedAgentsDeployment`

  List of deployments.

  - `type: "deployment"`

  - `id: string`

    Unique identifier for this deployment.

  - `agent: BetaManagedAgentsAgentReference`

    Reference to the agent this deployment runs, resolved to a concrete version.

    - `type: "agent"`

    - `id: string`

    - `version: number`

      format: int32

  - `archived_at: string or null`

    Time the deployment was archived. Null if not archived.

    format: date-time

  - `async_tools: BetaManagedAgentsSessionAsyncTools`

    Whether the agent can keep working and respond to messages while its tool calls run. Applies to each session created from this deployment.

    - `BetaManagedAgentsSessionAsyncToolsEnabled object`

      The agent can keep working while its tool calls run.

      - `type: "enabled"`

    - `BetaManagedAgentsSessionAsyncToolsDisabled object`

      The agent waits for the results of its tool calls before resuming work.

      - `type: "disabled"`

  - `created_at: string`

    Time the deployment was created.

    format: date-time

  - `description: string or null`

    Description of what the deployment does.

  - `environment_id: string`

    ID of the `environment` where sessions run.

  - `initial_events: array of BetaManagedAgentsDeploymentInitialEvent`

    Events sent to each session immediately after creation.

    - `BetaManagedAgentsDeploymentUserMessageEvent object`

      A user message sent to the session.

      - `type: "user.message"`

      - `content: array of BetaManagedAgentsTextBlock or BetaManagedAgentsImageBlock or BetaManagedAgentsDocumentBlock or BetaManagedAgentsRedactedBlock`

        Array of content blocks for the user message.

        - `BetaManagedAgentsTextBlock object`

          Regular text content.

          - `type: "text"`

          - `text: string`

            The text content.

            minLength: 1

        - `BetaManagedAgentsImageBlock object`

          Image content specified directly as base64 data or as a reference via a URL.

          - `type: "image"`

          - `source: BetaManagedAgentsBase64ImageSource or BetaManagedAgentsURLImageSource or BetaManagedAgentsFileImageSource`

            The source of the image data.

            - `BetaManagedAgentsBase64ImageSource object`

              Base64-encoded image data.

              - `type: "base64"`

              - `data: string`

                Base64-encoded image data.

                minLength: 1

              - `media_type: string`

                MIME type of the image (e.g., "image/png", "image/jpeg", "image/gif", "image/webp").

                minLength: 1

            - `BetaManagedAgentsURLImageSource object`

              Image referenced by URL.

              - `type: "url"`

              - `url: string`

                URL of the image to fetch.

                minLength: 1

            - `BetaManagedAgentsFileImageSource object`

              Image referenced by file ID.

              - `type: "file"`

              - `file_id: string`

                ID of a previously uploaded file.

                minLength: 1

        - `BetaManagedAgentsDocumentBlock object`

          Document content, either specified directly as base64 data, as text, or as a reference via a URL.

          - `type: "document"`

          - `source: BetaManagedAgentsBase64DocumentSource or BetaManagedAgentsPlainTextDocumentSource or BetaManagedAgentsURLDocumentSource or BetaManagedAgentsFileDocumentSource`

            The source of the document data.

            - `BetaManagedAgentsBase64DocumentSource object`

              Base64-encoded document data.

              - `type: "base64"`

              - `data: string`

                Base64-encoded document data.

                minLength: 1

              - `media_type: string`

                MIME type of the document (e.g., "application/pdf").

                minLength: 1

            - `BetaManagedAgentsPlainTextDocumentSource object`

              Plain text document content.

              - `type: "text"`

              - `data: string`

                The plain text content.

                minLength: 1

              - `media_type: "text/plain"`

                MIME type of the text content. Must be "text/plain".

            - `BetaManagedAgentsURLDocumentSource object`

              Document referenced by URL.

              - `type: "url"`

              - `url: string`

                URL of the document to fetch.

                minLength: 1

            - `BetaManagedAgentsFileDocumentSource object`

              Document referenced by file ID.

              - `type: "file"`

              - `file_id: string`

                ID of a previously uploaded file.

                minLength: 1

          - `context: optional string or null`

            Additional context about the document for the model.

          - `title: optional string or null`

            The title of the document.

        - `BetaManagedAgentsRedactedBlock object`

          Placeholder for content withheld by Anthropic model policy.

          - `type: "redacted"`

    - `BetaManagedAgentsDeploymentUserDefineOutcomeEvent object`

      An outcome the agent should work toward. The agent begins work on receipt.

      - `type: "user.define_outcome"`

      - `description: string`

        What the agent should produce. This is the task specification.

      - `rubric: BetaManagedAgentsFileRubric or BetaManagedAgentsTextRubric`

        How to grade the outcome. Text or file reference.

        - `BetaManagedAgentsFileRubric object`

          Rubric referenced by a file uploaded via the Files API.

          - `type: "file"`

          - `file_id: string`

            ID of the rubric file.

        - `BetaManagedAgentsTextRubric object`

          Rubric content provided inline as text.

          - `type: "text"`

          - `content: string`

            Rubric content. Plain text or markdown — the grader treats it as freeform text.

      - `max_iterations: optional number or null`

        Eval→revision cycles before giving up. Default 3, max 20.

        format: int32

    - `BetaManagedAgentsDeploymentSystemMessageEvent object`

      Privileged context for the accompanying turn and all subsequent turns, appended to the session's system context as a `role: "system"` turn rather than replacing the top-level system prompt.

      - `type: "system.message"`

      - `content: array of BetaManagedAgentsSystemContentBlock`

        System content blocks to append. Text-only.

        - `type: "text"`

        - `text: string`

          The text content.

          minLength: 1

  - `metadata: map[string]`

    Arbitrary key-value metadata. Maximum 16 pairs.

  - `name: string`

    Human-readable name.

  - `paused_reason: BetaManagedAgentsDeploymentPausedReason or null`

    Why the deployment is `paused`. Non-null exactly when `status` is `paused`; null otherwise.

    - `BetaManagedAgentsManualDeploymentPausedReason object`

      The caller invoked the pause endpoint on the deployment.

      - `type: "manual"`

    - `BetaManagedAgentsErrorDeploymentPausedReason object`

      A scheduled fire recorded a failed run whose error auto-pauses the deployment.

      - `type: "error"`

      - `error: BetaManagedAgentsDeploymentPausedReasonErrorObject`

        The failed run's error.

        - `BetaManagedAgentsEnvironmentArchivedDeploymentPausedReasonErrorObject object`

          The deployment's environment was archived.

          - `type: "environment_archived_error"`

        - `BetaManagedAgentsAgentArchivedDeploymentPausedReasonErrorObject object`

          The deployment's agent was archived.

          - `type: "agent_archived_error"`

        - `BetaManagedAgentsEnvironmentNotFoundDeploymentPausedReasonErrorObject object`

          The deployment's environment no longer exists.

          - `type: "environment_not_found_error"`

        - `BetaManagedAgentsVaultNotFoundDeploymentPausedReasonErrorObject object`

          A vault referenced by the deployment no longer exists.

          - `type: "vault_not_found_error"`

        - `BetaManagedAgentsFileNotFoundDeploymentPausedReasonErrorObject object`

          A file resource referenced by the deployment no longer exists.

          - `type: "file_not_found_error"`

        - `BetaManagedAgentsSessionResourceNotFoundDeploymentPausedReasonErrorObject object`

          A referenced resource no longer exists and its kind was not reported.

          - `type: "session_resource_not_found_error"`

        - `BetaManagedAgentsWorkspaceArchivedDeploymentPausedReasonErrorObject object`

          The deployment's workspace was archived.

          - `type: "workspace_archived_error"`

        - `BetaManagedAgentsOrganizationDisabledDeploymentPausedReasonErrorObject object`

          The deployment's organization is disabled.

          - `type: "organization_disabled_error"`

        - `BetaManagedAgentsMemoryStoreArchivedDeploymentPausedReasonErrorObject object`

          A memory store referenced by the deployment is archived.

          - `type: "memory_store_archived_error"`

        - `BetaManagedAgentsSkillNotFoundDeploymentPausedReasonErrorObject object`

          A skill referenced by the deployment's agent no longer exists.

          - `type: "skill_not_found_error"`

        - `BetaManagedAgentsVaultArchivedDeploymentPausedReasonErrorObject object`

          A vault referenced by the deployment is archived.

          - `type: "vault_archived_error"`

        - `BetaManagedAgentsUnknownDeploymentPausedReasonErrorObject object`

          An unrecognized error auto-paused the deployment. A fallback variant; matches a run whose `error.type` is `unknown_error`.

          - `type: "unknown_error"`

        - `BetaManagedAgentsSelfHostedResourcesUnsupportedDeploymentPausedReasonErrorObject object`

          The deployment configures resources, but its environment is self-hosted and cannot mount them.

          - `type: "self_hosted_resources_unsupported_error"`

        - `BetaManagedAgentsMCPEgressBlockedDeploymentPausedReasonErrorObject object`

          An MCP server host used by the deployment's agent is blocked by the environment's network policy.

          - `type: "mcp_egress_blocked_error"`

  - `resources: array of BetaManagedAgentsSessionResourceConfig`

    Resources attached to sessions created from this deployment. Echoes the input minus write-only credentials.

    - `BetaManagedAgentsGitHubRepositoryResourceConfig object`

      A GitHub repository mounted into each session's container. The authorization token is write-only and never returned.

      - `type: "github_repository"`

      - `url: string`

        Github URL of the repository

      - `checkout: optional BetaManagedAgentsBranchCheckout or BetaManagedAgentsCommitCheckout or null`

        Branch or commit to check out. Defaults to the repository's default branch.

        - `BetaManagedAgentsBranchCheckout object`

          - `type: "branch"`

          - `name: string`

            Branch name to check out.

            minLength: 1, maxLength: 255

        - `BetaManagedAgentsCommitCheckout object`

          - `type: "commit"`

          - `sha: string`

            Full commit SHA to check out.

            minLength: 7, maxLength: 64, pattern: ^[0-9a-fA-F]+$

      - `mount_path: optional string or null`

        Mount path in the container. Defaults to `/workspace/<repo-name>`.

    - `BetaManagedAgentsFileResourceConfig object`

      A file mounted into each session's container.

      - `type: "file"`

      - `file_id: string`

        ID of a previously uploaded file.

      - `mount_path: optional string or null`

        Mount path in the container. Defaults to `/mnt/session/uploads/<file_id>`.

    - `BetaManagedAgentsMemoryStoreResourceConfig object`

      A memory store attached to each session created from this deployment.

      - `type: "memory_store"`

      - `memory_store_id: string`

        The memory store ID (memstore_...). Must belong to the caller's organization and workspace.

      - `access: optional "read_write" or "read_only" or null`

        Access mode for the mounted store. Defaults to `read_write`. `read_only` mounts the store as a read-only filesystem.

        - `"read_write"`

        - `"read_only"`

      - `instructions: optional string or null`

        Per-attachment guidance for the agent on how to use this store. Rendered into the memory section of the system prompt. Max 4096 chars.

  - `schedule: BetaManagedAgentsSchedule or null`

    Recurring cron schedule. Presence enables scheduled execution; null means manual-only. Includes computed timestamps (next fire times, last run) on the cron variant.

    - `type: "cron"`

    - `expression: string`

      5-field POSIX cron expression: minute hour day-of-month month day-of-week (e.g., "0 9 * * 1-5" for weekdays at 9am). Day-of-week is 0-7 where 0 and 7 both mean Sunday. Extended cron syntax - seconds or year fields, and the special characters L, W, #, and ? - is not supported, nor are predefined shortcuts (@daily).

      minLength: 1, maxLength: 256

    - `timezone: string`

      IANA timezone identifier (e.g., "America/Los_Angeles", "UTC").

      minLength: 1

    - `last_run_at: optional string or null`

      Time the most recent scheduled run actually started. Null until one completes; preserved after the deployment is archived. Manual runs do not update this.

      format: date-time

    - `upcoming_runs_at: optional array of string`

      Up to 5 timestamps of upcoming cron occurrences. Non-empty for active and paused deployments (reflects what the schedule would do if unpaused); empty once the deployment is archived (`archived_at` set). Each fire is offset by a small per-schedule jitter, so a run will actually start at or shortly after its listed time.

  - `status: BetaManagedAgentsDeploymentStatus`

    Computed status of the deployment: `active` or `paused`. Archived deployments report `active` with `archived_at` set.

    - `"active"`

      The deployment is active and can run sessions. Archived deployments also report this status; check `archived_at` to distinguish them.

    - `"paused"`

      The deployment is paused. Autonomous triggers are suppressed; manual runs are still permitted.

  - `updated_at: string`

    Time the deployment was last updated.

    format: date-time

  - `vault_ids: array of string`

    Vault IDs supplying stored credentials for sessions created from this deployment.

  - `budget: optional BetaManagedAgentsBudgetLimit or null`

    Spend ceiling stamped onto each session created from this deployment. Absent when no budget is set.

    - `type: "limit"`

    - `max_list_cost: BetaMonetaryAmount`

      Maximum list cost the session may accrue. List price is used regardless of any negotiated discount, so the cap fires at or before the actual charge.

      - `amount: string`

        Amount in minor units of the currency, as an integer decimal string with no leading zeros: "2500" is $25.00 and "50" is fifty cents. A string rather than a number so no float rounding is ever applied.

        maxLength: 19, pattern: ^(0|[1-9]\d*)$

      - `currency: BetaCurrency`

        Uppercase ISO-4217 currency code. `USD` is the only currency currently supported; the accepted set is closed and grows only when a new currency is priced.

- `next_page: optional string or null`

  Opaque cursor for the next page. Null when no more results.

#### Example

```bash
curl https://api.anthropic.com/v1/deployments \
    -H 'anthropic-version: 2026-10-21' \
    -H 'anthropic-beta: managed-agents-2026-04-01' \
    -H "Authorization: Bearer $ANTHROPIC_API_KEY"
```

##### Response (200)

```json
{
  "data": [
    {
      "id": "depl_011CZkZcDH3vPqd7xnEfwTai",
      "agent": {
        "id": "agent_011CZkYpogX7uDKUyvBTophP",
        "type": "agent",
        "version": 1
      },
      "archived_at": null,
      "async_tools": {
        "type": "disabled"
      },
      "created_at": "2026-03-15T10:00:00Z",
      "description": "Compiles yesterday's orders into a report every weekday morning.",
      "environment_id": "env_011CZkZ9X2dpNyB7HsEFoRfW",
      "initial_events": [
        {
          "content": [
            {
              "text": "Compile yesterday's orders into report.md.",
              "type": "text"
            }
          ],
          "type": "user.message"
        }
      ],
      "metadata": {},
      "name": "Daily order report",
      "paused_reason": null,
      "resources": [],
      "schedule": {
        "expression": "0 9 * * 1-5",
        "timezone": "America/Los_Angeles",
        "type": "cron",
        "last_run_at": "2026-03-16T16:00:09Z",
        "upcoming_runs_at": [
          "2026-03-17T16:00:00Z",
          "2026-03-18T16:00:00Z"
        ]
      },
      "status": "active",
      "type": "deployment",
      "updated_at": "2026-03-15T10:00:00Z",
      "vault_ids": [
        "vlt_011CZkZDLs7fYzm1hXNPeRjv"
      ],
      "budget": {
        "max_list_cost": {
          "amount": "2500",
          "currency": "USD"
        },
        "type": "limit"
      }
    }
  ],
  "next_page": "page_MjAyNS0wNS0xNFQwMDowMDowMFo="
}
```

#### Example (Claude Platform on AWS)

```bash
curl https://aws-external-anthropic.$AWS_REGION.api.aws/v1/deployments \
    -H 'anthropic-version: 2026-10-21' \
    -H 'anthropic-beta: managed-agents-2026-04-01' \
    --aws-sigv4 "aws:amz:$AWS_REGION:aws-external-anthropic" \
    --user "$AWS_ACCESS_KEY_ID:$AWS_SECRET_ACCESS_KEY" \
    -H "x-amz-security-token: $AWS_SESSION_TOKEN" \
    -H "anthropic-workspace-id: $ANTHROPIC_AWS_WORKSPACE_ID"
```

#### Example (Google Cloud, Anthropic managed)

```bash
curl https://claude.googleapis.com/v1/projects/$ANTHROPIC_GOOGLE_CLOUD_PROJECT/locations/global/workspaces/$ANTHROPIC_GOOGLE_CLOUD_WORKSPACE_ID/invoke/v1/deployments \
    -H 'anthropic-version: 2026-10-21' \
    -H 'anthropic-beta: managed-agents-2026-04-01' \
    -H "Authorization: Bearer $(gcloud auth application-default print-access-token)"
```

### Get Deployment

**GET** `/v1/deployments/{deployment_id}`

Get Deployment

#### Path parameters

- `deployment_id: string`

  Unique identifier of the deployment.

#### Headers

- `"anthropic-version": optional string`

  The version of the Claude API you want to use.

  Read more about versioning and our version history [here](https://platform.claude.com/docs/en/api/versioning?sdk=http).

- `"anthropic-beta": optional array of AnthropicBeta`

  This endpoint is in beta: requests must send `managed-agents-2026-04-01` in this header.

  - `string`

  - `"computer-use-2024-10-22"`

  - `"computer-use-2025-01-24"`

  - `"output-128k-2025-02-19"`

  - `"mcp-client-2025-04-04"`

  - `"mcp-client-2025-11-20"`

  - `"dev-full-thinking-2025-05-14"`

  - `"interleaved-thinking-2025-05-14"`

  - `"code-execution-2025-05-22"`

  - `"context-1m-2025-08-07"`

  - `"context-management-2025-06-27"`

  - `"model-context-window-exceeded-2025-08-26"`

  - `"fast-mode-2026-02-01"`

  - `"output-300k-2026-03-24"`

  - `"user-profiles-2026-03-24"`

  - `"user-profiles-2026-08-18"`

  - `"user-profiles-2026-09-04"`

  - `"advisor-tool-2026-03-01"`

  - `"managed-agents-2026-04-01"`

  - `"dreaming-2026-04-21"`

  - `"thinking-token-count-2026-05-13"`

  - `"server-side-fallback-2026-06-01"`

  - `"server-side-fallback-2026-07-01"`

  - `"fallback-credit-2026-06-01"`

  - `"fallback-credit-2026-07-01"`

  - `"agent-memory-2026-07-22"`

  - `"mid-conversation-tool-changes-2026-07-01"`

  - `"compact-2026-01-12"`

  - `"computer-use-2025-11-24"`

  - `"mcp-tunnels-2026-06-22"`

  - `"structured-outputs-2025-11-13"`

  - `"task-budgets-2026-03-13"`

  - `"thinking-display-updates-2026-08-18"`

  - `"mid-conversation-output-config-2026-07-01"`

  - `"thinking-binding-controls-2026-08-01"`

  - `"mid-conversation-system-clear-at-2026-08-21"`

  - `"compact-2026-09-04"`

  - `"inline-tools-2026-09-15"`

  - `"mcp-client-2026-09-15"`

  - `"ce-plugins-2026-09-01"`

  - `"spend-limit-reads-2026-09-26"`

  - `"telemetry-destinations-2026-08-11"`

  - `"webhooks-2026-10-07"`

  - `"admin-user-sign-out-2026-10-08"`

  - `"message-threads-2026-08-12"`

  - `"analytics-usage-cost-2026-08-24"`

  - `"experimental-claude-tag-2026-10-21"`

  - `"admin-ip-allowlist-2026-10-22"`

  - `"ce-claude-code-managed-settings-2026-10-06"`

  - `"ce-connectors-2026-09-16"`

  - `"ce-project-tags-2026-10-09"`

  - `"efs-2026-10-01"`

  - `"google-managed-data-controls-2026-09-01"`

  - `"mcp-client-2026-11-21"`

  - `"platform-efs-attestation-2026-11-05"`

  - `"resumption-2026-10-08"`

  - `"thinking-display-titles-2026-12-01"`

  - `"user-profiles-billing-2026-10-01"`

- `"anthropic-workspace-id": optional string`

  Optional header to select the Workspace for this request. The value is a Workspace ID (for example, `wrkspc_011CZkZaBF1tNoB5wlCeusgy`).

  Only needed for credentials that can act on more than one Workspace. A credential that belongs to a specific Workspace may omit it; if sent, it must match that Workspace.

#### Returns

- `BetaManagedAgentsDeployment object`

  A deployment is a configured instance of an agent — it binds the agent to everything needed to run it autonomously: an environment, credentials, initial events, and an optional schedule.

  - `type: "deployment"`

  - `id: string`

    Unique identifier for this deployment.

  - `agent: BetaManagedAgentsAgentReference`

    Reference to the agent this deployment runs, resolved to a concrete version.

    - `type: "agent"`

    - `id: string`

    - `version: number`

      format: int32

  - `archived_at: string or null`

    Time the deployment was archived. Null if not archived.

    format: date-time

  - `async_tools: BetaManagedAgentsSessionAsyncTools`

    Whether the agent can keep working and respond to messages while its tool calls run. Applies to each session created from this deployment.

    - `BetaManagedAgentsSessionAsyncToolsEnabled object`

      The agent can keep working while its tool calls run.

      - `type: "enabled"`

    - `BetaManagedAgentsSessionAsyncToolsDisabled object`

      The agent waits for the results of its tool calls before resuming work.

      - `type: "disabled"`

  - `created_at: string`

    Time the deployment was created.

    format: date-time

  - `description: string or null`

    Description of what the deployment does.

  - `environment_id: string`

    ID of the `environment` where sessions run.

  - `initial_events: array of BetaManagedAgentsDeploymentInitialEvent`

    Events sent to each session immediately after creation.

    - `BetaManagedAgentsDeploymentUserMessageEvent object`

      A user message sent to the session.

      - `type: "user.message"`

      - `content: array of BetaManagedAgentsTextBlock or BetaManagedAgentsImageBlock or BetaManagedAgentsDocumentBlock or BetaManagedAgentsRedactedBlock`

        Array of content blocks for the user message.

        - `BetaManagedAgentsTextBlock object`

          Regular text content.

          - `type: "text"`

          - `text: string`

            The text content.

            minLength: 1

        - `BetaManagedAgentsImageBlock object`

          Image content specified directly as base64 data or as a reference via a URL.

          - `type: "image"`

          - `source: BetaManagedAgentsBase64ImageSource or BetaManagedAgentsURLImageSource or BetaManagedAgentsFileImageSource`

            The source of the image data.

            - `BetaManagedAgentsBase64ImageSource object`

              Base64-encoded image data.

              - `type: "base64"`

              - `data: string`

                Base64-encoded image data.

                minLength: 1

              - `media_type: string`

                MIME type of the image (e.g., "image/png", "image/jpeg", "image/gif", "image/webp").

                minLength: 1

            - `BetaManagedAgentsURLImageSource object`

              Image referenced by URL.

              - `type: "url"`

              - `url: string`

                URL of the image to fetch.

                minLength: 1

            - `BetaManagedAgentsFileImageSource object`

              Image referenced by file ID.

              - `type: "file"`

              - `file_id: string`

                ID of a previously uploaded file.

                minLength: 1

        - `BetaManagedAgentsDocumentBlock object`

          Document content, either specified directly as base64 data, as text, or as a reference via a URL.

          - `type: "document"`

          - `source: BetaManagedAgentsBase64DocumentSource or BetaManagedAgentsPlainTextDocumentSource or BetaManagedAgentsURLDocumentSource or BetaManagedAgentsFileDocumentSource`

            The source of the document data.

            - `BetaManagedAgentsBase64DocumentSource object`

              Base64-encoded document data.

              - `type: "base64"`

              - `data: string`

                Base64-encoded document data.

                minLength: 1

              - `media_type: string`

                MIME type of the document (e.g., "application/pdf").

                minLength: 1

            - `BetaManagedAgentsPlainTextDocumentSource object`

              Plain text document content.

              - `type: "text"`

              - `data: string`

                The plain text content.

                minLength: 1

              - `media_type: "text/plain"`

                MIME type of the text content. Must be "text/plain".

            - `BetaManagedAgentsURLDocumentSource object`

              Document referenced by URL.

              - `type: "url"`

              - `url: string`

                URL of the document to fetch.

                minLength: 1

            - `BetaManagedAgentsFileDocumentSource object`

              Document referenced by file ID.

              - `type: "file"`

              - `file_id: string`

                ID of a previously uploaded file.

                minLength: 1

          - `context: optional string or null`

            Additional context about the document for the model.

          - `title: optional string or null`

            The title of the document.

        - `BetaManagedAgentsRedactedBlock object`

          Placeholder for content withheld by Anthropic model policy.

          - `type: "redacted"`

    - `BetaManagedAgentsDeploymentUserDefineOutcomeEvent object`

      An outcome the agent should work toward. The agent begins work on receipt.

      - `type: "user.define_outcome"`

      - `description: string`

        What the agent should produce. This is the task specification.

      - `rubric: BetaManagedAgentsFileRubric or BetaManagedAgentsTextRubric`

        How to grade the outcome. Text or file reference.

        - `BetaManagedAgentsFileRubric object`

          Rubric referenced by a file uploaded via the Files API.

          - `type: "file"`

          - `file_id: string`

            ID of the rubric file.

        - `BetaManagedAgentsTextRubric object`

          Rubric content provided inline as text.

          - `type: "text"`

          - `content: string`

            Rubric content. Plain text or markdown — the grader treats it as freeform text.

      - `max_iterations: optional number or null`

        Eval→revision cycles before giving up. Default 3, max 20.

        format: int32

    - `BetaManagedAgentsDeploymentSystemMessageEvent object`

      Privileged context for the accompanying turn and all subsequent turns, appended to the session's system context as a `role: "system"` turn rather than replacing the top-level system prompt.

      - `type: "system.message"`

      - `content: array of BetaManagedAgentsSystemContentBlock`

        System content blocks to append. Text-only.

        - `type: "text"`

        - `text: string`

          The text content.

          minLength: 1

  - `metadata: map[string]`

    Arbitrary key-value metadata. Maximum 16 pairs.

  - `name: string`

    Human-readable name.

  - `paused_reason: BetaManagedAgentsDeploymentPausedReason or null`

    Why the deployment is `paused`. Non-null exactly when `status` is `paused`; null otherwise.

    - `BetaManagedAgentsManualDeploymentPausedReason object`

      The caller invoked the pause endpoint on the deployment.

      - `type: "manual"`

    - `BetaManagedAgentsErrorDeploymentPausedReason object`

      A scheduled fire recorded a failed run whose error auto-pauses the deployment.

      - `type: "error"`

      - `error: BetaManagedAgentsDeploymentPausedReasonErrorObject`

        The failed run's error.

        - `BetaManagedAgentsEnvironmentArchivedDeploymentPausedReasonErrorObject object`

          The deployment's environment was archived.

          - `type: "environment_archived_error"`

        - `BetaManagedAgentsAgentArchivedDeploymentPausedReasonErrorObject object`

          The deployment's agent was archived.

          - `type: "agent_archived_error"`

        - `BetaManagedAgentsEnvironmentNotFoundDeploymentPausedReasonErrorObject object`

          The deployment's environment no longer exists.

          - `type: "environment_not_found_error"`

        - `BetaManagedAgentsVaultNotFoundDeploymentPausedReasonErrorObject object`

          A vault referenced by the deployment no longer exists.

          - `type: "vault_not_found_error"`

        - `BetaManagedAgentsFileNotFoundDeploymentPausedReasonErrorObject object`

          A file resource referenced by the deployment no longer exists.

          - `type: "file_not_found_error"`

        - `BetaManagedAgentsSessionResourceNotFoundDeploymentPausedReasonErrorObject object`

          A referenced resource no longer exists and its kind was not reported.

          - `type: "session_resource_not_found_error"`

        - `BetaManagedAgentsWorkspaceArchivedDeploymentPausedReasonErrorObject object`

          The deployment's workspace was archived.

          - `type: "workspace_archived_error"`

        - `BetaManagedAgentsOrganizationDisabledDeploymentPausedReasonErrorObject object`

          The deployment's organization is disabled.

          - `type: "organization_disabled_error"`

        - `BetaManagedAgentsMemoryStoreArchivedDeploymentPausedReasonErrorObject object`

          A memory store referenced by the deployment is archived.

          - `type: "memory_store_archived_error"`

        - `BetaManagedAgentsSkillNotFoundDeploymentPausedReasonErrorObject object`

          A skill referenced by the deployment's agent no longer exists.

          - `type: "skill_not_found_error"`

        - `BetaManagedAgentsVaultArchivedDeploymentPausedReasonErrorObject object`

          A vault referenced by the deployment is archived.

          - `type: "vault_archived_error"`

        - `BetaManagedAgentsUnknownDeploymentPausedReasonErrorObject object`

          An unrecognized error auto-paused the deployment. A fallback variant; matches a run whose `error.type` is `unknown_error`.

          - `type: "unknown_error"`

        - `BetaManagedAgentsSelfHostedResourcesUnsupportedDeploymentPausedReasonErrorObject object`

          The deployment configures resources, but its environment is self-hosted and cannot mount them.

          - `type: "self_hosted_resources_unsupported_error"`

        - `BetaManagedAgentsMCPEgressBlockedDeploymentPausedReasonErrorObject object`

          An MCP server host used by the deployment's agent is blocked by the environment's network policy.

          - `type: "mcp_egress_blocked_error"`

  - `resources: array of BetaManagedAgentsSessionResourceConfig`

    Resources attached to sessions created from this deployment. Echoes the input minus write-only credentials.

    - `BetaManagedAgentsGitHubRepositoryResourceConfig object`

      A GitHub repository mounted into each session's container. The authorization token is write-only and never returned.

      - `type: "github_repository"`

      - `url: string`

        Github URL of the repository

      - `checkout: optional BetaManagedAgentsBranchCheckout or BetaManagedAgentsCommitCheckout or null`

        Branch or commit to check out. Defaults to the repository's default branch.

        - `BetaManagedAgentsBranchCheckout object`

          - `type: "branch"`

          - `name: string`

            Branch name to check out.

            minLength: 1, maxLength: 255

        - `BetaManagedAgentsCommitCheckout object`

          - `type: "commit"`

          - `sha: string`

            Full commit SHA to check out.

            minLength: 7, maxLength: 64, pattern: ^[0-9a-fA-F]+$

      - `mount_path: optional string or null`

        Mount path in the container. Defaults to `/workspace/<repo-name>`.

    - `BetaManagedAgentsFileResourceConfig object`

      A file mounted into each session's container.

      - `type: "file"`

      - `file_id: string`

        ID of a previously uploaded file.

      - `mount_path: optional string or null`

        Mount path in the container. Defaults to `/mnt/session/uploads/<file_id>`.

    - `BetaManagedAgentsMemoryStoreResourceConfig object`

      A memory store attached to each session created from this deployment.

      - `type: "memory_store"`

      - `memory_store_id: string`

        The memory store ID (memstore_...). Must belong to the caller's organization and workspace.

      - `access: optional "read_write" or "read_only" or null`

        Access mode for the mounted store. Defaults to `read_write`. `read_only` mounts the store as a read-only filesystem.

        - `"read_write"`

        - `"read_only"`

      - `instructions: optional string or null`

        Per-attachment guidance for the agent on how to use this store. Rendered into the memory section of the system prompt. Max 4096 chars.

  - `schedule: BetaManagedAgentsSchedule or null`

    Recurring cron schedule. Presence enables scheduled execution; null means manual-only. Includes computed timestamps (next fire times, last run) on the cron variant.

    - `type: "cron"`

    - `expression: string`

      5-field POSIX cron expression: minute hour day-of-month month day-of-week (e.g., "0 9 * * 1-5" for weekdays at 9am). Day-of-week is 0-7 where 0 and 7 both mean Sunday. Extended cron syntax - seconds or year fields, and the special characters L, W, #, and ? - is not supported, nor are predefined shortcuts (@daily).

      minLength: 1, maxLength: 256

    - `timezone: string`

      IANA timezone identifier (e.g., "America/Los_Angeles", "UTC").

      minLength: 1

    - `last_run_at: optional string or null`

      Time the most recent scheduled run actually started. Null until one completes; preserved after the deployment is archived. Manual runs do not update this.

      format: date-time

    - `upcoming_runs_at: optional array of string`

      Up to 5 timestamps of upcoming cron occurrences. Non-empty for active and paused deployments (reflects what the schedule would do if unpaused); empty once the deployment is archived (`archived_at` set). Each fire is offset by a small per-schedule jitter, so a run will actually start at or shortly after its listed time.

  - `status: BetaManagedAgentsDeploymentStatus`

    Computed status of the deployment: `active` or `paused`. Archived deployments report `active` with `archived_at` set.

    - `"active"`

      The deployment is active and can run sessions. Archived deployments also report this status; check `archived_at` to distinguish them.

    - `"paused"`

      The deployment is paused. Autonomous triggers are suppressed; manual runs are still permitted.

  - `updated_at: string`

    Time the deployment was last updated.

    format: date-time

  - `vault_ids: array of string`

    Vault IDs supplying stored credentials for sessions created from this deployment.

  - `budget: optional BetaManagedAgentsBudgetLimit or null`

    Spend ceiling stamped onto each session created from this deployment. Absent when no budget is set.

    - `type: "limit"`

    - `max_list_cost: BetaMonetaryAmount`

      Maximum list cost the session may accrue. List price is used regardless of any negotiated discount, so the cap fires at or before the actual charge.

      - `amount: string`

        Amount in minor units of the currency, as an integer decimal string with no leading zeros: "2500" is $25.00 and "50" is fifty cents. A string rather than a number so no float rounding is ever applied.

        maxLength: 19, pattern: ^(0|[1-9]\d*)$

      - `currency: BetaCurrency`

        Uppercase ISO-4217 currency code. `USD` is the only currency currently supported; the accepted set is closed and grows only when a new currency is priced.

#### Example

```bash
curl https://api.anthropic.com/v1/deployments/$DEPLOYMENT_ID \
    -H 'anthropic-version: 2026-10-21' \
    -H 'anthropic-beta: managed-agents-2026-04-01' \
    -H "Authorization: Bearer $ANTHROPIC_API_KEY"
```

##### Response (200)

```json
{
  "id": "depl_011CZkZcDH3vPqd7xnEfwTai",
  "agent": {
    "id": "agent_011CZkYpogX7uDKUyvBTophP",
    "type": "agent",
    "version": 1
  },
  "archived_at": null,
  "async_tools": {
    "type": "disabled"
  },
  "created_at": "2026-03-15T10:00:00Z",
  "description": "Compiles yesterday's orders into a report every weekday morning.",
  "environment_id": "env_011CZkZ9X2dpNyB7HsEFoRfW",
  "initial_events": [
    {
      "content": [
        {
          "text": "Compile yesterday's orders into report.md.",
          "type": "text"
        }
      ],
      "type": "user.message"
    }
  ],
  "metadata": {},
  "name": "Daily order report",
  "paused_reason": null,
  "resources": [],
  "schedule": {
    "expression": "0 9 * * 1-5",
    "timezone": "America/Los_Angeles",
    "type": "cron",
    "last_run_at": "2026-03-16T16:00:09Z",
    "upcoming_runs_at": [
      "2026-03-17T16:00:00Z",
      "2026-03-18T16:00:00Z"
    ]
  },
  "status": "active",
  "type": "deployment",
  "updated_at": "2026-03-15T10:00:00Z",
  "vault_ids": [
    "vlt_011CZkZDLs7fYzm1hXNPeRjv"
  ],
  "budget": {
    "max_list_cost": {
      "amount": "2500",
      "currency": "USD"
    },
    "type": "limit"
  }
}
```

#### Example (Claude Platform on AWS)

```bash
curl https://aws-external-anthropic.$AWS_REGION.api.aws/v1/deployments/$DEPLOYMENT_ID \
    -H 'anthropic-version: 2026-10-21' \
    -H 'anthropic-beta: managed-agents-2026-04-01' \
    --aws-sigv4 "aws:amz:$AWS_REGION:aws-external-anthropic" \
    --user "$AWS_ACCESS_KEY_ID:$AWS_SECRET_ACCESS_KEY" \
    -H "x-amz-security-token: $AWS_SESSION_TOKEN" \
    -H "anthropic-workspace-id: $ANTHROPIC_AWS_WORKSPACE_ID"
```

#### Example (Google Cloud, Anthropic managed)

```bash
curl https://claude.googleapis.com/v1/projects/$ANTHROPIC_GOOGLE_CLOUD_PROJECT/locations/global/workspaces/$ANTHROPIC_GOOGLE_CLOUD_WORKSPACE_ID/invoke/v1/deployments/$DEPLOYMENT_ID \
    -H 'anthropic-version: 2026-10-21' \
    -H 'anthropic-beta: managed-agents-2026-04-01' \
    -H "Authorization: Bearer $(gcloud auth application-default print-access-token)"
```

### Update Deployment

**POST** `/v1/deployments/{deployment_id}`

Update Deployment

#### Path parameters

- `deployment_id: string`

  Unique identifier of the deployment to update.

#### Headers

- `"anthropic-version": optional string`

  The version of the Claude API you want to use.

  Read more about versioning and our version history [here](https://platform.claude.com/docs/en/api/versioning?sdk=http).

- `"anthropic-beta": optional array of AnthropicBeta`

  This endpoint is in beta: requests must send `managed-agents-2026-04-01` in this header.

  - `string`

  - `"computer-use-2024-10-22"`

  - `"computer-use-2025-01-24"`

  - `"output-128k-2025-02-19"`

  - `"mcp-client-2025-04-04"`

  - `"mcp-client-2025-11-20"`

  - `"dev-full-thinking-2025-05-14"`

  - `"interleaved-thinking-2025-05-14"`

  - `"code-execution-2025-05-22"`

  - `"context-1m-2025-08-07"`

  - `"context-management-2025-06-27"`

  - `"model-context-window-exceeded-2025-08-26"`

  - `"fast-mode-2026-02-01"`

  - `"output-300k-2026-03-24"`

  - `"user-profiles-2026-03-24"`

  - `"user-profiles-2026-08-18"`

  - `"user-profiles-2026-09-04"`

  - `"advisor-tool-2026-03-01"`

  - `"managed-agents-2026-04-01"`

  - `"dreaming-2026-04-21"`

  - `"thinking-token-count-2026-05-13"`

  - `"server-side-fallback-2026-06-01"`

  - `"server-side-fallback-2026-07-01"`

  - `"fallback-credit-2026-06-01"`

  - `"fallback-credit-2026-07-01"`

  - `"agent-memory-2026-07-22"`

  - `"mid-conversation-tool-changes-2026-07-01"`

  - `"compact-2026-01-12"`

  - `"computer-use-2025-11-24"`

  - `"mcp-tunnels-2026-06-22"`

  - `"structured-outputs-2025-11-13"`

  - `"task-budgets-2026-03-13"`

  - `"thinking-display-updates-2026-08-18"`

  - `"mid-conversation-output-config-2026-07-01"`

  - `"thinking-binding-controls-2026-08-01"`

  - `"mid-conversation-system-clear-at-2026-08-21"`

  - `"compact-2026-09-04"`

  - `"inline-tools-2026-09-15"`

  - `"mcp-client-2026-09-15"`

  - `"ce-plugins-2026-09-01"`

  - `"spend-limit-reads-2026-09-26"`

  - `"telemetry-destinations-2026-08-11"`

  - `"webhooks-2026-10-07"`

  - `"admin-user-sign-out-2026-10-08"`

  - `"message-threads-2026-08-12"`

  - `"analytics-usage-cost-2026-08-24"`

  - `"experimental-claude-tag-2026-10-21"`

  - `"admin-ip-allowlist-2026-10-22"`

  - `"ce-claude-code-managed-settings-2026-10-06"`

  - `"ce-connectors-2026-09-16"`

  - `"ce-project-tags-2026-10-09"`

  - `"efs-2026-10-01"`

  - `"google-managed-data-controls-2026-09-01"`

  - `"mcp-client-2026-11-21"`

  - `"platform-efs-attestation-2026-11-05"`

  - `"resumption-2026-10-08"`

  - `"thinking-display-titles-2026-12-01"`

  - `"user-profiles-billing-2026-10-01"`

- `"anthropic-workspace-id": optional string`

  Optional header to select the Workspace for this request. The value is a Workspace ID (for example, `wrkspc_011CZkZaBF1tNoB5wlCeusgy`).

  Only needed for credentials that can act on more than one Workspace. A credential that belongs to a specific Workspace may omit it; if sent, it must match that Workspace.

#### Body parameters

- `agent: optional string or BetaManagedAgentsAgentParams`

  Agent to deploy. Accepts the `agent` ID string, which re-pins to the latest version, or an `agent` object with both id and version specified. Omit to preserve. Cannot be cleared.

  - `string`

  - `BetaManagedAgentsAgentParams object`

    Specification for an Agent. Provide a specific `version` or use the short-form `agent="agent_id"` for the most recent version

    - `type: "agent"`

    - `id: string`

      The `agent` ID.

      minLength: 1, maxLength: 128

    - `version: optional number`

      The specific `agent` version to use. Omit to use the latest version. Must be at least 1 if specified.

      format: int32

- `async_tools: optional BetaManagedAgentsSessionAsyncToolsParams`

  Whether the agent in future sessions can keep working and respond to messages while its tool calls run. With `enabled`, the request gets a 400 if a model that the agent can use does not support async tools. Omit to preserve; cannot be null. Applies from the next run.

  - `BetaManagedAgentsSessionAsyncToolsEnabledParams object`

    The agent can keep working while its tool calls run.

    - `type: "enabled"`

  - `BetaManagedAgentsSessionAsyncToolsDisabledParams object`

    The agent waits for the results of its tool calls before resuming work.

    - `type: "disabled"`

- `budget: optional BetaManagedAgentsBudgetLimit or null`

  Spend ceiling for future sessions. Full replacement. Omit to preserve; send null to clear (sessions created afterwards are uncapped). The deployment agent's model must have a public list price, or the request is rejected; a multiagent roster is re-validated in full when each fire copies the cap, which fails closed the same way.

  - `type: "limit"`

  - `max_list_cost: BetaMonetaryAmount`

    Maximum list cost the session may accrue. List price is used regardless of any negotiated discount, so the cap fires at or before the actual charge.

    - `amount: string`

      Amount in minor units of the currency, as an integer decimal string with no leading zeros: "2500" is $25.00 and "50" is fifty cents. A string rather than a number so no float rounding is ever applied.

      maxLength: 19, pattern: ^(0|[1-9]\d*)$

    - `currency: BetaCurrency`

      Uppercase ISO-4217 currency code. `USD` is the only currency currently supported; the accepted set is closed and grows only when a new currency is priced.

- `description: optional string or null`

  Description. Omit to preserve; send empty string or null to clear.

  maxLength: 2048

- `environment_id: optional string`

  ID of the `environment` where sessions run. Omit to preserve. Cannot be cleared.

  maxLength: 128

- `initial_events: optional array of BetaManagedAgentsDeploymentInitialEventParams`

  Initial events. Full replacement. Omit to preserve. Cannot be cleared. At least 1, maximum 50.

  - `BetaManagedAgentsUserMessageEventParams object`

    Parameters for sending a user message to the session.

    - `type: "user.message"`

    - `content: array of BetaManagedAgentsTextBlock or BetaManagedAgentsImageBlock or BetaManagedAgentsDocumentBlock or BetaManagedAgentsRedactedBlock`

      Array of content blocks for the user message.

      - `BetaManagedAgentsTextBlock object`

        Regular text content.

        - `type: "text"`

        - `text: string`

          The text content.

          minLength: 1

      - `BetaManagedAgentsImageBlock object`

        Image content specified directly as base64 data or as a reference via a URL.

        - `type: "image"`

        - `source: BetaManagedAgentsBase64ImageSource or BetaManagedAgentsURLImageSource or BetaManagedAgentsFileImageSource`

          The source of the image data.

          - `BetaManagedAgentsBase64ImageSource object`

            Base64-encoded image data.

            - `type: "base64"`

            - `data: string`

              Base64-encoded image data.

              minLength: 1

            - `media_type: string`

              MIME type of the image (e.g., "image/png", "image/jpeg", "image/gif", "image/webp").

              minLength: 1

          - `BetaManagedAgentsURLImageSource object`

            Image referenced by URL.

            - `type: "url"`

            - `url: string`

              URL of the image to fetch.

              minLength: 1

          - `BetaManagedAgentsFileImageSource object`

            Image referenced by file ID.

            - `type: "file"`

            - `file_id: string`

              ID of a previously uploaded file.

              minLength: 1

      - `BetaManagedAgentsDocumentBlock object`

        Document content, either specified directly as base64 data, as text, or as a reference via a URL.

        - `type: "document"`

        - `source: BetaManagedAgentsBase64DocumentSource or BetaManagedAgentsPlainTextDocumentSource or BetaManagedAgentsURLDocumentSource or BetaManagedAgentsFileDocumentSource`

          The source of the document data.

          - `BetaManagedAgentsBase64DocumentSource object`

            Base64-encoded document data.

            - `type: "base64"`

            - `data: string`

              Base64-encoded document data.

              minLength: 1

            - `media_type: string`

              MIME type of the document (e.g., "application/pdf").

              minLength: 1

          - `BetaManagedAgentsPlainTextDocumentSource object`

            Plain text document content.

            - `type: "text"`

            - `data: string`

              The plain text content.

              minLength: 1

            - `media_type: "text/plain"`

              MIME type of the text content. Must be "text/plain".

          - `BetaManagedAgentsURLDocumentSource object`

            Document referenced by URL.

            - `type: "url"`

            - `url: string`

              URL of the document to fetch.

              minLength: 1

          - `BetaManagedAgentsFileDocumentSource object`

            Document referenced by file ID.

            - `type: "file"`

            - `file_id: string`

              ID of a previously uploaded file.

              minLength: 1

        - `context: optional string or null`

          Additional context about the document for the model.

        - `title: optional string or null`

          The title of the document.

      - `BetaManagedAgentsRedactedBlock object`

        Placeholder for content withheld by Anthropic model policy.

        - `type: "redacted"`

  - `BetaManagedAgentsUserDefineOutcomeEventParams object`

    Parameters for defining an outcome the agent should work toward. The agent begins work on receipt.

    - `type: "user.define_outcome"`

    - `description: string`

      What the agent should produce. This is the task specification.

    - `rubric: BetaManagedAgentsFileRubricParams or BetaManagedAgentsTextRubricParams`

      How to grade the outcome. Text or file reference.

      - `BetaManagedAgentsFileRubricParams object`

        Rubric referenced by a file uploaded via the Files API.

        - `type: "file"`

        - `file_id: string`

          ID of the rubric file.

      - `BetaManagedAgentsTextRubricParams object`

        Rubric content provided inline as text.

        - `type: "text"`

        - `content: string`

          Rubric content. Plain text or markdown — the grader treats it as freeform text. Maximum 262144 characters.

          maxLength: 262144

    - `max_iterations: optional number or null`

      Eval→revision cycles before giving up. Default 3, max 20.

      format: int32

  - `BetaManagedAgentsSystemMessageEventParams object`

    Privileged context for the accompanying turn and all subsequent turns, appended to the session's system context as a `role: "system"` turn rather than replacing the top-level system prompt. At most one per request: it must be the final event and immediately follow the `user.message`, `user.tool_result`, or `user.custom_tool_result` it accompanies. Only supported on models that accept mid-conversation system messages.

    - `type: "system.message"`

    - `content: array of BetaManagedAgentsSystemContentBlock`

      System content blocks to append. Text-only.

      - `type: "text"`

      - `text: string`

        The text content.

        minLength: 1

- `metadata: optional map[string] or null`

  Metadata patch. Set a key to a string to upsert it, or to null to delete it. Omit the field to preserve. The stored bag is limited to 16 keys (up to 64 chars each) with values up to 512 chars.

- `name: optional string`

  Human-readable name. Must be non-empty. Omit to preserve. Cannot be cleared.

  maxLength: 256

- `resources: optional array of BetaManagedAgentsGitHubRepositoryResourceParams or BetaManagedAgentsFileResourceParams or BetaManagedAgentsMemoryStoreResourceParam or null`

  Session resources. Full replacement. Omit to preserve; send empty array or null to clear. Maximum 500.

  - `BetaManagedAgentsGitHubRepositoryResourceParams object`

    Mount a GitHub repository into the session's container.

    - `type: "github_repository"`

    - `url: string`

      Github URL of the repository

      minLength: 1, maxLength: 2048

    - `authorization_token: optional string`

      GitHub authorization token used to clone the repository. Required for private repositories; optional for public ones.

      minLength: 1, maxLength: 4096

    - `checkout: optional BetaManagedAgentsBranchCheckout or BetaManagedAgentsCommitCheckout or null`

      Branch or commit to check out. Defaults to the repository's default branch.

      - `BetaManagedAgentsBranchCheckout object`

        - `type: "branch"`

        - `name: string`

          Branch name to check out.

          minLength: 1, maxLength: 255

      - `BetaManagedAgentsCommitCheckout object`

        - `type: "commit"`

        - `sha: string`

          Full commit SHA to check out.

          minLength: 7, maxLength: 64, pattern: ^[0-9a-fA-F]+$

    - `mount_path: optional string or null`

      Mount path in the container. Defaults to `/workspace/<repo-name>`.

      minLength: 1, maxLength: 4096

  - `BetaManagedAgentsFileResourceParams object`

    Mount a file uploaded via the Files API into the session.

    - `type: "file"`

    - `file_id: string`

      ID of a previously uploaded file.

      minLength: 1, maxLength: 128

    - `mount_path: optional string or null`

      Mount path in the container. Defaults to `/mnt/session/uploads/<file_id>`.

      minLength: 1, maxLength: 4096

  - `BetaManagedAgentsMemoryStoreResourceParam object`

    Parameters for attaching a memory store to an agent session.

    - `type: "memory_store"`

    - `memory_store_id: string`

      The memory store ID (memstore_...). Must belong to the caller's organization and workspace.

      pattern: ^memstore_[a-zA-Z0-9_]+$

    - `access: optional "read_write" or "read_only" or null`

      Access mode for the mounted store. Defaults to read_write. read_only mounts the store as a read-only filesystem.

      - `"read_write"`

      - `"read_only"`

    - `instructions: optional string or null`

      Per-attachment guidance for the agent on how to use this store. Rendered into the memory section of the system prompt. Max 4096 chars.

      maxLength: 4096

- `schedule: optional BetaManagedAgentsScheduleParams or null`

  Cron schedule. Full replacement. Omit to preserve; send null to clear (revert to manual-only).

  - `type: "cron"`

  - `expression: string`

    5-field POSIX cron expression: minute hour day-of-month month day-of-week (e.g., "0 9 * * 1-5" for weekdays at 9am). Day-of-week is 0-7 where 0 and 7 both mean Sunday. Extended cron syntax - seconds or year fields, and the special characters L, W, #, and ? - is not supported, nor are predefined shortcuts (@daily).

    minLength: 1, maxLength: 256

  - `timezone: string`

    Required. IANA timezone identifier (e.g., "America/Los_Angeles", "UTC"). Validated against the IANA timezone database.

    minLength: 1

- `vault_ids: optional array of string or null`

  Vault IDs. Full replacement. Omit to preserve; send empty array or null to clear. Maximum 50.

#### Returns

- `BetaManagedAgentsDeployment object`

  A deployment is a configured instance of an agent — it binds the agent to everything needed to run it autonomously: an environment, credentials, initial events, and an optional schedule.

  - `type: "deployment"`

  - `id: string`

    Unique identifier for this deployment.

  - `agent: BetaManagedAgentsAgentReference`

    Reference to the agent this deployment runs, resolved to a concrete version.

    - `type: "agent"`

    - `id: string`

    - `version: number`

      format: int32

  - `archived_at: string or null`

    Time the deployment was archived. Null if not archived.

    format: date-time

  - `async_tools: BetaManagedAgentsSessionAsyncTools`

    Whether the agent can keep working and respond to messages while its tool calls run. Applies to each session created from this deployment.

    - `BetaManagedAgentsSessionAsyncToolsEnabled object`

      The agent can keep working while its tool calls run.

      - `type: "enabled"`

    - `BetaManagedAgentsSessionAsyncToolsDisabled object`

      The agent waits for the results of its tool calls before resuming work.

      - `type: "disabled"`

  - `created_at: string`

    Time the deployment was created.

    format: date-time

  - `description: string or null`

    Description of what the deployment does.

  - `environment_id: string`

    ID of the `environment` where sessions run.

  - `initial_events: array of BetaManagedAgentsDeploymentInitialEvent`

    Events sent to each session immediately after creation.

    - `BetaManagedAgentsDeploymentUserMessageEvent object`

      A user message sent to the session.

      - `type: "user.message"`

      - `content: array of BetaManagedAgentsTextBlock or BetaManagedAgentsImageBlock or BetaManagedAgentsDocumentBlock or BetaManagedAgentsRedactedBlock`

        Array of content blocks for the user message.

        - `BetaManagedAgentsTextBlock object`

          Regular text content.

          - `type: "text"`

          - `text: string`

            The text content.

            minLength: 1

        - `BetaManagedAgentsImageBlock object`

          Image content specified directly as base64 data or as a reference via a URL.

          - `type: "image"`

          - `source: BetaManagedAgentsBase64ImageSource or BetaManagedAgentsURLImageSource or BetaManagedAgentsFileImageSource`

            The source of the image data.

            - `BetaManagedAgentsBase64ImageSource object`

              Base64-encoded image data.

              - `type: "base64"`

              - `data: string`

                Base64-encoded image data.

                minLength: 1

              - `media_type: string`

                MIME type of the image (e.g., "image/png", "image/jpeg", "image/gif", "image/webp").

                minLength: 1

            - `BetaManagedAgentsURLImageSource object`

              Image referenced by URL.

              - `type: "url"`

              - `url: string`

                URL of the image to fetch.

                minLength: 1

            - `BetaManagedAgentsFileImageSource object`

              Image referenced by file ID.

              - `type: "file"`

              - `file_id: string`

                ID of a previously uploaded file.

                minLength: 1

        - `BetaManagedAgentsDocumentBlock object`

          Document content, either specified directly as base64 data, as text, or as a reference via a URL.

          - `type: "document"`

          - `source: BetaManagedAgentsBase64DocumentSource or BetaManagedAgentsPlainTextDocumentSource or BetaManagedAgentsURLDocumentSource or BetaManagedAgentsFileDocumentSource`

            The source of the document data.

            - `BetaManagedAgentsBase64DocumentSource object`

              Base64-encoded document data.

              - `type: "base64"`

              - `data: string`

                Base64-encoded document data.

                minLength: 1

              - `media_type: string`

                MIME type of the document (e.g., "application/pdf").

                minLength: 1

            - `BetaManagedAgentsPlainTextDocumentSource object`

              Plain text document content.

              - `type: "text"`

              - `data: string`

                The plain text content.

                minLength: 1

              - `media_type: "text/plain"`

                MIME type of the text content. Must be "text/plain".

            - `BetaManagedAgentsURLDocumentSource object`

              Document referenced by URL.

              - `type: "url"`

              - `url: string`

                URL of the document to fetch.

                minLength: 1

            - `BetaManagedAgentsFileDocumentSource object`

              Document referenced by file ID.

              - `type: "file"`

              - `file_id: string`

                ID of a previously uploaded file.

                minLength: 1

          - `context: optional string or null`

            Additional context about the document for the model.

          - `title: optional string or null`

            The title of the document.

        - `BetaManagedAgentsRedactedBlock object`

          Placeholder for content withheld by Anthropic model policy.

          - `type: "redacted"`

    - `BetaManagedAgentsDeploymentUserDefineOutcomeEvent object`

      An outcome the agent should work toward. The agent begins work on receipt.

      - `type: "user.define_outcome"`

      - `description: string`

        What the agent should produce. This is the task specification.

      - `rubric: BetaManagedAgentsFileRubric or BetaManagedAgentsTextRubric`

        How to grade the outcome. Text or file reference.

        - `BetaManagedAgentsFileRubric object`

          Rubric referenced by a file uploaded via the Files API.

          - `type: "file"`

          - `file_id: string`

            ID of the rubric file.

        - `BetaManagedAgentsTextRubric object`

          Rubric content provided inline as text.

          - `type: "text"`

          - `content: string`

            Rubric content. Plain text or markdown — the grader treats it as freeform text.

      - `max_iterations: optional number or null`

        Eval→revision cycles before giving up. Default 3, max 20.

        format: int32

    - `BetaManagedAgentsDeploymentSystemMessageEvent object`

      Privileged context for the accompanying turn and all subsequent turns, appended to the session's system context as a `role: "system"` turn rather than replacing the top-level system prompt.

      - `type: "system.message"`

      - `content: array of BetaManagedAgentsSystemContentBlock`

        System content blocks to append. Text-only.

        - `type: "text"`

        - `text: string`

          The text content.

          minLength: 1

  - `metadata: map[string]`

    Arbitrary key-value metadata. Maximum 16 pairs.

  - `name: string`

    Human-readable name.

  - `paused_reason: BetaManagedAgentsDeploymentPausedReason or null`

    Why the deployment is `paused`. Non-null exactly when `status` is `paused`; null otherwise.

    - `BetaManagedAgentsManualDeploymentPausedReason object`

      The caller invoked the pause endpoint on the deployment.

      - `type: "manual"`

    - `BetaManagedAgentsErrorDeploymentPausedReason object`

      A scheduled fire recorded a failed run whose error auto-pauses the deployment.

      - `type: "error"`

      - `error: BetaManagedAgentsDeploymentPausedReasonErrorObject`

        The failed run's error.

        - `BetaManagedAgentsEnvironmentArchivedDeploymentPausedReasonErrorObject object`

          The deployment's environment was archived.

          - `type: "environment_archived_error"`

        - `BetaManagedAgentsAgentArchivedDeploymentPausedReasonErrorObject object`

          The deployment's agent was archived.

          - `type: "agent_archived_error"`

        - `BetaManagedAgentsEnvironmentNotFoundDeploymentPausedReasonErrorObject object`

          The deployment's environment no longer exists.

          - `type: "environment_not_found_error"`

        - `BetaManagedAgentsVaultNotFoundDeploymentPausedReasonErrorObject object`

          A vault referenced by the deployment no longer exists.

          - `type: "vault_not_found_error"`

        - `BetaManagedAgentsFileNotFoundDeploymentPausedReasonErrorObject object`

          A file resource referenced by the deployment no longer exists.

          - `type: "file_not_found_error"`

        - `BetaManagedAgentsSessionResourceNotFoundDeploymentPausedReasonErrorObject object`

          A referenced resource no longer exists and its kind was not reported.

          - `type: "session_resource_not_found_error"`

        - `BetaManagedAgentsWorkspaceArchivedDeploymentPausedReasonErrorObject object`

          The deployment's workspace was archived.

          - `type: "workspace_archived_error"`

        - `BetaManagedAgentsOrganizationDisabledDeploymentPausedReasonErrorObject object`

          The deployment's organization is disabled.

          - `type: "organization_disabled_error"`

        - `BetaManagedAgentsMemoryStoreArchivedDeploymentPausedReasonErrorObject object`

          A memory store referenced by the deployment is archived.

          - `type: "memory_store_archived_error"`

        - `BetaManagedAgentsSkillNotFoundDeploymentPausedReasonErrorObject object`

          A skill referenced by the deployment's agent no longer exists.

          - `type: "skill_not_found_error"`

        - `BetaManagedAgentsVaultArchivedDeploymentPausedReasonErrorObject object`

          A vault referenced by the deployment is archived.

          - `type: "vault_archived_error"`

        - `BetaManagedAgentsUnknownDeploymentPausedReasonErrorObject object`

          An unrecognized error auto-paused the deployment. A fallback variant; matches a run whose `error.type` is `unknown_error`.

          - `type: "unknown_error"`

        - `BetaManagedAgentsSelfHostedResourcesUnsupportedDeploymentPausedReasonErrorObject object`

          The deployment configures resources, but its environment is self-hosted and cannot mount them.

          - `type: "self_hosted_resources_unsupported_error"`

        - `BetaManagedAgentsMCPEgressBlockedDeploymentPausedReasonErrorObject object`

          An MCP server host used by the deployment's agent is blocked by the environment's network policy.

          - `type: "mcp_egress_blocked_error"`

  - `resources: array of BetaManagedAgentsSessionResourceConfig`

    Resources attached to sessions created from this deployment. Echoes the input minus write-only credentials.

    - `BetaManagedAgentsGitHubRepositoryResourceConfig object`

      A GitHub repository mounted into each session's container. The authorization token is write-only and never returned.

      - `type: "github_repository"`

      - `url: string`

        Github URL of the repository

      - `checkout: optional BetaManagedAgentsBranchCheckout or BetaManagedAgentsCommitCheckout or null`

        Branch or commit to check out. Defaults to the repository's default branch.

        - `BetaManagedAgentsBranchCheckout object`

          - `type: "branch"`

          - `name: string`

            Branch name to check out.

            minLength: 1, maxLength: 255

        - `BetaManagedAgentsCommitCheckout object`

          - `type: "commit"`

          - `sha: string`

            Full commit SHA to check out.

            minLength: 7, maxLength: 64, pattern: ^[0-9a-fA-F]+$

      - `mount_path: optional string or null`

        Mount path in the container. Defaults to `/workspace/<repo-name>`.

    - `BetaManagedAgentsFileResourceConfig object`

      A file mounted into each session's container.

      - `type: "file"`

      - `file_id: string`

        ID of a previously uploaded file.

      - `mount_path: optional string or null`

        Mount path in the container. Defaults to `/mnt/session/uploads/<file_id>`.

    - `BetaManagedAgentsMemoryStoreResourceConfig object`

      A memory store attached to each session created from this deployment.

      - `type: "memory_store"`

      - `memory_store_id: string`

        The memory store ID (memstore_...). Must belong to the caller's organization and workspace.

      - `access: optional "read_write" or "read_only" or null`

        Access mode for the mounted store. Defaults to `read_write`. `read_only` mounts the store as a read-only filesystem.

        - `"read_write"`

        - `"read_only"`

      - `instructions: optional string or null`

        Per-attachment guidance for the agent on how to use this store. Rendered into the memory section of the system prompt. Max 4096 chars.

  - `schedule: BetaManagedAgentsSchedule or null`

    Recurring cron schedule. Presence enables scheduled execution; null means manual-only. Includes computed timestamps (next fire times, last run) on the cron variant.

    - `type: "cron"`

    - `expression: string`

      5-field POSIX cron expression: minute hour day-of-month month day-of-week (e.g., "0 9 * * 1-5" for weekdays at 9am). Day-of-week is 0-7 where 0 and 7 both mean Sunday. Extended cron syntax - seconds or year fields, and the special characters L, W, #, and ? - is not supported, nor are predefined shortcuts (@daily).

      minLength: 1, maxLength: 256

    - `timezone: string`

      IANA timezone identifier (e.g., "America/Los_Angeles", "UTC").

      minLength: 1

    - `last_run_at: optional string or null`

      Time the most recent scheduled run actually started. Null until one completes; preserved after the deployment is archived. Manual runs do not update this.

      format: date-time

    - `upcoming_runs_at: optional array of string`

      Up to 5 timestamps of upcoming cron occurrences. Non-empty for active and paused deployments (reflects what the schedule would do if unpaused); empty once the deployment is archived (`archived_at` set). Each fire is offset by a small per-schedule jitter, so a run will actually start at or shortly after its listed time.

  - `status: BetaManagedAgentsDeploymentStatus`

    Computed status of the deployment: `active` or `paused`. Archived deployments report `active` with `archived_at` set.

    - `"active"`

      The deployment is active and can run sessions. Archived deployments also report this status; check `archived_at` to distinguish them.

    - `"paused"`

      The deployment is paused. Autonomous triggers are suppressed; manual runs are still permitted.

  - `updated_at: string`

    Time the deployment was last updated.

    format: date-time

  - `vault_ids: array of string`

    Vault IDs supplying stored credentials for sessions created from this deployment.

  - `budget: optional BetaManagedAgentsBudgetLimit or null`

    Spend ceiling stamped onto each session created from this deployment. Absent when no budget is set.

    - `type: "limit"`

    - `max_list_cost: BetaMonetaryAmount`

      Maximum list cost the session may accrue. List price is used regardless of any negotiated discount, so the cap fires at or before the actual charge.

      - `amount: string`

        Amount in minor units of the currency, as an integer decimal string with no leading zeros: "2500" is $25.00 and "50" is fifty cents. A string rather than a number so no float rounding is ever applied.

        maxLength: 19, pattern: ^(0|[1-9]\d*)$

      - `currency: BetaCurrency`

        Uppercase ISO-4217 currency code. `USD` is the only currency currently supported; the accepted set is closed and grows only when a new currency is priced.

#### Example

```bash
curl https://api.anthropic.com/v1/deployments/$DEPLOYMENT_ID \
    -H 'Content-Type: application/json' \
    -H 'anthropic-version: 2026-10-21' \
    -H 'anthropic-beta: managed-agents-2026-04-01' \
    -H "Authorization: Bearer $ANTHROPIC_API_KEY" \
    -d '{
          "schedule": {
            "expression": "0 9 * * 1-5",
            "timezone": "America/Los_Angeles",
            "type": "cron"
          }
        }'
```

##### Response (200)

```json
{
  "id": "depl_011CZkZcDH3vPqd7xnEfwTai",
  "agent": {
    "id": "agent_011CZkYpogX7uDKUyvBTophP",
    "type": "agent",
    "version": 1
  },
  "archived_at": null,
  "async_tools": {
    "type": "disabled"
  },
  "created_at": "2026-03-15T10:00:00Z",
  "description": "Compiles yesterday's orders into a report every weekday morning.",
  "environment_id": "env_011CZkZ9X2dpNyB7HsEFoRfW",
  "initial_events": [
    {
      "content": [
        {
          "text": "Compile yesterday's orders into report.md.",
          "type": "text"
        }
      ],
      "type": "user.message"
    }
  ],
  "metadata": {},
  "name": "Daily order report",
  "paused_reason": null,
  "resources": [],
  "schedule": {
    "expression": "0 9 * * 1-5",
    "timezone": "America/Los_Angeles",
    "type": "cron",
    "last_run_at": "2026-03-16T16:00:09Z",
    "upcoming_runs_at": [
      "2026-03-17T16:00:00Z",
      "2026-03-18T16:00:00Z"
    ]
  },
  "status": "active",
  "type": "deployment",
  "updated_at": "2026-03-15T10:00:00Z",
  "vault_ids": [
    "vlt_011CZkZDLs7fYzm1hXNPeRjv"
  ],
  "budget": {
    "max_list_cost": {
      "amount": "2500",
      "currency": "USD"
    },
    "type": "limit"
  }
}
```

#### Example (Claude Platform on AWS)

```bash
curl https://aws-external-anthropic.$AWS_REGION.api.aws/v1/deployments/$DEPLOYMENT_ID \
    -H 'Content-Type: application/json' \
    -H 'anthropic-version: 2026-10-21' \
    -H 'anthropic-beta: managed-agents-2026-04-01' \
    --aws-sigv4 "aws:amz:$AWS_REGION:aws-external-anthropic" \
    --user "$AWS_ACCESS_KEY_ID:$AWS_SECRET_ACCESS_KEY" \
    -H "x-amz-security-token: $AWS_SESSION_TOKEN" \
    -H "anthropic-workspace-id: $ANTHROPIC_AWS_WORKSPACE_ID" \
    -d '{
          "schedule": {
            "expression": "0 9 * * 1-5",
            "timezone": "America/Los_Angeles",
            "type": "cron"
          }
        }'
```

#### Example (Google Cloud, Anthropic managed)

```bash
curl https://claude.googleapis.com/v1/projects/$ANTHROPIC_GOOGLE_CLOUD_PROJECT/locations/global/workspaces/$ANTHROPIC_GOOGLE_CLOUD_WORKSPACE_ID/invoke/v1/deployments/$DEPLOYMENT_ID \
    -H 'Content-Type: application/json' \
    -H 'anthropic-version: 2026-10-21' \
    -H 'anthropic-beta: managed-agents-2026-04-01' \
    -H "Authorization: Bearer $(gcloud auth application-default print-access-token)" \
    -d '{
          "schedule": {
            "expression": "0 9 * * 1-5",
            "timezone": "America/Los_Angeles",
            "type": "cron"
          }
        }'
```

### Archive Deployment

**POST** `/v1/deployments/{deployment_id}/archive`

Archive Deployment

#### Path parameters

- `deployment_id: string`

  Unique identifier of the deployment to archive.

#### Headers

- `"anthropic-version": optional string`

  The version of the Claude API you want to use.

  Read more about versioning and our version history [here](https://platform.claude.com/docs/en/api/versioning?sdk=http).

- `"anthropic-beta": optional array of AnthropicBeta`

  This endpoint is in beta: requests must send `managed-agents-2026-04-01` in this header.

  - `string`

  - `"computer-use-2024-10-22"`

  - `"computer-use-2025-01-24"`

  - `"output-128k-2025-02-19"`

  - `"mcp-client-2025-04-04"`

  - `"mcp-client-2025-11-20"`

  - `"dev-full-thinking-2025-05-14"`

  - `"interleaved-thinking-2025-05-14"`

  - `"code-execution-2025-05-22"`

  - `"context-1m-2025-08-07"`

  - `"context-management-2025-06-27"`

  - `"model-context-window-exceeded-2025-08-26"`

  - `"fast-mode-2026-02-01"`

  - `"output-300k-2026-03-24"`

  - `"user-profiles-2026-03-24"`

  - `"user-profiles-2026-08-18"`

  - `"user-profiles-2026-09-04"`

  - `"advisor-tool-2026-03-01"`

  - `"managed-agents-2026-04-01"`

  - `"dreaming-2026-04-21"`

  - `"thinking-token-count-2026-05-13"`

  - `"server-side-fallback-2026-06-01"`

  - `"server-side-fallback-2026-07-01"`

  - `"fallback-credit-2026-06-01"`

  - `"fallback-credit-2026-07-01"`

  - `"agent-memory-2026-07-22"`

  - `"mid-conversation-tool-changes-2026-07-01"`

  - `"compact-2026-01-12"`

  - `"computer-use-2025-11-24"`

  - `"mcp-tunnels-2026-06-22"`

  - `"structured-outputs-2025-11-13"`

  - `"task-budgets-2026-03-13"`

  - `"thinking-display-updates-2026-08-18"`

  - `"mid-conversation-output-config-2026-07-01"`

  - `"thinking-binding-controls-2026-08-01"`

  - `"mid-conversation-system-clear-at-2026-08-21"`

  - `"compact-2026-09-04"`

  - `"inline-tools-2026-09-15"`

  - `"mcp-client-2026-09-15"`

  - `"ce-plugins-2026-09-01"`

  - `"spend-limit-reads-2026-09-26"`

  - `"telemetry-destinations-2026-08-11"`

  - `"webhooks-2026-10-07"`

  - `"admin-user-sign-out-2026-10-08"`

  - `"message-threads-2026-08-12"`

  - `"analytics-usage-cost-2026-08-24"`

  - `"experimental-claude-tag-2026-10-21"`

  - `"admin-ip-allowlist-2026-10-22"`

  - `"ce-claude-code-managed-settings-2026-10-06"`

  - `"ce-connectors-2026-09-16"`

  - `"ce-project-tags-2026-10-09"`

  - `"efs-2026-10-01"`

  - `"google-managed-data-controls-2026-09-01"`

  - `"mcp-client-2026-11-21"`

  - `"platform-efs-attestation-2026-11-05"`

  - `"resumption-2026-10-08"`

  - `"thinking-display-titles-2026-12-01"`

  - `"user-profiles-billing-2026-10-01"`

- `"anthropic-workspace-id": optional string`

  Optional header to select the Workspace for this request. The value is a Workspace ID (for example, `wrkspc_011CZkZaBF1tNoB5wlCeusgy`).

  Only needed for credentials that can act on more than one Workspace. A credential that belongs to a specific Workspace may omit it; if sent, it must match that Workspace.

#### Returns

- `BetaManagedAgentsDeployment object`

  A deployment is a configured instance of an agent — it binds the agent to everything needed to run it autonomously: an environment, credentials, initial events, and an optional schedule.

  - `type: "deployment"`

  - `id: string`

    Unique identifier for this deployment.

  - `agent: BetaManagedAgentsAgentReference`

    Reference to the agent this deployment runs, resolved to a concrete version.

    - `type: "agent"`

    - `id: string`

    - `version: number`

      format: int32

  - `archived_at: string or null`

    Time the deployment was archived. Null if not archived.

    format: date-time

  - `async_tools: BetaManagedAgentsSessionAsyncTools`

    Whether the agent can keep working and respond to messages while its tool calls run. Applies to each session created from this deployment.

    - `BetaManagedAgentsSessionAsyncToolsEnabled object`

      The agent can keep working while its tool calls run.

      - `type: "enabled"`

    - `BetaManagedAgentsSessionAsyncToolsDisabled object`

      The agent waits for the results of its tool calls before resuming work.

      - `type: "disabled"`

  - `created_at: string`

    Time the deployment was created.

    format: date-time

  - `description: string or null`

    Description of what the deployment does.

  - `environment_id: string`

    ID of the `environment` where sessions run.

  - `initial_events: array of BetaManagedAgentsDeploymentInitialEvent`

    Events sent to each session immediately after creation.

    - `BetaManagedAgentsDeploymentUserMessageEvent object`

      A user message sent to the session.

      - `type: "user.message"`

      - `content: array of BetaManagedAgentsTextBlock or BetaManagedAgentsImageBlock or BetaManagedAgentsDocumentBlock or BetaManagedAgentsRedactedBlock`

        Array of content blocks for the user message.

        - `BetaManagedAgentsTextBlock object`

          Regular text content.

          - `type: "text"`

          - `text: string`

            The text content.

            minLength: 1

        - `BetaManagedAgentsImageBlock object`

          Image content specified directly as base64 data or as a reference via a URL.

          - `type: "image"`

          - `source: BetaManagedAgentsBase64ImageSource or BetaManagedAgentsURLImageSource or BetaManagedAgentsFileImageSource`

            The source of the image data.

            - `BetaManagedAgentsBase64ImageSource object`

              Base64-encoded image data.

              - `type: "base64"`

              - `data: string`

                Base64-encoded image data.

                minLength: 1

              - `media_type: string`

                MIME type of the image (e.g., "image/png", "image/jpeg", "image/gif", "image/webp").

                minLength: 1

            - `BetaManagedAgentsURLImageSource object`

              Image referenced by URL.

              - `type: "url"`

              - `url: string`

                URL of the image to fetch.

                minLength: 1

            - `BetaManagedAgentsFileImageSource object`

              Image referenced by file ID.

              - `type: "file"`

              - `file_id: string`

                ID of a previously uploaded file.

                minLength: 1

        - `BetaManagedAgentsDocumentBlock object`

          Document content, either specified directly as base64 data, as text, or as a reference via a URL.

          - `type: "document"`

          - `source: BetaManagedAgentsBase64DocumentSource or BetaManagedAgentsPlainTextDocumentSource or BetaManagedAgentsURLDocumentSource or BetaManagedAgentsFileDocumentSource`

            The source of the document data.

            - `BetaManagedAgentsBase64DocumentSource object`

              Base64-encoded document data.

              - `type: "base64"`

              - `data: string`

                Base64-encoded document data.

                minLength: 1

              - `media_type: string`

                MIME type of the document (e.g., "application/pdf").

                minLength: 1

            - `BetaManagedAgentsPlainTextDocumentSource object`

              Plain text document content.

              - `type: "text"`

              - `data: string`

                The plain text content.

                minLength: 1

              - `media_type: "text/plain"`

                MIME type of the text content. Must be "text/plain".

            - `BetaManagedAgentsURLDocumentSource object`

              Document referenced by URL.

              - `type: "url"`

              - `url: string`

                URL of the document to fetch.

                minLength: 1

            - `BetaManagedAgentsFileDocumentSource object`

              Document referenced by file ID.

              - `type: "file"`

              - `file_id: string`

                ID of a previously uploaded file.

                minLength: 1

          - `context: optional string or null`

            Additional context about the document for the model.

          - `title: optional string or null`

            The title of the document.

        - `BetaManagedAgentsRedactedBlock object`

          Placeholder for content withheld by Anthropic model policy.

          - `type: "redacted"`

    - `BetaManagedAgentsDeploymentUserDefineOutcomeEvent object`

      An outcome the agent should work toward. The agent begins work on receipt.

      - `type: "user.define_outcome"`

      - `description: string`

        What the agent should produce. This is the task specification.

      - `rubric: BetaManagedAgentsFileRubric or BetaManagedAgentsTextRubric`

        How to grade the outcome. Text or file reference.

        - `BetaManagedAgentsFileRubric object`

          Rubric referenced by a file uploaded via the Files API.

          - `type: "file"`

          - `file_id: string`

            ID of the rubric file.

        - `BetaManagedAgentsTextRubric object`

          Rubric content provided inline as text.

          - `type: "text"`

          - `content: string`

            Rubric content. Plain text or markdown — the grader treats it as freeform text.

      - `max_iterations: optional number or null`

        Eval→revision cycles before giving up. Default 3, max 20.

        format: int32

    - `BetaManagedAgentsDeploymentSystemMessageEvent object`

      Privileged context for the accompanying turn and all subsequent turns, appended to the session's system context as a `role: "system"` turn rather than replacing the top-level system prompt.

      - `type: "system.message"`

      - `content: array of BetaManagedAgentsSystemContentBlock`

        System content blocks to append. Text-only.

        - `type: "text"`

        - `text: string`

          The text content.

          minLength: 1

  - `metadata: map[string]`

    Arbitrary key-value metadata. Maximum 16 pairs.

  - `name: string`

    Human-readable name.

  - `paused_reason: BetaManagedAgentsDeploymentPausedReason or null`

    Why the deployment is `paused`. Non-null exactly when `status` is `paused`; null otherwise.

    - `BetaManagedAgentsManualDeploymentPausedReason object`

      The caller invoked the pause endpoint on the deployment.

      - `type: "manual"`

    - `BetaManagedAgentsErrorDeploymentPausedReason object`

      A scheduled fire recorded a failed run whose error auto-pauses the deployment.

      - `type: "error"`

      - `error: BetaManagedAgentsDeploymentPausedReasonErrorObject`

        The failed run's error.

        - `BetaManagedAgentsEnvironmentArchivedDeploymentPausedReasonErrorObject object`

          The deployment's environment was archived.

          - `type: "environment_archived_error"`

        - `BetaManagedAgentsAgentArchivedDeploymentPausedReasonErrorObject object`

          The deployment's agent was archived.

          - `type: "agent_archived_error"`

        - `BetaManagedAgentsEnvironmentNotFoundDeploymentPausedReasonErrorObject object`

          The deployment's environment no longer exists.

          - `type: "environment_not_found_error"`

        - `BetaManagedAgentsVaultNotFoundDeploymentPausedReasonErrorObject object`

          A vault referenced by the deployment no longer exists.

          - `type: "vault_not_found_error"`

        - `BetaManagedAgentsFileNotFoundDeploymentPausedReasonErrorObject object`

          A file resource referenced by the deployment no longer exists.

          - `type: "file_not_found_error"`

        - `BetaManagedAgentsSessionResourceNotFoundDeploymentPausedReasonErrorObject object`

          A referenced resource no longer exists and its kind was not reported.

          - `type: "session_resource_not_found_error"`

        - `BetaManagedAgentsWorkspaceArchivedDeploymentPausedReasonErrorObject object`

          The deployment's workspace was archived.

          - `type: "workspace_archived_error"`

        - `BetaManagedAgentsOrganizationDisabledDeploymentPausedReasonErrorObject object`

          The deployment's organization is disabled.

          - `type: "organization_disabled_error"`

        - `BetaManagedAgentsMemoryStoreArchivedDeploymentPausedReasonErrorObject object`

          A memory store referenced by the deployment is archived.

          - `type: "memory_store_archived_error"`

        - `BetaManagedAgentsSkillNotFoundDeploymentPausedReasonErrorObject object`

          A skill referenced by the deployment's agent no longer exists.

          - `type: "skill_not_found_error"`

        - `BetaManagedAgentsVaultArchivedDeploymentPausedReasonErrorObject object`

          A vault referenced by the deployment is archived.

          - `type: "vault_archived_error"`

        - `BetaManagedAgentsUnknownDeploymentPausedReasonErrorObject object`

          An unrecognized error auto-paused the deployment. A fallback variant; matches a run whose `error.type` is `unknown_error`.

          - `type: "unknown_error"`

        - `BetaManagedAgentsSelfHostedResourcesUnsupportedDeploymentPausedReasonErrorObject object`

          The deployment configures resources, but its environment is self-hosted and cannot mount them.

          - `type: "self_hosted_resources_unsupported_error"`

        - `BetaManagedAgentsMCPEgressBlockedDeploymentPausedReasonErrorObject object`

          An MCP server host used by the deployment's agent is blocked by the environment's network policy.

          - `type: "mcp_egress_blocked_error"`

  - `resources: array of BetaManagedAgentsSessionResourceConfig`

    Resources attached to sessions created from this deployment. Echoes the input minus write-only credentials.

    - `BetaManagedAgentsGitHubRepositoryResourceConfig object`

      A GitHub repository mounted into each session's container. The authorization token is write-only and never returned.

      - `type: "github_repository"`

      - `url: string`

        Github URL of the repository

      - `checkout: optional BetaManagedAgentsBranchCheckout or BetaManagedAgentsCommitCheckout or null`

        Branch or commit to check out. Defaults to the repository's default branch.

        - `BetaManagedAgentsBranchCheckout object`

          - `type: "branch"`

          - `name: string`

            Branch name to check out.

            minLength: 1, maxLength: 255

        - `BetaManagedAgentsCommitCheckout object`

          - `type: "commit"`

          - `sha: string`

            Full commit SHA to check out.

            minLength: 7, maxLength: 64, pattern: ^[0-9a-fA-F]+$

      - `mount_path: optional string or null`

        Mount path in the container. Defaults to `/workspace/<repo-name>`.

    - `BetaManagedAgentsFileResourceConfig object`

      A file mounted into each session's container.

      - `type: "file"`

      - `file_id: string`

        ID of a previously uploaded file.

      - `mount_path: optional string or null`

        Mount path in the container. Defaults to `/mnt/session/uploads/<file_id>`.

    - `BetaManagedAgentsMemoryStoreResourceConfig object`

      A memory store attached to each session created from this deployment.

      - `type: "memory_store"`

      - `memory_store_id: string`

        The memory store ID (memstore_...). Must belong to the caller's organization and workspace.

      - `access: optional "read_write" or "read_only" or null`

        Access mode for the mounted store. Defaults to `read_write`. `read_only` mounts the store as a read-only filesystem.

        - `"read_write"`

        - `"read_only"`

      - `instructions: optional string or null`

        Per-attachment guidance for the agent on how to use this store. Rendered into the memory section of the system prompt. Max 4096 chars.

  - `schedule: BetaManagedAgentsSchedule or null`

    Recurring cron schedule. Presence enables scheduled execution; null means manual-only. Includes computed timestamps (next fire times, last run) on the cron variant.

    - `type: "cron"`

    - `expression: string`

      5-field POSIX cron expression: minute hour day-of-month month day-of-week (e.g., "0 9 * * 1-5" for weekdays at 9am). Day-of-week is 0-7 where 0 and 7 both mean Sunday. Extended cron syntax - seconds or year fields, and the special characters L, W, #, and ? - is not supported, nor are predefined shortcuts (@daily).

      minLength: 1, maxLength: 256

    - `timezone: string`

      IANA timezone identifier (e.g., "America/Los_Angeles", "UTC").

      minLength: 1

    - `last_run_at: optional string or null`

      Time the most recent scheduled run actually started. Null until one completes; preserved after the deployment is archived. Manual runs do not update this.

      format: date-time

    - `upcoming_runs_at: optional array of string`

      Up to 5 timestamps of upcoming cron occurrences. Non-empty for active and paused deployments (reflects what the schedule would do if unpaused); empty once the deployment is archived (`archived_at` set). Each fire is offset by a small per-schedule jitter, so a run will actually start at or shortly after its listed time.

  - `status: BetaManagedAgentsDeploymentStatus`

    Computed status of the deployment: `active` or `paused`. Archived deployments report `active` with `archived_at` set.

    - `"active"`

      The deployment is active and can run sessions. Archived deployments also report this status; check `archived_at` to distinguish them.

    - `"paused"`

      The deployment is paused. Autonomous triggers are suppressed; manual runs are still permitted.

  - `updated_at: string`

    Time the deployment was last updated.

    format: date-time

  - `vault_ids: array of string`

    Vault IDs supplying stored credentials for sessions created from this deployment.

  - `budget: optional BetaManagedAgentsBudgetLimit or null`

    Spend ceiling stamped onto each session created from this deployment. Absent when no budget is set.

    - `type: "limit"`

    - `max_list_cost: BetaMonetaryAmount`

      Maximum list cost the session may accrue. List price is used regardless of any negotiated discount, so the cap fires at or before the actual charge.

      - `amount: string`

        Amount in minor units of the currency, as an integer decimal string with no leading zeros: "2500" is $25.00 and "50" is fifty cents. A string rather than a number so no float rounding is ever applied.

        maxLength: 19, pattern: ^(0|[1-9]\d*)$

      - `currency: BetaCurrency`

        Uppercase ISO-4217 currency code. `USD` is the only currency currently supported; the accepted set is closed and grows only when a new currency is priced.

#### Example

```bash
curl https://api.anthropic.com/v1/deployments/$DEPLOYMENT_ID/archive \
    -X POST \
    -H 'Content-Length: 0' \
    -H 'anthropic-version: 2026-10-21' \
    -H 'anthropic-beta: managed-agents-2026-04-01' \
    -H "Authorization: Bearer $ANTHROPIC_API_KEY"
```

##### Response (200)

```json
{
  "id": "depl_011CZkZcDH3vPqd7xnEfwTai",
  "agent": {
    "id": "agent_011CZkYpogX7uDKUyvBTophP",
    "type": "agent",
    "version": 1
  },
  "archived_at": null,
  "async_tools": {
    "type": "disabled"
  },
  "created_at": "2026-03-15T10:00:00Z",
  "description": "Compiles yesterday's orders into a report every weekday morning.",
  "environment_id": "env_011CZkZ9X2dpNyB7HsEFoRfW",
  "initial_events": [
    {
      "content": [
        {
          "text": "Compile yesterday's orders into report.md.",
          "type": "text"
        }
      ],
      "type": "user.message"
    }
  ],
  "metadata": {},
  "name": "Daily order report",
  "paused_reason": null,
  "resources": [],
  "schedule": {
    "expression": "0 9 * * 1-5",
    "timezone": "America/Los_Angeles",
    "type": "cron",
    "last_run_at": "2026-03-16T16:00:09Z",
    "upcoming_runs_at": [
      "2026-03-17T16:00:00Z",
      "2026-03-18T16:00:00Z"
    ]
  },
  "status": "active",
  "type": "deployment",
  "updated_at": "2026-03-15T10:00:00Z",
  "vault_ids": [
    "vlt_011CZkZDLs7fYzm1hXNPeRjv"
  ],
  "budget": {
    "max_list_cost": {
      "amount": "2500",
      "currency": "USD"
    },
    "type": "limit"
  }
}
```

#### Example (Claude Platform on AWS)

```bash
curl https://aws-external-anthropic.$AWS_REGION.api.aws/v1/deployments/$DEPLOYMENT_ID/archive \
    -X POST \
    -H 'anthropic-version: 2026-10-21' \
    -H 'anthropic-beta: managed-agents-2026-04-01' \
    --aws-sigv4 "aws:amz:$AWS_REGION:aws-external-anthropic" \
    --user "$AWS_ACCESS_KEY_ID:$AWS_SECRET_ACCESS_KEY" \
    -H "x-amz-security-token: $AWS_SESSION_TOKEN" \
    -H "anthropic-workspace-id: $ANTHROPIC_AWS_WORKSPACE_ID"
```

#### Example (Google Cloud, Anthropic managed)

```bash
curl https://claude.googleapis.com/v1/projects/$ANTHROPIC_GOOGLE_CLOUD_PROJECT/locations/global/workspaces/$ANTHROPIC_GOOGLE_CLOUD_WORKSPACE_ID/invoke/v1/deployments/$DEPLOYMENT_ID/archive \
    -X POST \
    -H 'Content-Length: 0' \
    -H 'anthropic-version: 2026-10-21' \
    -H 'anthropic-beta: managed-agents-2026-04-01' \
    -H "Authorization: Bearer $(gcloud auth application-default print-access-token)"
```

### Run Deployment Now

**POST** `/v1/deployments/{deployment_id}/run`

Run Deployment Now

#### Path parameters

- `deployment_id: string`

  Unique identifier of the deployment to run.

#### Headers

- `"anthropic-version": optional string`

  The version of the Claude API you want to use.

  Read more about versioning and our version history [here](https://platform.claude.com/docs/en/api/versioning?sdk=http).

- `"anthropic-beta": optional array of AnthropicBeta`

  This endpoint is in beta: requests must send `managed-agents-2026-04-01` in this header.

  - `string`

  - `"computer-use-2024-10-22"`

  - `"computer-use-2025-01-24"`

  - `"output-128k-2025-02-19"`

  - `"mcp-client-2025-04-04"`

  - `"mcp-client-2025-11-20"`

  - `"dev-full-thinking-2025-05-14"`

  - `"interleaved-thinking-2025-05-14"`

  - `"code-execution-2025-05-22"`

  - `"context-1m-2025-08-07"`

  - `"context-management-2025-06-27"`

  - `"model-context-window-exceeded-2025-08-26"`

  - `"fast-mode-2026-02-01"`

  - `"output-300k-2026-03-24"`

  - `"user-profiles-2026-03-24"`

  - `"user-profiles-2026-08-18"`

  - `"user-profiles-2026-09-04"`

  - `"advisor-tool-2026-03-01"`

  - `"managed-agents-2026-04-01"`

  - `"dreaming-2026-04-21"`

  - `"thinking-token-count-2026-05-13"`

  - `"server-side-fallback-2026-06-01"`

  - `"server-side-fallback-2026-07-01"`

  - `"fallback-credit-2026-06-01"`

  - `"fallback-credit-2026-07-01"`

  - `"agent-memory-2026-07-22"`

  - `"mid-conversation-tool-changes-2026-07-01"`

  - `"compact-2026-01-12"`

  - `"computer-use-2025-11-24"`

  - `"mcp-tunnels-2026-06-22"`

  - `"structured-outputs-2025-11-13"`

  - `"task-budgets-2026-03-13"`

  - `"thinking-display-updates-2026-08-18"`

  - `"mid-conversation-output-config-2026-07-01"`

  - `"thinking-binding-controls-2026-08-01"`

  - `"mid-conversation-system-clear-at-2026-08-21"`

  - `"compact-2026-09-04"`

  - `"inline-tools-2026-09-15"`

  - `"mcp-client-2026-09-15"`

  - `"ce-plugins-2026-09-01"`

  - `"spend-limit-reads-2026-09-26"`

  - `"telemetry-destinations-2026-08-11"`

  - `"webhooks-2026-10-07"`

  - `"admin-user-sign-out-2026-10-08"`

  - `"message-threads-2026-08-12"`

  - `"analytics-usage-cost-2026-08-24"`

  - `"experimental-claude-tag-2026-10-21"`

  - `"admin-ip-allowlist-2026-10-22"`

  - `"ce-claude-code-managed-settings-2026-10-06"`

  - `"ce-connectors-2026-09-16"`

  - `"ce-project-tags-2026-10-09"`

  - `"efs-2026-10-01"`

  - `"google-managed-data-controls-2026-09-01"`

  - `"mcp-client-2026-11-21"`

  - `"platform-efs-attestation-2026-11-05"`

  - `"resumption-2026-10-08"`

  - `"thinking-display-titles-2026-12-01"`

  - `"user-profiles-billing-2026-10-01"`

- `"anthropic-workspace-id": optional string`

  Optional header to select the Workspace for this request. The value is a Workspace ID (for example, `wrkspc_011CZkZaBF1tNoB5wlCeusgy`).

  Only needed for credentials that can act on more than one Workspace. A credential that belongs to a specific Workspace may omit it; if sent, it must match that Workspace.

#### Returns

- `BetaManagedAgentsDeploymentRun object`

  A persistent, append-only record of a single deployment execution. Records session creation success or failure — no session lifecycle tracking.

  - `type: "deployment_run"`

  - `id: string`

    Unique identifier for this run (`drun_...`).

  - `agent: BetaManagedAgentsAgentReference`

    Snapshot of the agent at fire time. Always fully resolved — deployments pin agent + version.

    - `type: "agent"`

    - `id: string`

    - `version: number`

      format: int32

  - `created_at: string`

    Time this run record was persisted.

    format: date-time

  - `deployment_id: string`

    ID of the deployment that produced this run.

  - `error: BetaManagedAgentsEnvironmentArchivedRunErrorObject or BetaManagedAgentsAgentArchivedRunErrorObject or BetaManagedAgentsEnvironmentNotFoundRunErrorObject or 13 more or null`

    Populated on creation failure. Null on success. Exactly one of `session_id` or `error` is non-null.

    - `BetaManagedAgentsEnvironmentArchivedRunErrorObject object`

      The deployment's environment was archived.

      - `type: "environment_archived_error"`

      - `message: string`

        Human-readable error description.

    - `BetaManagedAgentsAgentArchivedRunErrorObject object`

      The deployment's agent was archived.

      - `type: "agent_archived_error"`

      - `message: string`

        Human-readable error description.

    - `BetaManagedAgentsEnvironmentNotFoundRunErrorObject object`

      The deployment's environment no longer exists.

      - `type: "environment_not_found_error"`

      - `message: string`

        Human-readable error description.

    - `BetaManagedAgentsVaultNotFoundRunErrorObject object`

      A vault referenced by the deployment no longer exists.

      - `type: "vault_not_found_error"`

      - `message: string`

        Human-readable error description.

    - `BetaManagedAgentsVaultArchivedRunErrorObject object`

      A vault referenced by the deployment is archived.

      - `type: "vault_archived_error"`

      - `message: string`

        Human-readable error description.

    - `BetaManagedAgentsFileNotFoundRunErrorObject object`

      A file resource referenced by the deployment no longer exists.

      - `type: "file_not_found_error"`

      - `message: string`

        Human-readable error description.

    - `BetaManagedAgentsMemoryStoreArchivedRunErrorObject object`

      A memory store referenced by the deployment is archived.

      - `type: "memory_store_archived_error"`

      - `message: string`

        Human-readable error description.

    - `BetaManagedAgentsSkillNotFoundRunErrorObject object`

      A skill referenced by the deployment's agent no longer exists.

      - `type: "skill_not_found_error"`

      - `message: string`

        Human-readable error description.

    - `BetaManagedAgentsSessionResourceNotFoundRunErrorObject object`

      A referenced resource no longer exists and its kind was not reported.

      - `type: "session_resource_not_found_error"`

      - `message: string`

        Human-readable error description.

    - `BetaManagedAgentsWorkspaceArchivedRunErrorObject object`

      The deployment's workspace was archived.

      - `type: "workspace_archived_error"`

      - `message: string`

        Human-readable error description.

    - `BetaManagedAgentsOrganizationDisabledRunErrorObject object`

      The deployment's organization is disabled.

      - `type: "organization_disabled_error"`

      - `message: string`

        Human-readable error description.

    - `BetaManagedAgentsSessionRateLimitedRunErrorObject object`

      Session creation was rejected due to rate limiting. The schedule keeps firing; subsequent runs may succeed.

      - `type: "session_rate_limited_error"`

      - `message: string`

        Human-readable error description.

    - `BetaManagedAgentsSessionCreationRejectedRunErrorObject object`

      The session create request was rejected with a non-retryable validation error.

      - `type: "session_creation_rejected_error"`

      - `message: string`

        Human-readable error description.

    - `BetaManagedAgentsUnknownRunErrorObject object`

      An unknown or unexpected error caused the run to fail. A fallback variant; clients that do not recognize a new error type can match on message alone.

      - `type: "unknown_error"`

      - `message: string`

        Human-readable error description.

    - `BetaManagedAgentsSelfHostedResourcesUnsupportedRunErrorObject object`

      The deployment configures resources, but its environment is self-hosted and cannot mount them.

      - `type: "self_hosted_resources_unsupported_error"`

      - `message: string`

        Human-readable error description.

    - `BetaManagedAgentsMCPEgressBlockedRunErrorObject object`

      An MCP server host used by the deployment's agent is blocked by the environment's network policy.

      - `type: "mcp_egress_blocked_error"`

      - `message: string`

        Human-readable error description.

  - `session_id: string or null`

    Populated on success. Null on creation failure. Exactly one of `session_id` or `error` is non-null.

  - `trigger_context: BetaManagedAgentsTriggerContext`

    What triggered this run and trigger-specific metadata.

    - `BetaManagedAgentsScheduleTriggerContext object`

      The run was fired by the deployment's cron schedule.

      - `type: "schedule"`

      - `scheduled_at: string`

        The UTC instant at which the cron expression matched in the configured timezone, before jitter is applied. At most one run is recorded per (`deployment_id`, `scheduled_at`) pair.

        format: date-time

    - `BetaManagedAgentsManualTriggerContext object`

      The run was started manually by creating a session directly against the deployment.

      - `type: "manual"`

#### Example

```bash
curl https://api.anthropic.com/v1/deployments/$DEPLOYMENT_ID/run \
    -X POST \
    -H 'Content-Length: 0' \
    -H 'anthropic-version: 2026-10-21' \
    -H 'anthropic-beta: managed-agents-2026-04-01' \
    -H "Authorization: Bearer $ANTHROPIC_API_KEY"
```

##### Response (200)

```json
{
  "id": "id",
  "agent": {
    "id": "agent_011CZkYqphY8vELVzwCUpqiQ",
    "type": "agent",
    "version": 1
  },
  "created_at": "2019-12-27T18:11:19.117Z",
  "deployment_id": "deployment_id",
  "error": {
    "message": "message",
    "type": "environment_archived_error"
  },
  "session_id": "session_id",
  "trigger_context": {
    "scheduled_at": "2019-12-27T18:11:19.117Z",
    "type": "schedule"
  },
  "type": "deployment_run"
}
```

#### Example (Claude Platform on AWS)

```bash
curl https://aws-external-anthropic.$AWS_REGION.api.aws/v1/deployments/$DEPLOYMENT_ID/run \
    -X POST \
    -H 'anthropic-version: 2026-10-21' \
    -H 'anthropic-beta: managed-agents-2026-04-01' \
    --aws-sigv4 "aws:amz:$AWS_REGION:aws-external-anthropic" \
    --user "$AWS_ACCESS_KEY_ID:$AWS_SECRET_ACCESS_KEY" \
    -H "x-amz-security-token: $AWS_SESSION_TOKEN" \
    -H "anthropic-workspace-id: $ANTHROPIC_AWS_WORKSPACE_ID"
```

#### Example (Google Cloud, Anthropic managed)

```bash
curl https://claude.googleapis.com/v1/projects/$ANTHROPIC_GOOGLE_CLOUD_PROJECT/locations/global/workspaces/$ANTHROPIC_GOOGLE_CLOUD_WORKSPACE_ID/invoke/v1/deployments/$DEPLOYMENT_ID/run \
    -X POST \
    -H 'Content-Length: 0' \
    -H 'anthropic-version: 2026-10-21' \
    -H 'anthropic-beta: managed-agents-2026-04-01' \
    -H "Authorization: Bearer $(gcloud auth application-default print-access-token)"
```

### Pause Deployment

**POST** `/v1/deployments/{deployment_id}/pause`

Pause Deployment

#### Path parameters

- `deployment_id: string`

  Unique identifier of the deployment to pause.

#### Headers

- `"anthropic-version": optional string`

  The version of the Claude API you want to use.

  Read more about versioning and our version history [here](https://platform.claude.com/docs/en/api/versioning?sdk=http).

- `"anthropic-beta": optional array of AnthropicBeta`

  This endpoint is in beta: requests must send `managed-agents-2026-04-01` in this header.

  - `string`

  - `"computer-use-2024-10-22"`

  - `"computer-use-2025-01-24"`

  - `"output-128k-2025-02-19"`

  - `"mcp-client-2025-04-04"`

  - `"mcp-client-2025-11-20"`

  - `"dev-full-thinking-2025-05-14"`

  - `"interleaved-thinking-2025-05-14"`

  - `"code-execution-2025-05-22"`

  - `"context-1m-2025-08-07"`

  - `"context-management-2025-06-27"`

  - `"model-context-window-exceeded-2025-08-26"`

  - `"fast-mode-2026-02-01"`

  - `"output-300k-2026-03-24"`

  - `"user-profiles-2026-03-24"`

  - `"user-profiles-2026-08-18"`

  - `"user-profiles-2026-09-04"`

  - `"advisor-tool-2026-03-01"`

  - `"managed-agents-2026-04-01"`

  - `"dreaming-2026-04-21"`

  - `"thinking-token-count-2026-05-13"`

  - `"server-side-fallback-2026-06-01"`

  - `"server-side-fallback-2026-07-01"`

  - `"fallback-credit-2026-06-01"`

  - `"fallback-credit-2026-07-01"`

  - `"agent-memory-2026-07-22"`

  - `"mid-conversation-tool-changes-2026-07-01"`

  - `"compact-2026-01-12"`

  - `"computer-use-2025-11-24"`

  - `"mcp-tunnels-2026-06-22"`

  - `"structured-outputs-2025-11-13"`

  - `"task-budgets-2026-03-13"`

  - `"thinking-display-updates-2026-08-18"`

  - `"mid-conversation-output-config-2026-07-01"`

  - `"thinking-binding-controls-2026-08-01"`

  - `"mid-conversation-system-clear-at-2026-08-21"`

  - `"compact-2026-09-04"`

  - `"inline-tools-2026-09-15"`

  - `"mcp-client-2026-09-15"`

  - `"ce-plugins-2026-09-01"`

  - `"spend-limit-reads-2026-09-26"`

  - `"telemetry-destinations-2026-08-11"`

  - `"webhooks-2026-10-07"`

  - `"admin-user-sign-out-2026-10-08"`

  - `"message-threads-2026-08-12"`

  - `"analytics-usage-cost-2026-08-24"`

  - `"experimental-claude-tag-2026-10-21"`

  - `"admin-ip-allowlist-2026-10-22"`

  - `"ce-claude-code-managed-settings-2026-10-06"`

  - `"ce-connectors-2026-09-16"`

  - `"ce-project-tags-2026-10-09"`

  - `"efs-2026-10-01"`

  - `"google-managed-data-controls-2026-09-01"`

  - `"mcp-client-2026-11-21"`

  - `"platform-efs-attestation-2026-11-05"`

  - `"resumption-2026-10-08"`

  - `"thinking-display-titles-2026-12-01"`

  - `"user-profiles-billing-2026-10-01"`

- `"anthropic-workspace-id": optional string`

  Optional header to select the Workspace for this request. The value is a Workspace ID (for example, `wrkspc_011CZkZaBF1tNoB5wlCeusgy`).

  Only needed for credentials that can act on more than one Workspace. A credential that belongs to a specific Workspace may omit it; if sent, it must match that Workspace.

#### Returns

- `BetaManagedAgentsDeployment object`

  A deployment is a configured instance of an agent — it binds the agent to everything needed to run it autonomously: an environment, credentials, initial events, and an optional schedule.

  - `type: "deployment"`

  - `id: string`

    Unique identifier for this deployment.

  - `agent: BetaManagedAgentsAgentReference`

    Reference to the agent this deployment runs, resolved to a concrete version.

    - `type: "agent"`

    - `id: string`

    - `version: number`

      format: int32

  - `archived_at: string or null`

    Time the deployment was archived. Null if not archived.

    format: date-time

  - `async_tools: BetaManagedAgentsSessionAsyncTools`

    Whether the agent can keep working and respond to messages while its tool calls run. Applies to each session created from this deployment.

    - `BetaManagedAgentsSessionAsyncToolsEnabled object`

      The agent can keep working while its tool calls run.

      - `type: "enabled"`

    - `BetaManagedAgentsSessionAsyncToolsDisabled object`

      The agent waits for the results of its tool calls before resuming work.

      - `type: "disabled"`

  - `created_at: string`

    Time the deployment was created.

    format: date-time

  - `description: string or null`

    Description of what the deployment does.

  - `environment_id: string`

    ID of the `environment` where sessions run.

  - `initial_events: array of BetaManagedAgentsDeploymentInitialEvent`

    Events sent to each session immediately after creation.

    - `BetaManagedAgentsDeploymentUserMessageEvent object`

      A user message sent to the session.

      - `type: "user.message"`

      - `content: array of BetaManagedAgentsTextBlock or BetaManagedAgentsImageBlock or BetaManagedAgentsDocumentBlock or BetaManagedAgentsRedactedBlock`

        Array of content blocks for the user message.

        - `BetaManagedAgentsTextBlock object`

          Regular text content.

          - `type: "text"`

          - `text: string`

            The text content.

            minLength: 1

        - `BetaManagedAgentsImageBlock object`

          Image content specified directly as base64 data or as a reference via a URL.

          - `type: "image"`

          - `source: BetaManagedAgentsBase64ImageSource or BetaManagedAgentsURLImageSource or BetaManagedAgentsFileImageSource`

            The source of the image data.

            - `BetaManagedAgentsBase64ImageSource object`

              Base64-encoded image data.

              - `type: "base64"`

              - `data: string`

                Base64-encoded image data.

                minLength: 1

              - `media_type: string`

                MIME type of the image (e.g., "image/png", "image/jpeg", "image/gif", "image/webp").

                minLength: 1

            - `BetaManagedAgentsURLImageSource object`

              Image referenced by URL.

              - `type: "url"`

              - `url: string`

                URL of the image to fetch.

                minLength: 1

            - `BetaManagedAgentsFileImageSource object`

              Image referenced by file ID.

              - `type: "file"`

              - `file_id: string`

                ID of a previously uploaded file.

                minLength: 1

        - `BetaManagedAgentsDocumentBlock object`

          Document content, either specified directly as base64 data, as text, or as a reference via a URL.

          - `type: "document"`

          - `source: BetaManagedAgentsBase64DocumentSource or BetaManagedAgentsPlainTextDocumentSource or BetaManagedAgentsURLDocumentSource or BetaManagedAgentsFileDocumentSource`

            The source of the document data.

            - `BetaManagedAgentsBase64DocumentSource object`

              Base64-encoded document data.

              - `type: "base64"`

              - `data: string`

                Base64-encoded document data.

                minLength: 1

              - `media_type: string`

                MIME type of the document (e.g., "application/pdf").

                minLength: 1

            - `BetaManagedAgentsPlainTextDocumentSource object`

              Plain text document content.

              - `type: "text"`

              - `data: string`

                The plain text content.

                minLength: 1

              - `media_type: "text/plain"`

                MIME type of the text content. Must be "text/plain".

            - `BetaManagedAgentsURLDocumentSource object`

              Document referenced by URL.

              - `type: "url"`

              - `url: string`

                URL of the document to fetch.

                minLength: 1

            - `BetaManagedAgentsFileDocumentSource object`

              Document referenced by file ID.

              - `type: "file"`

              - `file_id: string`

                ID of a previously uploaded file.

                minLength: 1

          - `context: optional string or null`

            Additional context about the document for the model.

          - `title: optional string or null`

            The title of the document.

        - `BetaManagedAgentsRedactedBlock object`

          Placeholder for content withheld by Anthropic model policy.

          - `type: "redacted"`

    - `BetaManagedAgentsDeploymentUserDefineOutcomeEvent object`

      An outcome the agent should work toward. The agent begins work on receipt.

      - `type: "user.define_outcome"`

      - `description: string`

        What the agent should produce. This is the task specification.

      - `rubric: BetaManagedAgentsFileRubric or BetaManagedAgentsTextRubric`

        How to grade the outcome. Text or file reference.

        - `BetaManagedAgentsFileRubric object`

          Rubric referenced by a file uploaded via the Files API.

          - `type: "file"`

          - `file_id: string`

            ID of the rubric file.

        - `BetaManagedAgentsTextRubric object`

          Rubric content provided inline as text.

          - `type: "text"`

          - `content: string`

            Rubric content. Plain text or markdown — the grader treats it as freeform text.

      - `max_iterations: optional number or null`

        Eval→revision cycles before giving up. Default 3, max 20.

        format: int32

    - `BetaManagedAgentsDeploymentSystemMessageEvent object`

      Privileged context for the accompanying turn and all subsequent turns, appended to the session's system context as a `role: "system"` turn rather than replacing the top-level system prompt.

      - `type: "system.message"`

      - `content: array of BetaManagedAgentsSystemContentBlock`

        System content blocks to append. Text-only.

        - `type: "text"`

        - `text: string`

          The text content.

          minLength: 1

  - `metadata: map[string]`

    Arbitrary key-value metadata. Maximum 16 pairs.

  - `name: string`

    Human-readable name.

  - `paused_reason: BetaManagedAgentsDeploymentPausedReason or null`

    Why the deployment is `paused`. Non-null exactly when `status` is `paused`; null otherwise.

    - `BetaManagedAgentsManualDeploymentPausedReason object`

      The caller invoked the pause endpoint on the deployment.

      - `type: "manual"`

    - `BetaManagedAgentsErrorDeploymentPausedReason object`

      A scheduled fire recorded a failed run whose error auto-pauses the deployment.

      - `type: "error"`

      - `error: BetaManagedAgentsDeploymentPausedReasonErrorObject`

        The failed run's error.

        - `BetaManagedAgentsEnvironmentArchivedDeploymentPausedReasonErrorObject object`

          The deployment's environment was archived.

          - `type: "environment_archived_error"`

        - `BetaManagedAgentsAgentArchivedDeploymentPausedReasonErrorObject object`

          The deployment's agent was archived.

          - `type: "agent_archived_error"`

        - `BetaManagedAgentsEnvironmentNotFoundDeploymentPausedReasonErrorObject object`

          The deployment's environment no longer exists.

          - `type: "environment_not_found_error"`

        - `BetaManagedAgentsVaultNotFoundDeploymentPausedReasonErrorObject object`

          A vault referenced by the deployment no longer exists.

          - `type: "vault_not_found_error"`

        - `BetaManagedAgentsFileNotFoundDeploymentPausedReasonErrorObject object`

          A file resource referenced by the deployment no longer exists.

          - `type: "file_not_found_error"`

        - `BetaManagedAgentsSessionResourceNotFoundDeploymentPausedReasonErrorObject object`

          A referenced resource no longer exists and its kind was not reported.

          - `type: "session_resource_not_found_error"`

        - `BetaManagedAgentsWorkspaceArchivedDeploymentPausedReasonErrorObject object`

          The deployment's workspace was archived.

          - `type: "workspace_archived_error"`

        - `BetaManagedAgentsOrganizationDisabledDeploymentPausedReasonErrorObject object`

          The deployment's organization is disabled.

          - `type: "organization_disabled_error"`

        - `BetaManagedAgentsMemoryStoreArchivedDeploymentPausedReasonErrorObject object`

          A memory store referenced by the deployment is archived.

          - `type: "memory_store_archived_error"`

        - `BetaManagedAgentsSkillNotFoundDeploymentPausedReasonErrorObject object`

          A skill referenced by the deployment's agent no longer exists.

          - `type: "skill_not_found_error"`

        - `BetaManagedAgentsVaultArchivedDeploymentPausedReasonErrorObject object`

          A vault referenced by the deployment is archived.

          - `type: "vault_archived_error"`

        - `BetaManagedAgentsUnknownDeploymentPausedReasonErrorObject object`

          An unrecognized error auto-paused the deployment. A fallback variant; matches a run whose `error.type` is `unknown_error`.

          - `type: "unknown_error"`

        - `BetaManagedAgentsSelfHostedResourcesUnsupportedDeploymentPausedReasonErrorObject object`

          The deployment configures resources, but its environment is self-hosted and cannot mount them.

          - `type: "self_hosted_resources_unsupported_error"`

        - `BetaManagedAgentsMCPEgressBlockedDeploymentPausedReasonErrorObject object`

          An MCP server host used by the deployment's agent is blocked by the environment's network policy.

          - `type: "mcp_egress_blocked_error"`

  - `resources: array of BetaManagedAgentsSessionResourceConfig`

    Resources attached to sessions created from this deployment. Echoes the input minus write-only credentials.

    - `BetaManagedAgentsGitHubRepositoryResourceConfig object`

      A GitHub repository mounted into each session's container. The authorization token is write-only and never returned.

      - `type: "github_repository"`

      - `url: string`

        Github URL of the repository

      - `checkout: optional BetaManagedAgentsBranchCheckout or BetaManagedAgentsCommitCheckout or null`

        Branch or commit to check out. Defaults to the repository's default branch.

        - `BetaManagedAgentsBranchCheckout object`

          - `type: "branch"`

          - `name: string`

            Branch name to check out.

            minLength: 1, maxLength: 255

        - `BetaManagedAgentsCommitCheckout object`

          - `type: "commit"`

          - `sha: string`

            Full commit SHA to check out.

            minLength: 7, maxLength: 64, pattern: ^[0-9a-fA-F]+$

      - `mount_path: optional string or null`

        Mount path in the container. Defaults to `/workspace/<repo-name>`.

    - `BetaManagedAgentsFileResourceConfig object`

      A file mounted into each session's container.

      - `type: "file"`

      - `file_id: string`

        ID of a previously uploaded file.

      - `mount_path: optional string or null`

        Mount path in the container. Defaults to `/mnt/session/uploads/<file_id>`.

    - `BetaManagedAgentsMemoryStoreResourceConfig object`

      A memory store attached to each session created from this deployment.

      - `type: "memory_store"`

      - `memory_store_id: string`

        The memory store ID (memstore_...). Must belong to the caller's organization and workspace.

      - `access: optional "read_write" or "read_only" or null`

        Access mode for the mounted store. Defaults to `read_write`. `read_only` mounts the store as a read-only filesystem.

        - `"read_write"`

        - `"read_only"`

      - `instructions: optional string or null`

        Per-attachment guidance for the agent on how to use this store. Rendered into the memory section of the system prompt. Max 4096 chars.

  - `schedule: BetaManagedAgentsSchedule or null`

    Recurring cron schedule. Presence enables scheduled execution; null means manual-only. Includes computed timestamps (next fire times, last run) on the cron variant.

    - `type: "cron"`

    - `expression: string`

      5-field POSIX cron expression: minute hour day-of-month month day-of-week (e.g., "0 9 * * 1-5" for weekdays at 9am). Day-of-week is 0-7 where 0 and 7 both mean Sunday. Extended cron syntax - seconds or year fields, and the special characters L, W, #, and ? - is not supported, nor are predefined shortcuts (@daily).

      minLength: 1, maxLength: 256

    - `timezone: string`

      IANA timezone identifier (e.g., "America/Los_Angeles", "UTC").

      minLength: 1

    - `last_run_at: optional string or null`

      Time the most recent scheduled run actually started. Null until one completes; preserved after the deployment is archived. Manual runs do not update this.

      format: date-time

    - `upcoming_runs_at: optional array of string`

      Up to 5 timestamps of upcoming cron occurrences. Non-empty for active and paused deployments (reflects what the schedule would do if unpaused); empty once the deployment is archived (`archived_at` set). Each fire is offset by a small per-schedule jitter, so a run will actually start at or shortly after its listed time.

  - `status: BetaManagedAgentsDeploymentStatus`

    Computed status of the deployment: `active` or `paused`. Archived deployments report `active` with `archived_at` set.

    - `"active"`

      The deployment is active and can run sessions. Archived deployments also report this status; check `archived_at` to distinguish them.

    - `"paused"`

      The deployment is paused. Autonomous triggers are suppressed; manual runs are still permitted.

  - `updated_at: string`

    Time the deployment was last updated.

    format: date-time

  - `vault_ids: array of string`

    Vault IDs supplying stored credentials for sessions created from this deployment.

  - `budget: optional BetaManagedAgentsBudgetLimit or null`

    Spend ceiling stamped onto each session created from this deployment. Absent when no budget is set.

    - `type: "limit"`

    - `max_list_cost: BetaMonetaryAmount`

      Maximum list cost the session may accrue. List price is used regardless of any negotiated discount, so the cap fires at or before the actual charge.

      - `amount: string`

        Amount in minor units of the currency, as an integer decimal string with no leading zeros: "2500" is $25.00 and "50" is fifty cents. A string rather than a number so no float rounding is ever applied.

        maxLength: 19, pattern: ^(0|[1-9]\d*)$

      - `currency: BetaCurrency`

        Uppercase ISO-4217 currency code. `USD` is the only currency currently supported; the accepted set is closed and grows only when a new currency is priced.

#### Example

```bash
curl https://api.anthropic.com/v1/deployments/$DEPLOYMENT_ID/pause \
    -X POST \
    -H 'Content-Length: 0' \
    -H 'anthropic-version: 2026-10-21' \
    -H 'anthropic-beta: managed-agents-2026-04-01' \
    -H "Authorization: Bearer $ANTHROPIC_API_KEY"
```

##### Response (200)

```json
{
  "id": "depl_011CZkZcDH3vPqd7xnEfwTai",
  "agent": {
    "id": "agent_011CZkYpogX7uDKUyvBTophP",
    "type": "agent",
    "version": 1
  },
  "archived_at": null,
  "async_tools": {
    "type": "disabled"
  },
  "created_at": "2026-03-15T10:00:00Z",
  "description": "Compiles yesterday's orders into a report every weekday morning.",
  "environment_id": "env_011CZkZ9X2dpNyB7HsEFoRfW",
  "initial_events": [
    {
      "content": [
        {
          "text": "Compile yesterday's orders into report.md.",
          "type": "text"
        }
      ],
      "type": "user.message"
    }
  ],
  "metadata": {},
  "name": "Daily order report",
  "paused_reason": null,
  "resources": [],
  "schedule": {
    "expression": "0 9 * * 1-5",
    "timezone": "America/Los_Angeles",
    "type": "cron",
    "last_run_at": "2026-03-16T16:00:09Z",
    "upcoming_runs_at": [
      "2026-03-17T16:00:00Z",
      "2026-03-18T16:00:00Z"
    ]
  },
  "status": "active",
  "type": "deployment",
  "updated_at": "2026-03-15T10:00:00Z",
  "vault_ids": [
    "vlt_011CZkZDLs7fYzm1hXNPeRjv"
  ],
  "budget": {
    "max_list_cost": {
      "amount": "2500",
      "currency": "USD"
    },
    "type": "limit"
  }
}
```

#### Example (Claude Platform on AWS)

```bash
curl https://aws-external-anthropic.$AWS_REGION.api.aws/v1/deployments/$DEPLOYMENT_ID/pause \
    -X POST \
    -H 'anthropic-version: 2026-10-21' \
    -H 'anthropic-beta: managed-agents-2026-04-01' \
    --aws-sigv4 "aws:amz:$AWS_REGION:aws-external-anthropic" \
    --user "$AWS_ACCESS_KEY_ID:$AWS_SECRET_ACCESS_KEY" \
    -H "x-amz-security-token: $AWS_SESSION_TOKEN" \
    -H "anthropic-workspace-id: $ANTHROPIC_AWS_WORKSPACE_ID"
```

#### Example (Google Cloud, Anthropic managed)

```bash
curl https://claude.googleapis.com/v1/projects/$ANTHROPIC_GOOGLE_CLOUD_PROJECT/locations/global/workspaces/$ANTHROPIC_GOOGLE_CLOUD_WORKSPACE_ID/invoke/v1/deployments/$DEPLOYMENT_ID/pause \
    -X POST \
    -H 'Content-Length: 0' \
    -H 'anthropic-version: 2026-10-21' \
    -H 'anthropic-beta: managed-agents-2026-04-01' \
    -H "Authorization: Bearer $(gcloud auth application-default print-access-token)"
```

### Unpause Deployment

**POST** `/v1/deployments/{deployment_id}/unpause`

Unpause Deployment

#### Path parameters

- `deployment_id: string`

  Unique identifier of the deployment to unpause.

#### Headers

- `"anthropic-version": optional string`

  The version of the Claude API you want to use.

  Read more about versioning and our version history [here](https://platform.claude.com/docs/en/api/versioning?sdk=http).

- `"anthropic-beta": optional array of AnthropicBeta`

  This endpoint is in beta: requests must send `managed-agents-2026-04-01` in this header.

  - `string`

  - `"computer-use-2024-10-22"`

  - `"computer-use-2025-01-24"`

  - `"output-128k-2025-02-19"`

  - `"mcp-client-2025-04-04"`

  - `"mcp-client-2025-11-20"`

  - `"dev-full-thinking-2025-05-14"`

  - `"interleaved-thinking-2025-05-14"`

  - `"code-execution-2025-05-22"`

  - `"context-1m-2025-08-07"`

  - `"context-management-2025-06-27"`

  - `"model-context-window-exceeded-2025-08-26"`

  - `"fast-mode-2026-02-01"`

  - `"output-300k-2026-03-24"`

  - `"user-profiles-2026-03-24"`

  - `"user-profiles-2026-08-18"`

  - `"user-profiles-2026-09-04"`

  - `"advisor-tool-2026-03-01"`

  - `"managed-agents-2026-04-01"`

  - `"dreaming-2026-04-21"`

  - `"thinking-token-count-2026-05-13"`

  - `"server-side-fallback-2026-06-01"`

  - `"server-side-fallback-2026-07-01"`

  - `"fallback-credit-2026-06-01"`

  - `"fallback-credit-2026-07-01"`

  - `"agent-memory-2026-07-22"`

  - `"mid-conversation-tool-changes-2026-07-01"`

  - `"compact-2026-01-12"`

  - `"computer-use-2025-11-24"`

  - `"mcp-tunnels-2026-06-22"`

  - `"structured-outputs-2025-11-13"`

  - `"task-budgets-2026-03-13"`

  - `"thinking-display-updates-2026-08-18"`

  - `"mid-conversation-output-config-2026-07-01"`

  - `"thinking-binding-controls-2026-08-01"`

  - `"mid-conversation-system-clear-at-2026-08-21"`

  - `"compact-2026-09-04"`

  - `"inline-tools-2026-09-15"`

  - `"mcp-client-2026-09-15"`

  - `"ce-plugins-2026-09-01"`

  - `"spend-limit-reads-2026-09-26"`

  - `"telemetry-destinations-2026-08-11"`

  - `"webhooks-2026-10-07"`

  - `"admin-user-sign-out-2026-10-08"`

  - `"message-threads-2026-08-12"`

  - `"analytics-usage-cost-2026-08-24"`

  - `"experimental-claude-tag-2026-10-21"`

  - `"admin-ip-allowlist-2026-10-22"`

  - `"ce-claude-code-managed-settings-2026-10-06"`

  - `"ce-connectors-2026-09-16"`

  - `"ce-project-tags-2026-10-09"`

  - `"efs-2026-10-01"`

  - `"google-managed-data-controls-2026-09-01"`

  - `"mcp-client-2026-11-21"`

  - `"platform-efs-attestation-2026-11-05"`

  - `"resumption-2026-10-08"`

  - `"thinking-display-titles-2026-12-01"`

  - `"user-profiles-billing-2026-10-01"`

- `"anthropic-workspace-id": optional string`

  Optional header to select the Workspace for this request. The value is a Workspace ID (for example, `wrkspc_011CZkZaBF1tNoB5wlCeusgy`).

  Only needed for credentials that can act on more than one Workspace. A credential that belongs to a specific Workspace may omit it; if sent, it must match that Workspace.

#### Returns

- `BetaManagedAgentsDeployment object`

  A deployment is a configured instance of an agent — it binds the agent to everything needed to run it autonomously: an environment, credentials, initial events, and an optional schedule.

  - `type: "deployment"`

  - `id: string`

    Unique identifier for this deployment.

  - `agent: BetaManagedAgentsAgentReference`

    Reference to the agent this deployment runs, resolved to a concrete version.

    - `type: "agent"`

    - `id: string`

    - `version: number`

      format: int32

  - `archived_at: string or null`

    Time the deployment was archived. Null if not archived.

    format: date-time

  - `async_tools: BetaManagedAgentsSessionAsyncTools`

    Whether the agent can keep working and respond to messages while its tool calls run. Applies to each session created from this deployment.

    - `BetaManagedAgentsSessionAsyncToolsEnabled object`

      The agent can keep working while its tool calls run.

      - `type: "enabled"`

    - `BetaManagedAgentsSessionAsyncToolsDisabled object`

      The agent waits for the results of its tool calls before resuming work.

      - `type: "disabled"`

  - `created_at: string`

    Time the deployment was created.

    format: date-time

  - `description: string or null`

    Description of what the deployment does.

  - `environment_id: string`

    ID of the `environment` where sessions run.

  - `initial_events: array of BetaManagedAgentsDeploymentInitialEvent`

    Events sent to each session immediately after creation.

    - `BetaManagedAgentsDeploymentUserMessageEvent object`

      A user message sent to the session.

      - `type: "user.message"`

      - `content: array of BetaManagedAgentsTextBlock or BetaManagedAgentsImageBlock or BetaManagedAgentsDocumentBlock or BetaManagedAgentsRedactedBlock`

        Array of content blocks for the user message.

        - `BetaManagedAgentsTextBlock object`

          Regular text content.

          - `type: "text"`

          - `text: string`

            The text content.

            minLength: 1

        - `BetaManagedAgentsImageBlock object`

          Image content specified directly as base64 data or as a reference via a URL.

          - `type: "image"`

          - `source: BetaManagedAgentsBase64ImageSource or BetaManagedAgentsURLImageSource or BetaManagedAgentsFileImageSource`

            The source of the image data.

            - `BetaManagedAgentsBase64ImageSource object`

              Base64-encoded image data.

              - `type: "base64"`

              - `data: string`

                Base64-encoded image data.

                minLength: 1

              - `media_type: string`

                MIME type of the image (e.g., "image/png", "image/jpeg", "image/gif", "image/webp").

                minLength: 1

            - `BetaManagedAgentsURLImageSource object`

              Image referenced by URL.

              - `type: "url"`

              - `url: string`

                URL of the image to fetch.

                minLength: 1

            - `BetaManagedAgentsFileImageSource object`

              Image referenced by file ID.

              - `type: "file"`

              - `file_id: string`

                ID of a previously uploaded file.

                minLength: 1

        - `BetaManagedAgentsDocumentBlock object`

          Document content, either specified directly as base64 data, as text, or as a reference via a URL.

          - `type: "document"`

          - `source: BetaManagedAgentsBase64DocumentSource or BetaManagedAgentsPlainTextDocumentSource or BetaManagedAgentsURLDocumentSource or BetaManagedAgentsFileDocumentSource`

            The source of the document data.

            - `BetaManagedAgentsBase64DocumentSource object`

              Base64-encoded document data.

              - `type: "base64"`

              - `data: string`

                Base64-encoded document data.

                minLength: 1

              - `media_type: string`

                MIME type of the document (e.g., "application/pdf").

                minLength: 1

            - `BetaManagedAgentsPlainTextDocumentSource object`

              Plain text document content.

              - `type: "text"`

              - `data: string`

                The plain text content.

                minLength: 1

              - `media_type: "text/plain"`

                MIME type of the text content. Must be "text/plain".

            - `BetaManagedAgentsURLDocumentSource object`

              Document referenced by URL.

              - `type: "url"`

              - `url: string`

                URL of the document to fetch.

                minLength: 1

            - `BetaManagedAgentsFileDocumentSource object`

              Document referenced by file ID.

              - `type: "file"`

              - `file_id: string`

                ID of a previously uploaded file.

                minLength: 1

          - `context: optional string or null`

            Additional context about the document for the model.

          - `title: optional string or null`

            The title of the document.

        - `BetaManagedAgentsRedactedBlock object`

          Placeholder for content withheld by Anthropic model policy.

          - `type: "redacted"`

    - `BetaManagedAgentsDeploymentUserDefineOutcomeEvent object`

      An outcome the agent should work toward. The agent begins work on receipt.

      - `type: "user.define_outcome"`

      - `description: string`

        What the agent should produce. This is the task specification.

      - `rubric: BetaManagedAgentsFileRubric or BetaManagedAgentsTextRubric`

        How to grade the outcome. Text or file reference.

        - `BetaManagedAgentsFileRubric object`

          Rubric referenced by a file uploaded via the Files API.

          - `type: "file"`

          - `file_id: string`

            ID of the rubric file.

        - `BetaManagedAgentsTextRubric object`

          Rubric content provided inline as text.

          - `type: "text"`

          - `content: string`

            Rubric content. Plain text or markdown — the grader treats it as freeform text.

      - `max_iterations: optional number or null`

        Eval→revision cycles before giving up. Default 3, max 20.

        format: int32

    - `BetaManagedAgentsDeploymentSystemMessageEvent object`

      Privileged context for the accompanying turn and all subsequent turns, appended to the session's system context as a `role: "system"` turn rather than replacing the top-level system prompt.

      - `type: "system.message"`

      - `content: array of BetaManagedAgentsSystemContentBlock`

        System content blocks to append. Text-only.

        - `type: "text"`

        - `text: string`

          The text content.

          minLength: 1

  - `metadata: map[string]`

    Arbitrary key-value metadata. Maximum 16 pairs.

  - `name: string`

    Human-readable name.

  - `paused_reason: BetaManagedAgentsDeploymentPausedReason or null`

    Why the deployment is `paused`. Non-null exactly when `status` is `paused`; null otherwise.

    - `BetaManagedAgentsManualDeploymentPausedReason object`

      The caller invoked the pause endpoint on the deployment.

      - `type: "manual"`

    - `BetaManagedAgentsErrorDeploymentPausedReason object`

      A scheduled fire recorded a failed run whose error auto-pauses the deployment.

      - `type: "error"`

      - `error: BetaManagedAgentsDeploymentPausedReasonErrorObject`

        The failed run's error.

        - `BetaManagedAgentsEnvironmentArchivedDeploymentPausedReasonErrorObject object`

          The deployment's environment was archived.

          - `type: "environment_archived_error"`

        - `BetaManagedAgentsAgentArchivedDeploymentPausedReasonErrorObject object`

          The deployment's agent was archived.

          - `type: "agent_archived_error"`

        - `BetaManagedAgentsEnvironmentNotFoundDeploymentPausedReasonErrorObject object`

          The deployment's environment no longer exists.

          - `type: "environment_not_found_error"`

        - `BetaManagedAgentsVaultNotFoundDeploymentPausedReasonErrorObject object`

          A vault referenced by the deployment no longer exists.

          - `type: "vault_not_found_error"`

        - `BetaManagedAgentsFileNotFoundDeploymentPausedReasonErrorObject object`

          A file resource referenced by the deployment no longer exists.

          - `type: "file_not_found_error"`

        - `BetaManagedAgentsSessionResourceNotFoundDeploymentPausedReasonErrorObject object`

          A referenced resource no longer exists and its kind was not reported.

          - `type: "session_resource_not_found_error"`

        - `BetaManagedAgentsWorkspaceArchivedDeploymentPausedReasonErrorObject object`

          The deployment's workspace was archived.

          - `type: "workspace_archived_error"`

        - `BetaManagedAgentsOrganizationDisabledDeploymentPausedReasonErrorObject object`

          The deployment's organization is disabled.

          - `type: "organization_disabled_error"`

        - `BetaManagedAgentsMemoryStoreArchivedDeploymentPausedReasonErrorObject object`

          A memory store referenced by the deployment is archived.

          - `type: "memory_store_archived_error"`

        - `BetaManagedAgentsSkillNotFoundDeploymentPausedReasonErrorObject object`

          A skill referenced by the deployment's agent no longer exists.

          - `type: "skill_not_found_error"`

        - `BetaManagedAgentsVaultArchivedDeploymentPausedReasonErrorObject object`

          A vault referenced by the deployment is archived.

          - `type: "vault_archived_error"`

        - `BetaManagedAgentsUnknownDeploymentPausedReasonErrorObject object`

          An unrecognized error auto-paused the deployment. A fallback variant; matches a run whose `error.type` is `unknown_error`.

          - `type: "unknown_error"`

        - `BetaManagedAgentsSelfHostedResourcesUnsupportedDeploymentPausedReasonErrorObject object`

          The deployment configures resources, but its environment is self-hosted and cannot mount them.

          - `type: "self_hosted_resources_unsupported_error"`

        - `BetaManagedAgentsMCPEgressBlockedDeploymentPausedReasonErrorObject object`

          An MCP server host used by the deployment's agent is blocked by the environment's network policy.

          - `type: "mcp_egress_blocked_error"`

  - `resources: array of BetaManagedAgentsSessionResourceConfig`

    Resources attached to sessions created from this deployment. Echoes the input minus write-only credentials.

    - `BetaManagedAgentsGitHubRepositoryResourceConfig object`

      A GitHub repository mounted into each session's container. The authorization token is write-only and never returned.

      - `type: "github_repository"`

      - `url: string`

        Github URL of the repository

      - `checkout: optional BetaManagedAgentsBranchCheckout or BetaManagedAgentsCommitCheckout or null`

        Branch or commit to check out. Defaults to the repository's default branch.

        - `BetaManagedAgentsBranchCheckout object`

          - `type: "branch"`

          - `name: string`

            Branch name to check out.

            minLength: 1, maxLength: 255

        - `BetaManagedAgentsCommitCheckout object`

          - `type: "commit"`

          - `sha: string`

            Full commit SHA to check out.

            minLength: 7, maxLength: 64, pattern: ^[0-9a-fA-F]+$

      - `mount_path: optional string or null`

        Mount path in the container. Defaults to `/workspace/<repo-name>`.

    - `BetaManagedAgentsFileResourceConfig object`

      A file mounted into each session's container.

      - `type: "file"`

      - `file_id: string`

        ID of a previously uploaded file.

      - `mount_path: optional string or null`

        Mount path in the container. Defaults to `/mnt/session/uploads/<file_id>`.

    - `BetaManagedAgentsMemoryStoreResourceConfig object`

      A memory store attached to each session created from this deployment.

      - `type: "memory_store"`

      - `memory_store_id: string`

        The memory store ID (memstore_...). Must belong to the caller's organization and workspace.

      - `access: optional "read_write" or "read_only" or null`

        Access mode for the mounted store. Defaults to `read_write`. `read_only` mounts the store as a read-only filesystem.

        - `"read_write"`

        - `"read_only"`

      - `instructions: optional string or null`

        Per-attachment guidance for the agent on how to use this store. Rendered into the memory section of the system prompt. Max 4096 chars.

  - `schedule: BetaManagedAgentsSchedule or null`

    Recurring cron schedule. Presence enables scheduled execution; null means manual-only. Includes computed timestamps (next fire times, last run) on the cron variant.

    - `type: "cron"`

    - `expression: string`

      5-field POSIX cron expression: minute hour day-of-month month day-of-week (e.g., "0 9 * * 1-5" for weekdays at 9am). Day-of-week is 0-7 where 0 and 7 both mean Sunday. Extended cron syntax - seconds or year fields, and the special characters L, W, #, and ? - is not supported, nor are predefined shortcuts (@daily).

      minLength: 1, maxLength: 256

    - `timezone: string`

      IANA timezone identifier (e.g., "America/Los_Angeles", "UTC").

      minLength: 1

    - `last_run_at: optional string or null`

      Time the most recent scheduled run actually started. Null until one completes; preserved after the deployment is archived. Manual runs do not update this.

      format: date-time

    - `upcoming_runs_at: optional array of string`

      Up to 5 timestamps of upcoming cron occurrences. Non-empty for active and paused deployments (reflects what the schedule would do if unpaused); empty once the deployment is archived (`archived_at` set). Each fire is offset by a small per-schedule jitter, so a run will actually start at or shortly after its listed time.

  - `status: BetaManagedAgentsDeploymentStatus`

    Computed status of the deployment: `active` or `paused`. Archived deployments report `active` with `archived_at` set.

    - `"active"`

      The deployment is active and can run sessions. Archived deployments also report this status; check `archived_at` to distinguish them.

    - `"paused"`

      The deployment is paused. Autonomous triggers are suppressed; manual runs are still permitted.

  - `updated_at: string`

    Time the deployment was last updated.

    format: date-time

  - `vault_ids: array of string`

    Vault IDs supplying stored credentials for sessions created from this deployment.

  - `budget: optional BetaManagedAgentsBudgetLimit or null`

    Spend ceiling stamped onto each session created from this deployment. Absent when no budget is set.

    - `type: "limit"`

    - `max_list_cost: BetaMonetaryAmount`

      Maximum list cost the session may accrue. List price is used regardless of any negotiated discount, so the cap fires at or before the actual charge.

      - `amount: string`

        Amount in minor units of the currency, as an integer decimal string with no leading zeros: "2500" is $25.00 and "50" is fifty cents. A string rather than a number so no float rounding is ever applied.

        maxLength: 19, pattern: ^(0|[1-9]\d*)$

      - `currency: BetaCurrency`

        Uppercase ISO-4217 currency code. `USD` is the only currency currently supported; the accepted set is closed and grows only when a new currency is priced.

#### Example

```bash
curl https://api.anthropic.com/v1/deployments/$DEPLOYMENT_ID/unpause \
    -X POST \
    -H 'Content-Length: 0' \
    -H 'anthropic-version: 2026-10-21' \
    -H 'anthropic-beta: managed-agents-2026-04-01' \
    -H "Authorization: Bearer $ANTHROPIC_API_KEY"
```

##### Response (200)

```json
{
  "id": "depl_011CZkZcDH3vPqd7xnEfwTai",
  "agent": {
    "id": "agent_011CZkYpogX7uDKUyvBTophP",
    "type": "agent",
    "version": 1
  },
  "archived_at": null,
  "async_tools": {
    "type": "disabled"
  },
  "created_at": "2026-03-15T10:00:00Z",
  "description": "Compiles yesterday's orders into a report every weekday morning.",
  "environment_id": "env_011CZkZ9X2dpNyB7HsEFoRfW",
  "initial_events": [
    {
      "content": [
        {
          "text": "Compile yesterday's orders into report.md.",
          "type": "text"
        }
      ],
      "type": "user.message"
    }
  ],
  "metadata": {},
  "name": "Daily order report",
  "paused_reason": null,
  "resources": [],
  "schedule": {
    "expression": "0 9 * * 1-5",
    "timezone": "America/Los_Angeles",
    "type": "cron",
    "last_run_at": "2026-03-16T16:00:09Z",
    "upcoming_runs_at": [
      "2026-03-17T16:00:00Z",
      "2026-03-18T16:00:00Z"
    ]
  },
  "status": "active",
  "type": "deployment",
  "updated_at": "2026-03-15T10:00:00Z",
  "vault_ids": [
    "vlt_011CZkZDLs7fYzm1hXNPeRjv"
  ],
  "budget": {
    "max_list_cost": {
      "amount": "2500",
      "currency": "USD"
    },
    "type": "limit"
  }
}
```

#### Example (Claude Platform on AWS)

```bash
curl https://aws-external-anthropic.$AWS_REGION.api.aws/v1/deployments/$DEPLOYMENT_ID/unpause \
    -X POST \
    -H 'anthropic-version: 2026-10-21' \
    -H 'anthropic-beta: managed-agents-2026-04-01' \
    --aws-sigv4 "aws:amz:$AWS_REGION:aws-external-anthropic" \
    --user "$AWS_ACCESS_KEY_ID:$AWS_SECRET_ACCESS_KEY" \
    -H "x-amz-security-token: $AWS_SESSION_TOKEN" \
    -H "anthropic-workspace-id: $ANTHROPIC_AWS_WORKSPACE_ID"
```

#### Example (Google Cloud, Anthropic managed)

```bash
curl https://claude.googleapis.com/v1/projects/$ANTHROPIC_GOOGLE_CLOUD_PROJECT/locations/global/workspaces/$ANTHROPIC_GOOGLE_CLOUD_WORKSPACE_ID/invoke/v1/deployments/$DEPLOYMENT_ID/unpause \
    -X POST \
    -H 'Content-Length: 0' \
    -H 'anthropic-version: 2026-10-21' \
    -H 'anthropic-beta: managed-agents-2026-04-01' \
    -H "Authorization: Bearer $(gcloud auth application-default print-access-token)"
```

## Beta › Deployment Runs

### List Deployment Runs

**GET** `/v1/deployment_runs`

List Deployment Runs

#### Query parameters

- `"created_at[gt]": optional string`

  Return runs created strictly after this time (exclusive).

  format: date-time

- `"created_at[gte]": optional string`

  Return runs created at or after this time (inclusive).

  format: date-time

- `"created_at[lt]": optional string`

  Return runs created strictly before this time (exclusive).

  format: date-time

- `"created_at[lte]": optional string`

  Return runs created at or before this time (inclusive).

  format: date-time

- `deployment_id: optional string`

  Filter to a specific deployment. Omit to list across all deployments in the workspace. Filtering by a non-existent `deployment_id` returns 200 with empty data.

- `has_error: optional boolean`

  Filter: true for runs with non-null `error`, false for runs with non-null `session_id`. Omit for all.

- `limit: optional number`

  Maximum results per page. Default 20, maximum 1000.

  format: int32, maximum: 1000

- `page: optional string`

  Opaque pagination cursor. Pass `next_page` from the previous response. Invalid or expired cursors return 400.

- `trigger_type: optional BetaManagedAgentsTriggerType`

  Filter runs by what triggered them. Omit to return all runs.

  - `"schedule"`

    The run was fired by the deployment's cron schedule.

  - `"manual"`

    The run was started manually by creating a session directly against the deployment.

#### Headers

- `"anthropic-version": optional string`

  The version of the Claude API you want to use.

  Read more about versioning and our version history [here](https://platform.claude.com/docs/en/api/versioning?sdk=http).

- `"anthropic-beta": optional array of AnthropicBeta`

  This endpoint is in beta: requests must send `managed-agents-2026-04-01` in this header.

  - `string`

  - `"computer-use-2024-10-22"`

  - `"computer-use-2025-01-24"`

  - `"output-128k-2025-02-19"`

  - `"mcp-client-2025-04-04"`

  - `"mcp-client-2025-11-20"`

  - `"dev-full-thinking-2025-05-14"`

  - `"interleaved-thinking-2025-05-14"`

  - `"code-execution-2025-05-22"`

  - `"context-1m-2025-08-07"`

  - `"context-management-2025-06-27"`

  - `"model-context-window-exceeded-2025-08-26"`

  - `"fast-mode-2026-02-01"`

  - `"output-300k-2026-03-24"`

  - `"user-profiles-2026-03-24"`

  - `"user-profiles-2026-08-18"`

  - `"user-profiles-2026-09-04"`

  - `"advisor-tool-2026-03-01"`

  - `"managed-agents-2026-04-01"`

  - `"dreaming-2026-04-21"`

  - `"thinking-token-count-2026-05-13"`

  - `"server-side-fallback-2026-06-01"`

  - `"server-side-fallback-2026-07-01"`

  - `"fallback-credit-2026-06-01"`

  - `"fallback-credit-2026-07-01"`

  - `"agent-memory-2026-07-22"`

  - `"mid-conversation-tool-changes-2026-07-01"`

  - `"compact-2026-01-12"`

  - `"computer-use-2025-11-24"`

  - `"mcp-tunnels-2026-06-22"`

  - `"structured-outputs-2025-11-13"`

  - `"task-budgets-2026-03-13"`

  - `"thinking-display-updates-2026-08-18"`

  - `"mid-conversation-output-config-2026-07-01"`

  - `"thinking-binding-controls-2026-08-01"`

  - `"mid-conversation-system-clear-at-2026-08-21"`

  - `"compact-2026-09-04"`

  - `"inline-tools-2026-09-15"`

  - `"mcp-client-2026-09-15"`

  - `"ce-plugins-2026-09-01"`

  - `"spend-limit-reads-2026-09-26"`

  - `"telemetry-destinations-2026-08-11"`

  - `"webhooks-2026-10-07"`

  - `"admin-user-sign-out-2026-10-08"`

  - `"message-threads-2026-08-12"`

  - `"analytics-usage-cost-2026-08-24"`

  - `"experimental-claude-tag-2026-10-21"`

  - `"admin-ip-allowlist-2026-10-22"`

  - `"ce-claude-code-managed-settings-2026-10-06"`

  - `"ce-connectors-2026-09-16"`

  - `"ce-project-tags-2026-10-09"`

  - `"efs-2026-10-01"`

  - `"google-managed-data-controls-2026-09-01"`

  - `"mcp-client-2026-11-21"`

  - `"platform-efs-attestation-2026-11-05"`

  - `"resumption-2026-10-08"`

  - `"thinking-display-titles-2026-12-01"`

  - `"user-profiles-billing-2026-10-01"`

- `"anthropic-workspace-id": optional string`

  Optional header to select the Workspace for this request. The value is a Workspace ID (for example, `wrkspc_011CZkZaBF1tNoB5wlCeusgy`).

  Only needed for credentials that can act on more than one Workspace. A credential that belongs to a specific Workspace may omit it; if sent, it must match that Workspace.

#### Returns

- `data: array of BetaManagedAgentsDeploymentRun`

  List of deployment runs.

  - `type: "deployment_run"`

  - `id: string`

    Unique identifier for this run (`drun_...`).

  - `agent: BetaManagedAgentsAgentReference`

    Snapshot of the agent at fire time. Always fully resolved — deployments pin agent + version.

    - `type: "agent"`

    - `id: string`

    - `version: number`

      format: int32

  - `created_at: string`

    Time this run record was persisted.

    format: date-time

  - `deployment_id: string`

    ID of the deployment that produced this run.

  - `error: BetaManagedAgentsEnvironmentArchivedRunErrorObject or BetaManagedAgentsAgentArchivedRunErrorObject or BetaManagedAgentsEnvironmentNotFoundRunErrorObject or 13 more or null`

    Populated on creation failure. Null on success. Exactly one of `session_id` or `error` is non-null.

    - `BetaManagedAgentsEnvironmentArchivedRunErrorObject object`

      The deployment's environment was archived.

      - `type: "environment_archived_error"`

      - `message: string`

        Human-readable error description.

    - `BetaManagedAgentsAgentArchivedRunErrorObject object`

      The deployment's agent was archived.

      - `type: "agent_archived_error"`

      - `message: string`

        Human-readable error description.

    - `BetaManagedAgentsEnvironmentNotFoundRunErrorObject object`

      The deployment's environment no longer exists.

      - `type: "environment_not_found_error"`

      - `message: string`

        Human-readable error description.

    - `BetaManagedAgentsVaultNotFoundRunErrorObject object`

      A vault referenced by the deployment no longer exists.

      - `type: "vault_not_found_error"`

      - `message: string`

        Human-readable error description.

    - `BetaManagedAgentsVaultArchivedRunErrorObject object`

      A vault referenced by the deployment is archived.

      - `type: "vault_archived_error"`

      - `message: string`

        Human-readable error description.

    - `BetaManagedAgentsFileNotFoundRunErrorObject object`

      A file resource referenced by the deployment no longer exists.

      - `type: "file_not_found_error"`

      - `message: string`

        Human-readable error description.

    - `BetaManagedAgentsMemoryStoreArchivedRunErrorObject object`

      A memory store referenced by the deployment is archived.

      - `type: "memory_store_archived_error"`

      - `message: string`

        Human-readable error description.

    - `BetaManagedAgentsSkillNotFoundRunErrorObject object`

      A skill referenced by the deployment's agent no longer exists.

      - `type: "skill_not_found_error"`

      - `message: string`

        Human-readable error description.

    - `BetaManagedAgentsSessionResourceNotFoundRunErrorObject object`

      A referenced resource no longer exists and its kind was not reported.

      - `type: "session_resource_not_found_error"`

      - `message: string`

        Human-readable error description.

    - `BetaManagedAgentsWorkspaceArchivedRunErrorObject object`

      The deployment's workspace was archived.

      - `type: "workspace_archived_error"`

      - `message: string`

        Human-readable error description.

    - `BetaManagedAgentsOrganizationDisabledRunErrorObject object`

      The deployment's organization is disabled.

      - `type: "organization_disabled_error"`

      - `message: string`

        Human-readable error description.

    - `BetaManagedAgentsSessionRateLimitedRunErrorObject object`

      Session creation was rejected due to rate limiting. The schedule keeps firing; subsequent runs may succeed.

      - `type: "session_rate_limited_error"`

      - `message: string`

        Human-readable error description.

    - `BetaManagedAgentsSessionCreationRejectedRunErrorObject object`

      The session create request was rejected with a non-retryable validation error.

      - `type: "session_creation_rejected_error"`

      - `message: string`

        Human-readable error description.

    - `BetaManagedAgentsUnknownRunErrorObject object`

      An unknown or unexpected error caused the run to fail. A fallback variant; clients that do not recognize a new error type can match on message alone.

      - `type: "unknown_error"`

      - `message: string`

        Human-readable error description.

    - `BetaManagedAgentsSelfHostedResourcesUnsupportedRunErrorObject object`

      The deployment configures resources, but its environment is self-hosted and cannot mount them.

      - `type: "self_hosted_resources_unsupported_error"`

      - `message: string`

        Human-readable error description.

    - `BetaManagedAgentsMCPEgressBlockedRunErrorObject object`

      An MCP server host used by the deployment's agent is blocked by the environment's network policy.

      - `type: "mcp_egress_blocked_error"`

      - `message: string`

        Human-readable error description.

  - `session_id: string or null`

    Populated on success. Null on creation failure. Exactly one of `session_id` or `error` is non-null.

  - `trigger_context: BetaManagedAgentsTriggerContext`

    What triggered this run and trigger-specific metadata.

    - `BetaManagedAgentsScheduleTriggerContext object`

      The run was fired by the deployment's cron schedule.

      - `type: "schedule"`

      - `scheduled_at: string`

        The UTC instant at which the cron expression matched in the configured timezone, before jitter is applied. At most one run is recorded per (`deployment_id`, `scheduled_at`) pair.

        format: date-time

    - `BetaManagedAgentsManualTriggerContext object`

      The run was started manually by creating a session directly against the deployment.

      - `type: "manual"`

- `next_page: optional string or null`

  Opaque cursor for the next page. Null when no more results.

#### Example

```bash
curl https://api.anthropic.com/v1/deployment_runs \
    -H 'anthropic-version: 2026-10-21' \
    -H 'anthropic-beta: managed-agents-2026-04-01' \
    -H "Authorization: Bearer $ANTHROPIC_API_KEY"
```

##### Response (200)

```json
{
  "data": [
    {
      "id": "id",
      "agent": {
        "id": "agent_011CZkYqphY8vELVzwCUpqiQ",
        "type": "agent",
        "version": 1
      },
      "created_at": "2019-12-27T18:11:19.117Z",
      "deployment_id": "deployment_id",
      "error": {
        "message": "message",
        "type": "environment_archived_error"
      },
      "session_id": "session_id",
      "trigger_context": {
        "scheduled_at": "2019-12-27T18:11:19.117Z",
        "type": "schedule"
      },
      "type": "deployment_run"
    }
  ],
  "next_page": "next_page"
}
```

#### Example (Claude Platform on AWS)

```bash
curl https://aws-external-anthropic.$AWS_REGION.api.aws/v1/deployment_runs \
    -H 'anthropic-version: 2026-10-21' \
    -H 'anthropic-beta: managed-agents-2026-04-01' \
    --aws-sigv4 "aws:amz:$AWS_REGION:aws-external-anthropic" \
    --user "$AWS_ACCESS_KEY_ID:$AWS_SECRET_ACCESS_KEY" \
    -H "x-amz-security-token: $AWS_SESSION_TOKEN" \
    -H "anthropic-workspace-id: $ANTHROPIC_AWS_WORKSPACE_ID"
```

#### Example (Google Cloud, Anthropic managed)

```bash
curl https://claude.googleapis.com/v1/projects/$ANTHROPIC_GOOGLE_CLOUD_PROJECT/locations/global/workspaces/$ANTHROPIC_GOOGLE_CLOUD_WORKSPACE_ID/invoke/v1/deployment_runs \
    -H 'anthropic-version: 2026-10-21' \
    -H 'anthropic-beta: managed-agents-2026-04-01' \
    -H "Authorization: Bearer $(gcloud auth application-default print-access-token)"
```

### Get Deployment Run

**GET** `/v1/deployment_runs/{deployment_run_id}`

Get Deployment Run

#### Path parameters

- `deployment_run_id: string`

  Unique identifier of the deployment run.

#### Headers

- `"anthropic-version": optional string`

  The version of the Claude API you want to use.

  Read more about versioning and our version history [here](https://platform.claude.com/docs/en/api/versioning?sdk=http).

- `"anthropic-beta": optional array of AnthropicBeta`

  This endpoint is in beta: requests must send `managed-agents-2026-04-01` in this header.

  - `string`

  - `"computer-use-2024-10-22"`

  - `"computer-use-2025-01-24"`

  - `"output-128k-2025-02-19"`

  - `"mcp-client-2025-04-04"`

  - `"mcp-client-2025-11-20"`

  - `"dev-full-thinking-2025-05-14"`

  - `"interleaved-thinking-2025-05-14"`

  - `"code-execution-2025-05-22"`

  - `"context-1m-2025-08-07"`

  - `"context-management-2025-06-27"`

  - `"model-context-window-exceeded-2025-08-26"`

  - `"fast-mode-2026-02-01"`

  - `"output-300k-2026-03-24"`

  - `"user-profiles-2026-03-24"`

  - `"user-profiles-2026-08-18"`

  - `"user-profiles-2026-09-04"`

  - `"advisor-tool-2026-03-01"`

  - `"managed-agents-2026-04-01"`

  - `"dreaming-2026-04-21"`

  - `"thinking-token-count-2026-05-13"`

  - `"server-side-fallback-2026-06-01"`

  - `"server-side-fallback-2026-07-01"`

  - `"fallback-credit-2026-06-01"`

  - `"fallback-credit-2026-07-01"`

  - `"agent-memory-2026-07-22"`

  - `"mid-conversation-tool-changes-2026-07-01"`

  - `"compact-2026-01-12"`

  - `"computer-use-2025-11-24"`

  - `"mcp-tunnels-2026-06-22"`

  - `"structured-outputs-2025-11-13"`

  - `"task-budgets-2026-03-13"`

  - `"thinking-display-updates-2026-08-18"`

  - `"mid-conversation-output-config-2026-07-01"`

  - `"thinking-binding-controls-2026-08-01"`

  - `"mid-conversation-system-clear-at-2026-08-21"`

  - `"compact-2026-09-04"`

  - `"inline-tools-2026-09-15"`

  - `"mcp-client-2026-09-15"`

  - `"ce-plugins-2026-09-01"`

  - `"spend-limit-reads-2026-09-26"`

  - `"telemetry-destinations-2026-08-11"`

  - `"webhooks-2026-10-07"`

  - `"admin-user-sign-out-2026-10-08"`

  - `"message-threads-2026-08-12"`

  - `"analytics-usage-cost-2026-08-24"`

  - `"experimental-claude-tag-2026-10-21"`

  - `"admin-ip-allowlist-2026-10-22"`

  - `"ce-claude-code-managed-settings-2026-10-06"`

  - `"ce-connectors-2026-09-16"`

  - `"ce-project-tags-2026-10-09"`

  - `"efs-2026-10-01"`

  - `"google-managed-data-controls-2026-09-01"`

  - `"mcp-client-2026-11-21"`

  - `"platform-efs-attestation-2026-11-05"`

  - `"resumption-2026-10-08"`

  - `"thinking-display-titles-2026-12-01"`

  - `"user-profiles-billing-2026-10-01"`

- `"anthropic-workspace-id": optional string`

  Optional header to select the Workspace for this request. The value is a Workspace ID (for example, `wrkspc_011CZkZaBF1tNoB5wlCeusgy`).

  Only needed for credentials that can act on more than one Workspace. A credential that belongs to a specific Workspace may omit it; if sent, it must match that Workspace.

#### Returns

- `BetaManagedAgentsDeploymentRun object`

  A persistent, append-only record of a single deployment execution. Records session creation success or failure — no session lifecycle tracking.

  - `type: "deployment_run"`

  - `id: string`

    Unique identifier for this run (`drun_...`).

  - `agent: BetaManagedAgentsAgentReference`

    Snapshot of the agent at fire time. Always fully resolved — deployments pin agent + version.

    - `type: "agent"`

    - `id: string`

    - `version: number`

      format: int32

  - `created_at: string`

    Time this run record was persisted.

    format: date-time

  - `deployment_id: string`

    ID of the deployment that produced this run.

  - `error: BetaManagedAgentsEnvironmentArchivedRunErrorObject or BetaManagedAgentsAgentArchivedRunErrorObject or BetaManagedAgentsEnvironmentNotFoundRunErrorObject or 13 more or null`

    Populated on creation failure. Null on success. Exactly one of `session_id` or `error` is non-null.

    - `BetaManagedAgentsEnvironmentArchivedRunErrorObject object`

      The deployment's environment was archived.

      - `type: "environment_archived_error"`

      - `message: string`

        Human-readable error description.

    - `BetaManagedAgentsAgentArchivedRunErrorObject object`

      The deployment's agent was archived.

      - `type: "agent_archived_error"`

      - `message: string`

        Human-readable error description.

    - `BetaManagedAgentsEnvironmentNotFoundRunErrorObject object`

      The deployment's environment no longer exists.

      - `type: "environment_not_found_error"`

      - `message: string`

        Human-readable error description.

    - `BetaManagedAgentsVaultNotFoundRunErrorObject object`

      A vault referenced by the deployment no longer exists.

      - `type: "vault_not_found_error"`

      - `message: string`

        Human-readable error description.

    - `BetaManagedAgentsVaultArchivedRunErrorObject object`

      A vault referenced by the deployment is archived.

      - `type: "vault_archived_error"`

      - `message: string`

        Human-readable error description.

    - `BetaManagedAgentsFileNotFoundRunErrorObject object`

      A file resource referenced by the deployment no longer exists.

      - `type: "file_not_found_error"`

      - `message: string`

        Human-readable error description.

    - `BetaManagedAgentsMemoryStoreArchivedRunErrorObject object`

      A memory store referenced by the deployment is archived.

      - `type: "memory_store_archived_error"`

      - `message: string`

        Human-readable error description.

    - `BetaManagedAgentsSkillNotFoundRunErrorObject object`

      A skill referenced by the deployment's agent no longer exists.

      - `type: "skill_not_found_error"`

      - `message: string`

        Human-readable error description.

    - `BetaManagedAgentsSessionResourceNotFoundRunErrorObject object`

      A referenced resource no longer exists and its kind was not reported.

      - `type: "session_resource_not_found_error"`

      - `message: string`

        Human-readable error description.

    - `BetaManagedAgentsWorkspaceArchivedRunErrorObject object`

      The deployment's workspace was archived.

      - `type: "workspace_archived_error"`

      - `message: string`

        Human-readable error description.

    - `BetaManagedAgentsOrganizationDisabledRunErrorObject object`

      The deployment's organization is disabled.

      - `type: "organization_disabled_error"`

      - `message: string`

        Human-readable error description.

    - `BetaManagedAgentsSessionRateLimitedRunErrorObject object`

      Session creation was rejected due to rate limiting. The schedule keeps firing; subsequent runs may succeed.

      - `type: "session_rate_limited_error"`

      - `message: string`

        Human-readable error description.

    - `BetaManagedAgentsSessionCreationRejectedRunErrorObject object`

      The session create request was rejected with a non-retryable validation error.

      - `type: "session_creation_rejected_error"`

      - `message: string`

        Human-readable error description.

    - `BetaManagedAgentsUnknownRunErrorObject object`

      An unknown or unexpected error caused the run to fail. A fallback variant; clients that do not recognize a new error type can match on message alone.

      - `type: "unknown_error"`

      - `message: string`

        Human-readable error description.

    - `BetaManagedAgentsSelfHostedResourcesUnsupportedRunErrorObject object`

      The deployment configures resources, but its environment is self-hosted and cannot mount them.

      - `type: "self_hosted_resources_unsupported_error"`

      - `message: string`

        Human-readable error description.

    - `BetaManagedAgentsMCPEgressBlockedRunErrorObject object`

      An MCP server host used by the deployment's agent is blocked by the environment's network policy.

      - `type: "mcp_egress_blocked_error"`

      - `message: string`

        Human-readable error description.

  - `session_id: string or null`

    Populated on success. Null on creation failure. Exactly one of `session_id` or `error` is non-null.

  - `trigger_context: BetaManagedAgentsTriggerContext`

    What triggered this run and trigger-specific metadata.

    - `BetaManagedAgentsScheduleTriggerContext object`

      The run was fired by the deployment's cron schedule.

      - `type: "schedule"`

      - `scheduled_at: string`

        The UTC instant at which the cron expression matched in the configured timezone, before jitter is applied. At most one run is recorded per (`deployment_id`, `scheduled_at`) pair.

        format: date-time

    - `BetaManagedAgentsManualTriggerContext object`

      The run was started manually by creating a session directly against the deployment.

      - `type: "manual"`

#### Example

```bash
curl https://api.anthropic.com/v1/deployment_runs/$DEPLOYMENT_RUN_ID \
    -H 'anthropic-version: 2026-10-21' \
    -H 'anthropic-beta: managed-agents-2026-04-01' \
    -H "Authorization: Bearer $ANTHROPIC_API_KEY"
```

##### Response (200)

```json
{
  "id": "id",
  "agent": {
    "id": "agent_011CZkYqphY8vELVzwCUpqiQ",
    "type": "agent",
    "version": 1
  },
  "created_at": "2019-12-27T18:11:19.117Z",
  "deployment_id": "deployment_id",
  "error": {
    "message": "message",
    "type": "environment_archived_error"
  },
  "session_id": "session_id",
  "trigger_context": {
    "scheduled_at": "2019-12-27T18:11:19.117Z",
    "type": "schedule"
  },
  "type": "deployment_run"
}
```

#### Example (Claude Platform on AWS)

```bash
curl https://aws-external-anthropic.$AWS_REGION.api.aws/v1/deployment_runs/$DEPLOYMENT_RUN_ID \
    -H 'anthropic-version: 2026-10-21' \
    -H 'anthropic-beta: managed-agents-2026-04-01' \
    --aws-sigv4 "aws:amz:$AWS_REGION:aws-external-anthropic" \
    --user "$AWS_ACCESS_KEY_ID:$AWS_SECRET_ACCESS_KEY" \
    -H "x-amz-security-token: $AWS_SESSION_TOKEN" \
    -H "anthropic-workspace-id: $ANTHROPIC_AWS_WORKSPACE_ID"
```

#### Example (Google Cloud, Anthropic managed)

```bash
curl https://claude.googleapis.com/v1/projects/$ANTHROPIC_GOOGLE_CLOUD_PROJECT/locations/global/workspaces/$ANTHROPIC_GOOGLE_CLOUD_WORKSPACE_ID/invoke/v1/deployment_runs/$DEPLOYMENT_RUN_ID \
    -H 'anthropic-version: 2026-10-21' \
    -H 'anthropic-beta: managed-agents-2026-04-01' \
    -H "Authorization: Bearer $(gcloud auth application-default print-access-token)"
```

## Beta › Vaults

### Create a Vault

**POST** `/v1/vaults`

Create a Vault

#### Headers

- `"anthropic-version": optional string`

  The version of the Claude API you want to use.

  Read more about versioning and our version history [here](https://platform.claude.com/docs/en/api/versioning?sdk=http).

- `"anthropic-beta": optional array of AnthropicBeta`

  This endpoint is in beta: requests must send `managed-agents-2026-04-01` in this header.

  - `string`

  - `"computer-use-2024-10-22"`

  - `"computer-use-2025-01-24"`

  - `"output-128k-2025-02-19"`

  - `"mcp-client-2025-04-04"`

  - `"mcp-client-2025-11-20"`

  - `"dev-full-thinking-2025-05-14"`

  - `"interleaved-thinking-2025-05-14"`

  - `"code-execution-2025-05-22"`

  - `"context-1m-2025-08-07"`

  - `"context-management-2025-06-27"`

  - `"model-context-window-exceeded-2025-08-26"`

  - `"fast-mode-2026-02-01"`

  - `"output-300k-2026-03-24"`

  - `"user-profiles-2026-03-24"`

  - `"user-profiles-2026-08-18"`

  - `"user-profiles-2026-09-04"`

  - `"advisor-tool-2026-03-01"`

  - `"managed-agents-2026-04-01"`

  - `"dreaming-2026-04-21"`

  - `"thinking-token-count-2026-05-13"`

  - `"server-side-fallback-2026-06-01"`

  - `"server-side-fallback-2026-07-01"`

  - `"fallback-credit-2026-06-01"`

  - `"fallback-credit-2026-07-01"`

  - `"agent-memory-2026-07-22"`

  - `"mid-conversation-tool-changes-2026-07-01"`

  - `"compact-2026-01-12"`

  - `"computer-use-2025-11-24"`

  - `"mcp-tunnels-2026-06-22"`

  - `"structured-outputs-2025-11-13"`

  - `"task-budgets-2026-03-13"`

  - `"thinking-display-updates-2026-08-18"`

  - `"mid-conversation-output-config-2026-07-01"`

  - `"thinking-binding-controls-2026-08-01"`

  - `"mid-conversation-system-clear-at-2026-08-21"`

  - `"compact-2026-09-04"`

  - `"inline-tools-2026-09-15"`

  - `"mcp-client-2026-09-15"`

  - `"ce-plugins-2026-09-01"`

  - `"spend-limit-reads-2026-09-26"`

  - `"telemetry-destinations-2026-08-11"`

  - `"webhooks-2026-10-07"`

  - `"admin-user-sign-out-2026-10-08"`

  - `"message-threads-2026-08-12"`

  - `"analytics-usage-cost-2026-08-24"`

  - `"experimental-claude-tag-2026-10-21"`

  - `"admin-ip-allowlist-2026-10-22"`

  - `"ce-claude-code-managed-settings-2026-10-06"`

  - `"ce-connectors-2026-09-16"`

  - `"ce-project-tags-2026-10-09"`

  - `"efs-2026-10-01"`

  - `"google-managed-data-controls-2026-09-01"`

  - `"mcp-client-2026-11-21"`

  - `"platform-efs-attestation-2026-11-05"`

  - `"resumption-2026-10-08"`

  - `"thinking-display-titles-2026-12-01"`

  - `"user-profiles-billing-2026-10-01"`

- `"anthropic-workspace-id": optional string`

  Optional header to select the Workspace for this request. The value is a Workspace ID (for example, `wrkspc_011CZkZaBF1tNoB5wlCeusgy`).

  Only needed for credentials that can act on more than one Workspace. A credential that belongs to a specific Workspace may omit it; if sent, it must match that Workspace.

#### Body parameters

- `display_name: string`

  Human-readable name for the vault. 1-255 characters.

  minLength: 1, maxLength: 255

- `metadata: optional map[string]`

  Arbitrary key-value metadata to attach to the vault. Maximum 16 pairs, keys up to 64 chars, values up to 512 chars.

#### Returns

- `BetaManagedAgentsVault object`

  A vault that stores credentials for use by agents during sessions.

  - `type: "vault"`

  - `id: string`

    The unique ID of the vault (`vlt_...`).

  - `archived_at: string or null`

    When the vault was archived. Null if not archived.

    format: date-time

  - `created_at: string`

    A timestamp in RFC 3339 format

    format: date-time

  - `display_name: string`

    Human-readable name for the vault.

  - `metadata: map[string]`

    Arbitrary key-value metadata attached to the vault.

  - `updated_at: string`

    A timestamp in RFC 3339 format

    format: date-time

#### Example

```bash
curl https://api.anthropic.com/v1/vaults \
    -H 'Content-Type: application/json' \
    -H 'anthropic-version: 2026-10-21' \
    -H 'anthropic-beta: managed-agents-2026-04-01' \
    -H "Authorization: Bearer $ANTHROPIC_API_KEY" \
    -d '{
          "display_name": "Example vault",
          "metadata": {
            "environment": "production"
          }
        }'
```

##### Response (200)

```json
{
  "id": "vlt_011CZkZDLs7fYzm1hXNPeRjv",
  "archived_at": null,
  "created_at": "2026-03-15T10:00:00Z",
  "display_name": "Example vault",
  "metadata": {
    "environment": "production"
  },
  "type": "vault",
  "updated_at": "2026-03-15T10:00:00Z"
}
```

#### Example (Claude Platform on AWS)

```bash
curl https://aws-external-anthropic.$AWS_REGION.api.aws/v1/vaults \
    -H 'Content-Type: application/json' \
    -H 'anthropic-version: 2026-10-21' \
    -H 'anthropic-beta: managed-agents-2026-04-01' \
    --aws-sigv4 "aws:amz:$AWS_REGION:aws-external-anthropic" \
    --user "$AWS_ACCESS_KEY_ID:$AWS_SECRET_ACCESS_KEY" \
    -H "x-amz-security-token: $AWS_SESSION_TOKEN" \
    -H "anthropic-workspace-id: $ANTHROPIC_AWS_WORKSPACE_ID" \
    -d '{
          "display_name": "Example vault",
          "metadata": {
            "environment": "production"
          }
        }'
```

#### Example (Google Cloud, Anthropic managed)

```bash
curl https://claude.googleapis.com/v1/projects/$ANTHROPIC_GOOGLE_CLOUD_PROJECT/locations/global/workspaces/$ANTHROPIC_GOOGLE_CLOUD_WORKSPACE_ID/invoke/v1/vaults \
    -H 'Content-Type: application/json' \
    -H 'anthropic-version: 2026-10-21' \
    -H 'anthropic-beta: managed-agents-2026-04-01' \
    -H "Authorization: Bearer $(gcloud auth application-default print-access-token)" \
    -d '{
          "display_name": "Example vault",
          "metadata": {
            "environment": "production"
          }
        }'
```

### List Vaults

**GET** `/v1/vaults`

List Vaults

#### Query parameters

- `include_archived: optional boolean`

  Whether to include archived vaults in the results. Defaults to `false`.

- `limit: optional number`

  Maximum number of vaults to return per page. Defaults to 20, maximum 100.

  format: int32, maximum: 100

- `page: optional string`

  The `next_page` value from a previous [List Vaults](https://platform.claude.com/docs/en/api/beta/vaults/list?sdk=http) response, to get the next page. Leave it out to get the first page.

#### Headers

- `"anthropic-version": optional string`

  The version of the Claude API you want to use.

  Read more about versioning and our version history [here](https://platform.claude.com/docs/en/api/versioning?sdk=http).

- `"anthropic-beta": optional array of AnthropicBeta`

  This endpoint is in beta: requests must send `managed-agents-2026-04-01` in this header.

  - `string`

  - `"computer-use-2024-10-22"`

  - `"computer-use-2025-01-24"`

  - `"output-128k-2025-02-19"`

  - `"mcp-client-2025-04-04"`

  - `"mcp-client-2025-11-20"`

  - `"dev-full-thinking-2025-05-14"`

  - `"interleaved-thinking-2025-05-14"`

  - `"code-execution-2025-05-22"`

  - `"context-1m-2025-08-07"`

  - `"context-management-2025-06-27"`

  - `"model-context-window-exceeded-2025-08-26"`

  - `"fast-mode-2026-02-01"`

  - `"output-300k-2026-03-24"`

  - `"user-profiles-2026-03-24"`

  - `"user-profiles-2026-08-18"`

  - `"user-profiles-2026-09-04"`

  - `"advisor-tool-2026-03-01"`

  - `"managed-agents-2026-04-01"`

  - `"dreaming-2026-04-21"`

  - `"thinking-token-count-2026-05-13"`

  - `"server-side-fallback-2026-06-01"`

  - `"server-side-fallback-2026-07-01"`

  - `"fallback-credit-2026-06-01"`

  - `"fallback-credit-2026-07-01"`

  - `"agent-memory-2026-07-22"`

  - `"mid-conversation-tool-changes-2026-07-01"`

  - `"compact-2026-01-12"`

  - `"computer-use-2025-11-24"`

  - `"mcp-tunnels-2026-06-22"`

  - `"structured-outputs-2025-11-13"`

  - `"task-budgets-2026-03-13"`

  - `"thinking-display-updates-2026-08-18"`

  - `"mid-conversation-output-config-2026-07-01"`

  - `"thinking-binding-controls-2026-08-01"`

  - `"mid-conversation-system-clear-at-2026-08-21"`

  - `"compact-2026-09-04"`

  - `"inline-tools-2026-09-15"`

  - `"mcp-client-2026-09-15"`

  - `"ce-plugins-2026-09-01"`

  - `"spend-limit-reads-2026-09-26"`

  - `"telemetry-destinations-2026-08-11"`

  - `"webhooks-2026-10-07"`

  - `"admin-user-sign-out-2026-10-08"`

  - `"message-threads-2026-08-12"`

  - `"analytics-usage-cost-2026-08-24"`

  - `"experimental-claude-tag-2026-10-21"`

  - `"admin-ip-allowlist-2026-10-22"`

  - `"ce-claude-code-managed-settings-2026-10-06"`

  - `"ce-connectors-2026-09-16"`

  - `"ce-project-tags-2026-10-09"`

  - `"efs-2026-10-01"`

  - `"google-managed-data-controls-2026-09-01"`

  - `"mcp-client-2026-11-21"`

  - `"platform-efs-attestation-2026-11-05"`

  - `"resumption-2026-10-08"`

  - `"thinking-display-titles-2026-12-01"`

  - `"user-profiles-billing-2026-10-01"`

- `"anthropic-workspace-id": optional string`

  Optional header to select the Workspace for this request. The value is a Workspace ID (for example, `wrkspc_011CZkZaBF1tNoB5wlCeusgy`).

  Only needed for credentials that can act on more than one Workspace. A credential that belongs to a specific Workspace may omit it; if sent, it must match that Workspace.

#### Returns

- `data: optional array of BetaManagedAgentsVault`

  The vaults on this page, newest first.

  - `type: "vault"`

  - `id: string`

    The unique ID of the vault (`vlt_...`).

  - `archived_at: string or null`

    When the vault was archived. Null if not archived.

    format: date-time

  - `created_at: string`

    A timestamp in RFC 3339 format

    format: date-time

  - `display_name: string`

    Human-readable name for the vault.

  - `metadata: map[string]`

    Arbitrary key-value metadata attached to the vault.

  - `updated_at: string`

    A timestamp in RFC 3339 format

    format: date-time

- `next_page: optional string or null`

  Pagination token for the next page, or null if no more results.

#### Example

```bash
curl https://api.anthropic.com/v1/vaults \
    -H 'anthropic-version: 2026-10-21' \
    -H 'anthropic-beta: managed-agents-2026-04-01' \
    -H "Authorization: Bearer $ANTHROPIC_API_KEY"
```

##### Response (200)

```json
{
  "data": [
    {
      "id": "vlt_011CZkZDLs7fYzm1hXNPeRjv",
      "archived_at": null,
      "created_at": "2026-03-15T10:00:00Z",
      "display_name": "Example vault",
      "metadata": {
        "environment": "production"
      },
      "type": "vault",
      "updated_at": "2026-03-15T10:00:00Z"
    }
  ],
  "next_page": "page_MjAyNS0wNS0xNFQwMDowMDowMFo="
}
```

#### Example (Claude Platform on AWS)

```bash
curl https://aws-external-anthropic.$AWS_REGION.api.aws/v1/vaults \
    -H 'anthropic-version: 2026-10-21' \
    -H 'anthropic-beta: managed-agents-2026-04-01' \
    --aws-sigv4 "aws:amz:$AWS_REGION:aws-external-anthropic" \
    --user "$AWS_ACCESS_KEY_ID:$AWS_SECRET_ACCESS_KEY" \
    -H "x-amz-security-token: $AWS_SESSION_TOKEN" \
    -H "anthropic-workspace-id: $ANTHROPIC_AWS_WORKSPACE_ID"
```

#### Example (Google Cloud, Anthropic managed)

```bash
curl https://claude.googleapis.com/v1/projects/$ANTHROPIC_GOOGLE_CLOUD_PROJECT/locations/global/workspaces/$ANTHROPIC_GOOGLE_CLOUD_WORKSPACE_ID/invoke/v1/vaults \
    -H 'anthropic-version: 2026-10-21' \
    -H 'anthropic-beta: managed-agents-2026-04-01' \
    -H "Authorization: Bearer $(gcloud auth application-default print-access-token)"
```

### Retrieve a Vault

**GET** `/v1/vaults/{vault_id}`

Retrieve a Vault

#### Path parameters

- `vault_id: string`

  Unique identifier of the vault to retrieve.

#### Headers

- `"anthropic-version": optional string`

  The version of the Claude API you want to use.

  Read more about versioning and our version history [here](https://platform.claude.com/docs/en/api/versioning?sdk=http).

- `"anthropic-beta": optional array of AnthropicBeta`

  This endpoint is in beta: requests must send `managed-agents-2026-04-01` in this header.

  - `string`

  - `"computer-use-2024-10-22"`

  - `"computer-use-2025-01-24"`

  - `"output-128k-2025-02-19"`

  - `"mcp-client-2025-04-04"`

  - `"mcp-client-2025-11-20"`

  - `"dev-full-thinking-2025-05-14"`

  - `"interleaved-thinking-2025-05-14"`

  - `"code-execution-2025-05-22"`

  - `"context-1m-2025-08-07"`

  - `"context-management-2025-06-27"`

  - `"model-context-window-exceeded-2025-08-26"`

  - `"fast-mode-2026-02-01"`

  - `"output-300k-2026-03-24"`

  - `"user-profiles-2026-03-24"`

  - `"user-profiles-2026-08-18"`

  - `"user-profiles-2026-09-04"`

  - `"advisor-tool-2026-03-01"`

  - `"managed-agents-2026-04-01"`

  - `"dreaming-2026-04-21"`

  - `"thinking-token-count-2026-05-13"`

  - `"server-side-fallback-2026-06-01"`

  - `"server-side-fallback-2026-07-01"`

  - `"fallback-credit-2026-06-01"`

  - `"fallback-credit-2026-07-01"`

  - `"agent-memory-2026-07-22"`

  - `"mid-conversation-tool-changes-2026-07-01"`

  - `"compact-2026-01-12"`

  - `"computer-use-2025-11-24"`

  - `"mcp-tunnels-2026-06-22"`

  - `"structured-outputs-2025-11-13"`

  - `"task-budgets-2026-03-13"`

  - `"thinking-display-updates-2026-08-18"`

  - `"mid-conversation-output-config-2026-07-01"`

  - `"thinking-binding-controls-2026-08-01"`

  - `"mid-conversation-system-clear-at-2026-08-21"`

  - `"compact-2026-09-04"`

  - `"inline-tools-2026-09-15"`

  - `"mcp-client-2026-09-15"`

  - `"ce-plugins-2026-09-01"`

  - `"spend-limit-reads-2026-09-26"`

  - `"telemetry-destinations-2026-08-11"`

  - `"webhooks-2026-10-07"`

  - `"admin-user-sign-out-2026-10-08"`

  - `"message-threads-2026-08-12"`

  - `"analytics-usage-cost-2026-08-24"`

  - `"experimental-claude-tag-2026-10-21"`

  - `"admin-ip-allowlist-2026-10-22"`

  - `"ce-claude-code-managed-settings-2026-10-06"`

  - `"ce-connectors-2026-09-16"`

  - `"ce-project-tags-2026-10-09"`

  - `"efs-2026-10-01"`

  - `"google-managed-data-controls-2026-09-01"`

  - `"mcp-client-2026-11-21"`

  - `"platform-efs-attestation-2026-11-05"`

  - `"resumption-2026-10-08"`

  - `"thinking-display-titles-2026-12-01"`

  - `"user-profiles-billing-2026-10-01"`

- `"anthropic-workspace-id": optional string`

  Optional header to select the Workspace for this request. The value is a Workspace ID (for example, `wrkspc_011CZkZaBF1tNoB5wlCeusgy`).

  Only needed for credentials that can act on more than one Workspace. A credential that belongs to a specific Workspace may omit it; if sent, it must match that Workspace.

#### Returns

- `BetaManagedAgentsVault object`

  A vault that stores credentials for use by agents during sessions.

  - `type: "vault"`

  - `id: string`

    The unique ID of the vault (`vlt_...`).

  - `archived_at: string or null`

    When the vault was archived. Null if not archived.

    format: date-time

  - `created_at: string`

    A timestamp in RFC 3339 format

    format: date-time

  - `display_name: string`

    Human-readable name for the vault.

  - `metadata: map[string]`

    Arbitrary key-value metadata attached to the vault.

  - `updated_at: string`

    A timestamp in RFC 3339 format

    format: date-time

#### Example

```bash
curl https://api.anthropic.com/v1/vaults/$VAULT_ID \
    -H 'anthropic-version: 2026-10-21' \
    -H 'anthropic-beta: managed-agents-2026-04-01' \
    -H "Authorization: Bearer $ANTHROPIC_API_KEY"
```

##### Response (200)

```json
{
  "id": "vlt_011CZkZDLs7fYzm1hXNPeRjv",
  "archived_at": null,
  "created_at": "2026-03-15T10:00:00Z",
  "display_name": "Example vault",
  "metadata": {
    "environment": "production"
  },
  "type": "vault",
  "updated_at": "2026-03-15T10:00:00Z"
}
```

#### Example (Claude Platform on AWS)

```bash
curl https://aws-external-anthropic.$AWS_REGION.api.aws/v1/vaults/$VAULT_ID \
    -H 'anthropic-version: 2026-10-21' \
    -H 'anthropic-beta: managed-agents-2026-04-01' \
    --aws-sigv4 "aws:amz:$AWS_REGION:aws-external-anthropic" \
    --user "$AWS_ACCESS_KEY_ID:$AWS_SECRET_ACCESS_KEY" \
    -H "x-amz-security-token: $AWS_SESSION_TOKEN" \
    -H "anthropic-workspace-id: $ANTHROPIC_AWS_WORKSPACE_ID"
```

#### Example (Google Cloud, Anthropic managed)

```bash
curl https://claude.googleapis.com/v1/projects/$ANTHROPIC_GOOGLE_CLOUD_PROJECT/locations/global/workspaces/$ANTHROPIC_GOOGLE_CLOUD_WORKSPACE_ID/invoke/v1/vaults/$VAULT_ID \
    -H 'anthropic-version: 2026-10-21' \
    -H 'anthropic-beta: managed-agents-2026-04-01' \
    -H "Authorization: Bearer $(gcloud auth application-default print-access-token)"
```

### Update a Vault

**POST** `/v1/vaults/{vault_id}`

Update a Vault

#### Path parameters

- `vault_id: string`

  Unique identifier of the vault to update.

#### Headers

- `"anthropic-version": optional string`

  The version of the Claude API you want to use.

  Read more about versioning and our version history [here](https://platform.claude.com/docs/en/api/versioning?sdk=http).

- `"anthropic-beta": optional array of AnthropicBeta`

  This endpoint is in beta: requests must send `managed-agents-2026-04-01` in this header.

  - `string`

  - `"computer-use-2024-10-22"`

  - `"computer-use-2025-01-24"`

  - `"output-128k-2025-02-19"`

  - `"mcp-client-2025-04-04"`

  - `"mcp-client-2025-11-20"`

  - `"dev-full-thinking-2025-05-14"`

  - `"interleaved-thinking-2025-05-14"`

  - `"code-execution-2025-05-22"`

  - `"context-1m-2025-08-07"`

  - `"context-management-2025-06-27"`

  - `"model-context-window-exceeded-2025-08-26"`

  - `"fast-mode-2026-02-01"`

  - `"output-300k-2026-03-24"`

  - `"user-profiles-2026-03-24"`

  - `"user-profiles-2026-08-18"`

  - `"user-profiles-2026-09-04"`

  - `"advisor-tool-2026-03-01"`

  - `"managed-agents-2026-04-01"`

  - `"dreaming-2026-04-21"`

  - `"thinking-token-count-2026-05-13"`

  - `"server-side-fallback-2026-06-01"`

  - `"server-side-fallback-2026-07-01"`

  - `"fallback-credit-2026-06-01"`

  - `"fallback-credit-2026-07-01"`

  - `"agent-memory-2026-07-22"`

  - `"mid-conversation-tool-changes-2026-07-01"`

  - `"compact-2026-01-12"`

  - `"computer-use-2025-11-24"`

  - `"mcp-tunnels-2026-06-22"`

  - `"structured-outputs-2025-11-13"`

  - `"task-budgets-2026-03-13"`

  - `"thinking-display-updates-2026-08-18"`

  - `"mid-conversation-output-config-2026-07-01"`

  - `"thinking-binding-controls-2026-08-01"`

  - `"mid-conversation-system-clear-at-2026-08-21"`

  - `"compact-2026-09-04"`

  - `"inline-tools-2026-09-15"`

  - `"mcp-client-2026-09-15"`

  - `"ce-plugins-2026-09-01"`

  - `"spend-limit-reads-2026-09-26"`

  - `"telemetry-destinations-2026-08-11"`

  - `"webhooks-2026-10-07"`

  - `"admin-user-sign-out-2026-10-08"`

  - `"message-threads-2026-08-12"`

  - `"analytics-usage-cost-2026-08-24"`

  - `"experimental-claude-tag-2026-10-21"`

  - `"admin-ip-allowlist-2026-10-22"`

  - `"ce-claude-code-managed-settings-2026-10-06"`

  - `"ce-connectors-2026-09-16"`

  - `"ce-project-tags-2026-10-09"`

  - `"efs-2026-10-01"`

  - `"google-managed-data-controls-2026-09-01"`

  - `"mcp-client-2026-11-21"`

  - `"platform-efs-attestation-2026-11-05"`

  - `"resumption-2026-10-08"`

  - `"thinking-display-titles-2026-12-01"`

  - `"user-profiles-billing-2026-10-01"`

- `"anthropic-workspace-id": optional string`

  Optional header to select the Workspace for this request. The value is a Workspace ID (for example, `wrkspc_011CZkZaBF1tNoB5wlCeusgy`).

  Only needed for credentials that can act on more than one Workspace. A credential that belongs to a specific Workspace may omit it; if sent, it must match that Workspace.

#### Body parameters

- `display_name: optional string or null`

  Updated human-readable name for the vault. 1-255 characters.

  minLength: 1, maxLength: 255

- `metadata: optional map[string] or null`

  Metadata patch. Set a key to a string to upsert it, or to null to delete it. Omitted keys are preserved.

#### Returns

- `BetaManagedAgentsVault object`

  A vault that stores credentials for use by agents during sessions.

  - `type: "vault"`

  - `id: string`

    The unique ID of the vault (`vlt_...`).

  - `archived_at: string or null`

    When the vault was archived. Null if not archived.

    format: date-time

  - `created_at: string`

    A timestamp in RFC 3339 format

    format: date-time

  - `display_name: string`

    Human-readable name for the vault.

  - `metadata: map[string]`

    Arbitrary key-value metadata attached to the vault.

  - `updated_at: string`

    A timestamp in RFC 3339 format

    format: date-time

#### Example

```bash
curl https://api.anthropic.com/v1/vaults/$VAULT_ID \
    -H 'Content-Type: application/json' \
    -H 'anthropic-version: 2026-10-21' \
    -H 'anthropic-beta: managed-agents-2026-04-01' \
    -H "Authorization: Bearer $ANTHROPIC_API_KEY" \
    -d '{
          "display_name": "Example vault",
          "metadata": {
            "environment": "production"
          }
        }'
```

##### Response (200)

```json
{
  "id": "vlt_011CZkZDLs7fYzm1hXNPeRjv",
  "archived_at": null,
  "created_at": "2026-03-15T10:00:00Z",
  "display_name": "Example vault",
  "metadata": {
    "environment": "production"
  },
  "type": "vault",
  "updated_at": "2026-03-15T10:00:00Z"
}
```

#### Example (Claude Platform on AWS)

```bash
curl https://aws-external-anthropic.$AWS_REGION.api.aws/v1/vaults/$VAULT_ID \
    -H 'Content-Type: application/json' \
    -H 'anthropic-version: 2026-10-21' \
    -H 'anthropic-beta: managed-agents-2026-04-01' \
    --aws-sigv4 "aws:amz:$AWS_REGION:aws-external-anthropic" \
    --user "$AWS_ACCESS_KEY_ID:$AWS_SECRET_ACCESS_KEY" \
    -H "x-amz-security-token: $AWS_SESSION_TOKEN" \
    -H "anthropic-workspace-id: $ANTHROPIC_AWS_WORKSPACE_ID" \
    -d '{
          "display_name": "Example vault",
          "metadata": {
            "environment": "production"
          }
        }'
```

#### Example (Google Cloud, Anthropic managed)

```bash
curl https://claude.googleapis.com/v1/projects/$ANTHROPIC_GOOGLE_CLOUD_PROJECT/locations/global/workspaces/$ANTHROPIC_GOOGLE_CLOUD_WORKSPACE_ID/invoke/v1/vaults/$VAULT_ID \
    -H 'Content-Type: application/json' \
    -H 'anthropic-version: 2026-10-21' \
    -H 'anthropic-beta: managed-agents-2026-04-01' \
    -H "Authorization: Bearer $(gcloud auth application-default print-access-token)" \
    -d '{
          "display_name": "Example vault",
          "metadata": {
            "environment": "production"
          }
        }'
```

### Delete a Vault

**DELETE** `/v1/vaults/{vault_id}`

Delete a Vault

#### Path parameters

- `vault_id: string`

  Unique identifier of the vault to delete.

#### Headers

- `"anthropic-version": optional string`

  The version of the Claude API you want to use.

  Read more about versioning and our version history [here](https://platform.claude.com/docs/en/api/versioning?sdk=http).

- `"anthropic-beta": optional array of AnthropicBeta`

  This endpoint is in beta: requests must send `managed-agents-2026-04-01` in this header.

  - `string`

  - `"computer-use-2024-10-22"`

  - `"computer-use-2025-01-24"`

  - `"output-128k-2025-02-19"`

  - `"mcp-client-2025-04-04"`

  - `"mcp-client-2025-11-20"`

  - `"dev-full-thinking-2025-05-14"`

  - `"interleaved-thinking-2025-05-14"`

  - `"code-execution-2025-05-22"`

  - `"context-1m-2025-08-07"`

  - `"context-management-2025-06-27"`

  - `"model-context-window-exceeded-2025-08-26"`

  - `"fast-mode-2026-02-01"`

  - `"output-300k-2026-03-24"`

  - `"user-profiles-2026-03-24"`

  - `"user-profiles-2026-08-18"`

  - `"user-profiles-2026-09-04"`

  - `"advisor-tool-2026-03-01"`

  - `"managed-agents-2026-04-01"`

  - `"dreaming-2026-04-21"`

  - `"thinking-token-count-2026-05-13"`

  - `"server-side-fallback-2026-06-01"`

  - `"server-side-fallback-2026-07-01"`

  - `"fallback-credit-2026-06-01"`

  - `"fallback-credit-2026-07-01"`

  - `"agent-memory-2026-07-22"`

  - `"mid-conversation-tool-changes-2026-07-01"`

  - `"compact-2026-01-12"`

  - `"computer-use-2025-11-24"`

  - `"mcp-tunnels-2026-06-22"`

  - `"structured-outputs-2025-11-13"`

  - `"task-budgets-2026-03-13"`

  - `"thinking-display-updates-2026-08-18"`

  - `"mid-conversation-output-config-2026-07-01"`

  - `"thinking-binding-controls-2026-08-01"`

  - `"mid-conversation-system-clear-at-2026-08-21"`

  - `"compact-2026-09-04"`

  - `"inline-tools-2026-09-15"`

  - `"mcp-client-2026-09-15"`

  - `"ce-plugins-2026-09-01"`

  - `"spend-limit-reads-2026-09-26"`

  - `"telemetry-destinations-2026-08-11"`

  - `"webhooks-2026-10-07"`

  - `"admin-user-sign-out-2026-10-08"`

  - `"message-threads-2026-08-12"`

  - `"analytics-usage-cost-2026-08-24"`

  - `"experimental-claude-tag-2026-10-21"`

  - `"admin-ip-allowlist-2026-10-22"`

  - `"ce-claude-code-managed-settings-2026-10-06"`

  - `"ce-connectors-2026-09-16"`

  - `"ce-project-tags-2026-10-09"`

  - `"efs-2026-10-01"`

  - `"google-managed-data-controls-2026-09-01"`

  - `"mcp-client-2026-11-21"`

  - `"platform-efs-attestation-2026-11-05"`

  - `"resumption-2026-10-08"`

  - `"thinking-display-titles-2026-12-01"`

  - `"user-profiles-billing-2026-10-01"`

- `"anthropic-workspace-id": optional string`

  Optional header to select the Workspace for this request. The value is a Workspace ID (for example, `wrkspc_011CZkZaBF1tNoB5wlCeusgy`).

  Only needed for credentials that can act on more than one Workspace. A credential that belongs to a specific Workspace may omit it; if sent, it must match that Workspace.

#### Returns

- `BetaManagedAgentsDeletedVault object`

  Confirmation of a deleted vault.

  - `type: "vault_deleted"`

  - `vault_id: string`

    The unique ID of the deleted vault (`vlt_...`).

  - `id: string`

    **Deprecated**: Use `vault_id` instead; `id` always has the same value.

    The unique ID of the deleted vault (`vlt_...`).

#### Example

```bash
curl https://api.anthropic.com/v1/vaults/$VAULT_ID \
    -X DELETE \
    -H 'anthropic-version: 2026-10-21' \
    -H 'anthropic-beta: managed-agents-2026-04-01' \
    -H "Authorization: Bearer $ANTHROPIC_API_KEY"
```

##### Response (200)

```json
{
  "id": "vlt_011CZkZDLs7fYzm1hXNPeRjv",
  "type": "vault_deleted",
  "vault_id": "vlt_011CZkZDLs7fYzm1hXNPeRjv"
}
```

#### Example (Claude Platform on AWS)

```bash
curl https://aws-external-anthropic.$AWS_REGION.api.aws/v1/vaults/$VAULT_ID \
    -X DELETE \
    -H 'anthropic-version: 2026-10-21' \
    -H 'anthropic-beta: managed-agents-2026-04-01' \
    --aws-sigv4 "aws:amz:$AWS_REGION:aws-external-anthropic" \
    --user "$AWS_ACCESS_KEY_ID:$AWS_SECRET_ACCESS_KEY" \
    -H "x-amz-security-token: $AWS_SESSION_TOKEN" \
    -H "anthropic-workspace-id: $ANTHROPIC_AWS_WORKSPACE_ID"
```

#### Example (Google Cloud, Anthropic managed)

```bash
curl https://claude.googleapis.com/v1/projects/$ANTHROPIC_GOOGLE_CLOUD_PROJECT/locations/global/workspaces/$ANTHROPIC_GOOGLE_CLOUD_WORKSPACE_ID/invoke/v1/vaults/$VAULT_ID \
    -X DELETE \
    -H 'anthropic-version: 2026-10-21' \
    -H 'anthropic-beta: managed-agents-2026-04-01' \
    -H "Authorization: Bearer $(gcloud auth application-default print-access-token)"
```

### Archive a Vault

**POST** `/v1/vaults/{vault_id}/archive`

Archive a Vault

#### Path parameters

- `vault_id: string`

  Unique identifier of the vault to archive.

#### Headers

- `"anthropic-version": optional string`

  The version of the Claude API you want to use.

  Read more about versioning and our version history [here](https://platform.claude.com/docs/en/api/versioning?sdk=http).

- `"anthropic-beta": optional array of AnthropicBeta`

  This endpoint is in beta: requests must send `managed-agents-2026-04-01` in this header.

  - `string`

  - `"computer-use-2024-10-22"`

  - `"computer-use-2025-01-24"`

  - `"output-128k-2025-02-19"`

  - `"mcp-client-2025-04-04"`

  - `"mcp-client-2025-11-20"`

  - `"dev-full-thinking-2025-05-14"`

  - `"interleaved-thinking-2025-05-14"`

  - `"code-execution-2025-05-22"`

  - `"context-1m-2025-08-07"`

  - `"context-management-2025-06-27"`

  - `"model-context-window-exceeded-2025-08-26"`

  - `"fast-mode-2026-02-01"`

  - `"output-300k-2026-03-24"`

  - `"user-profiles-2026-03-24"`

  - `"user-profiles-2026-08-18"`

  - `"user-profiles-2026-09-04"`

  - `"advisor-tool-2026-03-01"`

  - `"managed-agents-2026-04-01"`

  - `"dreaming-2026-04-21"`

  - `"thinking-token-count-2026-05-13"`

  - `"server-side-fallback-2026-06-01"`

  - `"server-side-fallback-2026-07-01"`

  - `"fallback-credit-2026-06-01"`

  - `"fallback-credit-2026-07-01"`

  - `"agent-memory-2026-07-22"`

  - `"mid-conversation-tool-changes-2026-07-01"`

  - `"compact-2026-01-12"`

  - `"computer-use-2025-11-24"`

  - `"mcp-tunnels-2026-06-22"`

  - `"structured-outputs-2025-11-13"`

  - `"task-budgets-2026-03-13"`

  - `"thinking-display-updates-2026-08-18"`

  - `"mid-conversation-output-config-2026-07-01"`

  - `"thinking-binding-controls-2026-08-01"`

  - `"mid-conversation-system-clear-at-2026-08-21"`

  - `"compact-2026-09-04"`

  - `"inline-tools-2026-09-15"`

  - `"mcp-client-2026-09-15"`

  - `"ce-plugins-2026-09-01"`

  - `"spend-limit-reads-2026-09-26"`

  - `"telemetry-destinations-2026-08-11"`

  - `"webhooks-2026-10-07"`

  - `"admin-user-sign-out-2026-10-08"`

  - `"message-threads-2026-08-12"`

  - `"analytics-usage-cost-2026-08-24"`

  - `"experimental-claude-tag-2026-10-21"`

  - `"admin-ip-allowlist-2026-10-22"`

  - `"ce-claude-code-managed-settings-2026-10-06"`

  - `"ce-connectors-2026-09-16"`

  - `"ce-project-tags-2026-10-09"`

  - `"efs-2026-10-01"`

  - `"google-managed-data-controls-2026-09-01"`

  - `"mcp-client-2026-11-21"`

  - `"platform-efs-attestation-2026-11-05"`

  - `"resumption-2026-10-08"`

  - `"thinking-display-titles-2026-12-01"`

  - `"user-profiles-billing-2026-10-01"`

- `"anthropic-workspace-id": optional string`

  Optional header to select the Workspace for this request. The value is a Workspace ID (for example, `wrkspc_011CZkZaBF1tNoB5wlCeusgy`).

  Only needed for credentials that can act on more than one Workspace. A credential that belongs to a specific Workspace may omit it; if sent, it must match that Workspace.

#### Returns

- `BetaManagedAgentsVault object`

  A vault that stores credentials for use by agents during sessions.

  - `type: "vault"`

  - `id: string`

    The unique ID of the vault (`vlt_...`).

  - `archived_at: string or null`

    When the vault was archived. Null if not archived.

    format: date-time

  - `created_at: string`

    A timestamp in RFC 3339 format

    format: date-time

  - `display_name: string`

    Human-readable name for the vault.

  - `metadata: map[string]`

    Arbitrary key-value metadata attached to the vault.

  - `updated_at: string`

    A timestamp in RFC 3339 format

    format: date-time

#### Example

```bash
curl https://api.anthropic.com/v1/vaults/$VAULT_ID/archive \
    -X POST \
    -H 'Content-Length: 0' \
    -H 'anthropic-version: 2026-10-21' \
    -H 'anthropic-beta: managed-agents-2026-04-01' \
    -H "Authorization: Bearer $ANTHROPIC_API_KEY"
```

##### Response (200)

```json
{
  "id": "vlt_011CZkZDLs7fYzm1hXNPeRjv",
  "archived_at": null,
  "created_at": "2026-03-15T10:00:00Z",
  "display_name": "Example vault",
  "metadata": {
    "environment": "production"
  },
  "type": "vault",
  "updated_at": "2026-03-15T10:00:00Z"
}
```

#### Example (Claude Platform on AWS)

```bash
curl https://aws-external-anthropic.$AWS_REGION.api.aws/v1/vaults/$VAULT_ID/archive \
    -X POST \
    -H 'anthropic-version: 2026-10-21' \
    -H 'anthropic-beta: managed-agents-2026-04-01' \
    --aws-sigv4 "aws:amz:$AWS_REGION:aws-external-anthropic" \
    --user "$AWS_ACCESS_KEY_ID:$AWS_SECRET_ACCESS_KEY" \
    -H "x-amz-security-token: $AWS_SESSION_TOKEN" \
    -H "anthropic-workspace-id: $ANTHROPIC_AWS_WORKSPACE_ID"
```

#### Example (Google Cloud, Anthropic managed)

```bash
curl https://claude.googleapis.com/v1/projects/$ANTHROPIC_GOOGLE_CLOUD_PROJECT/locations/global/workspaces/$ANTHROPIC_GOOGLE_CLOUD_WORKSPACE_ID/invoke/v1/vaults/$VAULT_ID/archive \
    -X POST \
    -H 'Content-Length: 0' \
    -H 'anthropic-version: 2026-10-21' \
    -H 'anthropic-beta: managed-agents-2026-04-01' \
    -H "Authorization: Bearer $(gcloud auth application-default print-access-token)"
```

## Beta › Vaults › Credentials

### Create a Credential

**POST** `/v1/vaults/{vault_id}/credentials`

Create a Credential

#### Path parameters

- `vault_id: string`

  Identifier of the vault to create the credential in.

#### Headers

- `"anthropic-version": optional string`

  The version of the Claude API you want to use.

  Read more about versioning and our version history [here](https://platform.claude.com/docs/en/api/versioning?sdk=http).

- `"anthropic-beta": optional array of AnthropicBeta`

  This endpoint is in beta: requests must send `managed-agents-2026-04-01` in this header.

  - `string`

  - `"computer-use-2024-10-22"`

  - `"computer-use-2025-01-24"`

  - `"output-128k-2025-02-19"`

  - `"mcp-client-2025-04-04"`

  - `"mcp-client-2025-11-20"`

  - `"dev-full-thinking-2025-05-14"`

  - `"interleaved-thinking-2025-05-14"`

  - `"code-execution-2025-05-22"`

  - `"context-1m-2025-08-07"`

  - `"context-management-2025-06-27"`

  - `"model-context-window-exceeded-2025-08-26"`

  - `"fast-mode-2026-02-01"`

  - `"output-300k-2026-03-24"`

  - `"user-profiles-2026-03-24"`

  - `"user-profiles-2026-08-18"`

  - `"user-profiles-2026-09-04"`

  - `"advisor-tool-2026-03-01"`

  - `"managed-agents-2026-04-01"`

  - `"dreaming-2026-04-21"`

  - `"thinking-token-count-2026-05-13"`

  - `"server-side-fallback-2026-06-01"`

  - `"server-side-fallback-2026-07-01"`

  - `"fallback-credit-2026-06-01"`

  - `"fallback-credit-2026-07-01"`

  - `"agent-memory-2026-07-22"`

  - `"mid-conversation-tool-changes-2026-07-01"`

  - `"compact-2026-01-12"`

  - `"computer-use-2025-11-24"`

  - `"mcp-tunnels-2026-06-22"`

  - `"structured-outputs-2025-11-13"`

  - `"task-budgets-2026-03-13"`

  - `"thinking-display-updates-2026-08-18"`

  - `"mid-conversation-output-config-2026-07-01"`

  - `"thinking-binding-controls-2026-08-01"`

  - `"mid-conversation-system-clear-at-2026-08-21"`

  - `"compact-2026-09-04"`

  - `"inline-tools-2026-09-15"`

  - `"mcp-client-2026-09-15"`

  - `"ce-plugins-2026-09-01"`

  - `"spend-limit-reads-2026-09-26"`

  - `"telemetry-destinations-2026-08-11"`

  - `"webhooks-2026-10-07"`

  - `"admin-user-sign-out-2026-10-08"`

  - `"message-threads-2026-08-12"`

  - `"analytics-usage-cost-2026-08-24"`

  - `"experimental-claude-tag-2026-10-21"`

  - `"admin-ip-allowlist-2026-10-22"`

  - `"ce-claude-code-managed-settings-2026-10-06"`

  - `"ce-connectors-2026-09-16"`

  - `"ce-project-tags-2026-10-09"`

  - `"efs-2026-10-01"`

  - `"google-managed-data-controls-2026-09-01"`

  - `"mcp-client-2026-11-21"`

  - `"platform-efs-attestation-2026-11-05"`

  - `"resumption-2026-10-08"`

  - `"thinking-display-titles-2026-12-01"`

  - `"user-profiles-billing-2026-10-01"`

- `"anthropic-workspace-id": optional string`

  Optional header to select the Workspace for this request. The value is a Workspace ID (for example, `wrkspc_011CZkZaBF1tNoB5wlCeusgy`).

  Only needed for credentials that can act on more than one Workspace. A credential that belongs to a specific Workspace may omit it; if sent, it must match that Workspace.

#### Body parameters

- `auth: BetaManagedAgentsMCPOAuthCreateParams or BetaManagedAgentsStaticBearerCreateParams or BetaManagedAgentsEnvironmentVariableCreateParams`

  Authentication configuration for the credential.

  - `BetaManagedAgentsMCPOAuthCreateParams object`

    Parameters for creating an MCP OAuth credential.

    - `type: "mcp_oauth"`

    - `access_token: string`

      The OAuth access token to send to the MCP server.

      minLength: 1, maxLength: 8192, pattern: ^[^\x00-\x1f\x7f]*$

    - `mcp_server_url: string`

      URL of the MCP server this credential authenticates against.

      minLength: 1, maxLength: 2047

    - `expires_at: optional string or null`

      When `access_token` expires, in RFC 3339.

      Must be in the future.

      format: date-time

    - `refresh: optional BetaManagedAgentsMCPOAuthRefreshParams or null`

      Refresh token configuration, if the credential supports token refresh.

      - `client_id: string`

        The OAuth client ID to use when refreshing the access token. It can't be changed after the credential is created.

        minLength: 1, maxLength: 1024

      - `refresh_token: string`

        The OAuth refresh token that the API uses to get a new access token when the current one expires.

        minLength: 1, maxLength: 8192

      - `token_endpoint: string`

        Token endpoint URL used to refresh the access token.

        minLength: 1, maxLength: 2047

      - `token_endpoint_auth: BetaManagedAgentsTokenEndpointAuthNoneParam or BetaManagedAgentsTokenEndpointAuthBasicParam or BetaManagedAgentsTokenEndpointAuthPostParam`

        - `BetaManagedAgentsTokenEndpointAuthNoneParam object`

          Token endpoint requires no client authentication.

          - `type: "none"`

        - `BetaManagedAgentsTokenEndpointAuthBasicParam object`

          Token endpoint uses HTTP Basic authentication with client credentials.

          - `type: "client_secret_basic"`

          - `client_secret: string`

            The OAuth client secret, sent to `token_endpoint` with HTTP Basic authentication.

            minLength: 1, maxLength: 512

        - `BetaManagedAgentsTokenEndpointAuthPostParam object`

          Token endpoint uses POST body authentication with client credentials.

          - `type: "client_secret_post"`

          - `client_secret: string`

            The OAuth client secret, sent to `token_endpoint` in the POST body.

            minLength: 1, maxLength: 512

      - `resource: optional string or null`

        OAuth resource indicator.

        minLength: 1, maxLength: 2047

      - `scope: optional string or null`

        OAuth scope for the refresh request.

        minLength: 1, maxLength: 8192

  - `BetaManagedAgentsStaticBearerCreateParams object`

    Parameters for creating a static bearer token credential.

    - `type: "static_bearer"`

    - `token: string`

      The static bearer token to send to the MCP server, such as an API key or personal access token.

      minLength: 1, maxLength: 8192, pattern: ^[^\x00-\x1f\x7f]*$

    - `mcp_server_url: string`

      URL of the MCP server this credential authenticates against.

      minLength: 1, maxLength: 2047

  - `BetaManagedAgentsEnvironmentVariableCreateParams object`

    Parameters for creating an environment variable credential.

    - `type: "environment_variable"`

    - `networking: BetaManagedAgentsCredentialNetworkingParams`

      Outbound hosts the secret value is substituted on.

      - `BetaManagedAgentsUnrestrictedCredentialNetworkingParams object`

        Substitute the secret on any host the session's Environment network policy permits egress to. The Environment's network policy is the only boundary on where the secret can reach.

        - `type: "unrestricted"`

      - `BetaManagedAgentsLimitedCredentialNetworkingParams object`

        Substitute the secret only on requests to the listed hosts.

        - `type: "limited"`

        - `allowed_hosts: array of string`

          The destination hosts of the outbound requests that the credential's secret is substituted into.

          Each entry is a bare hostname (`api.example.com`), an IPv4 address (`192.0.2.1`), or a `*.` wildcard (`*.example.com`). URLs, ports, paths, and IPv6 addresses aren't accepted. The list can have up to 16 entries.

    - `secret_name: string`

      Name of the environment variable. Immutable after create.

      minLength: 1, maxLength: 255, pattern: ^[A-Z_][A-Z0-9_]*$

    - `secret_value: string`

      The secret to substitute into the agent's outbound requests. It's write-only and never returned in responses.

      minLength: 1, maxLength: 4096, pattern: ^[^\x00-\x1f\x7f]*$

    - `injection_location: optional BetaManagedAgentsInjectionLocationParams`

      Where in the outbound request the secret value may be substituted.

      - `body: optional boolean`

        Substitute when the placeholder appears in the request body.

      - `header: optional boolean`

        Substitute when the placeholder appears in a request header value.

- `display_name: optional string or null`

  Human-readable name for the credential. Up to 255 characters.

  maxLength: 255

- `metadata: optional map[string]`

  Arbitrary key-value metadata to attach to the credential. Maximum 16 pairs, keys up to 64 chars, values up to 512 chars.

#### Returns

- `BetaManagedAgentsCredential object`

  A credential stored in a vault. Sensitive fields are never returned in responses.

  - `type: "vault_credential"`

  - `id: string`

    The unique ID of the credential (`vcrd_...`).

  - `archived_at: string or null`

    When the credential was archived. Null if not archived.

    format: date-time

  - `auth: BetaManagedAgentsMCPOAuthAuthResponse or BetaManagedAgentsStaticBearerAuthResponse or BetaManagedAgentsEnvironmentVariableAuthResponse`

    Authentication configuration for this credential.

    - `BetaManagedAgentsMCPOAuthAuthResponse object`

      OAuth credential details for an MCP server.

      - `type: "mcp_oauth"`

      - `mcp_server_url: string`

        URL of the MCP server this credential authenticates against.

      - `expires_at: optional string or null`

        When the credential's access token expires, in RFC 3339. Absent if the expiry isn't known.

        format: date-time

      - `refresh: optional BetaManagedAgentsMCPOAuthRefreshResponse or null`

        Refresh token configuration, if the credential supports token refresh.

        - `client_id: string`

          The OAuth client ID used when refreshing the access token.

        - `token_endpoint: string`

          Token endpoint URL used to refresh the access token.

        - `token_endpoint_auth: BetaManagedAgentsTokenEndpointAuthNoneResponse or BetaManagedAgentsTokenEndpointAuthBasicResponse or BetaManagedAgentsTokenEndpointAuthPostResponse`

          - `BetaManagedAgentsTokenEndpointAuthNoneResponse object`

            Token endpoint requires no client authentication.

            - `type: "none"`

          - `BetaManagedAgentsTokenEndpointAuthBasicResponse object`

            Token endpoint uses HTTP Basic authentication with client credentials.

            - `type: "client_secret_basic"`

          - `BetaManagedAgentsTokenEndpointAuthPostResponse object`

            Token endpoint uses POST body authentication with client credentials.

            - `type: "client_secret_post"`

        - `resource: optional string or null`

          OAuth resource indicator.

        - `scope: optional string or null`

          OAuth scope for the refresh request.

    - `BetaManagedAgentsStaticBearerAuthResponse object`

      Static bearer token credential details for an MCP server.

      - `type: "static_bearer"`

      - `mcp_server_url: string`

        URL of the MCP server this credential authenticates against.

    - `BetaManagedAgentsEnvironmentVariableAuthResponse object`

      Environment variable credential details. The secret value is never returned.

      - `type: "environment_variable"`

      - `injection_location: BetaManagedAgentsInjectionLocationResponse`

        Where in the outbound request the secret value is substituted.

        - `body: boolean`

          Whether the placeholder is substituted in the request body.

        - `header: boolean`

          Whether the placeholder is substituted in request header values.

      - `networking: BetaManagedAgentsUnrestrictedCredentialNetworkingResponse or BetaManagedAgentsLimitedCredentialNetworkingResponse`

        Outbound hosts the secret value is substituted on.

        - `BetaManagedAgentsUnrestrictedCredentialNetworkingResponse object`

          The secret is substituted on any host the session's Environment network policy permits egress to.

          - `type: "unrestricted"`

        - `BetaManagedAgentsLimitedCredentialNetworkingResponse object`

          The secret is substituted only on requests to the listed hosts.

          - `type: "limited"`

          - `allowed_hosts: array of string`

            The destination hosts of the outbound requests that the credential's secret is substituted into.

            An entry matches the request host exactly. An entry such as `*.example.com` matches any subdomain of `example.com` but not `example.com` itself.

      - `secret_name: string`

        Name of the environment variable.

  - `created_at: string`

    A timestamp in RFC 3339 format

    format: date-time

  - `metadata: map[string]`

    Arbitrary key-value metadata attached to the credential.

  - `updated_at: string`

    A timestamp in RFC 3339 format

    format: date-time

  - `vault_id: string`

    Identifier of the vault this credential belongs to.

  - `display_name: optional string or null`

    Human-readable name for the credential.

#### Example

```bash
curl https://api.anthropic.com/v1/vaults/$VAULT_ID/credentials \
    -H 'Content-Type: application/json' \
    -H 'anthropic-version: 2026-10-21' \
    -H 'anthropic-beta: managed-agents-2026-04-01' \
    -H "Authorization: Bearer $ANTHROPIC_API_KEY" \
    -d '{
          "auth": {
            "token": "bearer_exampletoken",
            "mcp_server_url": "https://example-server.modelcontextprotocol.io/sse",
            "type": "static_bearer"
          },
          "display_name": "Example credential",
          "metadata": {
            "environment": "production"
          }
        }'
```

##### Response (200)

```json
{
  "id": "vcrd_011CZkZEMt8gZan2iYPQfSkw",
  "archived_at": null,
  "auth": {
    "mcp_server_url": "https://example-server.modelcontextprotocol.io/sse",
    "type": "static_bearer"
  },
  "created_at": "2026-03-15T10:00:00Z",
  "metadata": {
    "environment": "production"
  },
  "type": "vault_credential",
  "updated_at": "2026-03-15T10:00:00Z",
  "vault_id": "vlt_011CZkZDLs7fYzm1hXNPeRjv",
  "display_name": "Example credential"
}
```

#### Example (Claude Platform on AWS)

```bash
curl https://aws-external-anthropic.$AWS_REGION.api.aws/v1/vaults/$VAULT_ID/credentials \
    -H 'Content-Type: application/json' \
    -H 'anthropic-version: 2026-10-21' \
    -H 'anthropic-beta: managed-agents-2026-04-01' \
    --aws-sigv4 "aws:amz:$AWS_REGION:aws-external-anthropic" \
    --user "$AWS_ACCESS_KEY_ID:$AWS_SECRET_ACCESS_KEY" \
    -H "x-amz-security-token: $AWS_SESSION_TOKEN" \
    -H "anthropic-workspace-id: $ANTHROPIC_AWS_WORKSPACE_ID" \
    -d '{
          "auth": {
            "token": "bearer_exampletoken",
            "mcp_server_url": "https://example-server.modelcontextprotocol.io/sse",
            "type": "static_bearer"
          },
          "display_name": "Example credential",
          "metadata": {
            "environment": "production"
          }
        }'
```

#### Example (Google Cloud, Anthropic managed)

```bash
curl https://claude.googleapis.com/v1/projects/$ANTHROPIC_GOOGLE_CLOUD_PROJECT/locations/global/workspaces/$ANTHROPIC_GOOGLE_CLOUD_WORKSPACE_ID/invoke/v1/vaults/$VAULT_ID/credentials \
    -H 'Content-Type: application/json' \
    -H 'anthropic-version: 2026-10-21' \
    -H 'anthropic-beta: managed-agents-2026-04-01' \
    -H "Authorization: Bearer $(gcloud auth application-default print-access-token)" \
    -d '{
          "auth": {
            "token": "bearer_exampletoken",
            "mcp_server_url": "https://example-server.modelcontextprotocol.io/sse",
            "type": "static_bearer"
          },
          "display_name": "Example credential",
          "metadata": {
            "environment": "production"
          }
        }'
```

### List Credentials

**GET** `/v1/vaults/{vault_id}/credentials`

List Credentials

#### Path parameters

- `vault_id: string`

  Identifier of the vault to list credentials for.

#### Query parameters

- `include_archived: optional boolean`

  Whether to include archived credentials in the results. Defaults to `false`.

- `limit: optional number`

  Maximum number of credentials to return per page. Defaults to 20, maximum 100.

  format: int32, maximum: 100

- `page: optional string`

  The `next_page` value from a previous [List Credentials](https://platform.claude.com/docs/en/api/beta/vaults/credentials/list?sdk=http) response, to get the next page. Leave it out to get the first page.

#### Headers

- `"anthropic-version": optional string`

  The version of the Claude API you want to use.

  Read more about versioning and our version history [here](https://platform.claude.com/docs/en/api/versioning?sdk=http).

- `"anthropic-beta": optional array of AnthropicBeta`

  This endpoint is in beta: requests must send `managed-agents-2026-04-01` in this header.

  - `string`

  - `"computer-use-2024-10-22"`

  - `"computer-use-2025-01-24"`

  - `"output-128k-2025-02-19"`

  - `"mcp-client-2025-04-04"`

  - `"mcp-client-2025-11-20"`

  - `"dev-full-thinking-2025-05-14"`

  - `"interleaved-thinking-2025-05-14"`

  - `"code-execution-2025-05-22"`

  - `"context-1m-2025-08-07"`

  - `"context-management-2025-06-27"`

  - `"model-context-window-exceeded-2025-08-26"`

  - `"fast-mode-2026-02-01"`

  - `"output-300k-2026-03-24"`

  - `"user-profiles-2026-03-24"`

  - `"user-profiles-2026-08-18"`

  - `"user-profiles-2026-09-04"`

  - `"advisor-tool-2026-03-01"`

  - `"managed-agents-2026-04-01"`

  - `"dreaming-2026-04-21"`

  - `"thinking-token-count-2026-05-13"`

  - `"server-side-fallback-2026-06-01"`

  - `"server-side-fallback-2026-07-01"`

  - `"fallback-credit-2026-06-01"`

  - `"fallback-credit-2026-07-01"`

  - `"agent-memory-2026-07-22"`

  - `"mid-conversation-tool-changes-2026-07-01"`

  - `"compact-2026-01-12"`

  - `"computer-use-2025-11-24"`

  - `"mcp-tunnels-2026-06-22"`

  - `"structured-outputs-2025-11-13"`

  - `"task-budgets-2026-03-13"`

  - `"thinking-display-updates-2026-08-18"`

  - `"mid-conversation-output-config-2026-07-01"`

  - `"thinking-binding-controls-2026-08-01"`

  - `"mid-conversation-system-clear-at-2026-08-21"`

  - `"compact-2026-09-04"`

  - `"inline-tools-2026-09-15"`

  - `"mcp-client-2026-09-15"`

  - `"ce-plugins-2026-09-01"`

  - `"spend-limit-reads-2026-09-26"`

  - `"telemetry-destinations-2026-08-11"`

  - `"webhooks-2026-10-07"`

  - `"admin-user-sign-out-2026-10-08"`

  - `"message-threads-2026-08-12"`

  - `"analytics-usage-cost-2026-08-24"`

  - `"experimental-claude-tag-2026-10-21"`

  - `"admin-ip-allowlist-2026-10-22"`

  - `"ce-claude-code-managed-settings-2026-10-06"`

  - `"ce-connectors-2026-09-16"`

  - `"ce-project-tags-2026-10-09"`

  - `"efs-2026-10-01"`

  - `"google-managed-data-controls-2026-09-01"`

  - `"mcp-client-2026-11-21"`

  - `"platform-efs-attestation-2026-11-05"`

  - `"resumption-2026-10-08"`

  - `"thinking-display-titles-2026-12-01"`

  - `"user-profiles-billing-2026-10-01"`

- `"anthropic-workspace-id": optional string`

  Optional header to select the Workspace for this request. The value is a Workspace ID (for example, `wrkspc_011CZkZaBF1tNoB5wlCeusgy`).

  Only needed for credentials that can act on more than one Workspace. A credential that belongs to a specific Workspace may omit it; if sent, it must match that Workspace.

#### Returns

- `data: optional array of BetaManagedAgentsCredential`

  The credentials on this page, newest first.

  - `type: "vault_credential"`

  - `id: string`

    The unique ID of the credential (`vcrd_...`).

  - `archived_at: string or null`

    When the credential was archived. Null if not archived.

    format: date-time

  - `auth: BetaManagedAgentsMCPOAuthAuthResponse or BetaManagedAgentsStaticBearerAuthResponse or BetaManagedAgentsEnvironmentVariableAuthResponse`

    Authentication configuration for this credential.

    - `BetaManagedAgentsMCPOAuthAuthResponse object`

      OAuth credential details for an MCP server.

      - `type: "mcp_oauth"`

      - `mcp_server_url: string`

        URL of the MCP server this credential authenticates against.

      - `expires_at: optional string or null`

        When the credential's access token expires, in RFC 3339. Absent if the expiry isn't known.

        format: date-time

      - `refresh: optional BetaManagedAgentsMCPOAuthRefreshResponse or null`

        Refresh token configuration, if the credential supports token refresh.

        - `client_id: string`

          The OAuth client ID used when refreshing the access token.

        - `token_endpoint: string`

          Token endpoint URL used to refresh the access token.

        - `token_endpoint_auth: BetaManagedAgentsTokenEndpointAuthNoneResponse or BetaManagedAgentsTokenEndpointAuthBasicResponse or BetaManagedAgentsTokenEndpointAuthPostResponse`

          - `BetaManagedAgentsTokenEndpointAuthNoneResponse object`

            Token endpoint requires no client authentication.

            - `type: "none"`

          - `BetaManagedAgentsTokenEndpointAuthBasicResponse object`

            Token endpoint uses HTTP Basic authentication with client credentials.

            - `type: "client_secret_basic"`

          - `BetaManagedAgentsTokenEndpointAuthPostResponse object`

            Token endpoint uses POST body authentication with client credentials.

            - `type: "client_secret_post"`

        - `resource: optional string or null`

          OAuth resource indicator.

        - `scope: optional string or null`

          OAuth scope for the refresh request.

    - `BetaManagedAgentsStaticBearerAuthResponse object`

      Static bearer token credential details for an MCP server.

      - `type: "static_bearer"`

      - `mcp_server_url: string`

        URL of the MCP server this credential authenticates against.

    - `BetaManagedAgentsEnvironmentVariableAuthResponse object`

      Environment variable credential details. The secret value is never returned.

      - `type: "environment_variable"`

      - `injection_location: BetaManagedAgentsInjectionLocationResponse`

        Where in the outbound request the secret value is substituted.

        - `body: boolean`

          Whether the placeholder is substituted in the request body.

        - `header: boolean`

          Whether the placeholder is substituted in request header values.

      - `networking: BetaManagedAgentsUnrestrictedCredentialNetworkingResponse or BetaManagedAgentsLimitedCredentialNetworkingResponse`

        Outbound hosts the secret value is substituted on.

        - `BetaManagedAgentsUnrestrictedCredentialNetworkingResponse object`

          The secret is substituted on any host the session's Environment network policy permits egress to.

          - `type: "unrestricted"`

        - `BetaManagedAgentsLimitedCredentialNetworkingResponse object`

          The secret is substituted only on requests to the listed hosts.

          - `type: "limited"`

          - `allowed_hosts: array of string`

            The destination hosts of the outbound requests that the credential's secret is substituted into.

            An entry matches the request host exactly. An entry such as `*.example.com` matches any subdomain of `example.com` but not `example.com` itself.

      - `secret_name: string`

        Name of the environment variable.

  - `created_at: string`

    A timestamp in RFC 3339 format

    format: date-time

  - `metadata: map[string]`

    Arbitrary key-value metadata attached to the credential.

  - `updated_at: string`

    A timestamp in RFC 3339 format

    format: date-time

  - `vault_id: string`

    Identifier of the vault this credential belongs to.

  - `display_name: optional string or null`

    Human-readable name for the credential.

- `next_page: optional string or null`

  Pagination token for the next page, or null if no more results.

#### Example

```bash
curl https://api.anthropic.com/v1/vaults/$VAULT_ID/credentials \
    -H 'anthropic-version: 2026-10-21' \
    -H 'anthropic-beta: managed-agents-2026-04-01' \
    -H "Authorization: Bearer $ANTHROPIC_API_KEY"
```

##### Response (200)

```json
{
  "data": [
    {
      "id": "vcrd_011CZkZEMt8gZan2iYPQfSkw",
      "archived_at": null,
      "auth": {
        "mcp_server_url": "https://example-server.modelcontextprotocol.io/sse",
        "type": "static_bearer"
      },
      "created_at": "2026-03-15T10:00:00Z",
      "metadata": {
        "environment": "production"
      },
      "type": "vault_credential",
      "updated_at": "2026-03-15T10:00:00Z",
      "vault_id": "vlt_011CZkZDLs7fYzm1hXNPeRjv",
      "display_name": "Example credential"
    }
  ],
  "next_page": "page_MjAyNS0wNS0xNFQwMDowMDowMFo="
}
```

#### Example (Claude Platform on AWS)

```bash
curl https://aws-external-anthropic.$AWS_REGION.api.aws/v1/vaults/$VAULT_ID/credentials \
    -H 'anthropic-version: 2026-10-21' \
    -H 'anthropic-beta: managed-agents-2026-04-01' \
    --aws-sigv4 "aws:amz:$AWS_REGION:aws-external-anthropic" \
    --user "$AWS_ACCESS_KEY_ID:$AWS_SECRET_ACCESS_KEY" \
    -H "x-amz-security-token: $AWS_SESSION_TOKEN" \
    -H "anthropic-workspace-id: $ANTHROPIC_AWS_WORKSPACE_ID"
```

#### Example (Google Cloud, Anthropic managed)

```bash
curl https://claude.googleapis.com/v1/projects/$ANTHROPIC_GOOGLE_CLOUD_PROJECT/locations/global/workspaces/$ANTHROPIC_GOOGLE_CLOUD_WORKSPACE_ID/invoke/v1/vaults/$VAULT_ID/credentials \
    -H 'anthropic-version: 2026-10-21' \
    -H 'anthropic-beta: managed-agents-2026-04-01' \
    -H "Authorization: Bearer $(gcloud auth application-default print-access-token)"
```

### Retrieve a Credential

**GET** `/v1/vaults/{vault_id}/credentials/{credential_id}`

Retrieve a Credential

#### Path parameters

- `vault_id: string`

  Identifier of the vault containing the credential.

- `credential_id: string`

  Unique identifier of the credential to retrieve.

#### Headers

- `"anthropic-version": optional string`

  The version of the Claude API you want to use.

  Read more about versioning and our version history [here](https://platform.claude.com/docs/en/api/versioning?sdk=http).

- `"anthropic-beta": optional array of AnthropicBeta`

  This endpoint is in beta: requests must send `managed-agents-2026-04-01` in this header.

  - `string`

  - `"computer-use-2024-10-22"`

  - `"computer-use-2025-01-24"`

  - `"output-128k-2025-02-19"`

  - `"mcp-client-2025-04-04"`

  - `"mcp-client-2025-11-20"`

  - `"dev-full-thinking-2025-05-14"`

  - `"interleaved-thinking-2025-05-14"`

  - `"code-execution-2025-05-22"`

  - `"context-1m-2025-08-07"`

  - `"context-management-2025-06-27"`

  - `"model-context-window-exceeded-2025-08-26"`

  - `"fast-mode-2026-02-01"`

  - `"output-300k-2026-03-24"`

  - `"user-profiles-2026-03-24"`

  - `"user-profiles-2026-08-18"`

  - `"user-profiles-2026-09-04"`

  - `"advisor-tool-2026-03-01"`

  - `"managed-agents-2026-04-01"`

  - `"dreaming-2026-04-21"`

  - `"thinking-token-count-2026-05-13"`

  - `"server-side-fallback-2026-06-01"`

  - `"server-side-fallback-2026-07-01"`

  - `"fallback-credit-2026-06-01"`

  - `"fallback-credit-2026-07-01"`

  - `"agent-memory-2026-07-22"`

  - `"mid-conversation-tool-changes-2026-07-01"`

  - `"compact-2026-01-12"`

  - `"computer-use-2025-11-24"`

  - `"mcp-tunnels-2026-06-22"`

  - `"structured-outputs-2025-11-13"`

  - `"task-budgets-2026-03-13"`

  - `"thinking-display-updates-2026-08-18"`

  - `"mid-conversation-output-config-2026-07-01"`

  - `"thinking-binding-controls-2026-08-01"`

  - `"mid-conversation-system-clear-at-2026-08-21"`

  - `"compact-2026-09-04"`

  - `"inline-tools-2026-09-15"`

  - `"mcp-client-2026-09-15"`

  - `"ce-plugins-2026-09-01"`

  - `"spend-limit-reads-2026-09-26"`

  - `"telemetry-destinations-2026-08-11"`

  - `"webhooks-2026-10-07"`

  - `"admin-user-sign-out-2026-10-08"`

  - `"message-threads-2026-08-12"`

  - `"analytics-usage-cost-2026-08-24"`

  - `"experimental-claude-tag-2026-10-21"`

  - `"admin-ip-allowlist-2026-10-22"`

  - `"ce-claude-code-managed-settings-2026-10-06"`

  - `"ce-connectors-2026-09-16"`

  - `"ce-project-tags-2026-10-09"`

  - `"efs-2026-10-01"`

  - `"google-managed-data-controls-2026-09-01"`

  - `"mcp-client-2026-11-21"`

  - `"platform-efs-attestation-2026-11-05"`

  - `"resumption-2026-10-08"`

  - `"thinking-display-titles-2026-12-01"`

  - `"user-profiles-billing-2026-10-01"`

- `"anthropic-workspace-id": optional string`

  Optional header to select the Workspace for this request. The value is a Workspace ID (for example, `wrkspc_011CZkZaBF1tNoB5wlCeusgy`).

  Only needed for credentials that can act on more than one Workspace. A credential that belongs to a specific Workspace may omit it; if sent, it must match that Workspace.

#### Returns

- `BetaManagedAgentsCredential object`

  A credential stored in a vault. Sensitive fields are never returned in responses.

  - `type: "vault_credential"`

  - `id: string`

    The unique ID of the credential (`vcrd_...`).

  - `archived_at: string or null`

    When the credential was archived. Null if not archived.

    format: date-time

  - `auth: BetaManagedAgentsMCPOAuthAuthResponse or BetaManagedAgentsStaticBearerAuthResponse or BetaManagedAgentsEnvironmentVariableAuthResponse`

    Authentication configuration for this credential.

    - `BetaManagedAgentsMCPOAuthAuthResponse object`

      OAuth credential details for an MCP server.

      - `type: "mcp_oauth"`

      - `mcp_server_url: string`

        URL of the MCP server this credential authenticates against.

      - `expires_at: optional string or null`

        When the credential's access token expires, in RFC 3339. Absent if the expiry isn't known.

        format: date-time

      - `refresh: optional BetaManagedAgentsMCPOAuthRefreshResponse or null`

        Refresh token configuration, if the credential supports token refresh.

        - `client_id: string`

          The OAuth client ID used when refreshing the access token.

        - `token_endpoint: string`

          Token endpoint URL used to refresh the access token.

        - `token_endpoint_auth: BetaManagedAgentsTokenEndpointAuthNoneResponse or BetaManagedAgentsTokenEndpointAuthBasicResponse or BetaManagedAgentsTokenEndpointAuthPostResponse`

          - `BetaManagedAgentsTokenEndpointAuthNoneResponse object`

            Token endpoint requires no client authentication.

            - `type: "none"`

          - `BetaManagedAgentsTokenEndpointAuthBasicResponse object`

            Token endpoint uses HTTP Basic authentication with client credentials.

            - `type: "client_secret_basic"`

          - `BetaManagedAgentsTokenEndpointAuthPostResponse object`

            Token endpoint uses POST body authentication with client credentials.

            - `type: "client_secret_post"`

        - `resource: optional string or null`

          OAuth resource indicator.

        - `scope: optional string or null`

          OAuth scope for the refresh request.

    - `BetaManagedAgentsStaticBearerAuthResponse object`

      Static bearer token credential details for an MCP server.

      - `type: "static_bearer"`

      - `mcp_server_url: string`

        URL of the MCP server this credential authenticates against.

    - `BetaManagedAgentsEnvironmentVariableAuthResponse object`

      Environment variable credential details. The secret value is never returned.

      - `type: "environment_variable"`

      - `injection_location: BetaManagedAgentsInjectionLocationResponse`

        Where in the outbound request the secret value is substituted.

        - `body: boolean`

          Whether the placeholder is substituted in the request body.

        - `header: boolean`

          Whether the placeholder is substituted in request header values.

      - `networking: BetaManagedAgentsUnrestrictedCredentialNetworkingResponse or BetaManagedAgentsLimitedCredentialNetworkingResponse`

        Outbound hosts the secret value is substituted on.

        - `BetaManagedAgentsUnrestrictedCredentialNetworkingResponse object`

          The secret is substituted on any host the session's Environment network policy permits egress to.

          - `type: "unrestricted"`

        - `BetaManagedAgentsLimitedCredentialNetworkingResponse object`

          The secret is substituted only on requests to the listed hosts.

          - `type: "limited"`

          - `allowed_hosts: array of string`

            The destination hosts of the outbound requests that the credential's secret is substituted into.

            An entry matches the request host exactly. An entry such as `*.example.com` matches any subdomain of `example.com` but not `example.com` itself.

      - `secret_name: string`

        Name of the environment variable.

  - `created_at: string`

    A timestamp in RFC 3339 format

    format: date-time

  - `metadata: map[string]`

    Arbitrary key-value metadata attached to the credential.

  - `updated_at: string`

    A timestamp in RFC 3339 format

    format: date-time

  - `vault_id: string`

    Identifier of the vault this credential belongs to.

  - `display_name: optional string or null`

    Human-readable name for the credential.

#### Example

```bash
curl https://api.anthropic.com/v1/vaults/$VAULT_ID/credentials/$CREDENTIAL_ID \
    -H 'anthropic-version: 2026-10-21' \
    -H 'anthropic-beta: managed-agents-2026-04-01' \
    -H "Authorization: Bearer $ANTHROPIC_API_KEY"
```

##### Response (200)

```json
{
  "id": "vcrd_011CZkZEMt8gZan2iYPQfSkw",
  "archived_at": null,
  "auth": {
    "mcp_server_url": "https://example-server.modelcontextprotocol.io/sse",
    "type": "static_bearer"
  },
  "created_at": "2026-03-15T10:00:00Z",
  "metadata": {
    "environment": "production"
  },
  "type": "vault_credential",
  "updated_at": "2026-03-15T10:00:00Z",
  "vault_id": "vlt_011CZkZDLs7fYzm1hXNPeRjv",
  "display_name": "Example credential"
}
```

#### Example (Claude Platform on AWS)

```bash
curl https://aws-external-anthropic.$AWS_REGION.api.aws/v1/vaults/$VAULT_ID/credentials/$CREDENTIAL_ID \
    -H 'anthropic-version: 2026-10-21' \
    -H 'anthropic-beta: managed-agents-2026-04-01' \
    --aws-sigv4 "aws:amz:$AWS_REGION:aws-external-anthropic" \
    --user "$AWS_ACCESS_KEY_ID:$AWS_SECRET_ACCESS_KEY" \
    -H "x-amz-security-token: $AWS_SESSION_TOKEN" \
    -H "anthropic-workspace-id: $ANTHROPIC_AWS_WORKSPACE_ID"
```

#### Example (Google Cloud, Anthropic managed)

```bash
curl https://claude.googleapis.com/v1/projects/$ANTHROPIC_GOOGLE_CLOUD_PROJECT/locations/global/workspaces/$ANTHROPIC_GOOGLE_CLOUD_WORKSPACE_ID/invoke/v1/vaults/$VAULT_ID/credentials/$CREDENTIAL_ID \
    -H 'anthropic-version: 2026-10-21' \
    -H 'anthropic-beta: managed-agents-2026-04-01' \
    -H "Authorization: Bearer $(gcloud auth application-default print-access-token)"
```

### Update a Credential

**POST** `/v1/vaults/{vault_id}/credentials/{credential_id}`

Update a Credential

#### Path parameters

- `vault_id: string`

  Identifier of the vault containing the credential.

- `credential_id: string`

  Unique identifier of the credential to update.

#### Headers

- `"anthropic-version": optional string`

  The version of the Claude API you want to use.

  Read more about versioning and our version history [here](https://platform.claude.com/docs/en/api/versioning?sdk=http).

- `"anthropic-beta": optional array of AnthropicBeta`

  This endpoint is in beta: requests must send `managed-agents-2026-04-01` in this header.

  - `string`

  - `"computer-use-2024-10-22"`

  - `"computer-use-2025-01-24"`

  - `"output-128k-2025-02-19"`

  - `"mcp-client-2025-04-04"`

  - `"mcp-client-2025-11-20"`

  - `"dev-full-thinking-2025-05-14"`

  - `"interleaved-thinking-2025-05-14"`

  - `"code-execution-2025-05-22"`

  - `"context-1m-2025-08-07"`

  - `"context-management-2025-06-27"`

  - `"model-context-window-exceeded-2025-08-26"`

  - `"fast-mode-2026-02-01"`

  - `"output-300k-2026-03-24"`

  - `"user-profiles-2026-03-24"`

  - `"user-profiles-2026-08-18"`

  - `"user-profiles-2026-09-04"`

  - `"advisor-tool-2026-03-01"`

  - `"managed-agents-2026-04-01"`

  - `"dreaming-2026-04-21"`

  - `"thinking-token-count-2026-05-13"`

  - `"server-side-fallback-2026-06-01"`

  - `"server-side-fallback-2026-07-01"`

  - `"fallback-credit-2026-06-01"`

  - `"fallback-credit-2026-07-01"`

  - `"agent-memory-2026-07-22"`

  - `"mid-conversation-tool-changes-2026-07-01"`

  - `"compact-2026-01-12"`

  - `"computer-use-2025-11-24"`

  - `"mcp-tunnels-2026-06-22"`

  - `"structured-outputs-2025-11-13"`

  - `"task-budgets-2026-03-13"`

  - `"thinking-display-updates-2026-08-18"`

  - `"mid-conversation-output-config-2026-07-01"`

  - `"thinking-binding-controls-2026-08-01"`

  - `"mid-conversation-system-clear-at-2026-08-21"`

  - `"compact-2026-09-04"`

  - `"inline-tools-2026-09-15"`

  - `"mcp-client-2026-09-15"`

  - `"ce-plugins-2026-09-01"`

  - `"spend-limit-reads-2026-09-26"`

  - `"telemetry-destinations-2026-08-11"`

  - `"webhooks-2026-10-07"`

  - `"admin-user-sign-out-2026-10-08"`

  - `"message-threads-2026-08-12"`

  - `"analytics-usage-cost-2026-08-24"`

  - `"experimental-claude-tag-2026-10-21"`

  - `"admin-ip-allowlist-2026-10-22"`

  - `"ce-claude-code-managed-settings-2026-10-06"`

  - `"ce-connectors-2026-09-16"`

  - `"ce-project-tags-2026-10-09"`

  - `"efs-2026-10-01"`

  - `"google-managed-data-controls-2026-09-01"`

  - `"mcp-client-2026-11-21"`

  - `"platform-efs-attestation-2026-11-05"`

  - `"resumption-2026-10-08"`

  - `"thinking-display-titles-2026-12-01"`

  - `"user-profiles-billing-2026-10-01"`

- `"anthropic-workspace-id": optional string`

  Optional header to select the Workspace for this request. The value is a Workspace ID (for example, `wrkspc_011CZkZaBF1tNoB5wlCeusgy`).

  Only needed for credentials that can act on more than one Workspace. A credential that belongs to a specific Workspace may omit it; if sent, it must match that Workspace.

#### Body parameters

- `auth: optional BetaManagedAgentsMCPOAuthUpdateParams or BetaManagedAgentsStaticBearerUpdateParams or BetaManagedAgentsEnvironmentVariableUpdateParams`

  New authentication settings for the credential. The `type` must match the credential's current type, which can't be changed.

  - `BetaManagedAgentsMCPOAuthUpdateParams object`

    Parameters for updating an MCP OAuth credential. The `mcp_server_url` is immutable.

    - `type: "mcp_oauth"`

    - `access_token: optional string or null`

      The new OAuth access token to replace the stored one.

      minLength: 1, maxLength: 8192, pattern: ^[^\x00-\x1f\x7f]*$

    - `expires_at: optional string or null`

      When the credential's access token expires, in RFC 3339. Leave it out to keep the stored expiry.

      If you send a new `access_token`, send its `expires_at` too, or the new token keeps the old expiry.

      Must be in the future.

      format: date-time

    - `refresh: optional BetaManagedAgentsMCPOAuthRefreshUpdateParams or null`

      Updated refresh token configuration.

      - `refresh_token: optional string or null`

        The new OAuth refresh token to replace the stored one.

        minLength: 1, maxLength: 8192

      - `scope: optional string or null`

        The new OAuth scope for refresh requests. Send an empty string to clear the stored scope.

        maxLength: 8192

      - `token_endpoint_auth: optional BetaManagedAgentsTokenEndpointAuthBasicUpdateParam or BetaManagedAgentsTokenEndpointAuthPostUpdateParam`

        - `BetaManagedAgentsTokenEndpointAuthBasicUpdateParam object`

          Updated HTTP Basic authentication parameters for the token endpoint.

          - `type: "client_secret_basic"`

          - `client_secret: optional string or null`

            A new OAuth client secret to replace the stored one.

            The credential must already use `client_secret_basic` or `client_secret_post`. It keeps its current `token_endpoint_auth` type, even if the `type` sent with this secret is the other one.

            minLength: 1, maxLength: 512

        - `BetaManagedAgentsTokenEndpointAuthPostUpdateParam object`

          Updated POST body authentication parameters for the token endpoint.

          - `type: "client_secret_post"`

          - `client_secret: optional string or null`

            A new OAuth client secret to replace the stored one.

            The credential must already use `client_secret_basic` or `client_secret_post`. It keeps its current `token_endpoint_auth` type, even if the `type` sent with this secret is the other one.

            minLength: 1, maxLength: 512

  - `BetaManagedAgentsStaticBearerUpdateParams object`

    Parameters for updating a static bearer token credential. The `mcp_server_url` is immutable.

    - `type: "static_bearer"`

    - `token: optional string or null`

      The new static bearer token to replace the stored one.

      minLength: 1, maxLength: 8192, pattern: ^[^\x00-\x1f\x7f]*$

  - `BetaManagedAgentsEnvironmentVariableUpdateParams object`

    Parameters for updating an environment variable credential. `secret_name` is immutable.

    - `type: "environment_variable"`

    - `injection_location: optional BetaManagedAgentsInjectionLocationUpdateParams`

      Updated injection location.

      - `body: optional boolean`

        Substitute when the placeholder appears in the request body.

      - `header: optional boolean`

        Substitute when the placeholder appears in a request header value.

    - `networking: optional BetaManagedAgentsCredentialNetworkingParams or null`

      The new networking scope, which replaces the stored one as a whole.

      - `BetaManagedAgentsUnrestrictedCredentialNetworkingParams object`

        Substitute the secret on any host the session's Environment network policy permits egress to. The Environment's network policy is the only boundary on where the secret can reach.

        - `type: "unrestricted"`

      - `BetaManagedAgentsLimitedCredentialNetworkingParams object`

        Substitute the secret only on requests to the listed hosts.

        - `type: "limited"`

        - `allowed_hosts: array of string`

          The destination hosts of the outbound requests that the credential's secret is substituted into.

          Each entry is a bare hostname (`api.example.com`), an IPv4 address (`192.0.2.1`), or a `*.` wildcard (`*.example.com`). URLs, ports, paths, and IPv6 addresses aren't accepted. The list can have up to 16 entries.

    - `secret_value: optional string or null`

      The new secret value to replace the stored one.

      minLength: 1, maxLength: 4096, pattern: ^[^\x00-\x1f\x7f]*$

- `display_name: optional string or null`

  Updated human-readable name for the credential. 1-255 characters.

  minLength: 1, maxLength: 255

- `metadata: optional map[string] or null`

  Metadata patch. Set a key to a string to upsert it, or to null to delete it. Omitted keys are preserved.

#### Returns

- `BetaManagedAgentsCredential object`

  A credential stored in a vault. Sensitive fields are never returned in responses.

  - `type: "vault_credential"`

  - `id: string`

    The unique ID of the credential (`vcrd_...`).

  - `archived_at: string or null`

    When the credential was archived. Null if not archived.

    format: date-time

  - `auth: BetaManagedAgentsMCPOAuthAuthResponse or BetaManagedAgentsStaticBearerAuthResponse or BetaManagedAgentsEnvironmentVariableAuthResponse`

    Authentication configuration for this credential.

    - `BetaManagedAgentsMCPOAuthAuthResponse object`

      OAuth credential details for an MCP server.

      - `type: "mcp_oauth"`

      - `mcp_server_url: string`

        URL of the MCP server this credential authenticates against.

      - `expires_at: optional string or null`

        When the credential's access token expires, in RFC 3339. Absent if the expiry isn't known.

        format: date-time

      - `refresh: optional BetaManagedAgentsMCPOAuthRefreshResponse or null`

        Refresh token configuration, if the credential supports token refresh.

        - `client_id: string`

          The OAuth client ID used when refreshing the access token.

        - `token_endpoint: string`

          Token endpoint URL used to refresh the access token.

        - `token_endpoint_auth: BetaManagedAgentsTokenEndpointAuthNoneResponse or BetaManagedAgentsTokenEndpointAuthBasicResponse or BetaManagedAgentsTokenEndpointAuthPostResponse`

          - `BetaManagedAgentsTokenEndpointAuthNoneResponse object`

            Token endpoint requires no client authentication.

            - `type: "none"`

          - `BetaManagedAgentsTokenEndpointAuthBasicResponse object`

            Token endpoint uses HTTP Basic authentication with client credentials.

            - `type: "client_secret_basic"`

          - `BetaManagedAgentsTokenEndpointAuthPostResponse object`

            Token endpoint uses POST body authentication with client credentials.

            - `type: "client_secret_post"`

        - `resource: optional string or null`

          OAuth resource indicator.

        - `scope: optional string or null`

          OAuth scope for the refresh request.

    - `BetaManagedAgentsStaticBearerAuthResponse object`

      Static bearer token credential details for an MCP server.

      - `type: "static_bearer"`

      - `mcp_server_url: string`

        URL of the MCP server this credential authenticates against.

    - `BetaManagedAgentsEnvironmentVariableAuthResponse object`

      Environment variable credential details. The secret value is never returned.

      - `type: "environment_variable"`

      - `injection_location: BetaManagedAgentsInjectionLocationResponse`

        Where in the outbound request the secret value is substituted.

        - `body: boolean`

          Whether the placeholder is substituted in the request body.

        - `header: boolean`

          Whether the placeholder is substituted in request header values.

      - `networking: BetaManagedAgentsUnrestrictedCredentialNetworkingResponse or BetaManagedAgentsLimitedCredentialNetworkingResponse`

        Outbound hosts the secret value is substituted on.

        - `BetaManagedAgentsUnrestrictedCredentialNetworkingResponse object`

          The secret is substituted on any host the session's Environment network policy permits egress to.

          - `type: "unrestricted"`

        - `BetaManagedAgentsLimitedCredentialNetworkingResponse object`

          The secret is substituted only on requests to the listed hosts.

          - `type: "limited"`

          - `allowed_hosts: array of string`

            The destination hosts of the outbound requests that the credential's secret is substituted into.

            An entry matches the request host exactly. An entry such as `*.example.com` matches any subdomain of `example.com` but not `example.com` itself.

      - `secret_name: string`

        Name of the environment variable.

  - `created_at: string`

    A timestamp in RFC 3339 format

    format: date-time

  - `metadata: map[string]`

    Arbitrary key-value metadata attached to the credential.

  - `updated_at: string`

    A timestamp in RFC 3339 format

    format: date-time

  - `vault_id: string`

    Identifier of the vault this credential belongs to.

  - `display_name: optional string or null`

    Human-readable name for the credential.

#### Example

```bash
curl https://api.anthropic.com/v1/vaults/$VAULT_ID/credentials/$CREDENTIAL_ID \
    -H 'Content-Type: application/json' \
    -H 'anthropic-version: 2026-10-21' \
    -H 'anthropic-beta: managed-agents-2026-04-01' \
    -H "Authorization: Bearer $ANTHROPIC_API_KEY" \
    -d '{
          "display_name": "Example credential",
          "metadata": {
            "environment": "production"
          }
        }'
```

##### Response (200)

```json
{
  "id": "vcrd_011CZkZEMt8gZan2iYPQfSkw",
  "archived_at": null,
  "auth": {
    "mcp_server_url": "https://example-server.modelcontextprotocol.io/sse",
    "type": "static_bearer"
  },
  "created_at": "2026-03-15T10:00:00Z",
  "metadata": {
    "environment": "production"
  },
  "type": "vault_credential",
  "updated_at": "2026-03-15T10:00:00Z",
  "vault_id": "vlt_011CZkZDLs7fYzm1hXNPeRjv",
  "display_name": "Example credential"
}
```

#### Example (Claude Platform on AWS)

```bash
curl https://aws-external-anthropic.$AWS_REGION.api.aws/v1/vaults/$VAULT_ID/credentials/$CREDENTIAL_ID \
    -H 'Content-Type: application/json' \
    -H 'anthropic-version: 2026-10-21' \
    -H 'anthropic-beta: managed-agents-2026-04-01' \
    --aws-sigv4 "aws:amz:$AWS_REGION:aws-external-anthropic" \
    --user "$AWS_ACCESS_KEY_ID:$AWS_SECRET_ACCESS_KEY" \
    -H "x-amz-security-token: $AWS_SESSION_TOKEN" \
    -H "anthropic-workspace-id: $ANTHROPIC_AWS_WORKSPACE_ID" \
    -d '{
          "display_name": "Example credential",
          "metadata": {
            "environment": "production"
          }
        }'
```

#### Example (Google Cloud, Anthropic managed)

```bash
curl https://claude.googleapis.com/v1/projects/$ANTHROPIC_GOOGLE_CLOUD_PROJECT/locations/global/workspaces/$ANTHROPIC_GOOGLE_CLOUD_WORKSPACE_ID/invoke/v1/vaults/$VAULT_ID/credentials/$CREDENTIAL_ID \
    -H 'Content-Type: application/json' \
    -H 'anthropic-version: 2026-10-21' \
    -H 'anthropic-beta: managed-agents-2026-04-01' \
    -H "Authorization: Bearer $(gcloud auth application-default print-access-token)" \
    -d '{
          "display_name": "Example credential",
          "metadata": {
            "environment": "production"
          }
        }'
```

### Delete a Credential

**DELETE** `/v1/vaults/{vault_id}/credentials/{credential_id}`

Delete a Credential

#### Path parameters

- `vault_id: string`

  Identifier of the vault containing the credential.

- `credential_id: string`

  Unique identifier of the credential to delete.

#### Headers

- `"anthropic-version": optional string`

  The version of the Claude API you want to use.

  Read more about versioning and our version history [here](https://platform.claude.com/docs/en/api/versioning?sdk=http).

- `"anthropic-beta": optional array of AnthropicBeta`

  This endpoint is in beta: requests must send `managed-agents-2026-04-01` in this header.

  - `string`

  - `"computer-use-2024-10-22"`

  - `"computer-use-2025-01-24"`

  - `"output-128k-2025-02-19"`

  - `"mcp-client-2025-04-04"`

  - `"mcp-client-2025-11-20"`

  - `"dev-full-thinking-2025-05-14"`

  - `"interleaved-thinking-2025-05-14"`

  - `"code-execution-2025-05-22"`

  - `"context-1m-2025-08-07"`

  - `"context-management-2025-06-27"`

  - `"model-context-window-exceeded-2025-08-26"`

  - `"fast-mode-2026-02-01"`

  - `"output-300k-2026-03-24"`

  - `"user-profiles-2026-03-24"`

  - `"user-profiles-2026-08-18"`

  - `"user-profiles-2026-09-04"`

  - `"advisor-tool-2026-03-01"`

  - `"managed-agents-2026-04-01"`

  - `"dreaming-2026-04-21"`

  - `"thinking-token-count-2026-05-13"`

  - `"server-side-fallback-2026-06-01"`

  - `"server-side-fallback-2026-07-01"`

  - `"fallback-credit-2026-06-01"`

  - `"fallback-credit-2026-07-01"`

  - `"agent-memory-2026-07-22"`

  - `"mid-conversation-tool-changes-2026-07-01"`

  - `"compact-2026-01-12"`

  - `"computer-use-2025-11-24"`

  - `"mcp-tunnels-2026-06-22"`

  - `"structured-outputs-2025-11-13"`

  - `"task-budgets-2026-03-13"`

  - `"thinking-display-updates-2026-08-18"`

  - `"mid-conversation-output-config-2026-07-01"`

  - `"thinking-binding-controls-2026-08-01"`

  - `"mid-conversation-system-clear-at-2026-08-21"`

  - `"compact-2026-09-04"`

  - `"inline-tools-2026-09-15"`

  - `"mcp-client-2026-09-15"`

  - `"ce-plugins-2026-09-01"`

  - `"spend-limit-reads-2026-09-26"`

  - `"telemetry-destinations-2026-08-11"`

  - `"webhooks-2026-10-07"`

  - `"admin-user-sign-out-2026-10-08"`

  - `"message-threads-2026-08-12"`

  - `"analytics-usage-cost-2026-08-24"`

  - `"experimental-claude-tag-2026-10-21"`

  - `"admin-ip-allowlist-2026-10-22"`

  - `"ce-claude-code-managed-settings-2026-10-06"`

  - `"ce-connectors-2026-09-16"`

  - `"ce-project-tags-2026-10-09"`

  - `"efs-2026-10-01"`

  - `"google-managed-data-controls-2026-09-01"`

  - `"mcp-client-2026-11-21"`

  - `"platform-efs-attestation-2026-11-05"`

  - `"resumption-2026-10-08"`

  - `"thinking-display-titles-2026-12-01"`

  - `"user-profiles-billing-2026-10-01"`

- `"anthropic-workspace-id": optional string`

  Optional header to select the Workspace for this request. The value is a Workspace ID (for example, `wrkspc_011CZkZaBF1tNoB5wlCeusgy`).

  Only needed for credentials that can act on more than one Workspace. A credential that belongs to a specific Workspace may omit it; if sent, it must match that Workspace.

#### Returns

- `BetaManagedAgentsDeletedCredential object`

  Confirmation of a deleted credential.

  - `type: "vault_credential_deleted"`

  - `vault_credential_id: string`

    The unique ID of the deleted credential (`vcrd_...`).

  - `id: string`

    **Deprecated**: Use `vault_credential_id` instead; `id` always has the same value.

    The unique ID of the deleted credential (`vcrd_...`).

#### Example

```bash
curl https://api.anthropic.com/v1/vaults/$VAULT_ID/credentials/$CREDENTIAL_ID \
    -X DELETE \
    -H 'anthropic-version: 2026-10-21' \
    -H 'anthropic-beta: managed-agents-2026-04-01' \
    -H "Authorization: Bearer $ANTHROPIC_API_KEY"
```

##### Response (200)

```json
{
  "id": "vcrd_011CZkZEMt8gZan2iYPQfSkw",
  "type": "vault_credential_deleted",
  "vault_credential_id": "vcrd_011CZkZEMt8gZan2iYPQfSkw"
}
```

#### Example (Claude Platform on AWS)

```bash
curl https://aws-external-anthropic.$AWS_REGION.api.aws/v1/vaults/$VAULT_ID/credentials/$CREDENTIAL_ID \
    -X DELETE \
    -H 'anthropic-version: 2026-10-21' \
    -H 'anthropic-beta: managed-agents-2026-04-01' \
    --aws-sigv4 "aws:amz:$AWS_REGION:aws-external-anthropic" \
    --user "$AWS_ACCESS_KEY_ID:$AWS_SECRET_ACCESS_KEY" \
    -H "x-amz-security-token: $AWS_SESSION_TOKEN" \
    -H "anthropic-workspace-id: $ANTHROPIC_AWS_WORKSPACE_ID"
```

#### Example (Google Cloud, Anthropic managed)

```bash
curl https://claude.googleapis.com/v1/projects/$ANTHROPIC_GOOGLE_CLOUD_PROJECT/locations/global/workspaces/$ANTHROPIC_GOOGLE_CLOUD_WORKSPACE_ID/invoke/v1/vaults/$VAULT_ID/credentials/$CREDENTIAL_ID \
    -X DELETE \
    -H 'anthropic-version: 2026-10-21' \
    -H 'anthropic-beta: managed-agents-2026-04-01' \
    -H "Authorization: Bearer $(gcloud auth application-default print-access-token)"
```

### Archive a Credential

**POST** `/v1/vaults/{vault_id}/credentials/{credential_id}/archive`

Archive a Credential

#### Path parameters

- `vault_id: string`

  Identifier of the vault containing the credential.

- `credential_id: string`

  Unique identifier of the credential to archive.

#### Headers

- `"anthropic-version": optional string`

  The version of the Claude API you want to use.

  Read more about versioning and our version history [here](https://platform.claude.com/docs/en/api/versioning?sdk=http).

- `"anthropic-beta": optional array of AnthropicBeta`

  This endpoint is in beta: requests must send `managed-agents-2026-04-01` in this header.

  - `string`

  - `"computer-use-2024-10-22"`

  - `"computer-use-2025-01-24"`

  - `"output-128k-2025-02-19"`

  - `"mcp-client-2025-04-04"`

  - `"mcp-client-2025-11-20"`

  - `"dev-full-thinking-2025-05-14"`

  - `"interleaved-thinking-2025-05-14"`

  - `"code-execution-2025-05-22"`

  - `"context-1m-2025-08-07"`

  - `"context-management-2025-06-27"`

  - `"model-context-window-exceeded-2025-08-26"`

  - `"fast-mode-2026-02-01"`

  - `"output-300k-2026-03-24"`

  - `"user-profiles-2026-03-24"`

  - `"user-profiles-2026-08-18"`

  - `"user-profiles-2026-09-04"`

  - `"advisor-tool-2026-03-01"`

  - `"managed-agents-2026-04-01"`

  - `"dreaming-2026-04-21"`

  - `"thinking-token-count-2026-05-13"`

  - `"server-side-fallback-2026-06-01"`

  - `"server-side-fallback-2026-07-01"`

  - `"fallback-credit-2026-06-01"`

  - `"fallback-credit-2026-07-01"`

  - `"agent-memory-2026-07-22"`

  - `"mid-conversation-tool-changes-2026-07-01"`

  - `"compact-2026-01-12"`

  - `"computer-use-2025-11-24"`

  - `"mcp-tunnels-2026-06-22"`

  - `"structured-outputs-2025-11-13"`

  - `"task-budgets-2026-03-13"`

  - `"thinking-display-updates-2026-08-18"`

  - `"mid-conversation-output-config-2026-07-01"`

  - `"thinking-binding-controls-2026-08-01"`

  - `"mid-conversation-system-clear-at-2026-08-21"`

  - `"compact-2026-09-04"`

  - `"inline-tools-2026-09-15"`

  - `"mcp-client-2026-09-15"`

  - `"ce-plugins-2026-09-01"`

  - `"spend-limit-reads-2026-09-26"`

  - `"telemetry-destinations-2026-08-11"`

  - `"webhooks-2026-10-07"`

  - `"admin-user-sign-out-2026-10-08"`

  - `"message-threads-2026-08-12"`

  - `"analytics-usage-cost-2026-08-24"`

  - `"experimental-claude-tag-2026-10-21"`

  - `"admin-ip-allowlist-2026-10-22"`

  - `"ce-claude-code-managed-settings-2026-10-06"`

  - `"ce-connectors-2026-09-16"`

  - `"ce-project-tags-2026-10-09"`

  - `"efs-2026-10-01"`

  - `"google-managed-data-controls-2026-09-01"`

  - `"mcp-client-2026-11-21"`

  - `"platform-efs-attestation-2026-11-05"`

  - `"resumption-2026-10-08"`

  - `"thinking-display-titles-2026-12-01"`

  - `"user-profiles-billing-2026-10-01"`

- `"anthropic-workspace-id": optional string`

  Optional header to select the Workspace for this request. The value is a Workspace ID (for example, `wrkspc_011CZkZaBF1tNoB5wlCeusgy`).

  Only needed for credentials that can act on more than one Workspace. A credential that belongs to a specific Workspace may omit it; if sent, it must match that Workspace.

#### Returns

- `BetaManagedAgentsCredential object`

  A credential stored in a vault. Sensitive fields are never returned in responses.

  - `type: "vault_credential"`

  - `id: string`

    The unique ID of the credential (`vcrd_...`).

  - `archived_at: string or null`

    When the credential was archived. Null if not archived.

    format: date-time

  - `auth: BetaManagedAgentsMCPOAuthAuthResponse or BetaManagedAgentsStaticBearerAuthResponse or BetaManagedAgentsEnvironmentVariableAuthResponse`

    Authentication configuration for this credential.

    - `BetaManagedAgentsMCPOAuthAuthResponse object`

      OAuth credential details for an MCP server.

      - `type: "mcp_oauth"`

      - `mcp_server_url: string`

        URL of the MCP server this credential authenticates against.

      - `expires_at: optional string or null`

        When the credential's access token expires, in RFC 3339. Absent if the expiry isn't known.

        format: date-time

      - `refresh: optional BetaManagedAgentsMCPOAuthRefreshResponse or null`

        Refresh token configuration, if the credential supports token refresh.

        - `client_id: string`

          The OAuth client ID used when refreshing the access token.

        - `token_endpoint: string`

          Token endpoint URL used to refresh the access token.

        - `token_endpoint_auth: BetaManagedAgentsTokenEndpointAuthNoneResponse or BetaManagedAgentsTokenEndpointAuthBasicResponse or BetaManagedAgentsTokenEndpointAuthPostResponse`

          - `BetaManagedAgentsTokenEndpointAuthNoneResponse object`

            Token endpoint requires no client authentication.

            - `type: "none"`

          - `BetaManagedAgentsTokenEndpointAuthBasicResponse object`

            Token endpoint uses HTTP Basic authentication with client credentials.

            - `type: "client_secret_basic"`

          - `BetaManagedAgentsTokenEndpointAuthPostResponse object`

            Token endpoint uses POST body authentication with client credentials.

            - `type: "client_secret_post"`

        - `resource: optional string or null`

          OAuth resource indicator.

        - `scope: optional string or null`

          OAuth scope for the refresh request.

    - `BetaManagedAgentsStaticBearerAuthResponse object`

      Static bearer token credential details for an MCP server.

      - `type: "static_bearer"`

      - `mcp_server_url: string`

        URL of the MCP server this credential authenticates against.

    - `BetaManagedAgentsEnvironmentVariableAuthResponse object`

      Environment variable credential details. The secret value is never returned.

      - `type: "environment_variable"`

      - `injection_location: BetaManagedAgentsInjectionLocationResponse`

        Where in the outbound request the secret value is substituted.

        - `body: boolean`

          Whether the placeholder is substituted in the request body.

        - `header: boolean`

          Whether the placeholder is substituted in request header values.

      - `networking: BetaManagedAgentsUnrestrictedCredentialNetworkingResponse or BetaManagedAgentsLimitedCredentialNetworkingResponse`

        Outbound hosts the secret value is substituted on.

        - `BetaManagedAgentsUnrestrictedCredentialNetworkingResponse object`

          The secret is substituted on any host the session's Environment network policy permits egress to.

          - `type: "unrestricted"`

        - `BetaManagedAgentsLimitedCredentialNetworkingResponse object`

          The secret is substituted only on requests to the listed hosts.

          - `type: "limited"`

          - `allowed_hosts: array of string`

            The destination hosts of the outbound requests that the credential's secret is substituted into.

            An entry matches the request host exactly. An entry such as `*.example.com` matches any subdomain of `example.com` but not `example.com` itself.

      - `secret_name: string`

        Name of the environment variable.

  - `created_at: string`

    A timestamp in RFC 3339 format

    format: date-time

  - `metadata: map[string]`

    Arbitrary key-value metadata attached to the credential.

  - `updated_at: string`

    A timestamp in RFC 3339 format

    format: date-time

  - `vault_id: string`

    Identifier of the vault this credential belongs to.

  - `display_name: optional string or null`

    Human-readable name for the credential.

#### Example

```bash
curl https://api.anthropic.com/v1/vaults/$VAULT_ID/credentials/$CREDENTIAL_ID/archive \
    -X POST \
    -H 'Content-Length: 0' \
    -H 'anthropic-version: 2026-10-21' \
    -H 'anthropic-beta: managed-agents-2026-04-01' \
    -H "Authorization: Bearer $ANTHROPIC_API_KEY"
```

##### Response (200)

```json
{
  "id": "vcrd_011CZkZEMt8gZan2iYPQfSkw",
  "archived_at": null,
  "auth": {
    "mcp_server_url": "https://example-server.modelcontextprotocol.io/sse",
    "type": "static_bearer"
  },
  "created_at": "2026-03-15T10:00:00Z",
  "metadata": {
    "environment": "production"
  },
  "type": "vault_credential",
  "updated_at": "2026-03-15T10:00:00Z",
  "vault_id": "vlt_011CZkZDLs7fYzm1hXNPeRjv",
  "display_name": "Example credential"
}
```

#### Example (Claude Platform on AWS)

```bash
curl https://aws-external-anthropic.$AWS_REGION.api.aws/v1/vaults/$VAULT_ID/credentials/$CREDENTIAL_ID/archive \
    -X POST \
    -H 'anthropic-version: 2026-10-21' \
    -H 'anthropic-beta: managed-agents-2026-04-01' \
    --aws-sigv4 "aws:amz:$AWS_REGION:aws-external-anthropic" \
    --user "$AWS_ACCESS_KEY_ID:$AWS_SECRET_ACCESS_KEY" \
    -H "x-amz-security-token: $AWS_SESSION_TOKEN" \
    -H "anthropic-workspace-id: $ANTHROPIC_AWS_WORKSPACE_ID"
```

#### Example (Google Cloud, Anthropic managed)

```bash
curl https://claude.googleapis.com/v1/projects/$ANTHROPIC_GOOGLE_CLOUD_PROJECT/locations/global/workspaces/$ANTHROPIC_GOOGLE_CLOUD_WORKSPACE_ID/invoke/v1/vaults/$VAULT_ID/credentials/$CREDENTIAL_ID/archive \
    -X POST \
    -H 'Content-Length: 0' \
    -H 'anthropic-version: 2026-10-21' \
    -H 'anthropic-beta: managed-agents-2026-04-01' \
    -H "Authorization: Bearer $(gcloud auth application-default print-access-token)"
```

### Validate an MCP OAuth Credential

**POST** `/v1/vaults/{vault_id}/credentials/{credential_id}/mcp_oauth_validate`

Validate an MCP OAuth Credential

#### Path parameters

- `vault_id: string`

  Identifier of the vault containing the credential.

- `credential_id: string`

  Unique identifier of the credential to validate.

#### Headers

- `"anthropic-version": optional string`

  The version of the Claude API you want to use.

  Read more about versioning and our version history [here](https://platform.claude.com/docs/en/api/versioning?sdk=http).

- `"anthropic-beta": optional array of AnthropicBeta`

  This endpoint is in beta: requests must send `managed-agents-2026-04-01` in this header.

  - `string`

  - `"computer-use-2024-10-22"`

  - `"computer-use-2025-01-24"`

  - `"output-128k-2025-02-19"`

  - `"mcp-client-2025-04-04"`

  - `"mcp-client-2025-11-20"`

  - `"dev-full-thinking-2025-05-14"`

  - `"interleaved-thinking-2025-05-14"`

  - `"code-execution-2025-05-22"`

  - `"context-1m-2025-08-07"`

  - `"context-management-2025-06-27"`

  - `"model-context-window-exceeded-2025-08-26"`

  - `"fast-mode-2026-02-01"`

  - `"output-300k-2026-03-24"`

  - `"user-profiles-2026-03-24"`

  - `"user-profiles-2026-08-18"`

  - `"user-profiles-2026-09-04"`

  - `"advisor-tool-2026-03-01"`

  - `"managed-agents-2026-04-01"`

  - `"dreaming-2026-04-21"`

  - `"thinking-token-count-2026-05-13"`

  - `"server-side-fallback-2026-06-01"`

  - `"server-side-fallback-2026-07-01"`

  - `"fallback-credit-2026-06-01"`

  - `"fallback-credit-2026-07-01"`

  - `"agent-memory-2026-07-22"`

  - `"mid-conversation-tool-changes-2026-07-01"`

  - `"compact-2026-01-12"`

  - `"computer-use-2025-11-24"`

  - `"mcp-tunnels-2026-06-22"`

  - `"structured-outputs-2025-11-13"`

  - `"task-budgets-2026-03-13"`

  - `"thinking-display-updates-2026-08-18"`

  - `"mid-conversation-output-config-2026-07-01"`

  - `"thinking-binding-controls-2026-08-01"`

  - `"mid-conversation-system-clear-at-2026-08-21"`

  - `"compact-2026-09-04"`

  - `"inline-tools-2026-09-15"`

  - `"mcp-client-2026-09-15"`

  - `"ce-plugins-2026-09-01"`

  - `"spend-limit-reads-2026-09-26"`

  - `"telemetry-destinations-2026-08-11"`

  - `"webhooks-2026-10-07"`

  - `"admin-user-sign-out-2026-10-08"`

  - `"message-threads-2026-08-12"`

  - `"analytics-usage-cost-2026-08-24"`

  - `"experimental-claude-tag-2026-10-21"`

  - `"admin-ip-allowlist-2026-10-22"`

  - `"ce-claude-code-managed-settings-2026-10-06"`

  - `"ce-connectors-2026-09-16"`

  - `"ce-project-tags-2026-10-09"`

  - `"efs-2026-10-01"`

  - `"google-managed-data-controls-2026-09-01"`

  - `"mcp-client-2026-11-21"`

  - `"platform-efs-attestation-2026-11-05"`

  - `"resumption-2026-10-08"`

  - `"thinking-display-titles-2026-12-01"`

  - `"user-profiles-billing-2026-10-01"`

- `"anthropic-workspace-id": optional string`

  Optional header to select the Workspace for this request. The value is a Workspace ID (for example, `wrkspc_011CZkZaBF1tNoB5wlCeusgy`).

  Only needed for credentials that can act on more than one Workspace. A credential that belongs to a specific Workspace may omit it; if sent, it must match that Workspace.

#### Returns

- `BetaManagedAgentsCredentialValidation object`

  Result of live-probing a credential against its configured MCP server.

  - `type: "vault_credential_validation"`

  - `credential_id: string`

    Unique identifier of the credential that was validated.

  - `has_refresh_token: boolean`

    Whether the credential has a refresh token configured.

  - `mcp_probe: BetaManagedAgentsMCPProbe or null`

    Details of the MCP probe step that failed, or `null` if the probe succeeded or there was no access token to test.

    - `http_response: BetaManagedAgentsRefreshHTTPResponse or null`

      The HTTP error response from the MCP server, or `null` if the MCP server didn't return one for the failing step, for example after a timeout or a DNS or TLS failure.

      - `body: string`

        Response body. May be truncated and has sensitive values scrubbed.

      - `body_truncated: boolean`

        Whether `body` was truncated.

      - `content_type: string`

        Value of the `Content-Type` response header.

      - `status_code: number`

        HTTP status code.

        format: int32

    - `method: string`

      The MCP method that failed (for example `initialize` or `tools/list`).

  - `refresh: BetaManagedAgentsRefreshObject or null`

    Details of the refresh-token exchange attempted on a 401. Null when no refresh was attempted.

    - `http_response: BetaManagedAgentsRefreshHTTPResponse or null`

      The captured HTTP error response from the token endpoint. Populated only when `status` is `failed`.

    - `status: "succeeded" or "failed" or "connect_error" or "no_refresh_token"`

      Outcome of the refresh attempt.

      - `"succeeded"`

        The token endpoint returned a new access token.

      - `"failed"`

        The token endpoint returned an error response. See `http_response` for detail.

      - `"connect_error"`

        The token endpoint could not be reached (DNS, TLS, or connection error).

      - `"no_refresh_token"`

        No refresh token is stored for the credential, so no exchange was attempted.

  - `status: BetaManagedAgentsCredentialValidationStatus`

    Overall verdict of the validation probe.

    - `"valid"`

      The credential successfully authenticated against its MCP server.

    - `"invalid"`

      The probe reached the MCP server and the server rejected the credential, or no access token is stored. A refresh, if one was tried, didn't recover it. Usually the end user needs to authorize again.

    - `"unknown"`

      The probe couldn't tell whether the credential works, for example because of a network error or because a refresh succeeded but the new access token wasn't tested. Validate the credential again to find out.

  - `validated_at: string`

    When the validation probe was performed.

    format: date-time

  - `vault_id: string`

    Identifier of the vault containing the credential.

#### Example

```bash
curl https://api.anthropic.com/v1/vaults/$VAULT_ID/credentials/$CREDENTIAL_ID/mcp_oauth_validate \
    -X POST \
    -H 'Content-Length: 0' \
    -H 'anthropic-version: 2026-10-21' \
    -H 'anthropic-beta: managed-agents-2026-04-01' \
    -H "Authorization: Bearer $ANTHROPIC_API_KEY"
```

##### Response (200)

```json
{
  "credential_id": "vcrd_011CZkZEMt8gZan2iYPQfSkw",
  "has_refresh_token": true,
  "mcp_probe": null,
  "refresh": null,
  "status": "valid",
  "type": "vault_credential_validation",
  "validated_at": "2026-03-15T10:00:00Z",
  "vault_id": "vlt_011CZkZDLs7fYzm1hXNPeRjv"
}
```

#### Example (Claude Platform on AWS)

```bash
curl https://aws-external-anthropic.$AWS_REGION.api.aws/v1/vaults/$VAULT_ID/credentials/$CREDENTIAL_ID/mcp_oauth_validate \
    -X POST \
    -H 'anthropic-version: 2026-10-21' \
    -H 'anthropic-beta: managed-agents-2026-04-01' \
    --aws-sigv4 "aws:amz:$AWS_REGION:aws-external-anthropic" \
    --user "$AWS_ACCESS_KEY_ID:$AWS_SECRET_ACCESS_KEY" \
    -H "x-amz-security-token: $AWS_SESSION_TOKEN" \
    -H "anthropic-workspace-id: $ANTHROPIC_AWS_WORKSPACE_ID"
```

#### Example (Google Cloud, Anthropic managed)

```bash
curl https://claude.googleapis.com/v1/projects/$ANTHROPIC_GOOGLE_CLOUD_PROJECT/locations/global/workspaces/$ANTHROPIC_GOOGLE_CLOUD_WORKSPACE_ID/invoke/v1/vaults/$VAULT_ID/credentials/$CREDENTIAL_ID/mcp_oauth_validate \
    -X POST \
    -H 'Content-Length: 0' \
    -H 'anthropic-version: 2026-10-21' \
    -H 'anthropic-beta: managed-agents-2026-04-01' \
    -H "Authorization: Bearer $(gcloud auth application-default print-access-token)"
```

## Beta › Memory Stores

### Create a Memory Store

**POST** `/v1/memory_stores`

Create a Memory Store

#### Headers

- `"anthropic-version": optional string`

  The version of the Claude API you want to use.

  Read more about versioning and our version history [here](https://platform.claude.com/docs/en/api/versioning?sdk=http).

- `"anthropic-beta": optional array of AnthropicBeta`

  This endpoint is in beta: requests must send `agent-memory-2026-07-22` or `managed-agents-2026-04-01` in this header.

  - `string`

  - `"computer-use-2024-10-22"`

  - `"computer-use-2025-01-24"`

  - `"output-128k-2025-02-19"`

  - `"mcp-client-2025-04-04"`

  - `"mcp-client-2025-11-20"`

  - `"dev-full-thinking-2025-05-14"`

  - `"interleaved-thinking-2025-05-14"`

  - `"code-execution-2025-05-22"`

  - `"context-1m-2025-08-07"`

  - `"context-management-2025-06-27"`

  - `"model-context-window-exceeded-2025-08-26"`

  - `"fast-mode-2026-02-01"`

  - `"output-300k-2026-03-24"`

  - `"user-profiles-2026-03-24"`

  - `"user-profiles-2026-08-18"`

  - `"user-profiles-2026-09-04"`

  - `"advisor-tool-2026-03-01"`

  - `"managed-agents-2026-04-01"`

  - `"dreaming-2026-04-21"`

  - `"thinking-token-count-2026-05-13"`

  - `"server-side-fallback-2026-06-01"`

  - `"server-side-fallback-2026-07-01"`

  - `"fallback-credit-2026-06-01"`

  - `"fallback-credit-2026-07-01"`

  - `"agent-memory-2026-07-22"`

  - `"mid-conversation-tool-changes-2026-07-01"`

  - `"compact-2026-01-12"`

  - `"computer-use-2025-11-24"`

  - `"mcp-tunnels-2026-06-22"`

  - `"structured-outputs-2025-11-13"`

  - `"task-budgets-2026-03-13"`

  - `"thinking-display-updates-2026-08-18"`

  - `"mid-conversation-output-config-2026-07-01"`

  - `"thinking-binding-controls-2026-08-01"`

  - `"mid-conversation-system-clear-at-2026-08-21"`

  - `"compact-2026-09-04"`

  - `"inline-tools-2026-09-15"`

  - `"mcp-client-2026-09-15"`

  - `"ce-plugins-2026-09-01"`

  - `"spend-limit-reads-2026-09-26"`

  - `"telemetry-destinations-2026-08-11"`

  - `"webhooks-2026-10-07"`

  - `"admin-user-sign-out-2026-10-08"`

  - `"message-threads-2026-08-12"`

  - `"analytics-usage-cost-2026-08-24"`

  - `"experimental-claude-tag-2026-10-21"`

  - `"admin-ip-allowlist-2026-10-22"`

  - `"ce-claude-code-managed-settings-2026-10-06"`

  - `"ce-connectors-2026-09-16"`

  - `"ce-project-tags-2026-10-09"`

  - `"efs-2026-10-01"`

  - `"google-managed-data-controls-2026-09-01"`

  - `"mcp-client-2026-11-21"`

  - `"platform-efs-attestation-2026-11-05"`

  - `"resumption-2026-10-08"`

  - `"thinking-display-titles-2026-12-01"`

  - `"user-profiles-billing-2026-10-01"`

- `"anthropic-workspace-id": optional string`

  Optional header to select the Workspace for this request. The value is a Workspace ID (for example, `wrkspc_011CZkZaBF1tNoB5wlCeusgy`).

  Only needed for credentials that can act on more than one Workspace. A credential that belongs to a specific Workspace may omit it; if sent, it must match that Workspace.

#### Body parameters

- `name: string`

  The name of the memory store, 1 to 255 characters long, without control characters. Names don't have to be unique in a workspace.

  In a session, the store's directory under `/mnt/memory/` is based on this name. The name is lowercased and every run of characters other than ASCII letters and digits becomes one hyphen. The session's memory store resource gives the exact path in `mount_path`.

  See the [memory guide](https://platform.claude.com/docs/en/managed-agents/memory?sdk=http#how-the-agent-accesses-memory) to learn more about how agents access memory stores.

  minLength: 1, maxLength: 255

- `description: optional string`

  Free-text description of what the store contains, up to 1,024 characters. Included in the agent's system prompt when the store is attached, so word it to be useful to the agent.

  maxLength: 1024

- `metadata: optional map[string]`

  Key-value pairs for your own use, such as the end user that the store belongs to. The agent doesn't see them.

  A store has at most 16 pairs. Keys are 1 to 64 characters long and values at most 512 characters.

#### Returns

- `BetaManagedAgentsMemoryStore object`

  A `memory_store`: a named container for agent memories, scoped to a workspace. Attach a store to a session via `resources[]` to mount it as a directory the agent can read and write.

  - `type: "memory_store"`

  - `id: string`

    The unique ID of the memory store (`memstore_...`). Use it to attach the store to a session.

  - `archived_at: string or null`

    When the memory store was archived, in RFC 3339, or `null` if it hasn't been.

    Archiving can't be undone. An archived store can't be attached to new sessions. You can't create or update its memories or update the store. You can still read and delete its memories, redact their versions, and delete the store.

    See the [memory guide](https://platform.claude.com/docs/en/managed-agents/memory?sdk=http#archive-a-store) to learn more about archiving.

    format: date-time

  - `created_at: string`

    When the memory store was created, in RFC 3339.

    format: date-time

  - `description: string`

    Free-text description of what the store contains, up to 1,024 characters. Included in the agent's system prompt when the store is attached, so word it to be useful to the agent. Empty string when unset.

  - `metadata: map[string]`

    Key-value pairs for your own use, such as the end user that the store belongs to.

    A store has at most 16 pairs. Keys are 1 to 64 characters long and values at most 512 characters. You can't filter lists by metadata.

  - `name: string`

    Human-readable name for the store. 1–255 characters. The store's mount-path slug under `/mnt/memory/` is derived from this name.

  - `updated_at: string`

    When the memory store was last changed, in RFC 3339.

    Changing its `name`, `description`, or `metadata` updates it. Archiving the store does too. Changes to the store's memories don't.

    format: date-time

#### Example

```bash
curl https://api.anthropic.com/v1/memory_stores \
    -H 'Content-Type: application/json' \
    -H 'anthropic-version: 2026-10-21' \
    -H 'anthropic-beta: agent-memory-2026-07-22' \
    -H "Authorization: Bearer $ANTHROPIC_API_KEY" \
    -d '{
          "name": "x"
        }'
```

##### Response (200)

```json
{
  "id": "id",
  "archived_at": "2019-12-27T18:11:19.117Z",
  "created_at": "2019-12-27T18:11:19.117Z",
  "description": "description",
  "metadata": {
    "foo": "string"
  },
  "name": "name",
  "type": "memory_store",
  "updated_at": "2019-12-27T18:11:19.117Z"
}
```

#### Example (Claude Platform on AWS)

```bash
curl https://aws-external-anthropic.$AWS_REGION.api.aws/v1/memory_stores \
    -H 'Content-Type: application/json' \
    -H 'anthropic-version: 2026-10-21' \
    -H 'anthropic-beta: agent-memory-2026-07-22' \
    --aws-sigv4 "aws:amz:$AWS_REGION:aws-external-anthropic" \
    --user "$AWS_ACCESS_KEY_ID:$AWS_SECRET_ACCESS_KEY" \
    -H "x-amz-security-token: $AWS_SESSION_TOKEN" \
    -H "anthropic-workspace-id: $ANTHROPIC_AWS_WORKSPACE_ID" \
    -d '{
          "name": "x"
        }'
```

#### Example (Google Cloud, Anthropic managed)

```bash
curl https://claude.googleapis.com/v1/projects/$ANTHROPIC_GOOGLE_CLOUD_PROJECT/locations/global/workspaces/$ANTHROPIC_GOOGLE_CLOUD_WORKSPACE_ID/invoke/v1/memory_stores \
    -H 'Content-Type: application/json' \
    -H 'anthropic-version: 2026-10-21' \
    -H 'anthropic-beta: agent-memory-2026-07-22' \
    -H "Authorization: Bearer $(gcloud auth application-default print-access-token)" \
    -d '{
          "name": "x"
        }'
```

### List Memory Stores

**GET** `/v1/memory_stores`

List Memory Stores

#### Query parameters

- `"created_at[gte]": optional string`

  Return only memory stores created at or after this time (inclusive).

  format: date-time

- `"created_at[lte]": optional string`

  Return only memory stores created at or before this time (inclusive).

  format: date-time

- `include_archived: optional boolean`

  When `true`, archived stores are included in the results. Defaults to `false` (archived stores are excluded).

- `limit: optional number`

  Maximum number of stores to return per page. Must be between 1 and 100. Defaults to 20 when omitted.

  format: int32, maximum: 100

- `page: optional string`

  The `next_page` value from a previous response, to get the next page. Omit it to get the first page.

#### Headers

- `"anthropic-version": optional string`

  The version of the Claude API you want to use.

  Read more about versioning and our version history [here](https://platform.claude.com/docs/en/api/versioning?sdk=http).

- `"anthropic-beta": optional array of AnthropicBeta`

  This endpoint is in beta: requests must send `agent-memory-2026-07-22` or `managed-agents-2026-04-01` in this header.

  - `string`

  - `"computer-use-2024-10-22"`

  - `"computer-use-2025-01-24"`

  - `"output-128k-2025-02-19"`

  - `"mcp-client-2025-04-04"`

  - `"mcp-client-2025-11-20"`

  - `"dev-full-thinking-2025-05-14"`

  - `"interleaved-thinking-2025-05-14"`

  - `"code-execution-2025-05-22"`

  - `"context-1m-2025-08-07"`

  - `"context-management-2025-06-27"`

  - `"model-context-window-exceeded-2025-08-26"`

  - `"fast-mode-2026-02-01"`

  - `"output-300k-2026-03-24"`

  - `"user-profiles-2026-03-24"`

  - `"user-profiles-2026-08-18"`

  - `"user-profiles-2026-09-04"`

  - `"advisor-tool-2026-03-01"`

  - `"managed-agents-2026-04-01"`

  - `"dreaming-2026-04-21"`

  - `"thinking-token-count-2026-05-13"`

  - `"server-side-fallback-2026-06-01"`

  - `"server-side-fallback-2026-07-01"`

  - `"fallback-credit-2026-06-01"`

  - `"fallback-credit-2026-07-01"`

  - `"agent-memory-2026-07-22"`

  - `"mid-conversation-tool-changes-2026-07-01"`

  - `"compact-2026-01-12"`

  - `"computer-use-2025-11-24"`

  - `"mcp-tunnels-2026-06-22"`

  - `"structured-outputs-2025-11-13"`

  - `"task-budgets-2026-03-13"`

  - `"thinking-display-updates-2026-08-18"`

  - `"mid-conversation-output-config-2026-07-01"`

  - `"thinking-binding-controls-2026-08-01"`

  - `"mid-conversation-system-clear-at-2026-08-21"`

  - `"compact-2026-09-04"`

  - `"inline-tools-2026-09-15"`

  - `"mcp-client-2026-09-15"`

  - `"ce-plugins-2026-09-01"`

  - `"spend-limit-reads-2026-09-26"`

  - `"telemetry-destinations-2026-08-11"`

  - `"webhooks-2026-10-07"`

  - `"admin-user-sign-out-2026-10-08"`

  - `"message-threads-2026-08-12"`

  - `"analytics-usage-cost-2026-08-24"`

  - `"experimental-claude-tag-2026-10-21"`

  - `"admin-ip-allowlist-2026-10-22"`

  - `"ce-claude-code-managed-settings-2026-10-06"`

  - `"ce-connectors-2026-09-16"`

  - `"ce-project-tags-2026-10-09"`

  - `"efs-2026-10-01"`

  - `"google-managed-data-controls-2026-09-01"`

  - `"mcp-client-2026-11-21"`

  - `"platform-efs-attestation-2026-11-05"`

  - `"resumption-2026-10-08"`

  - `"thinking-display-titles-2026-12-01"`

  - `"user-profiles-billing-2026-10-01"`

- `"anthropic-workspace-id": optional string`

  Optional header to select the Workspace for this request. The value is a Workspace ID (for example, `wrkspc_011CZkZaBF1tNoB5wlCeusgy`).

  Only needed for credentials that can act on more than one Workspace. A credential that belongs to a specific Workspace may omit it; if sent, it must match that Workspace.

#### Returns

- `data: optional array of BetaManagedAgentsMemoryStore`

  Memory stores on this page, newest first. Empty when there are no stores matching the filters.

  - `type: "memory_store"`

  - `id: string`

    The unique ID of the memory store (`memstore_...`). Use it to attach the store to a session.

  - `archived_at: string or null`

    When the memory store was archived, in RFC 3339, or `null` if it hasn't been.

    Archiving can't be undone. An archived store can't be attached to new sessions. You can't create or update its memories or update the store. You can still read and delete its memories, redact their versions, and delete the store.

    See the [memory guide](https://platform.claude.com/docs/en/managed-agents/memory?sdk=http#archive-a-store) to learn more about archiving.

    format: date-time

  - `created_at: string`

    When the memory store was created, in RFC 3339.

    format: date-time

  - `description: string`

    Free-text description of what the store contains, up to 1,024 characters. Included in the agent's system prompt when the store is attached, so word it to be useful to the agent. Empty string when unset.

  - `metadata: map[string]`

    Key-value pairs for your own use, such as the end user that the store belongs to.

    A store has at most 16 pairs. Keys are 1 to 64 characters long and values at most 512 characters. You can't filter lists by metadata.

  - `name: string`

    Human-readable name for the store. 1–255 characters. The store's mount-path slug under `/mnt/memory/` is derived from this name.

  - `updated_at: string`

    When the memory store was last changed, in RFC 3339.

    Changing its `name`, `description`, or `metadata` updates it. Archiving the store does too. Changes to the store's memories don't.

    format: date-time

- `next_page: optional string or null`

  The value to pass as `page` to get the next page, or `null` if there are no more results.

#### Example

```bash
curl https://api.anthropic.com/v1/memory_stores \
    -H 'anthropic-version: 2026-10-21' \
    -H 'anthropic-beta: agent-memory-2026-07-22' \
    -H "Authorization: Bearer $ANTHROPIC_API_KEY"
```

##### Response (200)

```json
{
  "data": [
    {
      "id": "memstore_01Wf3kQ8tZxB2mVr7HcJ4aNd",
      "archived_at": null,
      "created_at": "2026-03-15T10:00:00Z",
      "description": "Per-user preferences and project context.",
      "metadata": {},
      "name": "User Preferences",
      "type": "memory_store",
      "updated_at": "2026-03-15T10:00:00Z"
    }
  ],
  "next_page": "page_MjAyNS0wNS0xNFQwMDowMDowMFo="
}
```

#### Example (Claude Platform on AWS)

```bash
curl https://aws-external-anthropic.$AWS_REGION.api.aws/v1/memory_stores \
    -H 'anthropic-version: 2026-10-21' \
    -H 'anthropic-beta: agent-memory-2026-07-22' \
    --aws-sigv4 "aws:amz:$AWS_REGION:aws-external-anthropic" \
    --user "$AWS_ACCESS_KEY_ID:$AWS_SECRET_ACCESS_KEY" \
    -H "x-amz-security-token: $AWS_SESSION_TOKEN" \
    -H "anthropic-workspace-id: $ANTHROPIC_AWS_WORKSPACE_ID"
```

#### Example (Google Cloud, Anthropic managed)

```bash
curl https://claude.googleapis.com/v1/projects/$ANTHROPIC_GOOGLE_CLOUD_PROJECT/locations/global/workspaces/$ANTHROPIC_GOOGLE_CLOUD_WORKSPACE_ID/invoke/v1/memory_stores \
    -H 'anthropic-version: 2026-10-21' \
    -H 'anthropic-beta: agent-memory-2026-07-22' \
    -H "Authorization: Bearer $(gcloud auth application-default print-access-token)"
```

### Retrieve a Memory Store

**GET** `/v1/memory_stores/{memory_store_id}`

Retrieve a Memory Store

#### Path parameters

- `memory_store_id: string`

  The ID of the memory store to retrieve (`memstore_...`).

#### Headers

- `"anthropic-version": optional string`

  The version of the Claude API you want to use.

  Read more about versioning and our version history [here](https://platform.claude.com/docs/en/api/versioning?sdk=http).

- `"anthropic-beta": optional array of AnthropicBeta`

  This endpoint is in beta: requests must send `agent-memory-2026-07-22` or `managed-agents-2026-04-01` in this header.

  - `string`

  - `"computer-use-2024-10-22"`

  - `"computer-use-2025-01-24"`

  - `"output-128k-2025-02-19"`

  - `"mcp-client-2025-04-04"`

  - `"mcp-client-2025-11-20"`

  - `"dev-full-thinking-2025-05-14"`

  - `"interleaved-thinking-2025-05-14"`

  - `"code-execution-2025-05-22"`

  - `"context-1m-2025-08-07"`

  - `"context-management-2025-06-27"`

  - `"model-context-window-exceeded-2025-08-26"`

  - `"fast-mode-2026-02-01"`

  - `"output-300k-2026-03-24"`

  - `"user-profiles-2026-03-24"`

  - `"user-profiles-2026-08-18"`

  - `"user-profiles-2026-09-04"`

  - `"advisor-tool-2026-03-01"`

  - `"managed-agents-2026-04-01"`

  - `"dreaming-2026-04-21"`

  - `"thinking-token-count-2026-05-13"`

  - `"server-side-fallback-2026-06-01"`

  - `"server-side-fallback-2026-07-01"`

  - `"fallback-credit-2026-06-01"`

  - `"fallback-credit-2026-07-01"`

  - `"agent-memory-2026-07-22"`

  - `"mid-conversation-tool-changes-2026-07-01"`

  - `"compact-2026-01-12"`

  - `"computer-use-2025-11-24"`

  - `"mcp-tunnels-2026-06-22"`

  - `"structured-outputs-2025-11-13"`

  - `"task-budgets-2026-03-13"`

  - `"thinking-display-updates-2026-08-18"`

  - `"mid-conversation-output-config-2026-07-01"`

  - `"thinking-binding-controls-2026-08-01"`

  - `"mid-conversation-system-clear-at-2026-08-21"`

  - `"compact-2026-09-04"`

  - `"inline-tools-2026-09-15"`

  - `"mcp-client-2026-09-15"`

  - `"ce-plugins-2026-09-01"`

  - `"spend-limit-reads-2026-09-26"`

  - `"telemetry-destinations-2026-08-11"`

  - `"webhooks-2026-10-07"`

  - `"admin-user-sign-out-2026-10-08"`

  - `"message-threads-2026-08-12"`

  - `"analytics-usage-cost-2026-08-24"`

  - `"experimental-claude-tag-2026-10-21"`

  - `"admin-ip-allowlist-2026-10-22"`

  - `"ce-claude-code-managed-settings-2026-10-06"`

  - `"ce-connectors-2026-09-16"`

  - `"ce-project-tags-2026-10-09"`

  - `"efs-2026-10-01"`

  - `"google-managed-data-controls-2026-09-01"`

  - `"mcp-client-2026-11-21"`

  - `"platform-efs-attestation-2026-11-05"`

  - `"resumption-2026-10-08"`

  - `"thinking-display-titles-2026-12-01"`

  - `"user-profiles-billing-2026-10-01"`

- `"anthropic-workspace-id": optional string`

  Optional header to select the Workspace for this request. The value is a Workspace ID (for example, `wrkspc_011CZkZaBF1tNoB5wlCeusgy`).

  Only needed for credentials that can act on more than one Workspace. A credential that belongs to a specific Workspace may omit it; if sent, it must match that Workspace.

#### Returns

- `BetaManagedAgentsMemoryStore object`

  A `memory_store`: a named container for agent memories, scoped to a workspace. Attach a store to a session via `resources[]` to mount it as a directory the agent can read and write.

  - `type: "memory_store"`

  - `id: string`

    The unique ID of the memory store (`memstore_...`). Use it to attach the store to a session.

  - `archived_at: string or null`

    When the memory store was archived, in RFC 3339, or `null` if it hasn't been.

    Archiving can't be undone. An archived store can't be attached to new sessions. You can't create or update its memories or update the store. You can still read and delete its memories, redact their versions, and delete the store.

    See the [memory guide](https://platform.claude.com/docs/en/managed-agents/memory?sdk=http#archive-a-store) to learn more about archiving.

    format: date-time

  - `created_at: string`

    When the memory store was created, in RFC 3339.

    format: date-time

  - `description: string`

    Free-text description of what the store contains, up to 1,024 characters. Included in the agent's system prompt when the store is attached, so word it to be useful to the agent. Empty string when unset.

  - `metadata: map[string]`

    Key-value pairs for your own use, such as the end user that the store belongs to.

    A store has at most 16 pairs. Keys are 1 to 64 characters long and values at most 512 characters. You can't filter lists by metadata.

  - `name: string`

    Human-readable name for the store. 1–255 characters. The store's mount-path slug under `/mnt/memory/` is derived from this name.

  - `updated_at: string`

    When the memory store was last changed, in RFC 3339.

    Changing its `name`, `description`, or `metadata` updates it. Archiving the store does too. Changes to the store's memories don't.

    format: date-time

#### Example

```bash
curl https://api.anthropic.com/v1/memory_stores/$MEMORY_STORE_ID \
    -H 'anthropic-version: 2026-10-21' \
    -H 'anthropic-beta: agent-memory-2026-07-22' \
    -H "Authorization: Bearer $ANTHROPIC_API_KEY"
```

##### Response (200)

```json
{
  "id": "id",
  "archived_at": "2019-12-27T18:11:19.117Z",
  "created_at": "2019-12-27T18:11:19.117Z",
  "description": "description",
  "metadata": {
    "foo": "string"
  },
  "name": "name",
  "type": "memory_store",
  "updated_at": "2019-12-27T18:11:19.117Z"
}
```

#### Example (Claude Platform on AWS)

```bash
curl https://aws-external-anthropic.$AWS_REGION.api.aws/v1/memory_stores/$MEMORY_STORE_ID \
    -H 'anthropic-version: 2026-10-21' \
    -H 'anthropic-beta: agent-memory-2026-07-22' \
    --aws-sigv4 "aws:amz:$AWS_REGION:aws-external-anthropic" \
    --user "$AWS_ACCESS_KEY_ID:$AWS_SECRET_ACCESS_KEY" \
    -H "x-amz-security-token: $AWS_SESSION_TOKEN" \
    -H "anthropic-workspace-id: $ANTHROPIC_AWS_WORKSPACE_ID"
```

#### Example (Google Cloud, Anthropic managed)

```bash
curl https://claude.googleapis.com/v1/projects/$ANTHROPIC_GOOGLE_CLOUD_PROJECT/locations/global/workspaces/$ANTHROPIC_GOOGLE_CLOUD_WORKSPACE_ID/invoke/v1/memory_stores/$MEMORY_STORE_ID \
    -H 'anthropic-version: 2026-10-21' \
    -H 'anthropic-beta: agent-memory-2026-07-22' \
    -H "Authorization: Bearer $(gcloud auth application-default print-access-token)"
```

### Update a Memory Store

**POST** `/v1/memory_stores/{memory_store_id}`

Update a Memory Store

#### Path parameters

- `memory_store_id: string`

  The ID of the memory store to update (`memstore_...`).

  The request fails with HTTP status 400 if the store is archived.

#### Headers

- `"anthropic-version": optional string`

  The version of the Claude API you want to use.

  Read more about versioning and our version history [here](https://platform.claude.com/docs/en/api/versioning?sdk=http).

- `"anthropic-beta": optional array of AnthropicBeta`

  This endpoint is in beta: requests must send `agent-memory-2026-07-22` or `managed-agents-2026-04-01` in this header.

  - `string`

  - `"computer-use-2024-10-22"`

  - `"computer-use-2025-01-24"`

  - `"output-128k-2025-02-19"`

  - `"mcp-client-2025-04-04"`

  - `"mcp-client-2025-11-20"`

  - `"dev-full-thinking-2025-05-14"`

  - `"interleaved-thinking-2025-05-14"`

  - `"code-execution-2025-05-22"`

  - `"context-1m-2025-08-07"`

  - `"context-management-2025-06-27"`

  - `"model-context-window-exceeded-2025-08-26"`

  - `"fast-mode-2026-02-01"`

  - `"output-300k-2026-03-24"`

  - `"user-profiles-2026-03-24"`

  - `"user-profiles-2026-08-18"`

  - `"user-profiles-2026-09-04"`

  - `"advisor-tool-2026-03-01"`

  - `"managed-agents-2026-04-01"`

  - `"dreaming-2026-04-21"`

  - `"thinking-token-count-2026-05-13"`

  - `"server-side-fallback-2026-06-01"`

  - `"server-side-fallback-2026-07-01"`

  - `"fallback-credit-2026-06-01"`

  - `"fallback-credit-2026-07-01"`

  - `"agent-memory-2026-07-22"`

  - `"mid-conversation-tool-changes-2026-07-01"`

  - `"compact-2026-01-12"`

  - `"computer-use-2025-11-24"`

  - `"mcp-tunnels-2026-06-22"`

  - `"structured-outputs-2025-11-13"`

  - `"task-budgets-2026-03-13"`

  - `"thinking-display-updates-2026-08-18"`

  - `"mid-conversation-output-config-2026-07-01"`

  - `"thinking-binding-controls-2026-08-01"`

  - `"mid-conversation-system-clear-at-2026-08-21"`

  - `"compact-2026-09-04"`

  - `"inline-tools-2026-09-15"`

  - `"mcp-client-2026-09-15"`

  - `"ce-plugins-2026-09-01"`

  - `"spend-limit-reads-2026-09-26"`

  - `"telemetry-destinations-2026-08-11"`

  - `"webhooks-2026-10-07"`

  - `"admin-user-sign-out-2026-10-08"`

  - `"message-threads-2026-08-12"`

  - `"analytics-usage-cost-2026-08-24"`

  - `"experimental-claude-tag-2026-10-21"`

  - `"admin-ip-allowlist-2026-10-22"`

  - `"ce-claude-code-managed-settings-2026-10-06"`

  - `"ce-connectors-2026-09-16"`

  - `"ce-project-tags-2026-10-09"`

  - `"efs-2026-10-01"`

  - `"google-managed-data-controls-2026-09-01"`

  - `"mcp-client-2026-11-21"`

  - `"platform-efs-attestation-2026-11-05"`

  - `"resumption-2026-10-08"`

  - `"thinking-display-titles-2026-12-01"`

  - `"user-profiles-billing-2026-10-01"`

- `"anthropic-workspace-id": optional string`

  Optional header to select the Workspace for this request. The value is a Workspace ID (for example, `wrkspc_011CZkZaBF1tNoB5wlCeusgy`).

  Only needed for credentials that can act on more than one Workspace. A credential that belongs to a specific Workspace may omit it; if sent, it must match that Workspace.

#### Body parameters

- `description: optional string or null`

  New description for the store, up to 1,024 characters. Pass an empty string to clear it.

  maxLength: 1024

- `metadata: optional map[string] or null`

  Changes to apply to the memory store's metadata. Keys you leave out keep their values.

  Set a key to a string to add or replace it, or to `null` to remove it. After the change, the metadata can hold at most 16 key-value pairs. Keys are 1 to 64 characters long and values at most 512 characters.

- `name: optional string or null`

  The new name of the memory store, 1 to 255 characters long, without control characters.

  Sessions created after the change use the new name for the store's directory under `/mnt/memory/`.

  minLength: 1, maxLength: 255

#### Returns

- `BetaManagedAgentsMemoryStore object`

  A `memory_store`: a named container for agent memories, scoped to a workspace. Attach a store to a session via `resources[]` to mount it as a directory the agent can read and write.

  - `type: "memory_store"`

  - `id: string`

    The unique ID of the memory store (`memstore_...`). Use it to attach the store to a session.

  - `archived_at: string or null`

    When the memory store was archived, in RFC 3339, or `null` if it hasn't been.

    Archiving can't be undone. An archived store can't be attached to new sessions. You can't create or update its memories or update the store. You can still read and delete its memories, redact their versions, and delete the store.

    See the [memory guide](https://platform.claude.com/docs/en/managed-agents/memory?sdk=http#archive-a-store) to learn more about archiving.

    format: date-time

  - `created_at: string`

    When the memory store was created, in RFC 3339.

    format: date-time

  - `description: string`

    Free-text description of what the store contains, up to 1,024 characters. Included in the agent's system prompt when the store is attached, so word it to be useful to the agent. Empty string when unset.

  - `metadata: map[string]`

    Key-value pairs for your own use, such as the end user that the store belongs to.

    A store has at most 16 pairs. Keys are 1 to 64 characters long and values at most 512 characters. You can't filter lists by metadata.

  - `name: string`

    Human-readable name for the store. 1–255 characters. The store's mount-path slug under `/mnt/memory/` is derived from this name.

  - `updated_at: string`

    When the memory store was last changed, in RFC 3339.

    Changing its `name`, `description`, or `metadata` updates it. Archiving the store does too. Changes to the store's memories don't.

    format: date-time

#### Example

```bash
curl https://api.anthropic.com/v1/memory_stores/$MEMORY_STORE_ID \
    -H 'Content-Type: application/json' \
    -H 'anthropic-version: 2026-10-21' \
    -H 'anthropic-beta: agent-memory-2026-07-22' \
    -H "Authorization: Bearer $ANTHROPIC_API_KEY" \
    -d '{}'
```

##### Response (200)

```json
{
  "id": "id",
  "archived_at": "2019-12-27T18:11:19.117Z",
  "created_at": "2019-12-27T18:11:19.117Z",
  "description": "description",
  "metadata": {
    "foo": "string"
  },
  "name": "name",
  "type": "memory_store",
  "updated_at": "2019-12-27T18:11:19.117Z"
}
```

#### Example (Claude Platform on AWS)

```bash
curl https://aws-external-anthropic.$AWS_REGION.api.aws/v1/memory_stores/$MEMORY_STORE_ID \
    -H 'Content-Type: application/json' \
    -H 'anthropic-version: 2026-10-21' \
    -H 'anthropic-beta: agent-memory-2026-07-22' \
    --aws-sigv4 "aws:amz:$AWS_REGION:aws-external-anthropic" \
    --user "$AWS_ACCESS_KEY_ID:$AWS_SECRET_ACCESS_KEY" \
    -H "x-amz-security-token: $AWS_SESSION_TOKEN" \
    -H "anthropic-workspace-id: $ANTHROPIC_AWS_WORKSPACE_ID" \
    -d '{}'
```

#### Example (Google Cloud, Anthropic managed)

```bash
curl https://claude.googleapis.com/v1/projects/$ANTHROPIC_GOOGLE_CLOUD_PROJECT/locations/global/workspaces/$ANTHROPIC_GOOGLE_CLOUD_WORKSPACE_ID/invoke/v1/memory_stores/$MEMORY_STORE_ID \
    -H 'Content-Type: application/json' \
    -H 'anthropic-version: 2026-10-21' \
    -H 'anthropic-beta: agent-memory-2026-07-22' \
    -H "Authorization: Bearer $(gcloud auth application-default print-access-token)" \
    -d '{}'
```

### Delete a Memory Store

**DELETE** `/v1/memory_stores/{memory_store_id}`

Delete a Memory Store

#### Path parameters

- `memory_store_id: string`

  The ID of the memory store to delete (`memstore_...`).

  Deleting a store also deletes all its memories and memory versions. It can't be undone.

#### Headers

- `"anthropic-version": optional string`

  The version of the Claude API you want to use.

  Read more about versioning and our version history [here](https://platform.claude.com/docs/en/api/versioning?sdk=http).

- `"anthropic-beta": optional array of AnthropicBeta`

  This endpoint is in beta: requests must send `agent-memory-2026-07-22` or `managed-agents-2026-04-01` in this header.

  - `string`

  - `"computer-use-2024-10-22"`

  - `"computer-use-2025-01-24"`

  - `"output-128k-2025-02-19"`

  - `"mcp-client-2025-04-04"`

  - `"mcp-client-2025-11-20"`

  - `"dev-full-thinking-2025-05-14"`

  - `"interleaved-thinking-2025-05-14"`

  - `"code-execution-2025-05-22"`

  - `"context-1m-2025-08-07"`

  - `"context-management-2025-06-27"`

  - `"model-context-window-exceeded-2025-08-26"`

  - `"fast-mode-2026-02-01"`

  - `"output-300k-2026-03-24"`

  - `"user-profiles-2026-03-24"`

  - `"user-profiles-2026-08-18"`

  - `"user-profiles-2026-09-04"`

  - `"advisor-tool-2026-03-01"`

  - `"managed-agents-2026-04-01"`

  - `"dreaming-2026-04-21"`

  - `"thinking-token-count-2026-05-13"`

  - `"server-side-fallback-2026-06-01"`

  - `"server-side-fallback-2026-07-01"`

  - `"fallback-credit-2026-06-01"`

  - `"fallback-credit-2026-07-01"`

  - `"agent-memory-2026-07-22"`

  - `"mid-conversation-tool-changes-2026-07-01"`

  - `"compact-2026-01-12"`

  - `"computer-use-2025-11-24"`

  - `"mcp-tunnels-2026-06-22"`

  - `"structured-outputs-2025-11-13"`

  - `"task-budgets-2026-03-13"`

  - `"thinking-display-updates-2026-08-18"`

  - `"mid-conversation-output-config-2026-07-01"`

  - `"thinking-binding-controls-2026-08-01"`

  - `"mid-conversation-system-clear-at-2026-08-21"`

  - `"compact-2026-09-04"`

  - `"inline-tools-2026-09-15"`

  - `"mcp-client-2026-09-15"`

  - `"ce-plugins-2026-09-01"`

  - `"spend-limit-reads-2026-09-26"`

  - `"telemetry-destinations-2026-08-11"`

  - `"webhooks-2026-10-07"`

  - `"admin-user-sign-out-2026-10-08"`

  - `"message-threads-2026-08-12"`

  - `"analytics-usage-cost-2026-08-24"`

  - `"experimental-claude-tag-2026-10-21"`

  - `"admin-ip-allowlist-2026-10-22"`

  - `"ce-claude-code-managed-settings-2026-10-06"`

  - `"ce-connectors-2026-09-16"`

  - `"ce-project-tags-2026-10-09"`

  - `"efs-2026-10-01"`

  - `"google-managed-data-controls-2026-09-01"`

  - `"mcp-client-2026-11-21"`

  - `"platform-efs-attestation-2026-11-05"`

  - `"resumption-2026-10-08"`

  - `"thinking-display-titles-2026-12-01"`

  - `"user-profiles-billing-2026-10-01"`

- `"anthropic-workspace-id": optional string`

  Optional header to select the Workspace for this request. The value is a Workspace ID (for example, `wrkspc_011CZkZaBF1tNoB5wlCeusgy`).

  Only needed for credentials that can act on more than one Workspace. A credential that belongs to a specific Workspace may omit it; if sent, it must match that Workspace.

#### Returns

- `BetaManagedAgentsDeletedMemoryStore object`

  Confirmation that a `memory_store` was deleted.

  - `type: "memory_store_deleted"`

  - `memory_store_id: string`

    ID of the deleted memory store (a `memstore_...` identifier). The store and all its memories and versions are no longer retrievable.

  - `id: string`

    **Deprecated**: Use `memory_store_id` instead.

    ID of the deleted memory store (a `memstore_...` identifier). The store and all its memories and versions are no longer retrievable.

#### Example

```bash
curl https://api.anthropic.com/v1/memory_stores/$MEMORY_STORE_ID \
    -X DELETE \
    -H 'anthropic-version: 2026-10-21' \
    -H 'anthropic-beta: agent-memory-2026-07-22' \
    -H "Authorization: Bearer $ANTHROPIC_API_KEY"
```

##### Response (200)

```json
{
  "id": "id",
  "memory_store_id": "memory_store_id",
  "type": "memory_store_deleted"
}
```

#### Example (Claude Platform on AWS)

```bash
curl https://aws-external-anthropic.$AWS_REGION.api.aws/v1/memory_stores/$MEMORY_STORE_ID \
    -X DELETE \
    -H 'anthropic-version: 2026-10-21' \
    -H 'anthropic-beta: agent-memory-2026-07-22' \
    --aws-sigv4 "aws:amz:$AWS_REGION:aws-external-anthropic" \
    --user "$AWS_ACCESS_KEY_ID:$AWS_SECRET_ACCESS_KEY" \
    -H "x-amz-security-token: $AWS_SESSION_TOKEN" \
    -H "anthropic-workspace-id: $ANTHROPIC_AWS_WORKSPACE_ID"
```

#### Example (Google Cloud, Anthropic managed)

```bash
curl https://claude.googleapis.com/v1/projects/$ANTHROPIC_GOOGLE_CLOUD_PROJECT/locations/global/workspaces/$ANTHROPIC_GOOGLE_CLOUD_WORKSPACE_ID/invoke/v1/memory_stores/$MEMORY_STORE_ID \
    -X DELETE \
    -H 'anthropic-version: 2026-10-21' \
    -H 'anthropic-beta: agent-memory-2026-07-22' \
    -H "Authorization: Bearer $(gcloud auth application-default print-access-token)"
```

### Archive a Memory Store

**POST** `/v1/memory_stores/{memory_store_id}/archive`

Archive a Memory Store

#### Path parameters

- `memory_store_id: string`

  The ID of the memory store to archive (`memstore_...`).

  Archiving can't be undone. Archiving a store that is already archived returns it unchanged.

#### Headers

- `"anthropic-version": optional string`

  The version of the Claude API you want to use.

  Read more about versioning and our version history [here](https://platform.claude.com/docs/en/api/versioning?sdk=http).

- `"anthropic-beta": optional array of AnthropicBeta`

  This endpoint is in beta: requests must send `agent-memory-2026-07-22` or `managed-agents-2026-04-01` in this header.

  - `string`

  - `"computer-use-2024-10-22"`

  - `"computer-use-2025-01-24"`

  - `"output-128k-2025-02-19"`

  - `"mcp-client-2025-04-04"`

  - `"mcp-client-2025-11-20"`

  - `"dev-full-thinking-2025-05-14"`

  - `"interleaved-thinking-2025-05-14"`

  - `"code-execution-2025-05-22"`

  - `"context-1m-2025-08-07"`

  - `"context-management-2025-06-27"`

  - `"model-context-window-exceeded-2025-08-26"`

  - `"fast-mode-2026-02-01"`

  - `"output-300k-2026-03-24"`

  - `"user-profiles-2026-03-24"`

  - `"user-profiles-2026-08-18"`

  - `"user-profiles-2026-09-04"`

  - `"advisor-tool-2026-03-01"`

  - `"managed-agents-2026-04-01"`

  - `"dreaming-2026-04-21"`

  - `"thinking-token-count-2026-05-13"`

  - `"server-side-fallback-2026-06-01"`

  - `"server-side-fallback-2026-07-01"`

  - `"fallback-credit-2026-06-01"`

  - `"fallback-credit-2026-07-01"`

  - `"agent-memory-2026-07-22"`

  - `"mid-conversation-tool-changes-2026-07-01"`

  - `"compact-2026-01-12"`

  - `"computer-use-2025-11-24"`

  - `"mcp-tunnels-2026-06-22"`

  - `"structured-outputs-2025-11-13"`

  - `"task-budgets-2026-03-13"`

  - `"thinking-display-updates-2026-08-18"`

  - `"mid-conversation-output-config-2026-07-01"`

  - `"thinking-binding-controls-2026-08-01"`

  - `"mid-conversation-system-clear-at-2026-08-21"`

  - `"compact-2026-09-04"`

  - `"inline-tools-2026-09-15"`

  - `"mcp-client-2026-09-15"`

  - `"ce-plugins-2026-09-01"`

  - `"spend-limit-reads-2026-09-26"`

  - `"telemetry-destinations-2026-08-11"`

  - `"webhooks-2026-10-07"`

  - `"admin-user-sign-out-2026-10-08"`

  - `"message-threads-2026-08-12"`

  - `"analytics-usage-cost-2026-08-24"`

  - `"experimental-claude-tag-2026-10-21"`

  - `"admin-ip-allowlist-2026-10-22"`

  - `"ce-claude-code-managed-settings-2026-10-06"`

  - `"ce-connectors-2026-09-16"`

  - `"ce-project-tags-2026-10-09"`

  - `"efs-2026-10-01"`

  - `"google-managed-data-controls-2026-09-01"`

  - `"mcp-client-2026-11-21"`

  - `"platform-efs-attestation-2026-11-05"`

  - `"resumption-2026-10-08"`

  - `"thinking-display-titles-2026-12-01"`

  - `"user-profiles-billing-2026-10-01"`

- `"anthropic-workspace-id": optional string`

  Optional header to select the Workspace for this request. The value is a Workspace ID (for example, `wrkspc_011CZkZaBF1tNoB5wlCeusgy`).

  Only needed for credentials that can act on more than one Workspace. A credential that belongs to a specific Workspace may omit it; if sent, it must match that Workspace.

#### Returns

- `BetaManagedAgentsMemoryStore object`

  A `memory_store`: a named container for agent memories, scoped to a workspace. Attach a store to a session via `resources[]` to mount it as a directory the agent can read and write.

  - `type: "memory_store"`

  - `id: string`

    The unique ID of the memory store (`memstore_...`). Use it to attach the store to a session.

  - `archived_at: string or null`

    When the memory store was archived, in RFC 3339, or `null` if it hasn't been.

    Archiving can't be undone. An archived store can't be attached to new sessions. You can't create or update its memories or update the store. You can still read and delete its memories, redact their versions, and delete the store.

    See the [memory guide](https://platform.claude.com/docs/en/managed-agents/memory?sdk=http#archive-a-store) to learn more about archiving.

    format: date-time

  - `created_at: string`

    When the memory store was created, in RFC 3339.

    format: date-time

  - `description: string`

    Free-text description of what the store contains, up to 1,024 characters. Included in the agent's system prompt when the store is attached, so word it to be useful to the agent. Empty string when unset.

  - `metadata: map[string]`

    Key-value pairs for your own use, such as the end user that the store belongs to.

    A store has at most 16 pairs. Keys are 1 to 64 characters long and values at most 512 characters. You can't filter lists by metadata.

  - `name: string`

    Human-readable name for the store. 1–255 characters. The store's mount-path slug under `/mnt/memory/` is derived from this name.

  - `updated_at: string`

    When the memory store was last changed, in RFC 3339.

    Changing its `name`, `description`, or `metadata` updates it. Archiving the store does too. Changes to the store's memories don't.

    format: date-time

#### Example

```bash
curl https://api.anthropic.com/v1/memory_stores/$MEMORY_STORE_ID/archive \
    -X POST \
    -H 'Content-Length: 0' \
    -H 'anthropic-version: 2026-10-21' \
    -H 'anthropic-beta: agent-memory-2026-07-22' \
    -H "Authorization: Bearer $ANTHROPIC_API_KEY"
```

##### Response (200)

```json
{
  "id": "id",
  "archived_at": "2019-12-27T18:11:19.117Z",
  "created_at": "2019-12-27T18:11:19.117Z",
  "description": "description",
  "metadata": {
    "foo": "string"
  },
  "name": "name",
  "type": "memory_store",
  "updated_at": "2019-12-27T18:11:19.117Z"
}
```

#### Example (Claude Platform on AWS)

```bash
curl https://aws-external-anthropic.$AWS_REGION.api.aws/v1/memory_stores/$MEMORY_STORE_ID/archive \
    -X POST \
    -H 'anthropic-version: 2026-10-21' \
    -H 'anthropic-beta: agent-memory-2026-07-22' \
    --aws-sigv4 "aws:amz:$AWS_REGION:aws-external-anthropic" \
    --user "$AWS_ACCESS_KEY_ID:$AWS_SECRET_ACCESS_KEY" \
    -H "x-amz-security-token: $AWS_SESSION_TOKEN" \
    -H "anthropic-workspace-id: $ANTHROPIC_AWS_WORKSPACE_ID"
```

#### Example (Google Cloud, Anthropic managed)

```bash
curl https://claude.googleapis.com/v1/projects/$ANTHROPIC_GOOGLE_CLOUD_PROJECT/locations/global/workspaces/$ANTHROPIC_GOOGLE_CLOUD_WORKSPACE_ID/invoke/v1/memory_stores/$MEMORY_STORE_ID/archive \
    -X POST \
    -H 'Content-Length: 0' \
    -H 'anthropic-version: 2026-10-21' \
    -H 'anthropic-beta: agent-memory-2026-07-22' \
    -H "Authorization: Bearer $(gcloud auth application-default print-access-token)"
```

## Beta › Memory Stores › Memories

### Create a Memory

**POST** `/v1/memory_stores/{memory_store_id}/memories`

Create a Memory

#### Path parameters

- `memory_store_id: string`

  The ID of the memory store to create the memory in (`memstore_...`).

#### Query parameters

- `view: optional BetaManagedAgentsMemoryView`

  Whether a `memory` or `memory_version` in the response includes its `content`. Defaults to `full` on retrieve operations and to `basic` on list, create, and update operations.

  With `full`, list operations return at most 20 items per page.

  - `"basic"`

    Return the object with `content` set to `null`. The `content_size_bytes` and `content_sha256` fields remain populated, so sync clients can diff without fetching content.

  - `"full"`

    Return the object with `content` populated. On list endpoints, `view=full` caps `limit` at 20.

#### Headers

- `"anthropic-version": optional string`

  The version of the Claude API you want to use.

  Read more about versioning and our version history [here](https://platform.claude.com/docs/en/api/versioning?sdk=http).

- `"anthropic-beta": optional array of AnthropicBeta`

  This endpoint is in beta: requests must send `agent-memory-2026-07-22` or `managed-agents-2026-04-01` in this header.

  - `string`

  - `"computer-use-2024-10-22"`

  - `"computer-use-2025-01-24"`

  - `"output-128k-2025-02-19"`

  - `"mcp-client-2025-04-04"`

  - `"mcp-client-2025-11-20"`

  - `"dev-full-thinking-2025-05-14"`

  - `"interleaved-thinking-2025-05-14"`

  - `"code-execution-2025-05-22"`

  - `"context-1m-2025-08-07"`

  - `"context-management-2025-06-27"`

  - `"model-context-window-exceeded-2025-08-26"`

  - `"fast-mode-2026-02-01"`

  - `"output-300k-2026-03-24"`

  - `"user-profiles-2026-03-24"`

  - `"user-profiles-2026-08-18"`

  - `"user-profiles-2026-09-04"`

  - `"advisor-tool-2026-03-01"`

  - `"managed-agents-2026-04-01"`

  - `"dreaming-2026-04-21"`

  - `"thinking-token-count-2026-05-13"`

  - `"server-side-fallback-2026-06-01"`

  - `"server-side-fallback-2026-07-01"`

  - `"fallback-credit-2026-06-01"`

  - `"fallback-credit-2026-07-01"`

  - `"agent-memory-2026-07-22"`

  - `"mid-conversation-tool-changes-2026-07-01"`

  - `"compact-2026-01-12"`

  - `"computer-use-2025-11-24"`

  - `"mcp-tunnels-2026-06-22"`

  - `"structured-outputs-2025-11-13"`

  - `"task-budgets-2026-03-13"`

  - `"thinking-display-updates-2026-08-18"`

  - `"mid-conversation-output-config-2026-07-01"`

  - `"thinking-binding-controls-2026-08-01"`

  - `"mid-conversation-system-clear-at-2026-08-21"`

  - `"compact-2026-09-04"`

  - `"inline-tools-2026-09-15"`

  - `"mcp-client-2026-09-15"`

  - `"ce-plugins-2026-09-01"`

  - `"spend-limit-reads-2026-09-26"`

  - `"telemetry-destinations-2026-08-11"`

  - `"webhooks-2026-10-07"`

  - `"admin-user-sign-out-2026-10-08"`

  - `"message-threads-2026-08-12"`

  - `"analytics-usage-cost-2026-08-24"`

  - `"experimental-claude-tag-2026-10-21"`

  - `"admin-ip-allowlist-2026-10-22"`

  - `"ce-claude-code-managed-settings-2026-10-06"`

  - `"ce-connectors-2026-09-16"`

  - `"ce-project-tags-2026-10-09"`

  - `"efs-2026-10-01"`

  - `"google-managed-data-controls-2026-09-01"`

  - `"mcp-client-2026-11-21"`

  - `"platform-efs-attestation-2026-11-05"`

  - `"resumption-2026-10-08"`

  - `"thinking-display-titles-2026-12-01"`

  - `"user-profiles-billing-2026-10-01"`

- `"anthropic-workspace-id": optional string`

  Optional header to select the Workspace for this request. The value is a Workspace ID (for example, `wrkspc_011CZkZaBF1tNoB5wlCeusgy`).

  Only needed for credentials that can act on more than one Workspace. A credential that belongs to a specific Workspace may omit it; if sent, it must match that Workspace.

#### Body parameters

- `content: string or null`

  The UTF-8 text content of the new memory. Pass `""` to create an empty memory.

  The maximum size is 100 kB (102,400 bytes).

- `path: string`

  The path of the new memory, such as `/projects/foo/notes.md`. Paths are case-sensitive.

  A path starts with `/` and has 1 to 20 segments. A segment can't be empty and can't be `.` or `..`. A path can't contain control characters, format characters, or the line and paragraph separators U+2028 and U+2029. It must be in Unicode Normalization Form C and at most 1,024 bytes long.

  minLength: 2, maxLength: 1024, pattern: ^(/[^/ ]+)+$

#### Returns

- `BetaManagedAgentsMemory object`

  A text document at a path inside a memory store.

  `content` is `null` when the response uses `view=basic`. `content_size_bytes` and `content_sha256` are always set, so you can detect changes without fetching the content. To retrieve, update, or delete a memory, pass its ID, which stays the same when its path changes.

  See the [memory guide](https://platform.claude.com/docs/en/managed-agents/memory?sdk=http#view-and-edit-memories) to learn more about working with memories.

  - `type: "memory"`

  - `id: string`

    The unique ID of the memory (`mem_...`). It stays the same when the memory's path changes.

    To retrieve, update, or delete the memory, pass this ID.

  - `content_sha256: string`

    Lowercase hex SHA-256 digest of the UTF-8 `content` bytes (64 characters). The server applies no normalization, so clients can compute the same hash locally for staleness checks and as the value for a `content_sha256` precondition on update. Always populated, regardless of `view`.

  - `content_size_bytes: number`

    The size of the memory's `content` in UTF-8 bytes. It is set regardless of `view`.

    format: int32

  - `created_at: string`

    When this memory was created, in RFC 3339 format.

    format: date-time

  - `memory_store_id: string`

    ID of the memory store this memory belongs to (a `memstore_...` value).

  - `memory_version_id: string`

    The ID of the memory version that holds the memory's current content (`memver_...`).

    Memory versions don't have a flag that marks the latest one. Compare their IDs with this field instead.

    See the [memory guide](https://platform.claude.com/docs/en/managed-agents/memory?sdk=http#audit-memory-changes) to learn more about memory versions.

  - `path: string`

    Hierarchical path of the memory within the store, e.g. `/projects/foo/notes.md`. Always starts with `/`. Paths are case-sensitive and unique within a store. Maximum 1,024 bytes.

  - `updated_at: string`

    When the memory was last changed, in RFC 3339.

    To find out who made the change, look at `created_by` on the memory version that `memory_version_id` references.

    format: date-time

  - `content: optional string or null`

    The memory's UTF-8 text content, or `null` when the response uses `view=basic`.

    The maximum size is 100 kB (102,400 bytes).

#### Example

```bash
curl https://api.anthropic.com/v1/memory_stores/$MEMORY_STORE_ID/memories \
    -H 'Content-Type: application/json' \
    -H 'anthropic-version: 2026-10-21' \
    -H 'anthropic-beta: agent-memory-2026-07-22' \
    -H "Authorization: Bearer $ANTHROPIC_API_KEY" \
    -d '{
          "content": "content",
          "path": "/P"
        }'
```

##### Response (200)

```json
{
  "id": "id",
  "content_sha256": "content_sha256",
  "content_size_bytes": 0,
  "created_at": "2019-12-27T18:11:19.117Z",
  "memory_store_id": "memory_store_id",
  "memory_version_id": "memory_version_id",
  "path": "path",
  "type": "memory",
  "updated_at": "2019-12-27T18:11:19.117Z",
  "content": "content"
}
```

#### Example (Claude Platform on AWS)

```bash
curl https://aws-external-anthropic.$AWS_REGION.api.aws/v1/memory_stores/$MEMORY_STORE_ID/memories \
    -H 'Content-Type: application/json' \
    -H 'anthropic-version: 2026-10-21' \
    -H 'anthropic-beta: agent-memory-2026-07-22' \
    --aws-sigv4 "aws:amz:$AWS_REGION:aws-external-anthropic" \
    --user "$AWS_ACCESS_KEY_ID:$AWS_SECRET_ACCESS_KEY" \
    -H "x-amz-security-token: $AWS_SESSION_TOKEN" \
    -H "anthropic-workspace-id: $ANTHROPIC_AWS_WORKSPACE_ID" \
    -d '{
          "content": "content",
          "path": "/P"
        }'
```

#### Example (Google Cloud, Anthropic managed)

```bash
curl https://claude.googleapis.com/v1/projects/$ANTHROPIC_GOOGLE_CLOUD_PROJECT/locations/global/workspaces/$ANTHROPIC_GOOGLE_CLOUD_WORKSPACE_ID/invoke/v1/memory_stores/$MEMORY_STORE_ID/memories \
    -H 'Content-Type: application/json' \
    -H 'anthropic-version: 2026-10-21' \
    -H 'anthropic-beta: agent-memory-2026-07-22' \
    -H "Authorization: Bearer $(gcloud auth application-default print-access-token)" \
    -d '{
          "content": "content",
          "path": "/P"
        }'
```

### List Memories

**GET** `/v1/memory_stores/{memory_store_id}/memories`

List Memories

#### Path parameters

- `memory_store_id: string`

  The ID of the memory store to list memories from (`memstore_...`).

#### Query parameters

- `depth: optional number`

  How far below `path_prefix` to list. Defaults to `0`, which lists every memory below the prefix.

  Pass `1` to list only the direct children. Deeper memories are then grouped into `memory_prefix` items.

  format: int32, maximum: 1

- `limit: optional number`

  The maximum number of items to return per page, from 1 to 100. Defaults to 20.

  With `view=full`, a page holds at most 20 items. `memory` and `memory_prefix` items both count toward the limit.

  format: int32

- `page: optional string`

  The `next_page` value from a previous response, to get the next page. Omit it to get the first page.

- `path_prefix: optional string`

  Return only memories whose path starts with this prefix, such as `/notes/`. This value appears in request URLs. Do not include secrets or personally identifiable information.

  Omit it to list the whole store. The prefix must end with `/` and matches whole segments, so `/notes/` matches `/notes/todo.md` but not `/notes-archive/todo.md`.

- `view: optional BetaManagedAgentsMemoryView`

  Whether each memory in the response includes `content`. Defaults to `basic`, which sets it to `null`.

  With `full`, a page holds at most 20 items.

  - `"basic"`

    Return the object with `content` set to `null`. The `content_size_bytes` and `content_sha256` fields remain populated, so sync clients can diff without fetching content.

  - `"full"`

    Return the object with `content` populated. On list endpoints, `view=full` caps `limit` at 20.

#### Headers

- `"anthropic-version": optional string`

  The version of the Claude API you want to use.

  Read more about versioning and our version history [here](https://platform.claude.com/docs/en/api/versioning?sdk=http).

- `"anthropic-beta": optional array of AnthropicBeta`

  This endpoint is in beta: requests must send `agent-memory-2026-07-22` or `managed-agents-2026-04-01` in this header.

  - `string`

  - `"computer-use-2024-10-22"`

  - `"computer-use-2025-01-24"`

  - `"output-128k-2025-02-19"`

  - `"mcp-client-2025-04-04"`

  - `"mcp-client-2025-11-20"`

  - `"dev-full-thinking-2025-05-14"`

  - `"interleaved-thinking-2025-05-14"`

  - `"code-execution-2025-05-22"`

  - `"context-1m-2025-08-07"`

  - `"context-management-2025-06-27"`

  - `"model-context-window-exceeded-2025-08-26"`

  - `"fast-mode-2026-02-01"`

  - `"output-300k-2026-03-24"`

  - `"user-profiles-2026-03-24"`

  - `"user-profiles-2026-08-18"`

  - `"user-profiles-2026-09-04"`

  - `"advisor-tool-2026-03-01"`

  - `"managed-agents-2026-04-01"`

  - `"dreaming-2026-04-21"`

  - `"thinking-token-count-2026-05-13"`

  - `"server-side-fallback-2026-06-01"`

  - `"server-side-fallback-2026-07-01"`

  - `"fallback-credit-2026-06-01"`

  - `"fallback-credit-2026-07-01"`

  - `"agent-memory-2026-07-22"`

  - `"mid-conversation-tool-changes-2026-07-01"`

  - `"compact-2026-01-12"`

  - `"computer-use-2025-11-24"`

  - `"mcp-tunnels-2026-06-22"`

  - `"structured-outputs-2025-11-13"`

  - `"task-budgets-2026-03-13"`

  - `"thinking-display-updates-2026-08-18"`

  - `"mid-conversation-output-config-2026-07-01"`

  - `"thinking-binding-controls-2026-08-01"`

  - `"mid-conversation-system-clear-at-2026-08-21"`

  - `"compact-2026-09-04"`

  - `"inline-tools-2026-09-15"`

  - `"mcp-client-2026-09-15"`

  - `"ce-plugins-2026-09-01"`

  - `"spend-limit-reads-2026-09-26"`

  - `"telemetry-destinations-2026-08-11"`

  - `"webhooks-2026-10-07"`

  - `"admin-user-sign-out-2026-10-08"`

  - `"message-threads-2026-08-12"`

  - `"analytics-usage-cost-2026-08-24"`

  - `"experimental-claude-tag-2026-10-21"`

  - `"admin-ip-allowlist-2026-10-22"`

  - `"ce-claude-code-managed-settings-2026-10-06"`

  - `"ce-connectors-2026-09-16"`

  - `"ce-project-tags-2026-10-09"`

  - `"efs-2026-10-01"`

  - `"google-managed-data-controls-2026-09-01"`

  - `"mcp-client-2026-11-21"`

  - `"platform-efs-attestation-2026-11-05"`

  - `"resumption-2026-10-08"`

  - `"thinking-display-titles-2026-12-01"`

  - `"user-profiles-billing-2026-10-01"`

- `"anthropic-workspace-id": optional string`

  Optional header to select the Workspace for this request. The value is a Workspace ID (for example, `wrkspc_011CZkZaBF1tNoB5wlCeusgy`).

  Only needed for credentials that can act on more than one Workspace. A credential that belongs to a specific Workspace may omit it; if sent, it must match that Workspace.

#### Returns

- `data: optional array of BetaManagedAgentsMemoryListItem`

  One page of results. Each item is either a `memory` object or, when `depth` was set, a `memory_prefix` rollup marker. Items are returned in a stable, server-defined order.

  - `BetaManagedAgentsMemory object`

    A text document at a path inside a memory store.

    `content` is `null` when the response uses `view=basic`. `content_size_bytes` and `content_sha256` are always set, so you can detect changes without fetching the content. To retrieve, update, or delete a memory, pass its ID, which stays the same when its path changes.

    See the [memory guide](https://platform.claude.com/docs/en/managed-agents/memory?sdk=http#view-and-edit-memories) to learn more about working with memories.

    - `type: "memory"`

    - `id: string`

      The unique ID of the memory (`mem_...`). It stays the same when the memory's path changes.

      To retrieve, update, or delete the memory, pass this ID.

    - `content_sha256: string`

      Lowercase hex SHA-256 digest of the UTF-8 `content` bytes (64 characters). The server applies no normalization, so clients can compute the same hash locally for staleness checks and as the value for a `content_sha256` precondition on update. Always populated, regardless of `view`.

    - `content_size_bytes: number`

      The size of the memory's `content` in UTF-8 bytes. It is set regardless of `view`.

      format: int32

    - `created_at: string`

      When this memory was created, in RFC 3339 format.

      format: date-time

    - `memory_store_id: string`

      ID of the memory store this memory belongs to (a `memstore_...` value).

    - `memory_version_id: string`

      The ID of the memory version that holds the memory's current content (`memver_...`).

      Memory versions don't have a flag that marks the latest one. Compare their IDs with this field instead.

      See the [memory guide](https://platform.claude.com/docs/en/managed-agents/memory?sdk=http#audit-memory-changes) to learn more about memory versions.

    - `path: string`

      Hierarchical path of the memory within the store, e.g. `/projects/foo/notes.md`. Always starts with `/`. Paths are case-sensitive and unique within a store. Maximum 1,024 bytes.

    - `updated_at: string`

      When the memory was last changed, in RFC 3339.

      To find out who made the change, look at `created_by` on the memory version that `memory_version_id` references.

      format: date-time

    - `content: optional string or null`

      The memory's UTF-8 text content, or `null` when the response uses `view=basic`.

      The maximum size is 100 kB (102,400 bytes).

  - `BetaManagedAgentsMemoryPrefix object`

    A directory marker that [List Memories](https://platform.claude.com/docs/en/api/beta/memory_stores/memories/list?sdk=http) returns instead of the memories below the requested `depth`.

    It stands for one or more memories whose paths start with `path`. It isn't a stored object and doesn't have an ID. Each marker counts toward the page `limit`.

    - `type: "memory_prefix"`

    - `path: string`

      The rolled-up path prefix, including a trailing `/` (e.g. `/projects/foo/`). Pass this value as `path_prefix` on a subsequent list call to drill into the directory.

- `next_page: optional string or null`

  The value to pass as `page` to get the next page, or `null` if there are no more results.

#### Example

```bash
curl https://api.anthropic.com/v1/memory_stores/$MEMORY_STORE_ID/memories \
    -H 'anthropic-version: 2026-10-21' \
    -H 'anthropic-beta: agent-memory-2026-07-22' \
    -H "Authorization: Bearer $ANTHROPIC_API_KEY"
```

##### Response (200)

```json
{
  "data": [
    {
      "id": "mem_011CZkZ9X2dpNyB6YbtxvB6e",
      "content_sha256": "ba7936d94c84d948a2232088f78228f175df6a8353b2d5bc9228eee5794a0024",
      "content_size_bytes": 28,
      "created_at": "2026-03-15T10:00:00Z",
      "memory_store_id": "memstore_01Wf3kQ8tZxB2mVr7HcJ4aNd",
      "memory_version_id": "memver_011CZkZBJq5dWxk9fVLNcPht",
      "path": "/preferences/formatting.md",
      "type": "memory",
      "updated_at": "2026-03-15T10:00:00Z",
      "content": null
    }
  ],
  "next_page": "page_MjAyNS0wNS0xNFQwMDowMDowMFo="
}
```

#### Example (Claude Platform on AWS)

```bash
curl https://aws-external-anthropic.$AWS_REGION.api.aws/v1/memory_stores/$MEMORY_STORE_ID/memories \
    -H 'anthropic-version: 2026-10-21' \
    -H 'anthropic-beta: agent-memory-2026-07-22' \
    --aws-sigv4 "aws:amz:$AWS_REGION:aws-external-anthropic" \
    --user "$AWS_ACCESS_KEY_ID:$AWS_SECRET_ACCESS_KEY" \
    -H "x-amz-security-token: $AWS_SESSION_TOKEN" \
    -H "anthropic-workspace-id: $ANTHROPIC_AWS_WORKSPACE_ID"
```

#### Example (Google Cloud, Anthropic managed)

```bash
curl https://claude.googleapis.com/v1/projects/$ANTHROPIC_GOOGLE_CLOUD_PROJECT/locations/global/workspaces/$ANTHROPIC_GOOGLE_CLOUD_WORKSPACE_ID/invoke/v1/memory_stores/$MEMORY_STORE_ID/memories \
    -H 'anthropic-version: 2026-10-21' \
    -H 'anthropic-beta: agent-memory-2026-07-22' \
    -H "Authorization: Bearer $(gcloud auth application-default print-access-token)"
```

### Retrieve a Memory

**GET** `/v1/memory_stores/{memory_store_id}/memories/{memory_id}`

Retrieve a Memory

#### Path parameters

- `memory_store_id: string`

  The ID of the memory store that holds the memory (`memstore_...`).

- `memory_id: string`

  The ID of the memory to retrieve (`mem_...`).

#### Query parameters

- `view: optional BetaManagedAgentsMemoryView`

  Whether a `memory` or `memory_version` in the response includes its `content`. Defaults to `full` on retrieve operations and to `basic` on list, create, and update operations.

  With `full`, list operations return at most 20 items per page.

  - `"basic"`

    Return the object with `content` set to `null`. The `content_size_bytes` and `content_sha256` fields remain populated, so sync clients can diff without fetching content.

  - `"full"`

    Return the object with `content` populated. On list endpoints, `view=full` caps `limit` at 20.

#### Headers

- `"anthropic-version": optional string`

  The version of the Claude API you want to use.

  Read more about versioning and our version history [here](https://platform.claude.com/docs/en/api/versioning?sdk=http).

- `"anthropic-beta": optional array of AnthropicBeta`

  This endpoint is in beta: requests must send `agent-memory-2026-07-22` or `managed-agents-2026-04-01` in this header.

  - `string`

  - `"computer-use-2024-10-22"`

  - `"computer-use-2025-01-24"`

  - `"output-128k-2025-02-19"`

  - `"mcp-client-2025-04-04"`

  - `"mcp-client-2025-11-20"`

  - `"dev-full-thinking-2025-05-14"`

  - `"interleaved-thinking-2025-05-14"`

  - `"code-execution-2025-05-22"`

  - `"context-1m-2025-08-07"`

  - `"context-management-2025-06-27"`

  - `"model-context-window-exceeded-2025-08-26"`

  - `"fast-mode-2026-02-01"`

  - `"output-300k-2026-03-24"`

  - `"user-profiles-2026-03-24"`

  - `"user-profiles-2026-08-18"`

  - `"user-profiles-2026-09-04"`

  - `"advisor-tool-2026-03-01"`

  - `"managed-agents-2026-04-01"`

  - `"dreaming-2026-04-21"`

  - `"thinking-token-count-2026-05-13"`

  - `"server-side-fallback-2026-06-01"`

  - `"server-side-fallback-2026-07-01"`

  - `"fallback-credit-2026-06-01"`

  - `"fallback-credit-2026-07-01"`

  - `"agent-memory-2026-07-22"`

  - `"mid-conversation-tool-changes-2026-07-01"`

  - `"compact-2026-01-12"`

  - `"computer-use-2025-11-24"`

  - `"mcp-tunnels-2026-06-22"`

  - `"structured-outputs-2025-11-13"`

  - `"task-budgets-2026-03-13"`

  - `"thinking-display-updates-2026-08-18"`

  - `"mid-conversation-output-config-2026-07-01"`

  - `"thinking-binding-controls-2026-08-01"`

  - `"mid-conversation-system-clear-at-2026-08-21"`

  - `"compact-2026-09-04"`

  - `"inline-tools-2026-09-15"`

  - `"mcp-client-2026-09-15"`

  - `"ce-plugins-2026-09-01"`

  - `"spend-limit-reads-2026-09-26"`

  - `"telemetry-destinations-2026-08-11"`

  - `"webhooks-2026-10-07"`

  - `"admin-user-sign-out-2026-10-08"`

  - `"message-threads-2026-08-12"`

  - `"analytics-usage-cost-2026-08-24"`

  - `"experimental-claude-tag-2026-10-21"`

  - `"admin-ip-allowlist-2026-10-22"`

  - `"ce-claude-code-managed-settings-2026-10-06"`

  - `"ce-connectors-2026-09-16"`

  - `"ce-project-tags-2026-10-09"`

  - `"efs-2026-10-01"`

  - `"google-managed-data-controls-2026-09-01"`

  - `"mcp-client-2026-11-21"`

  - `"platform-efs-attestation-2026-11-05"`

  - `"resumption-2026-10-08"`

  - `"thinking-display-titles-2026-12-01"`

  - `"user-profiles-billing-2026-10-01"`

- `"anthropic-workspace-id": optional string`

  Optional header to select the Workspace for this request. The value is a Workspace ID (for example, `wrkspc_011CZkZaBF1tNoB5wlCeusgy`).

  Only needed for credentials that can act on more than one Workspace. A credential that belongs to a specific Workspace may omit it; if sent, it must match that Workspace.

#### Returns

- `BetaManagedAgentsMemory object`

  A text document at a path inside a memory store.

  `content` is `null` when the response uses `view=basic`. `content_size_bytes` and `content_sha256` are always set, so you can detect changes without fetching the content. To retrieve, update, or delete a memory, pass its ID, which stays the same when its path changes.

  See the [memory guide](https://platform.claude.com/docs/en/managed-agents/memory?sdk=http#view-and-edit-memories) to learn more about working with memories.

  - `type: "memory"`

  - `id: string`

    The unique ID of the memory (`mem_...`). It stays the same when the memory's path changes.

    To retrieve, update, or delete the memory, pass this ID.

  - `content_sha256: string`

    Lowercase hex SHA-256 digest of the UTF-8 `content` bytes (64 characters). The server applies no normalization, so clients can compute the same hash locally for staleness checks and as the value for a `content_sha256` precondition on update. Always populated, regardless of `view`.

  - `content_size_bytes: number`

    The size of the memory's `content` in UTF-8 bytes. It is set regardless of `view`.

    format: int32

  - `created_at: string`

    When this memory was created, in RFC 3339 format.

    format: date-time

  - `memory_store_id: string`

    ID of the memory store this memory belongs to (a `memstore_...` value).

  - `memory_version_id: string`

    The ID of the memory version that holds the memory's current content (`memver_...`).

    Memory versions don't have a flag that marks the latest one. Compare their IDs with this field instead.

    See the [memory guide](https://platform.claude.com/docs/en/managed-agents/memory?sdk=http#audit-memory-changes) to learn more about memory versions.

  - `path: string`

    Hierarchical path of the memory within the store, e.g. `/projects/foo/notes.md`. Always starts with `/`. Paths are case-sensitive and unique within a store. Maximum 1,024 bytes.

  - `updated_at: string`

    When the memory was last changed, in RFC 3339.

    To find out who made the change, look at `created_by` on the memory version that `memory_version_id` references.

    format: date-time

  - `content: optional string or null`

    The memory's UTF-8 text content, or `null` when the response uses `view=basic`.

    The maximum size is 100 kB (102,400 bytes).

#### Example

```bash
curl https://api.anthropic.com/v1/memory_stores/$MEMORY_STORE_ID/memories/$MEMORY_ID \
    -H 'anthropic-version: 2026-10-21' \
    -H 'anthropic-beta: agent-memory-2026-07-22' \
    -H "Authorization: Bearer $ANTHROPIC_API_KEY"
```

##### Response (200)

```json
{
  "id": "id",
  "content_sha256": "content_sha256",
  "content_size_bytes": 0,
  "created_at": "2019-12-27T18:11:19.117Z",
  "memory_store_id": "memory_store_id",
  "memory_version_id": "memory_version_id",
  "path": "path",
  "type": "memory",
  "updated_at": "2019-12-27T18:11:19.117Z",
  "content": "content"
}
```

#### Example (Claude Platform on AWS)

```bash
curl https://aws-external-anthropic.$AWS_REGION.api.aws/v1/memory_stores/$MEMORY_STORE_ID/memories/$MEMORY_ID \
    -H 'anthropic-version: 2026-10-21' \
    -H 'anthropic-beta: agent-memory-2026-07-22' \
    --aws-sigv4 "aws:amz:$AWS_REGION:aws-external-anthropic" \
    --user "$AWS_ACCESS_KEY_ID:$AWS_SECRET_ACCESS_KEY" \
    -H "x-amz-security-token: $AWS_SESSION_TOKEN" \
    -H "anthropic-workspace-id: $ANTHROPIC_AWS_WORKSPACE_ID"
```

#### Example (Google Cloud, Anthropic managed)

```bash
curl https://claude.googleapis.com/v1/projects/$ANTHROPIC_GOOGLE_CLOUD_PROJECT/locations/global/workspaces/$ANTHROPIC_GOOGLE_CLOUD_WORKSPACE_ID/invoke/v1/memory_stores/$MEMORY_STORE_ID/memories/$MEMORY_ID \
    -H 'anthropic-version: 2026-10-21' \
    -H 'anthropic-beta: agent-memory-2026-07-22' \
    -H "Authorization: Bearer $(gcloud auth application-default print-access-token)"
```

### Update a Memory

**POST** `/v1/memory_stores/{memory_store_id}/memories/{memory_id}`

Update a Memory

#### Path parameters

- `memory_store_id: string`

  The ID of the memory store that holds the memory (`memstore_...`).

- `memory_id: string`

  The ID of the memory to update (`mem_...`).

#### Query parameters

- `view: optional BetaManagedAgentsMemoryView`

  Whether a `memory` or `memory_version` in the response includes its `content`. Defaults to `full` on retrieve operations and to `basic` on list, create, and update operations.

  With `full`, list operations return at most 20 items per page.

  - `"basic"`

    Return the object with `content` set to `null`. The `content_size_bytes` and `content_sha256` fields remain populated, so sync clients can diff without fetching content.

  - `"full"`

    Return the object with `content` populated. On list endpoints, `view=full` caps `limit` at 20.

#### Headers

- `"anthropic-version": optional string`

  The version of the Claude API you want to use.

  Read more about versioning and our version history [here](https://platform.claude.com/docs/en/api/versioning?sdk=http).

- `"anthropic-beta": optional array of AnthropicBeta`

  This endpoint is in beta: requests must send `agent-memory-2026-07-22` or `managed-agents-2026-04-01` in this header.

  - `string`

  - `"computer-use-2024-10-22"`

  - `"computer-use-2025-01-24"`

  - `"output-128k-2025-02-19"`

  - `"mcp-client-2025-04-04"`

  - `"mcp-client-2025-11-20"`

  - `"dev-full-thinking-2025-05-14"`

  - `"interleaved-thinking-2025-05-14"`

  - `"code-execution-2025-05-22"`

  - `"context-1m-2025-08-07"`

  - `"context-management-2025-06-27"`

  - `"model-context-window-exceeded-2025-08-26"`

  - `"fast-mode-2026-02-01"`

  - `"output-300k-2026-03-24"`

  - `"user-profiles-2026-03-24"`

  - `"user-profiles-2026-08-18"`

  - `"user-profiles-2026-09-04"`

  - `"advisor-tool-2026-03-01"`

  - `"managed-agents-2026-04-01"`

  - `"dreaming-2026-04-21"`

  - `"thinking-token-count-2026-05-13"`

  - `"server-side-fallback-2026-06-01"`

  - `"server-side-fallback-2026-07-01"`

  - `"fallback-credit-2026-06-01"`

  - `"fallback-credit-2026-07-01"`

  - `"agent-memory-2026-07-22"`

  - `"mid-conversation-tool-changes-2026-07-01"`

  - `"compact-2026-01-12"`

  - `"computer-use-2025-11-24"`

  - `"mcp-tunnels-2026-06-22"`

  - `"structured-outputs-2025-11-13"`

  - `"task-budgets-2026-03-13"`

  - `"thinking-display-updates-2026-08-18"`

  - `"mid-conversation-output-config-2026-07-01"`

  - `"thinking-binding-controls-2026-08-01"`

  - `"mid-conversation-system-clear-at-2026-08-21"`

  - `"compact-2026-09-04"`

  - `"inline-tools-2026-09-15"`

  - `"mcp-client-2026-09-15"`

  - `"ce-plugins-2026-09-01"`

  - `"spend-limit-reads-2026-09-26"`

  - `"telemetry-destinations-2026-08-11"`

  - `"webhooks-2026-10-07"`

  - `"admin-user-sign-out-2026-10-08"`

  - `"message-threads-2026-08-12"`

  - `"analytics-usage-cost-2026-08-24"`

  - `"experimental-claude-tag-2026-10-21"`

  - `"admin-ip-allowlist-2026-10-22"`

  - `"ce-claude-code-managed-settings-2026-10-06"`

  - `"ce-connectors-2026-09-16"`

  - `"ce-project-tags-2026-10-09"`

  - `"efs-2026-10-01"`

  - `"google-managed-data-controls-2026-09-01"`

  - `"mcp-client-2026-11-21"`

  - `"platform-efs-attestation-2026-11-05"`

  - `"resumption-2026-10-08"`

  - `"thinking-display-titles-2026-12-01"`

  - `"user-profiles-billing-2026-10-01"`

- `"anthropic-workspace-id": optional string`

  Optional header to select the Workspace for this request. The value is a Workspace ID (for example, `wrkspc_011CZkZaBF1tNoB5wlCeusgy`).

  Only needed for credentials that can act on more than one Workspace. A credential that belongs to a specific Workspace may omit it; if sent, it must match that Workspace.

#### Body parameters

- `content: optional string or null`

  New UTF-8 text content for the memory. Maximum 100 kB (102,400 bytes). Omit to leave the content unchanged (e.g., for a rename-only update).

- `path: optional string or null`

  The new path of the memory, which renames it. Omit it to keep the current path.

  The memory keeps its `id`. A path starts with `/` and has 1 to 20 segments. A segment can't be empty and can't be `.` or `..`. A path can't contain control characters, format characters, or the line and paragraph separators U+2028 and U+2029. It must be in Unicode Normalization Form C and at most 1,024 bytes long. Paths are case-sensitive.

  minLength: 2, maxLength: 1024, pattern: ^(/[^/ ]+)+$

- `precondition: optional BetaManagedAgentsPrecondition`

  The condition that the memory must meet for the update to apply. Omit it to update unconditionally.

  If the condition fails, the request fails with HTTP status 409.

  - `type: "content_sha256"`

  - `content_sha256: optional string`

    Expected `content_sha256` of the stored memory (64 lowercase hexadecimal characters). Typically the `content_sha256` returned by a prior read or list call. Because the server applies no content normalization, clients can also compute this locally as the SHA-256 of the UTF-8 content bytes.

    pattern: ^[a-f0-9]{64}$

#### Returns

- `BetaManagedAgentsMemory object`

  A text document at a path inside a memory store.

  `content` is `null` when the response uses `view=basic`. `content_size_bytes` and `content_sha256` are always set, so you can detect changes without fetching the content. To retrieve, update, or delete a memory, pass its ID, which stays the same when its path changes.

  See the [memory guide](https://platform.claude.com/docs/en/managed-agents/memory?sdk=http#view-and-edit-memories) to learn more about working with memories.

  - `type: "memory"`

  - `id: string`

    The unique ID of the memory (`mem_...`). It stays the same when the memory's path changes.

    To retrieve, update, or delete the memory, pass this ID.

  - `content_sha256: string`

    Lowercase hex SHA-256 digest of the UTF-8 `content` bytes (64 characters). The server applies no normalization, so clients can compute the same hash locally for staleness checks and as the value for a `content_sha256` precondition on update. Always populated, regardless of `view`.

  - `content_size_bytes: number`

    The size of the memory's `content` in UTF-8 bytes. It is set regardless of `view`.

    format: int32

  - `created_at: string`

    When this memory was created, in RFC 3339 format.

    format: date-time

  - `memory_store_id: string`

    ID of the memory store this memory belongs to (a `memstore_...` value).

  - `memory_version_id: string`

    The ID of the memory version that holds the memory's current content (`memver_...`).

    Memory versions don't have a flag that marks the latest one. Compare their IDs with this field instead.

    See the [memory guide](https://platform.claude.com/docs/en/managed-agents/memory?sdk=http#audit-memory-changes) to learn more about memory versions.

  - `path: string`

    Hierarchical path of the memory within the store, e.g. `/projects/foo/notes.md`. Always starts with `/`. Paths are case-sensitive and unique within a store. Maximum 1,024 bytes.

  - `updated_at: string`

    When the memory was last changed, in RFC 3339.

    To find out who made the change, look at `created_by` on the memory version that `memory_version_id` references.

    format: date-time

  - `content: optional string or null`

    The memory's UTF-8 text content, or `null` when the response uses `view=basic`.

    The maximum size is 100 kB (102,400 bytes).

#### Example

```bash
curl https://api.anthropic.com/v1/memory_stores/$MEMORY_STORE_ID/memories/$MEMORY_ID \
    -H 'Content-Type: application/json' \
    -H 'anthropic-version: 2026-10-21' \
    -H 'anthropic-beta: agent-memory-2026-07-22' \
    -H "Authorization: Bearer $ANTHROPIC_API_KEY" \
    -d '{}'
```

##### Response (200)

```json
{
  "id": "id",
  "content_sha256": "content_sha256",
  "content_size_bytes": 0,
  "created_at": "2019-12-27T18:11:19.117Z",
  "memory_store_id": "memory_store_id",
  "memory_version_id": "memory_version_id",
  "path": "path",
  "type": "memory",
  "updated_at": "2019-12-27T18:11:19.117Z",
  "content": "content"
}
```

#### Example (Claude Platform on AWS)

```bash
curl https://aws-external-anthropic.$AWS_REGION.api.aws/v1/memory_stores/$MEMORY_STORE_ID/memories/$MEMORY_ID \
    -H 'Content-Type: application/json' \
    -H 'anthropic-version: 2026-10-21' \
    -H 'anthropic-beta: agent-memory-2026-07-22' \
    --aws-sigv4 "aws:amz:$AWS_REGION:aws-external-anthropic" \
    --user "$AWS_ACCESS_KEY_ID:$AWS_SECRET_ACCESS_KEY" \
    -H "x-amz-security-token: $AWS_SESSION_TOKEN" \
    -H "anthropic-workspace-id: $ANTHROPIC_AWS_WORKSPACE_ID" \
    -d '{}'
```

#### Example (Google Cloud, Anthropic managed)

```bash
curl https://claude.googleapis.com/v1/projects/$ANTHROPIC_GOOGLE_CLOUD_PROJECT/locations/global/workspaces/$ANTHROPIC_GOOGLE_CLOUD_WORKSPACE_ID/invoke/v1/memory_stores/$MEMORY_STORE_ID/memories/$MEMORY_ID \
    -H 'Content-Type: application/json' \
    -H 'anthropic-version: 2026-10-21' \
    -H 'anthropic-beta: agent-memory-2026-07-22' \
    -H "Authorization: Bearer $(gcloud auth application-default print-access-token)" \
    -d '{}'
```

### Delete a Memory

**DELETE** `/v1/memory_stores/{memory_store_id}/memories/{memory_id}`

Delete a Memory

#### Path parameters

- `memory_store_id: string`

  The ID of the memory store that holds the memory (`memstore_...`).

- `memory_id: string`

  The ID of the memory to delete (`mem_...`).

#### Query parameters

- `expected_content_sha256: optional string`

  Delete the memory only if its current `content_sha256` equals this value, given as 64 lowercase hexadecimal characters. Omit it to delete unconditionally.

  If the hashes differ, the request fails with HTTP status 409 and nothing is deleted.

#### Headers

- `"anthropic-version": optional string`

  The version of the Claude API you want to use.

  Read more about versioning and our version history [here](https://platform.claude.com/docs/en/api/versioning?sdk=http).

- `"anthropic-beta": optional array of AnthropicBeta`

  This endpoint is in beta: requests must send `agent-memory-2026-07-22` or `managed-agents-2026-04-01` in this header.

  - `string`

  - `"computer-use-2024-10-22"`

  - `"computer-use-2025-01-24"`

  - `"output-128k-2025-02-19"`

  - `"mcp-client-2025-04-04"`

  - `"mcp-client-2025-11-20"`

  - `"dev-full-thinking-2025-05-14"`

  - `"interleaved-thinking-2025-05-14"`

  - `"code-execution-2025-05-22"`

  - `"context-1m-2025-08-07"`

  - `"context-management-2025-06-27"`

  - `"model-context-window-exceeded-2025-08-26"`

  - `"fast-mode-2026-02-01"`

  - `"output-300k-2026-03-24"`

  - `"user-profiles-2026-03-24"`

  - `"user-profiles-2026-08-18"`

  - `"user-profiles-2026-09-04"`

  - `"advisor-tool-2026-03-01"`

  - `"managed-agents-2026-04-01"`

  - `"dreaming-2026-04-21"`

  - `"thinking-token-count-2026-05-13"`

  - `"server-side-fallback-2026-06-01"`

  - `"server-side-fallback-2026-07-01"`

  - `"fallback-credit-2026-06-01"`

  - `"fallback-credit-2026-07-01"`

  - `"agent-memory-2026-07-22"`

  - `"mid-conversation-tool-changes-2026-07-01"`

  - `"compact-2026-01-12"`

  - `"computer-use-2025-11-24"`

  - `"mcp-tunnels-2026-06-22"`

  - `"structured-outputs-2025-11-13"`

  - `"task-budgets-2026-03-13"`

  - `"thinking-display-updates-2026-08-18"`

  - `"mid-conversation-output-config-2026-07-01"`

  - `"thinking-binding-controls-2026-08-01"`

  - `"mid-conversation-system-clear-at-2026-08-21"`

  - `"compact-2026-09-04"`

  - `"inline-tools-2026-09-15"`

  - `"mcp-client-2026-09-15"`

  - `"ce-plugins-2026-09-01"`

  - `"spend-limit-reads-2026-09-26"`

  - `"telemetry-destinations-2026-08-11"`

  - `"webhooks-2026-10-07"`

  - `"admin-user-sign-out-2026-10-08"`

  - `"message-threads-2026-08-12"`

  - `"analytics-usage-cost-2026-08-24"`

  - `"experimental-claude-tag-2026-10-21"`

  - `"admin-ip-allowlist-2026-10-22"`

  - `"ce-claude-code-managed-settings-2026-10-06"`

  - `"ce-connectors-2026-09-16"`

  - `"ce-project-tags-2026-10-09"`

  - `"efs-2026-10-01"`

  - `"google-managed-data-controls-2026-09-01"`

  - `"mcp-client-2026-11-21"`

  - `"platform-efs-attestation-2026-11-05"`

  - `"resumption-2026-10-08"`

  - `"thinking-display-titles-2026-12-01"`

  - `"user-profiles-billing-2026-10-01"`

- `"anthropic-workspace-id": optional string`

  Optional header to select the Workspace for this request. The value is a Workspace ID (for example, `wrkspc_011CZkZaBF1tNoB5wlCeusgy`).

  Only needed for credentials that can act on more than one Workspace. A credential that belongs to a specific Workspace may omit it; if sent, it must match that Workspace.

#### Returns

- `BetaManagedAgentsDeletedMemory object`

  The confirmation that [Delete a Memory](https://platform.claude.com/docs/en/api/beta/memory_stores/memories/delete?sdk=http) returns.

  Deleting a memory doesn't delete its versions. [List Memory Versions](https://platform.claude.com/docs/en/api/beta/memory_stores/memory_versions/list?sdk=http) returns them while they are retained: each version is kept for at least the version retention period after it was written, unless the store itself is deleted.

  See the [memory guide](https://platform.claude.com/docs/en/managed-agents/memory?sdk=http#audit-memory-changes) to learn more about how long versions are kept.

  - `type: "memory_deleted"`

  - `memory_id: string`

    ID of the deleted memory (a `mem_...` value).

  - `id: string`

    **Deprecated**: Use `memory_id` instead.

    ID of the deleted memory (a `mem_...` value).

#### Example

```bash
curl https://api.anthropic.com/v1/memory_stores/$MEMORY_STORE_ID/memories/$MEMORY_ID \
    -X DELETE \
    -H 'anthropic-version: 2026-10-21' \
    -H 'anthropic-beta: agent-memory-2026-07-22' \
    -H "Authorization: Bearer $ANTHROPIC_API_KEY"
```

##### Response (200)

```json
{
  "id": "id",
  "memory_id": "memory_id",
  "type": "memory_deleted"
}
```

#### Example (Claude Platform on AWS)

```bash
curl https://aws-external-anthropic.$AWS_REGION.api.aws/v1/memory_stores/$MEMORY_STORE_ID/memories/$MEMORY_ID \
    -X DELETE \
    -H 'anthropic-version: 2026-10-21' \
    -H 'anthropic-beta: agent-memory-2026-07-22' \
    --aws-sigv4 "aws:amz:$AWS_REGION:aws-external-anthropic" \
    --user "$AWS_ACCESS_KEY_ID:$AWS_SECRET_ACCESS_KEY" \
    -H "x-amz-security-token: $AWS_SESSION_TOKEN" \
    -H "anthropic-workspace-id: $ANTHROPIC_AWS_WORKSPACE_ID"
```

#### Example (Google Cloud, Anthropic managed)

```bash
curl https://claude.googleapis.com/v1/projects/$ANTHROPIC_GOOGLE_CLOUD_PROJECT/locations/global/workspaces/$ANTHROPIC_GOOGLE_CLOUD_WORKSPACE_ID/invoke/v1/memory_stores/$MEMORY_STORE_ID/memories/$MEMORY_ID \
    -X DELETE \
    -H 'anthropic-version: 2026-10-21' \
    -H 'anthropic-beta: agent-memory-2026-07-22' \
    -H "Authorization: Bearer $(gcloud auth application-default print-access-token)"
```

## Beta › Memory Stores › Memory Versions

### List Memory Versions

**GET** `/v1/memory_stores/{memory_store_id}/memory_versions`

List Memory Versions

#### Path parameters

- `memory_store_id: string`

  The ID of the memory store whose version history to list (`memstore_...`).

#### Query parameters

- `api_key_id: optional string`

  Return only versions written with the API key that has this ID.

- `"created_at[gte]": optional string`

  Return versions created at or after this time (inclusive).

  format: date-time

- `"created_at[lte]": optional string`

  Return versions created at or before this time (inclusive).

  format: date-time

- `limit: optional number`

  The maximum number of versions to return per page, from 1 to 100. Defaults to 20.

  With `view=full`, a page holds at most 20 versions.

  format: int32, maximum: 100

- `memory_id: optional string`

  Return only versions of the memory with this ID (`mem_...`).

  The filter still works after the memory is deleted. While that memory's versions are retained, the results include the version whose `operation` is `deleted`.

- `operation: optional BetaManagedAgentsMemoryVersionOperation`

  Return only versions that record this kind of change.

  - `"created"`

    The memory was created. The first version in any memory's lineage.

  - `"modified"`

    The memory's `content`, `path`, or both were changed via update. Writes the agent makes through the filesystem mount also appear as `modified`.

  - `"deleted"`

    The memory was deleted. The `content`, `content_size_bytes`, and `content_sha256` fields are `null` on this version. The preceding version, while it is retained, records the deleted content's size and hash.

- `page: optional string`

  The `next_page` value from a previous response, to get the next page. Omit it to get the first page.

- `service_account_id: optional string`

  Return only versions written by the service account with this ID (`svac_...`).

- `session_id: optional string`

  Return only versions written by the session with this ID.

- `view: optional BetaManagedAgentsMemoryView`

  Whether a `memory` or `memory_version` in the response includes its `content`. Defaults to `full` on retrieve operations and to `basic` on list, create, and update operations.

  With `full`, list operations return at most 20 items per page.

  - `"basic"`

    Return the object with `content` set to `null`. The `content_size_bytes` and `content_sha256` fields remain populated, so sync clients can diff without fetching content.

  - `"full"`

    Return the object with `content` populated. On list endpoints, `view=full` caps `limit` at 20.

#### Headers

- `"anthropic-version": optional string`

  The version of the Claude API you want to use.

  Read more about versioning and our version history [here](https://platform.claude.com/docs/en/api/versioning?sdk=http).

- `"anthropic-beta": optional array of AnthropicBeta`

  This endpoint is in beta: requests must send `agent-memory-2026-07-22` or `managed-agents-2026-04-01` in this header.

  - `string`

  - `"computer-use-2024-10-22"`

  - `"computer-use-2025-01-24"`

  - `"output-128k-2025-02-19"`

  - `"mcp-client-2025-04-04"`

  - `"mcp-client-2025-11-20"`

  - `"dev-full-thinking-2025-05-14"`

  - `"interleaved-thinking-2025-05-14"`

  - `"code-execution-2025-05-22"`

  - `"context-1m-2025-08-07"`

  - `"context-management-2025-06-27"`

  - `"model-context-window-exceeded-2025-08-26"`

  - `"fast-mode-2026-02-01"`

  - `"output-300k-2026-03-24"`

  - `"user-profiles-2026-03-24"`

  - `"user-profiles-2026-08-18"`

  - `"user-profiles-2026-09-04"`

  - `"advisor-tool-2026-03-01"`

  - `"managed-agents-2026-04-01"`

  - `"dreaming-2026-04-21"`

  - `"thinking-token-count-2026-05-13"`

  - `"server-side-fallback-2026-06-01"`

  - `"server-side-fallback-2026-07-01"`

  - `"fallback-credit-2026-06-01"`

  - `"fallback-credit-2026-07-01"`

  - `"agent-memory-2026-07-22"`

  - `"mid-conversation-tool-changes-2026-07-01"`

  - `"compact-2026-01-12"`

  - `"computer-use-2025-11-24"`

  - `"mcp-tunnels-2026-06-22"`

  - `"structured-outputs-2025-11-13"`

  - `"task-budgets-2026-03-13"`

  - `"thinking-display-updates-2026-08-18"`

  - `"mid-conversation-output-config-2026-07-01"`

  - `"thinking-binding-controls-2026-08-01"`

  - `"mid-conversation-system-clear-at-2026-08-21"`

  - `"compact-2026-09-04"`

  - `"inline-tools-2026-09-15"`

  - `"mcp-client-2026-09-15"`

  - `"ce-plugins-2026-09-01"`

  - `"spend-limit-reads-2026-09-26"`

  - `"telemetry-destinations-2026-08-11"`

  - `"webhooks-2026-10-07"`

  - `"admin-user-sign-out-2026-10-08"`

  - `"message-threads-2026-08-12"`

  - `"analytics-usage-cost-2026-08-24"`

  - `"experimental-claude-tag-2026-10-21"`

  - `"admin-ip-allowlist-2026-10-22"`

  - `"ce-claude-code-managed-settings-2026-10-06"`

  - `"ce-connectors-2026-09-16"`

  - `"ce-project-tags-2026-10-09"`

  - `"efs-2026-10-01"`

  - `"google-managed-data-controls-2026-09-01"`

  - `"mcp-client-2026-11-21"`

  - `"platform-efs-attestation-2026-11-05"`

  - `"resumption-2026-10-08"`

  - `"thinking-display-titles-2026-12-01"`

  - `"user-profiles-billing-2026-10-01"`

- `"anthropic-workspace-id": optional string`

  Optional header to select the Workspace for this request. The value is a Workspace ID (for example, `wrkspc_011CZkZaBF1tNoB5wlCeusgy`).

  Only needed for credentials that can act on more than one Workspace. A credential that belongs to a specific Workspace may omit it; if sent, it must match that Workspace.

#### Returns

- `data: optional array of BetaManagedAgentsMemoryVersion`

  One page of `memory_version` objects, ordered by `created_at` descending (newest first), with `id` as tiebreak.

  - `type: "memory_version"`

  - `id: string`

    Unique identifier for this version (a `memver_...` value).

  - `created_at: string`

    When this version was written, in RFC 3339 format.

    format: date-time

  - `memory_id: string`

    The ID of the memory that this version belongs to (`mem_...`).

    The ID stays valid after the memory is deleted. Pass it as `memory_id` to [List Memory Versions](https://platform.claude.com/docs/en/api/beta/memory_stores/memory_versions/list?sdk=http) to get the memory's retained versions, including its `deleted` version while the lineage is retained.

  - `memory_store_id: string`

    ID of the memory store this version belongs to (a `memstore_...` value).

  - `operation: BetaManagedAgentsMemoryVersionOperation`

    The kind of mutation this version records: `created`, `modified`, or `deleted`.

    - `"created"`

      The memory was created. The first version in any memory's lineage.

    - `"modified"`

      The memory's `content`, `path`, or both were changed via update. Writes the agent makes through the filesystem mount also appear as `modified`.

    - `"deleted"`

      The memory was deleted. The `content`, `content_size_bytes`, and `content_sha256` fields are `null` on this version. The preceding version, while it is retained, records the deleted content's size and hash.

  - `content: optional string or null`

    The memory's UTF-8 text content as of this version. `null` when `view=basic`, when `operation` is `deleted`, or when `redacted_at` is set.

  - `content_sha256: optional string or null`

    Lowercase hex SHA-256 digest of `content` as of this version (64 characters). `null` when `redacted_at` is set or `operation` is `deleted`. Populated regardless of `view` otherwise.

  - `content_size_bytes: optional number or null`

    Size of `content` in bytes as of this version. `null` when `redacted_at` is set or `operation` is `deleted`. Populated regardless of `view` otherwise.

    format: int32

  - `created_by: optional BetaManagedAgentsActor`

    Who made this change to the memory, or `null` if the author wasn't recorded.

    Redacting the version doesn't change this field. A `session_actor` here is an agent that wrote through the store's mounted filesystem at `/mnt/memory/`. The version doesn't record the API key that created that session. So the author in `created_by` is who made the change, not who is ultimately responsible for it.

    You can [retrieve the session](https://platform.claude.com/docs/en/api/beta/sessions/retrieve?sdk=http) to learn more about where the change came from.

    - `BetaManagedAgentsSessionActor object`

      An agent acting during a session, for example through the session's mounted filesystem. It names the session itself, not the user or API key that started the session.

      - `type: "session_actor"`

      - `session_id: string`

        ID of the session (a `sesn_...` value). Look up the session via [Retrieve a session](https://platform.claude.com/docs/en/api/beta/sessions/retrieve?sdk=http) for further provenance.

        minLength: 1

    - `BetaManagedAgentsAPIActor object`

      A direct caller of the public API, identified by the API key that authenticated the request.

      - `type: "api_actor"`

      - `api_key_id: string`

        ID of the API key (an `apikey_...` value). This identifies the key, not the secret.

        minLength: 1

    - `BetaManagedAgentsUserActor object`

      A human user, for example acting through the Anthropic Console.

      - `type: "user_actor"`

      - `user_id: string`

        ID of the user (a `user_...` value).

        minLength: 1

    - `BetaManagedAgentsServiceAccountActor object`

      A workload authenticated as a service account, for example via Workload Identity Federation.

      - `type: "service_account_actor"`

      - `service_account_id: string`

        ID of the service account (a `svac_...` value).

        minLength: 1

  - `path: optional string or null`

    The memory's path at the time of this write. `null` if and only if `redacted_at` is set.

  - `redacted_at: optional string or null`

    When the version was redacted, in RFC 3339, or `null` if it hasn't been.

    When set, `content`, `path`, `content_size_bytes`, and `content_sha256` are `null`.

    See the [memory guide](https://platform.claude.com/docs/en/managed-agents/memory?sdk=http#redact-a-version) to learn more about redaction.

    format: date-time

  - `redacted_by: optional BetaManagedAgentsActor`

    Who redacted this version, or `null` if it has not been redacted. In practice always an `api_actor`, `user_actor`, or `service_account_actor` (agents do not have a redact capability).

- `next_page: optional string or null`

  The value to pass as `page` to get the next page, or `null` if there are no more results.

#### Example

```bash
curl https://api.anthropic.com/v1/memory_stores/$MEMORY_STORE_ID/memory_versions \
    -H 'anthropic-version: 2026-10-21' \
    -H 'anthropic-beta: agent-memory-2026-07-22' \
    -H "Authorization: Bearer $ANTHROPIC_API_KEY"
```

##### Response (200)

```json
{
  "data": [
    {
      "id": "memver_011CZkZBJq5dWxk9fVLNcPht",
      "created_at": "2026-03-15T10:00:00Z",
      "memory_id": "mem_011CZkZ9X2dpNyB6YbtxvB6e",
      "memory_store_id": "memstore_01Wf3kQ8tZxB2mVr7HcJ4aNd",
      "operation": "created",
      "type": "memory_version",
      "content": null,
      "content_sha256": "ba7936d94c84d948a2232088f78228f175df6a8353b2d5bc9228eee5794a0024",
      "content_size_bytes": 28,
      "created_by": {
        "session_id": "sesn_011CZkZAtmR3yMPDzynEDxu7",
        "type": "session_actor"
      },
      "path": "/preferences/formatting.md",
      "redacted_at": null,
      "redacted_by": {
        "session_id": "x",
        "type": "session_actor"
      }
    }
  ],
  "next_page": "page_MjAyNS0wNS0xNFQwMDowMDowMFo="
}
```

#### Example (Claude Platform on AWS)

```bash
curl https://aws-external-anthropic.$AWS_REGION.api.aws/v1/memory_stores/$MEMORY_STORE_ID/memory_versions \
    -H 'anthropic-version: 2026-10-21' \
    -H 'anthropic-beta: agent-memory-2026-07-22' \
    --aws-sigv4 "aws:amz:$AWS_REGION:aws-external-anthropic" \
    --user "$AWS_ACCESS_KEY_ID:$AWS_SECRET_ACCESS_KEY" \
    -H "x-amz-security-token: $AWS_SESSION_TOKEN" \
    -H "anthropic-workspace-id: $ANTHROPIC_AWS_WORKSPACE_ID"
```

#### Example (Google Cloud, Anthropic managed)

```bash
curl https://claude.googleapis.com/v1/projects/$ANTHROPIC_GOOGLE_CLOUD_PROJECT/locations/global/workspaces/$ANTHROPIC_GOOGLE_CLOUD_WORKSPACE_ID/invoke/v1/memory_stores/$MEMORY_STORE_ID/memory_versions \
    -H 'anthropic-version: 2026-10-21' \
    -H 'anthropic-beta: agent-memory-2026-07-22' \
    -H "Authorization: Bearer $(gcloud auth application-default print-access-token)"
```

### Retrieve a Memory Version

**GET** `/v1/memory_stores/{memory_store_id}/memory_versions/{memory_version_id}`

Retrieve a Memory Version

#### Path parameters

- `memory_store_id: string`

  The ID of the memory store that holds the version (`memstore_...`).

- `memory_version_id: string`

  The ID of the memory version to retrieve (`memver_...`).

#### Query parameters

- `view: optional BetaManagedAgentsMemoryView`

  Whether a `memory` or `memory_version` in the response includes its `content`. Defaults to `full` on retrieve operations and to `basic` on list, create, and update operations.

  With `full`, list operations return at most 20 items per page.

  - `"basic"`

    Return the object with `content` set to `null`. The `content_size_bytes` and `content_sha256` fields remain populated, so sync clients can diff without fetching content.

  - `"full"`

    Return the object with `content` populated. On list endpoints, `view=full` caps `limit` at 20.

#### Headers

- `"anthropic-version": optional string`

  The version of the Claude API you want to use.

  Read more about versioning and our version history [here](https://platform.claude.com/docs/en/api/versioning?sdk=http).

- `"anthropic-beta": optional array of AnthropicBeta`

  This endpoint is in beta: requests must send `agent-memory-2026-07-22` or `managed-agents-2026-04-01` in this header.

  - `string`

  - `"computer-use-2024-10-22"`

  - `"computer-use-2025-01-24"`

  - `"output-128k-2025-02-19"`

  - `"mcp-client-2025-04-04"`

  - `"mcp-client-2025-11-20"`

  - `"dev-full-thinking-2025-05-14"`

  - `"interleaved-thinking-2025-05-14"`

  - `"code-execution-2025-05-22"`

  - `"context-1m-2025-08-07"`

  - `"context-management-2025-06-27"`

  - `"model-context-window-exceeded-2025-08-26"`

  - `"fast-mode-2026-02-01"`

  - `"output-300k-2026-03-24"`

  - `"user-profiles-2026-03-24"`

  - `"user-profiles-2026-08-18"`

  - `"user-profiles-2026-09-04"`

  - `"advisor-tool-2026-03-01"`

  - `"managed-agents-2026-04-01"`

  - `"dreaming-2026-04-21"`

  - `"thinking-token-count-2026-05-13"`

  - `"server-side-fallback-2026-06-01"`

  - `"server-side-fallback-2026-07-01"`

  - `"fallback-credit-2026-06-01"`

  - `"fallback-credit-2026-07-01"`

  - `"agent-memory-2026-07-22"`

  - `"mid-conversation-tool-changes-2026-07-01"`

  - `"compact-2026-01-12"`

  - `"computer-use-2025-11-24"`

  - `"mcp-tunnels-2026-06-22"`

  - `"structured-outputs-2025-11-13"`

  - `"task-budgets-2026-03-13"`

  - `"thinking-display-updates-2026-08-18"`

  - `"mid-conversation-output-config-2026-07-01"`

  - `"thinking-binding-controls-2026-08-01"`

  - `"mid-conversation-system-clear-at-2026-08-21"`

  - `"compact-2026-09-04"`

  - `"inline-tools-2026-09-15"`

  - `"mcp-client-2026-09-15"`

  - `"ce-plugins-2026-09-01"`

  - `"spend-limit-reads-2026-09-26"`

  - `"telemetry-destinations-2026-08-11"`

  - `"webhooks-2026-10-07"`

  - `"admin-user-sign-out-2026-10-08"`

  - `"message-threads-2026-08-12"`

  - `"analytics-usage-cost-2026-08-24"`

  - `"experimental-claude-tag-2026-10-21"`

  - `"admin-ip-allowlist-2026-10-22"`

  - `"ce-claude-code-managed-settings-2026-10-06"`

  - `"ce-connectors-2026-09-16"`

  - `"ce-project-tags-2026-10-09"`

  - `"efs-2026-10-01"`

  - `"google-managed-data-controls-2026-09-01"`

  - `"mcp-client-2026-11-21"`

  - `"platform-efs-attestation-2026-11-05"`

  - `"resumption-2026-10-08"`

  - `"thinking-display-titles-2026-12-01"`

  - `"user-profiles-billing-2026-10-01"`

- `"anthropic-workspace-id": optional string`

  Optional header to select the Workspace for this request. The value is a Workspace ID (for example, `wrkspc_011CZkZaBF1tNoB5wlCeusgy`).

  Only needed for credentials that can act on more than one Workspace. A credential that belongs to a specific Workspace may omit it; if sent, it must match that Workspace.

#### Returns

- `BetaManagedAgentsMemoryVersion object`

  One entry in a memory's history, recording a single change and who made it.

  Every change to a memory adds one version. Only redaction can change a version after that. Versions belong to the memory store and stay after the memory is deleted. Each version is retained for at least the version retention period after it was written, unless the store itself is deleted.

  Retrieving a redacted version succeeds, with `content`, `path`, `content_size_bytes`, and `content_sha256` set to `null`. Check `redacted_at` to find out whether a version was redacted.

  See the [memory guide](https://platform.claude.com/docs/en/managed-agents/memory?sdk=http#audit-memory-changes) to learn more about memory versions.

  - `type: "memory_version"`

  - `id: string`

    Unique identifier for this version (a `memver_...` value).

  - `created_at: string`

    When this version was written, in RFC 3339 format.

    format: date-time

  - `memory_id: string`

    The ID of the memory that this version belongs to (`mem_...`).

    The ID stays valid after the memory is deleted. Pass it as `memory_id` to [List Memory Versions](https://platform.claude.com/docs/en/api/beta/memory_stores/memory_versions/list?sdk=http) to get the memory's retained versions, including its `deleted` version while the lineage is retained.

  - `memory_store_id: string`

    ID of the memory store this version belongs to (a `memstore_...` value).

  - `operation: BetaManagedAgentsMemoryVersionOperation`

    The kind of mutation this version records: `created`, `modified`, or `deleted`.

    - `"created"`

      The memory was created. The first version in any memory's lineage.

    - `"modified"`

      The memory's `content`, `path`, or both were changed via update. Writes the agent makes through the filesystem mount also appear as `modified`.

    - `"deleted"`

      The memory was deleted. The `content`, `content_size_bytes`, and `content_sha256` fields are `null` on this version. The preceding version, while it is retained, records the deleted content's size and hash.

  - `content: optional string or null`

    The memory's UTF-8 text content as of this version. `null` when `view=basic`, when `operation` is `deleted`, or when `redacted_at` is set.

  - `content_sha256: optional string or null`

    Lowercase hex SHA-256 digest of `content` as of this version (64 characters). `null` when `redacted_at` is set or `operation` is `deleted`. Populated regardless of `view` otherwise.

  - `content_size_bytes: optional number or null`

    Size of `content` in bytes as of this version. `null` when `redacted_at` is set or `operation` is `deleted`. Populated regardless of `view` otherwise.

    format: int32

  - `created_by: optional BetaManagedAgentsActor`

    Who made this change to the memory, or `null` if the author wasn't recorded.

    Redacting the version doesn't change this field. A `session_actor` here is an agent that wrote through the store's mounted filesystem at `/mnt/memory/`. The version doesn't record the API key that created that session. So the author in `created_by` is who made the change, not who is ultimately responsible for it.

    You can [retrieve the session](https://platform.claude.com/docs/en/api/beta/sessions/retrieve?sdk=http) to learn more about where the change came from.

    - `BetaManagedAgentsSessionActor object`

      An agent acting during a session, for example through the session's mounted filesystem. It names the session itself, not the user or API key that started the session.

      - `type: "session_actor"`

      - `session_id: string`

        ID of the session (a `sesn_...` value). Look up the session via [Retrieve a session](https://platform.claude.com/docs/en/api/beta/sessions/retrieve?sdk=http) for further provenance.

        minLength: 1

    - `BetaManagedAgentsAPIActor object`

      A direct caller of the public API, identified by the API key that authenticated the request.

      - `type: "api_actor"`

      - `api_key_id: string`

        ID of the API key (an `apikey_...` value). This identifies the key, not the secret.

        minLength: 1

    - `BetaManagedAgentsUserActor object`

      A human user, for example acting through the Anthropic Console.

      - `type: "user_actor"`

      - `user_id: string`

        ID of the user (a `user_...` value).

        minLength: 1

    - `BetaManagedAgentsServiceAccountActor object`

      A workload authenticated as a service account, for example via Workload Identity Federation.

      - `type: "service_account_actor"`

      - `service_account_id: string`

        ID of the service account (a `svac_...` value).

        minLength: 1

  - `path: optional string or null`

    The memory's path at the time of this write. `null` if and only if `redacted_at` is set.

  - `redacted_at: optional string or null`

    When the version was redacted, in RFC 3339, or `null` if it hasn't been.

    When set, `content`, `path`, `content_size_bytes`, and `content_sha256` are `null`.

    See the [memory guide](https://platform.claude.com/docs/en/managed-agents/memory?sdk=http#redact-a-version) to learn more about redaction.

    format: date-time

  - `redacted_by: optional BetaManagedAgentsActor`

    Who redacted this version, or `null` if it has not been redacted. In practice always an `api_actor`, `user_actor`, or `service_account_actor` (agents do not have a redact capability).

#### Example

```bash
curl https://api.anthropic.com/v1/memory_stores/$MEMORY_STORE_ID/memory_versions/$MEMORY_VERSION_ID \
    -H 'anthropic-version: 2026-10-21' \
    -H 'anthropic-beta: agent-memory-2026-07-22' \
    -H "Authorization: Bearer $ANTHROPIC_API_KEY"
```

##### Response (200)

```json
{
  "id": "id",
  "created_at": "2019-12-27T18:11:19.117Z",
  "memory_id": "memory_id",
  "memory_store_id": "memory_store_id",
  "operation": "created",
  "type": "memory_version",
  "content": "content",
  "content_sha256": "content_sha256",
  "content_size_bytes": 0,
  "created_by": {
    "session_id": "x",
    "type": "session_actor"
  },
  "path": "path",
  "redacted_at": "2019-12-27T18:11:19.117Z",
  "redacted_by": {
    "session_id": "x",
    "type": "session_actor"
  }
}
```

#### Example (Claude Platform on AWS)

```bash
curl https://aws-external-anthropic.$AWS_REGION.api.aws/v1/memory_stores/$MEMORY_STORE_ID/memory_versions/$MEMORY_VERSION_ID \
    -H 'anthropic-version: 2026-10-21' \
    -H 'anthropic-beta: agent-memory-2026-07-22' \
    --aws-sigv4 "aws:amz:$AWS_REGION:aws-external-anthropic" \
    --user "$AWS_ACCESS_KEY_ID:$AWS_SECRET_ACCESS_KEY" \
    -H "x-amz-security-token: $AWS_SESSION_TOKEN" \
    -H "anthropic-workspace-id: $ANTHROPIC_AWS_WORKSPACE_ID"
```

#### Example (Google Cloud, Anthropic managed)

```bash
curl https://claude.googleapis.com/v1/projects/$ANTHROPIC_GOOGLE_CLOUD_PROJECT/locations/global/workspaces/$ANTHROPIC_GOOGLE_CLOUD_WORKSPACE_ID/invoke/v1/memory_stores/$MEMORY_STORE_ID/memory_versions/$MEMORY_VERSION_ID \
    -H 'anthropic-version: 2026-10-21' \
    -H 'anthropic-beta: agent-memory-2026-07-22' \
    -H "Authorization: Bearer $(gcloud auth application-default print-access-token)"
```

### Redact a Memory Version

**POST** `/v1/memory_stores/{memory_store_id}/memory_versions/{memory_version_id}/redact`

Redact a Memory Version

#### Path parameters

- `memory_store_id: string`

  The ID of the memory store that holds the version (`memstore_...`).

- `memory_version_id: string`

  The ID of the memory version to redact (`memver_...`).

#### Headers

- `"anthropic-version": optional string`

  The version of the Claude API you want to use.

  Read more about versioning and our version history [here](https://platform.claude.com/docs/en/api/versioning?sdk=http).

- `"anthropic-beta": optional array of AnthropicBeta`

  This endpoint is in beta: requests must send `agent-memory-2026-07-22` or `managed-agents-2026-04-01` in this header.

  - `string`

  - `"computer-use-2024-10-22"`

  - `"computer-use-2025-01-24"`

  - `"output-128k-2025-02-19"`

  - `"mcp-client-2025-04-04"`

  - `"mcp-client-2025-11-20"`

  - `"dev-full-thinking-2025-05-14"`

  - `"interleaved-thinking-2025-05-14"`

  - `"code-execution-2025-05-22"`

  - `"context-1m-2025-08-07"`

  - `"context-management-2025-06-27"`

  - `"model-context-window-exceeded-2025-08-26"`

  - `"fast-mode-2026-02-01"`

  - `"output-300k-2026-03-24"`

  - `"user-profiles-2026-03-24"`

  - `"user-profiles-2026-08-18"`

  - `"user-profiles-2026-09-04"`

  - `"advisor-tool-2026-03-01"`

  - `"managed-agents-2026-04-01"`

  - `"dreaming-2026-04-21"`

  - `"thinking-token-count-2026-05-13"`

  - `"server-side-fallback-2026-06-01"`

  - `"server-side-fallback-2026-07-01"`

  - `"fallback-credit-2026-06-01"`

  - `"fallback-credit-2026-07-01"`

  - `"agent-memory-2026-07-22"`

  - `"mid-conversation-tool-changes-2026-07-01"`

  - `"compact-2026-01-12"`

  - `"computer-use-2025-11-24"`

  - `"mcp-tunnels-2026-06-22"`

  - `"structured-outputs-2025-11-13"`

  - `"task-budgets-2026-03-13"`

  - `"thinking-display-updates-2026-08-18"`

  - `"mid-conversation-output-config-2026-07-01"`

  - `"thinking-binding-controls-2026-08-01"`

  - `"mid-conversation-system-clear-at-2026-08-21"`

  - `"compact-2026-09-04"`

  - `"inline-tools-2026-09-15"`

  - `"mcp-client-2026-09-15"`

  - `"ce-plugins-2026-09-01"`

  - `"spend-limit-reads-2026-09-26"`

  - `"telemetry-destinations-2026-08-11"`

  - `"webhooks-2026-10-07"`

  - `"admin-user-sign-out-2026-10-08"`

  - `"message-threads-2026-08-12"`

  - `"analytics-usage-cost-2026-08-24"`

  - `"experimental-claude-tag-2026-10-21"`

  - `"admin-ip-allowlist-2026-10-22"`

  - `"ce-claude-code-managed-settings-2026-10-06"`

  - `"ce-connectors-2026-09-16"`

  - `"ce-project-tags-2026-10-09"`

  - `"efs-2026-10-01"`

  - `"google-managed-data-controls-2026-09-01"`

  - `"mcp-client-2026-11-21"`

  - `"platform-efs-attestation-2026-11-05"`

  - `"resumption-2026-10-08"`

  - `"thinking-display-titles-2026-12-01"`

  - `"user-profiles-billing-2026-10-01"`

- `"anthropic-workspace-id": optional string`

  Optional header to select the Workspace for this request. The value is a Workspace ID (for example, `wrkspc_011CZkZaBF1tNoB5wlCeusgy`).

  Only needed for credentials that can act on more than one Workspace. A credential that belongs to a specific Workspace may omit it; if sent, it must match that Workspace.

#### Returns

- `BetaManagedAgentsMemoryVersion object`

  One entry in a memory's history, recording a single change and who made it.

  Every change to a memory adds one version. Only redaction can change a version after that. Versions belong to the memory store and stay after the memory is deleted. Each version is retained for at least the version retention period after it was written, unless the store itself is deleted.

  Retrieving a redacted version succeeds, with `content`, `path`, `content_size_bytes`, and `content_sha256` set to `null`. Check `redacted_at` to find out whether a version was redacted.

  See the [memory guide](https://platform.claude.com/docs/en/managed-agents/memory?sdk=http#audit-memory-changes) to learn more about memory versions.

  - `type: "memory_version"`

  - `id: string`

    Unique identifier for this version (a `memver_...` value).

  - `created_at: string`

    When this version was written, in RFC 3339 format.

    format: date-time

  - `memory_id: string`

    The ID of the memory that this version belongs to (`mem_...`).

    The ID stays valid after the memory is deleted. Pass it as `memory_id` to [List Memory Versions](https://platform.claude.com/docs/en/api/beta/memory_stores/memory_versions/list?sdk=http) to get the memory's retained versions, including its `deleted` version while the lineage is retained.

  - `memory_store_id: string`

    ID of the memory store this version belongs to (a `memstore_...` value).

  - `operation: BetaManagedAgentsMemoryVersionOperation`

    The kind of mutation this version records: `created`, `modified`, or `deleted`.

    - `"created"`

      The memory was created. The first version in any memory's lineage.

    - `"modified"`

      The memory's `content`, `path`, or both were changed via update. Writes the agent makes through the filesystem mount also appear as `modified`.

    - `"deleted"`

      The memory was deleted. The `content`, `content_size_bytes`, and `content_sha256` fields are `null` on this version. The preceding version, while it is retained, records the deleted content's size and hash.

  - `content: optional string or null`

    The memory's UTF-8 text content as of this version. `null` when `view=basic`, when `operation` is `deleted`, or when `redacted_at` is set.

  - `content_sha256: optional string or null`

    Lowercase hex SHA-256 digest of `content` as of this version (64 characters). `null` when `redacted_at` is set or `operation` is `deleted`. Populated regardless of `view` otherwise.

  - `content_size_bytes: optional number or null`

    Size of `content` in bytes as of this version. `null` when `redacted_at` is set or `operation` is `deleted`. Populated regardless of `view` otherwise.

    format: int32

  - `created_by: optional BetaManagedAgentsActor`

    Who made this change to the memory, or `null` if the author wasn't recorded.

    Redacting the version doesn't change this field. A `session_actor` here is an agent that wrote through the store's mounted filesystem at `/mnt/memory/`. The version doesn't record the API key that created that session. So the author in `created_by` is who made the change, not who is ultimately responsible for it.

    You can [retrieve the session](https://platform.claude.com/docs/en/api/beta/sessions/retrieve?sdk=http) to learn more about where the change came from.

    - `BetaManagedAgentsSessionActor object`

      An agent acting during a session, for example through the session's mounted filesystem. It names the session itself, not the user or API key that started the session.

      - `type: "session_actor"`

      - `session_id: string`

        ID of the session (a `sesn_...` value). Look up the session via [Retrieve a session](https://platform.claude.com/docs/en/api/beta/sessions/retrieve?sdk=http) for further provenance.

        minLength: 1

    - `BetaManagedAgentsAPIActor object`

      A direct caller of the public API, identified by the API key that authenticated the request.

      - `type: "api_actor"`

      - `api_key_id: string`

        ID of the API key (an `apikey_...` value). This identifies the key, not the secret.

        minLength: 1

    - `BetaManagedAgentsUserActor object`

      A human user, for example acting through the Anthropic Console.

      - `type: "user_actor"`

      - `user_id: string`

        ID of the user (a `user_...` value).

        minLength: 1

    - `BetaManagedAgentsServiceAccountActor object`

      A workload authenticated as a service account, for example via Workload Identity Federation.

      - `type: "service_account_actor"`

      - `service_account_id: string`

        ID of the service account (a `svac_...` value).

        minLength: 1

  - `path: optional string or null`

    The memory's path at the time of this write. `null` if and only if `redacted_at` is set.

  - `redacted_at: optional string or null`

    When the version was redacted, in RFC 3339, or `null` if it hasn't been.

    When set, `content`, `path`, `content_size_bytes`, and `content_sha256` are `null`.

    See the [memory guide](https://platform.claude.com/docs/en/managed-agents/memory?sdk=http#redact-a-version) to learn more about redaction.

    format: date-time

  - `redacted_by: optional BetaManagedAgentsActor`

    Who redacted this version, or `null` if it has not been redacted. In practice always an `api_actor`, `user_actor`, or `service_account_actor` (agents do not have a redact capability).

#### Example

```bash
curl https://api.anthropic.com/v1/memory_stores/$MEMORY_STORE_ID/memory_versions/$MEMORY_VERSION_ID/redact \
    -X POST \
    -H 'Content-Length: 0' \
    -H 'anthropic-version: 2026-10-21' \
    -H 'anthropic-beta: agent-memory-2026-07-22' \
    -H "Authorization: Bearer $ANTHROPIC_API_KEY"
```

##### Response (200)

```json
{
  "id": "id",
  "created_at": "2019-12-27T18:11:19.117Z",
  "memory_id": "memory_id",
  "memory_store_id": "memory_store_id",
  "operation": "created",
  "type": "memory_version",
  "content": "content",
  "content_sha256": "content_sha256",
  "content_size_bytes": 0,
  "created_by": {
    "session_id": "x",
    "type": "session_actor"
  },
  "path": "path",
  "redacted_at": "2019-12-27T18:11:19.117Z",
  "redacted_by": {
    "session_id": "x",
    "type": "session_actor"
  }
}
```

#### Example (Claude Platform on AWS)

```bash
curl https://aws-external-anthropic.$AWS_REGION.api.aws/v1/memory_stores/$MEMORY_STORE_ID/memory_versions/$MEMORY_VERSION_ID/redact \
    -X POST \
    -H 'anthropic-version: 2026-10-21' \
    -H 'anthropic-beta: agent-memory-2026-07-22' \
    --aws-sigv4 "aws:amz:$AWS_REGION:aws-external-anthropic" \
    --user "$AWS_ACCESS_KEY_ID:$AWS_SECRET_ACCESS_KEY" \
    -H "x-amz-security-token: $AWS_SESSION_TOKEN" \
    -H "anthropic-workspace-id: $ANTHROPIC_AWS_WORKSPACE_ID"
```

#### Example (Google Cloud, Anthropic managed)

```bash
curl https://claude.googleapis.com/v1/projects/$ANTHROPIC_GOOGLE_CLOUD_PROJECT/locations/global/workspaces/$ANTHROPIC_GOOGLE_CLOUD_WORKSPACE_ID/invoke/v1/memory_stores/$MEMORY_STORE_ID/memory_versions/$MEMORY_VERSION_ID/redact \
    -X POST \
    -H 'Content-Length: 0' \
    -H 'anthropic-version: 2026-10-21' \
    -H 'anthropic-beta: agent-memory-2026-07-22' \
    -H "Authorization: Bearer $(gcloud auth application-default print-access-token)"
```

## Beta › Files

### Upload File

**POST** `/v1/files`

Upload File

#### Headers

- `"anthropic-version": optional string`

  The version of the Claude API you want to use.

  Read more about versioning and our version history [here](https://platform.claude.com/docs/en/api/versioning?sdk=http).

- `"anthropic-beta": optional array of AnthropicBeta`

  Optional header to specify the beta version(s) you want to use.

  - `string`

  - `"computer-use-2024-10-22"`

  - `"computer-use-2025-01-24"`

  - `"output-128k-2025-02-19"`

  - `"mcp-client-2025-04-04"`

  - `"mcp-client-2025-11-20"`

  - `"dev-full-thinking-2025-05-14"`

  - `"interleaved-thinking-2025-05-14"`

  - `"code-execution-2025-05-22"`

  - `"context-1m-2025-08-07"`

  - `"context-management-2025-06-27"`

  - `"model-context-window-exceeded-2025-08-26"`

  - `"fast-mode-2026-02-01"`

  - `"output-300k-2026-03-24"`

  - `"user-profiles-2026-03-24"`

  - `"user-profiles-2026-08-18"`

  - `"user-profiles-2026-09-04"`

  - `"advisor-tool-2026-03-01"`

  - `"managed-agents-2026-04-01"`

  - `"dreaming-2026-04-21"`

  - `"thinking-token-count-2026-05-13"`

  - `"server-side-fallback-2026-06-01"`

  - `"server-side-fallback-2026-07-01"`

  - `"fallback-credit-2026-06-01"`

  - `"fallback-credit-2026-07-01"`

  - `"agent-memory-2026-07-22"`

  - `"mid-conversation-tool-changes-2026-07-01"`

  - `"compact-2026-01-12"`

  - `"computer-use-2025-11-24"`

  - `"mcp-tunnels-2026-06-22"`

  - `"structured-outputs-2025-11-13"`

  - `"task-budgets-2026-03-13"`

  - `"thinking-display-updates-2026-08-18"`

  - `"mid-conversation-output-config-2026-07-01"`

  - `"thinking-binding-controls-2026-08-01"`

  - `"mid-conversation-system-clear-at-2026-08-21"`

  - `"compact-2026-09-04"`

  - `"inline-tools-2026-09-15"`

  - `"mcp-client-2026-09-15"`

  - `"ce-plugins-2026-09-01"`

  - `"spend-limit-reads-2026-09-26"`

  - `"telemetry-destinations-2026-08-11"`

  - `"webhooks-2026-10-07"`

  - `"admin-user-sign-out-2026-10-08"`

  - `"message-threads-2026-08-12"`

  - `"analytics-usage-cost-2026-08-24"`

  - `"experimental-claude-tag-2026-10-21"`

  - `"admin-ip-allowlist-2026-10-22"`

  - `"ce-claude-code-managed-settings-2026-10-06"`

  - `"ce-connectors-2026-09-16"`

  - `"ce-project-tags-2026-10-09"`

  - `"efs-2026-10-01"`

  - `"google-managed-data-controls-2026-09-01"`

  - `"mcp-client-2026-11-21"`

  - `"platform-efs-attestation-2026-11-05"`

  - `"resumption-2026-10-08"`

  - `"thinking-display-titles-2026-12-01"`

  - `"user-profiles-billing-2026-10-01"`

- `"anthropic-workspace-id": optional string`

  Optional header to select the Workspace for this request. The value is a Workspace ID (for example, `wrkspc_011CZkZaBF1tNoB5wlCeusgy`).

  Only needed for credentials that can act on more than one Workspace. A credential that belongs to a specific Workspace may omit it; if sent, it must match that Workspace.

#### Body parameters (form-data)

- `file: file`

  The file to upload. Only the final path component of the part's `filename` is kept; an absent or empty `filename` is replaced with `unnamed` plus the extension for the file's stored `mime_type`, when known.

  format: binary

- `expires_in_seconds: optional number`

  Seconds from upload until the file expires and its bytes become permanently unavailable. Must be between 3600 (one hour) and 7776000 (ninety days).

  minimum: 3600, maximum: 7776000

#### Returns

- `BetaFileMetadata object`

  - `type: "file"`

    Object type.

    For files, this is always `"file"`.

  - `id: string`

    Unique object identifier.

    The format and length of IDs may change over time.

  - `created_at: string`

    RFC 3339 datetime string representing when the file was created.

    format: date-time

  - `filename: string`

    Original filename of the uploaded file.

    minLength: 1, maxLength: 500

  - `mime_type: string`

    MIME type of the file.

    minLength: 1, maxLength: 255

  - `size_bytes: number`

    Size of the file in bytes.

    minimum: 0

  - `downloadable: optional boolean`

    Whether the file can be downloaded.

    default: false

  - `expires_at: optional string or null`

    RFC 3339 datetime string representing when the file will expire and become unavailable for download. Null if the file does not expire. For files uploaded with `expires_in_seconds`, this is the upload time plus that value.

    format: date-time

  - `scope: optional BetaFileScope or null`

    The scope of this file, indicating the context in which it was created (e.g., a session).

    - `type: "session"`

      The type of scope (e.g., `"session"`).

    - `id: string`

      The ID of the scoping resource (e.g., the session ID).

#### Errors

Any method can also return the general [HTTP errors](https://platform.claude.com/docs/en/api/errors?sdk=http).

Each code below is the value of `error.details.error_code` in the response body.

- `claude_code_key_creator_not_member` (HTTP status 400)

  The API key belongs to the Claude Code workspace, and the user who created it is no longer a member of the organization or of that workspace.

- `cmek_key_disabled` (HTTP status 400)

  The workspace's customer-managed encryption key is disabled or revoked. Re-enable the key, then retry.

- `cmek_key_network_blocked` (HTTP status 400)

  The key management service's network access controls blocked the request to the workspace's customer-managed encryption key. The key itself may be healthy.

- `organization_on_hold` (HTTP status 400)

  Anthropic has disabled the organization for trust and safety reasons. An organization disabled for any other reason, such as billing, does not get this code. `appeal_url`, when present, is where the organization can appeal.

- `storage_quota_exceeded` (HTTP status 400)

  The organization's file storage quota is exhausted. Delete files to free up space, then retry the upload.

#### Example

```bash
curl https://api.anthropic.com/v1/files \
    -H 'Content-Type: multipart/form-data' \
    -H 'anthropic-version: 2026-10-21' \
    -H "Authorization: Bearer $ANTHROPIC_API_KEY" \
    -F 'file=@/path/to/file'
```

##### Response (200)

```json
{
  "id": "file_011CNha8iCJcU1wXNR6q4V8w",
  "created_at": "2025-04-15T18:37:24.100435Z",
  "filename": "document.pdf",
  "mime_type": "application/pdf",
  "size_bytes": 102400,
  "type": "file",
  "downloadable": false,
  "expires_at": "2025-05-15T18:37:24.100435Z",
  "scope": {
    "id": "id",
    "type": "session"
  }
}
```

#### Example (Claude Platform on AWS)

```bash
curl https://aws-external-anthropic.$AWS_REGION.api.aws/v1/files \
    -H 'Content-Type: multipart/form-data' \
    -H 'anthropic-version: 2026-10-21' \
    -H "Authorization: Bearer $ANTHROPIC_AWS_API_KEY" \
    -H "anthropic-workspace-id: $ANTHROPIC_AWS_WORKSPACE_ID" \
    -F 'file=@/path/to/file'
```

#### Example (Google Cloud, Anthropic managed)

```bash
curl https://claude.googleapis.com/v1/projects/$ANTHROPIC_GOOGLE_CLOUD_PROJECT/locations/global/workspaces/$ANTHROPIC_GOOGLE_CLOUD_WORKSPACE_ID/invoke/v1/files \
    -H 'Content-Type: multipart/form-data' \
    -H 'anthropic-version: 2026-10-21' \
    -H "Authorization: Bearer $(gcloud auth application-default print-access-token)" \
    -F 'file=@/path/to/file'
```

#### Example (Microsoft Foundry)

```bash
curl https://$ANTHROPIC_FOUNDRY_RESOURCE.services.ai.azure.com/anthropic/v1/files \
    -H 'Content-Type: multipart/form-data' \
    -H 'anthropic-version: 2026-10-21' \
    -H "api-key: $ANTHROPIC_FOUNDRY_API_KEY" \
    -F 'file=@/path/to/file'
```

### List Files

**GET** `/v1/files`

List Files

#### Query parameters

- `"ids[]": optional array of string`

  Restrict the result set to Files whose `id` is in this list. At most 100 entries (after de-duplication). Mutually exclusive with `page` and `limit`. When supplied, the response is always a single page (`next_page` is null). IDs that do not resolve to a visible File — including deleted Files — are silently omitted.

- `limit: optional number`

  Number of items to return per page.

  Defaults to `20`. Ranges from `1` to `1000`.

  default: 20, minimum: 1, maximum: 1000

- `page: optional string`

  Opaque page cursor returned in a prior list response's `next_page`. Prefixed `page_`.

- `scope_id: optional string`

  Filter by scope ID. Only returns files associated with the specified scope (e.g., a session ID).

#### Headers

- `"anthropic-version": optional string`

  The version of the Claude API you want to use.

  Read more about versioning and our version history [here](https://platform.claude.com/docs/en/api/versioning?sdk=http).

- `"anthropic-beta": optional array of AnthropicBeta`

  Optional header to specify the beta version(s) you want to use.

  - `string`

  - `"computer-use-2024-10-22"`

  - `"computer-use-2025-01-24"`

  - `"output-128k-2025-02-19"`

  - `"mcp-client-2025-04-04"`

  - `"mcp-client-2025-11-20"`

  - `"dev-full-thinking-2025-05-14"`

  - `"interleaved-thinking-2025-05-14"`

  - `"code-execution-2025-05-22"`

  - `"context-1m-2025-08-07"`

  - `"context-management-2025-06-27"`

  - `"model-context-window-exceeded-2025-08-26"`

  - `"fast-mode-2026-02-01"`

  - `"output-300k-2026-03-24"`

  - `"user-profiles-2026-03-24"`

  - `"user-profiles-2026-08-18"`

  - `"user-profiles-2026-09-04"`

  - `"advisor-tool-2026-03-01"`

  - `"managed-agents-2026-04-01"`

  - `"dreaming-2026-04-21"`

  - `"thinking-token-count-2026-05-13"`

  - `"server-side-fallback-2026-06-01"`

  - `"server-side-fallback-2026-07-01"`

  - `"fallback-credit-2026-06-01"`

  - `"fallback-credit-2026-07-01"`

  - `"agent-memory-2026-07-22"`

  - `"mid-conversation-tool-changes-2026-07-01"`

  - `"compact-2026-01-12"`

  - `"computer-use-2025-11-24"`

  - `"mcp-tunnels-2026-06-22"`

  - `"structured-outputs-2025-11-13"`

  - `"task-budgets-2026-03-13"`

  - `"thinking-display-updates-2026-08-18"`

  - `"mid-conversation-output-config-2026-07-01"`

  - `"thinking-binding-controls-2026-08-01"`

  - `"mid-conversation-system-clear-at-2026-08-21"`

  - `"compact-2026-09-04"`

  - `"inline-tools-2026-09-15"`

  - `"mcp-client-2026-09-15"`

  - `"ce-plugins-2026-09-01"`

  - `"spend-limit-reads-2026-09-26"`

  - `"telemetry-destinations-2026-08-11"`

  - `"webhooks-2026-10-07"`

  - `"admin-user-sign-out-2026-10-08"`

  - `"message-threads-2026-08-12"`

  - `"analytics-usage-cost-2026-08-24"`

  - `"experimental-claude-tag-2026-10-21"`

  - `"admin-ip-allowlist-2026-10-22"`

  - `"ce-claude-code-managed-settings-2026-10-06"`

  - `"ce-connectors-2026-09-16"`

  - `"ce-project-tags-2026-10-09"`

  - `"efs-2026-10-01"`

  - `"google-managed-data-controls-2026-09-01"`

  - `"mcp-client-2026-11-21"`

  - `"platform-efs-attestation-2026-11-05"`

  - `"resumption-2026-10-08"`

  - `"thinking-display-titles-2026-12-01"`

  - `"user-profiles-billing-2026-10-01"`

- `"anthropic-workspace-id": optional string`

  Optional header to select the Workspace for this request. The value is a Workspace ID (for example, `wrkspc_011CZkZaBF1tNoB5wlCeusgy`).

  Only needed for credentials that can act on more than one Workspace. A credential that belongs to a specific Workspace may omit it; if sent, it must match that Workspace.

#### Returns

- `data: array of BetaFileMetadata`

  List of file metadata objects.

  - `type: "file"`

    Object type.

    For files, this is always `"file"`.

  - `id: string`

    Unique object identifier.

    The format and length of IDs may change over time.

  - `created_at: string`

    RFC 3339 datetime string representing when the file was created.

    format: date-time

  - `filename: string`

    Original filename of the uploaded file.

    minLength: 1, maxLength: 500

  - `mime_type: string`

    MIME type of the file.

    minLength: 1, maxLength: 255

  - `size_bytes: number`

    Size of the file in bytes.

    minimum: 0

  - `downloadable: optional boolean`

    Whether the file can be downloaded.

    default: false

  - `expires_at: optional string or null`

    RFC 3339 datetime string representing when the file will expire and become unavailable for download. Null if the file does not expire. For files uploaded with `expires_in_seconds`, this is the upload time plus that value.

    format: date-time

  - `scope: optional BetaFileScope or null`

    The scope of this file, indicating the context in which it was created (e.g., a session).

    - `type: "session"`

      The type of scope (e.g., `"session"`).

    - `id: string`

      The ID of the scoping resource (e.g., the session ID).

- `next_page: optional string or null`

  Opaque cursor for the next page. Supply as `?page=` to fetch the next page; null when there are no more results.

#### Errors

Any method can also return the general [HTTP errors](https://platform.claude.com/docs/en/api/errors?sdk=http).

Each code below is the value of `error.details.error_code` in the response body.

- `claude_code_key_creator_not_member` (HTTP status 400)

  The API key belongs to the Claude Code workspace, and the user who created it is no longer a member of the organization or of that workspace.

- `cmek_key_disabled` (HTTP status 400)

  The workspace's customer-managed encryption key is disabled or revoked. Re-enable the key, then retry.

- `cmek_key_network_blocked` (HTTP status 400)

  The key management service's network access controls blocked the request to the workspace's customer-managed encryption key. The key itself may be healthy.

- `organization_on_hold` (HTTP status 400)

  Anthropic has disabled the organization for trust and safety reasons. An organization disabled for any other reason, such as billing, does not get this code. `appeal_url`, when present, is where the organization can appeal.

#### Example

```bash
curl https://api.anthropic.com/v1/files \
    -H 'anthropic-version: 2026-10-21' \
    -H "Authorization: Bearer $ANTHROPIC_API_KEY"
```

##### Response (200)

```json
{
  "data": [
    {
      "id": "file_011CNha8iCJcU1wXNR6q4V8w",
      "created_at": "2025-04-15T18:37:24.100435Z",
      "filename": "document.pdf",
      "mime_type": "application/pdf",
      "size_bytes": 102400,
      "type": "file",
      "downloadable": false,
      "expires_at": "2025-05-15T18:37:24.100435Z",
      "scope": {
        "id": "id",
        "type": "session"
      }
    }
  ],
  "next_page": "next_page"
}
```

#### Example (Claude Platform on AWS)

```bash
curl https://aws-external-anthropic.$AWS_REGION.api.aws/v1/files \
    -H 'anthropic-version: 2026-10-21' \
    --aws-sigv4 "aws:amz:$AWS_REGION:aws-external-anthropic" \
    --user "$AWS_ACCESS_KEY_ID:$AWS_SECRET_ACCESS_KEY" \
    -H "x-amz-security-token: $AWS_SESSION_TOKEN" \
    -H "anthropic-workspace-id: $ANTHROPIC_AWS_WORKSPACE_ID"
```

#### Example (Google Cloud, Anthropic managed)

```bash
curl https://claude.googleapis.com/v1/projects/$ANTHROPIC_GOOGLE_CLOUD_PROJECT/locations/global/workspaces/$ANTHROPIC_GOOGLE_CLOUD_WORKSPACE_ID/invoke/v1/files \
    -H 'anthropic-version: 2026-10-21' \
    -H "Authorization: Bearer $(gcloud auth application-default print-access-token)"
```

#### Example (Microsoft Foundry)

```bash
curl https://$ANTHROPIC_FOUNDRY_RESOURCE.services.ai.azure.com/anthropic/v1/files \
    -H 'anthropic-version: 2026-10-21' \
    -H "api-key: $ANTHROPIC_FOUNDRY_API_KEY"
```

### Download File

**GET** `/v1/files/{file_id}/content`

Download File

#### Path parameters

- `file_id: string`

  ID of the File.

#### Headers

- `"anthropic-version": optional string`

  The version of the Claude API you want to use.

  Read more about versioning and our version history [here](https://platform.claude.com/docs/en/api/versioning?sdk=http).

- `"anthropic-beta": optional array of AnthropicBeta`

  Optional header to specify the beta version(s) you want to use.

  - `string`

  - `"computer-use-2024-10-22"`

  - `"computer-use-2025-01-24"`

  - `"output-128k-2025-02-19"`

  - `"mcp-client-2025-04-04"`

  - `"mcp-client-2025-11-20"`

  - `"dev-full-thinking-2025-05-14"`

  - `"interleaved-thinking-2025-05-14"`

  - `"code-execution-2025-05-22"`

  - `"context-1m-2025-08-07"`

  - `"context-management-2025-06-27"`

  - `"model-context-window-exceeded-2025-08-26"`

  - `"fast-mode-2026-02-01"`

  - `"output-300k-2026-03-24"`

  - `"user-profiles-2026-03-24"`

  - `"user-profiles-2026-08-18"`

  - `"user-profiles-2026-09-04"`

  - `"advisor-tool-2026-03-01"`

  - `"managed-agents-2026-04-01"`

  - `"dreaming-2026-04-21"`

  - `"thinking-token-count-2026-05-13"`

  - `"server-side-fallback-2026-06-01"`

  - `"server-side-fallback-2026-07-01"`

  - `"fallback-credit-2026-06-01"`

  - `"fallback-credit-2026-07-01"`

  - `"agent-memory-2026-07-22"`

  - `"mid-conversation-tool-changes-2026-07-01"`

  - `"compact-2026-01-12"`

  - `"computer-use-2025-11-24"`

  - `"mcp-tunnels-2026-06-22"`

  - `"structured-outputs-2025-11-13"`

  - `"task-budgets-2026-03-13"`

  - `"thinking-display-updates-2026-08-18"`

  - `"mid-conversation-output-config-2026-07-01"`

  - `"thinking-binding-controls-2026-08-01"`

  - `"mid-conversation-system-clear-at-2026-08-21"`

  - `"compact-2026-09-04"`

  - `"inline-tools-2026-09-15"`

  - `"mcp-client-2026-09-15"`

  - `"ce-plugins-2026-09-01"`

  - `"spend-limit-reads-2026-09-26"`

  - `"telemetry-destinations-2026-08-11"`

  - `"webhooks-2026-10-07"`

  - `"admin-user-sign-out-2026-10-08"`

  - `"message-threads-2026-08-12"`

  - `"analytics-usage-cost-2026-08-24"`

  - `"experimental-claude-tag-2026-10-21"`

  - `"admin-ip-allowlist-2026-10-22"`

  - `"ce-claude-code-managed-settings-2026-10-06"`

  - `"ce-connectors-2026-09-16"`

  - `"ce-project-tags-2026-10-09"`

  - `"efs-2026-10-01"`

  - `"google-managed-data-controls-2026-09-01"`

  - `"mcp-client-2026-11-21"`

  - `"platform-efs-attestation-2026-11-05"`

  - `"resumption-2026-10-08"`

  - `"thinking-display-titles-2026-12-01"`

  - `"user-profiles-billing-2026-10-01"`

- `"anthropic-workspace-id": optional string`

  Optional header to select the Workspace for this request. The value is a Workspace ID (for example, `wrkspc_011CZkZaBF1tNoB5wlCeusgy`).

  Only needed for credentials that can act on more than one Workspace. A credential that belongs to a specific Workspace may omit it; if sent, it must match that Workspace.

#### Errors

Any method can also return the general [HTTP errors](https://platform.claude.com/docs/en/api/errors?sdk=http).

Each code below is the value of `error.details.error_code` in the response body.

- `claude_code_key_creator_not_member` (HTTP status 400)

  The API key belongs to the Claude Code workspace, and the user who created it is no longer a member of the organization or of that workspace.

- `cmek_key_disabled` (HTTP status 400)

  The workspace's customer-managed encryption key is disabled or revoked. Re-enable the key, then retry.

- `cmek_key_network_blocked` (HTTP status 400)

  The key management service's network access controls blocked the request to the workspace's customer-managed encryption key. The key itself may be healthy.

- `file_not_downloadable` (HTTP status 400)

  The file has `downloadable: false`. Only files generated by a tool, such as the code execution tool, can be downloaded.

- `organization_on_hold` (HTTP status 400)

  Anthropic has disabled the organization for trust and safety reasons. An organization disabled for any other reason, such as billing, does not get this code. `appeal_url`, when present, is where the organization can appeal.

- `file_expired` (HTTP status 404)

  The file's `expires_at` has passed, so its content is no longer available.

#### Example

```bash
curl https://api.anthropic.com/v1/files/$FILE_ID/content \
    -H 'anthropic-version: 2026-10-21' \
    -H "Authorization: Bearer $ANTHROPIC_API_KEY"
```

#### Example (Claude Platform on AWS)

```bash
curl https://aws-external-anthropic.$AWS_REGION.api.aws/v1/files/$FILE_ID/content \
    -H 'anthropic-version: 2026-10-21' \
    --aws-sigv4 "aws:amz:$AWS_REGION:aws-external-anthropic" \
    --user "$AWS_ACCESS_KEY_ID:$AWS_SECRET_ACCESS_KEY" \
    -H "x-amz-security-token: $AWS_SESSION_TOKEN" \
    -H "anthropic-workspace-id: $ANTHROPIC_AWS_WORKSPACE_ID"
```

#### Example (Google Cloud, Anthropic managed)

```bash
curl https://claude.googleapis.com/v1/projects/$ANTHROPIC_GOOGLE_CLOUD_PROJECT/locations/global/workspaces/$ANTHROPIC_GOOGLE_CLOUD_WORKSPACE_ID/invoke/v1/files/$FILE_ID/content \
    -H 'anthropic-version: 2026-10-21' \
    -H "Authorization: Bearer $(gcloud auth application-default print-access-token)"
```

#### Example (Microsoft Foundry)

```bash
curl https://$ANTHROPIC_FOUNDRY_RESOURCE.services.ai.azure.com/anthropic/v1/files/$FILE_ID/content \
    -H 'anthropic-version: 2026-10-21' \
    -H "api-key: $ANTHROPIC_FOUNDRY_API_KEY"
```

### Get File Metadata

**GET** `/v1/files/{file_id}`

Get File Metadata

#### Path parameters

- `file_id: string`

  ID of the File.

#### Headers

- `"anthropic-version": optional string`

  The version of the Claude API you want to use.

  Read more about versioning and our version history [here](https://platform.claude.com/docs/en/api/versioning?sdk=http).

- `"anthropic-beta": optional array of AnthropicBeta`

  Optional header to specify the beta version(s) you want to use.

  - `string`

  - `"computer-use-2024-10-22"`

  - `"computer-use-2025-01-24"`

  - `"output-128k-2025-02-19"`

  - `"mcp-client-2025-04-04"`

  - `"mcp-client-2025-11-20"`

  - `"dev-full-thinking-2025-05-14"`

  - `"interleaved-thinking-2025-05-14"`

  - `"code-execution-2025-05-22"`

  - `"context-1m-2025-08-07"`

  - `"context-management-2025-06-27"`

  - `"model-context-window-exceeded-2025-08-26"`

  - `"fast-mode-2026-02-01"`

  - `"output-300k-2026-03-24"`

  - `"user-profiles-2026-03-24"`

  - `"user-profiles-2026-08-18"`

  - `"user-profiles-2026-09-04"`

  - `"advisor-tool-2026-03-01"`

  - `"managed-agents-2026-04-01"`

  - `"dreaming-2026-04-21"`

  - `"thinking-token-count-2026-05-13"`

  - `"server-side-fallback-2026-06-01"`

  - `"server-side-fallback-2026-07-01"`

  - `"fallback-credit-2026-06-01"`

  - `"fallback-credit-2026-07-01"`

  - `"agent-memory-2026-07-22"`

  - `"mid-conversation-tool-changes-2026-07-01"`

  - `"compact-2026-01-12"`

  - `"computer-use-2025-11-24"`

  - `"mcp-tunnels-2026-06-22"`

  - `"structured-outputs-2025-11-13"`

  - `"task-budgets-2026-03-13"`

  - `"thinking-display-updates-2026-08-18"`

  - `"mid-conversation-output-config-2026-07-01"`

  - `"thinking-binding-controls-2026-08-01"`

  - `"mid-conversation-system-clear-at-2026-08-21"`

  - `"compact-2026-09-04"`

  - `"inline-tools-2026-09-15"`

  - `"mcp-client-2026-09-15"`

  - `"ce-plugins-2026-09-01"`

  - `"spend-limit-reads-2026-09-26"`

  - `"telemetry-destinations-2026-08-11"`

  - `"webhooks-2026-10-07"`

  - `"admin-user-sign-out-2026-10-08"`

  - `"message-threads-2026-08-12"`

  - `"analytics-usage-cost-2026-08-24"`

  - `"experimental-claude-tag-2026-10-21"`

  - `"admin-ip-allowlist-2026-10-22"`

  - `"ce-claude-code-managed-settings-2026-10-06"`

  - `"ce-connectors-2026-09-16"`

  - `"ce-project-tags-2026-10-09"`

  - `"efs-2026-10-01"`

  - `"google-managed-data-controls-2026-09-01"`

  - `"mcp-client-2026-11-21"`

  - `"platform-efs-attestation-2026-11-05"`

  - `"resumption-2026-10-08"`

  - `"thinking-display-titles-2026-12-01"`

  - `"user-profiles-billing-2026-10-01"`

- `"anthropic-workspace-id": optional string`

  Optional header to select the Workspace for this request. The value is a Workspace ID (for example, `wrkspc_011CZkZaBF1tNoB5wlCeusgy`).

  Only needed for credentials that can act on more than one Workspace. A credential that belongs to a specific Workspace may omit it; if sent, it must match that Workspace.

#### Returns

- `BetaFileMetadata object`

  - `type: "file"`

    Object type.

    For files, this is always `"file"`.

  - `id: string`

    Unique object identifier.

    The format and length of IDs may change over time.

  - `created_at: string`

    RFC 3339 datetime string representing when the file was created.

    format: date-time

  - `filename: string`

    Original filename of the uploaded file.

    minLength: 1, maxLength: 500

  - `mime_type: string`

    MIME type of the file.

    minLength: 1, maxLength: 255

  - `size_bytes: number`

    Size of the file in bytes.

    minimum: 0

  - `downloadable: optional boolean`

    Whether the file can be downloaded.

    default: false

  - `expires_at: optional string or null`

    RFC 3339 datetime string representing when the file will expire and become unavailable for download. Null if the file does not expire. For files uploaded with `expires_in_seconds`, this is the upload time plus that value.

    format: date-time

  - `scope: optional BetaFileScope or null`

    The scope of this file, indicating the context in which it was created (e.g., a session).

    - `type: "session"`

      The type of scope (e.g., `"session"`).

    - `id: string`

      The ID of the scoping resource (e.g., the session ID).

#### Errors

Any method can also return the general [HTTP errors](https://platform.claude.com/docs/en/api/errors?sdk=http).

Each code below is the value of `error.details.error_code` in the response body.

- `claude_code_key_creator_not_member` (HTTP status 400)

  The API key belongs to the Claude Code workspace, and the user who created it is no longer a member of the organization or of that workspace.

- `cmek_key_disabled` (HTTP status 400)

  The workspace's customer-managed encryption key is disabled or revoked. Re-enable the key, then retry.

- `cmek_key_network_blocked` (HTTP status 400)

  The key management service's network access controls blocked the request to the workspace's customer-managed encryption key. The key itself may be healthy.

- `organization_on_hold` (HTTP status 400)

  Anthropic has disabled the organization for trust and safety reasons. An organization disabled for any other reason, such as billing, does not get this code. `appeal_url`, when present, is where the organization can appeal.

#### Example

```bash
curl https://api.anthropic.com/v1/files/$FILE_ID \
    -H 'anthropic-version: 2026-10-21' \
    -H "Authorization: Bearer $ANTHROPIC_API_KEY"
```

##### Response (200)

```json
{
  "id": "file_011CNha8iCJcU1wXNR6q4V8w",
  "created_at": "2025-04-15T18:37:24.100435Z",
  "filename": "document.pdf",
  "mime_type": "application/pdf",
  "size_bytes": 102400,
  "type": "file",
  "downloadable": false,
  "expires_at": "2025-05-15T18:37:24.100435Z",
  "scope": {
    "id": "id",
    "type": "session"
  }
}
```

#### Example (Claude Platform on AWS)

```bash
curl https://aws-external-anthropic.$AWS_REGION.api.aws/v1/files/$FILE_ID \
    -H 'anthropic-version: 2026-10-21' \
    --aws-sigv4 "aws:amz:$AWS_REGION:aws-external-anthropic" \
    --user "$AWS_ACCESS_KEY_ID:$AWS_SECRET_ACCESS_KEY" \
    -H "x-amz-security-token: $AWS_SESSION_TOKEN" \
    -H "anthropic-workspace-id: $ANTHROPIC_AWS_WORKSPACE_ID"
```

#### Example (Google Cloud, Anthropic managed)

```bash
curl https://claude.googleapis.com/v1/projects/$ANTHROPIC_GOOGLE_CLOUD_PROJECT/locations/global/workspaces/$ANTHROPIC_GOOGLE_CLOUD_WORKSPACE_ID/invoke/v1/files/$FILE_ID \
    -H 'anthropic-version: 2026-10-21' \
    -H "Authorization: Bearer $(gcloud auth application-default print-access-token)"
```

#### Example (Microsoft Foundry)

```bash
curl https://$ANTHROPIC_FOUNDRY_RESOURCE.services.ai.azure.com/anthropic/v1/files/$FILE_ID \
    -H 'anthropic-version: 2026-10-21' \
    -H "api-key: $ANTHROPIC_FOUNDRY_API_KEY"
```

### Delete File

**DELETE** `/v1/files/{file_id}`

Delete File

#### Path parameters

- `file_id: string`

  ID of the File.

#### Headers

- `"anthropic-version": optional string`

  The version of the Claude API you want to use.

  Read more about versioning and our version history [here](https://platform.claude.com/docs/en/api/versioning?sdk=http).

- `"anthropic-beta": optional array of AnthropicBeta`

  Optional header to specify the beta version(s) you want to use.

  - `string`

  - `"computer-use-2024-10-22"`

  - `"computer-use-2025-01-24"`

  - `"output-128k-2025-02-19"`

  - `"mcp-client-2025-04-04"`

  - `"mcp-client-2025-11-20"`

  - `"dev-full-thinking-2025-05-14"`

  - `"interleaved-thinking-2025-05-14"`

  - `"code-execution-2025-05-22"`

  - `"context-1m-2025-08-07"`

  - `"context-management-2025-06-27"`

  - `"model-context-window-exceeded-2025-08-26"`

  - `"fast-mode-2026-02-01"`

  - `"output-300k-2026-03-24"`

  - `"user-profiles-2026-03-24"`

  - `"user-profiles-2026-08-18"`

  - `"user-profiles-2026-09-04"`

  - `"advisor-tool-2026-03-01"`

  - `"managed-agents-2026-04-01"`

  - `"dreaming-2026-04-21"`

  - `"thinking-token-count-2026-05-13"`

  - `"server-side-fallback-2026-06-01"`

  - `"server-side-fallback-2026-07-01"`

  - `"fallback-credit-2026-06-01"`

  - `"fallback-credit-2026-07-01"`

  - `"agent-memory-2026-07-22"`

  - `"mid-conversation-tool-changes-2026-07-01"`

  - `"compact-2026-01-12"`

  - `"computer-use-2025-11-24"`

  - `"mcp-tunnels-2026-06-22"`

  - `"structured-outputs-2025-11-13"`

  - `"task-budgets-2026-03-13"`

  - `"thinking-display-updates-2026-08-18"`

  - `"mid-conversation-output-config-2026-07-01"`

  - `"thinking-binding-controls-2026-08-01"`

  - `"mid-conversation-system-clear-at-2026-08-21"`

  - `"compact-2026-09-04"`

  - `"inline-tools-2026-09-15"`

  - `"mcp-client-2026-09-15"`

  - `"ce-plugins-2026-09-01"`

  - `"spend-limit-reads-2026-09-26"`

  - `"telemetry-destinations-2026-08-11"`

  - `"webhooks-2026-10-07"`

  - `"admin-user-sign-out-2026-10-08"`

  - `"message-threads-2026-08-12"`

  - `"analytics-usage-cost-2026-08-24"`

  - `"experimental-claude-tag-2026-10-21"`

  - `"admin-ip-allowlist-2026-10-22"`

  - `"ce-claude-code-managed-settings-2026-10-06"`

  - `"ce-connectors-2026-09-16"`

  - `"ce-project-tags-2026-10-09"`

  - `"efs-2026-10-01"`

  - `"google-managed-data-controls-2026-09-01"`

  - `"mcp-client-2026-11-21"`

  - `"platform-efs-attestation-2026-11-05"`

  - `"resumption-2026-10-08"`

  - `"thinking-display-titles-2026-12-01"`

  - `"user-profiles-billing-2026-10-01"`

- `"anthropic-workspace-id": optional string`

  Optional header to select the Workspace for this request. The value is a Workspace ID (for example, `wrkspc_011CZkZaBF1tNoB5wlCeusgy`).

  Only needed for credentials that can act on more than one Workspace. A credential that belongs to a specific Workspace may omit it; if sent, it must match that Workspace.

#### Returns

- `BetaDeletedFile object`

  - `type: optional "file_deleted"`

    Deleted object type.

    For file deletion, this is always `"file_deleted"`.

    default: file_deleted

  - `id: string`

    ID of the deleted file.

#### Errors

Any method can also return the general [HTTP errors](https://platform.claude.com/docs/en/api/errors?sdk=http).

Each code below is the value of `error.details.error_code` in the response body.

- `claude_code_key_creator_not_member` (HTTP status 400)

  The API key belongs to the Claude Code workspace, and the user who created it is no longer a member of the organization or of that workspace.

- `cmek_key_disabled` (HTTP status 400)

  The workspace's customer-managed encryption key is disabled or revoked. Re-enable the key, then retry.

- `cmek_key_network_blocked` (HTTP status 400)

  The key management service's network access controls blocked the request to the workspace's customer-managed encryption key. The key itself may be healthy.

- `organization_on_hold` (HTTP status 400)

  Anthropic has disabled the organization for trust and safety reasons. An organization disabled for any other reason, such as billing, does not get this code. `appeal_url`, when present, is where the organization can appeal.

#### Example

```bash
curl https://api.anthropic.com/v1/files/$FILE_ID \
    -X DELETE \
    -H 'anthropic-version: 2026-10-21' \
    -H "Authorization: Bearer $ANTHROPIC_API_KEY"
```

##### Response (200)

```json
{
  "id": "file_011CNha8iCJcU1wXNR6q4V8w",
  "type": "file_deleted"
}
```

#### Example (Claude Platform on AWS)

```bash
curl https://aws-external-anthropic.$AWS_REGION.api.aws/v1/files/$FILE_ID \
    -X DELETE \
    -H 'anthropic-version: 2026-10-21' \
    --aws-sigv4 "aws:amz:$AWS_REGION:aws-external-anthropic" \
    --user "$AWS_ACCESS_KEY_ID:$AWS_SECRET_ACCESS_KEY" \
    -H "x-amz-security-token: $AWS_SESSION_TOKEN" \
    -H "anthropic-workspace-id: $ANTHROPIC_AWS_WORKSPACE_ID"
```

#### Example (Google Cloud, Anthropic managed)

```bash
curl https://claude.googleapis.com/v1/projects/$ANTHROPIC_GOOGLE_CLOUD_PROJECT/locations/global/workspaces/$ANTHROPIC_GOOGLE_CLOUD_WORKSPACE_ID/invoke/v1/files/$FILE_ID \
    -X DELETE \
    -H 'anthropic-version: 2026-10-21' \
    -H "Authorization: Bearer $(gcloud auth application-default print-access-token)"
```

#### Example (Microsoft Foundry)

```bash
curl https://$ANTHROPIC_FOUNDRY_RESOURCE.services.ai.azure.com/anthropic/v1/files/$FILE_ID \
    -X DELETE \
    -H 'anthropic-version: 2026-10-21' \
    -H "api-key: $ANTHROPIC_FOUNDRY_API_KEY"
```

## Beta › Skills

### Create Skill

**POST** `/v1/skills`

Create Skill

#### Headers

- `"anthropic-version": optional string`

  The version of the Claude API you want to use.

  Read more about versioning and our version history [here](https://platform.claude.com/docs/en/api/versioning?sdk=http).

- `"anthropic-beta": optional array of AnthropicBeta`

  Optional header to specify the beta version(s) you want to use.

  - `string`

  - `"computer-use-2024-10-22"`

  - `"computer-use-2025-01-24"`

  - `"output-128k-2025-02-19"`

  - `"mcp-client-2025-04-04"`

  - `"mcp-client-2025-11-20"`

  - `"dev-full-thinking-2025-05-14"`

  - `"interleaved-thinking-2025-05-14"`

  - `"code-execution-2025-05-22"`

  - `"context-1m-2025-08-07"`

  - `"context-management-2025-06-27"`

  - `"model-context-window-exceeded-2025-08-26"`

  - `"fast-mode-2026-02-01"`

  - `"output-300k-2026-03-24"`

  - `"user-profiles-2026-03-24"`

  - `"user-profiles-2026-08-18"`

  - `"user-profiles-2026-09-04"`

  - `"advisor-tool-2026-03-01"`

  - `"managed-agents-2026-04-01"`

  - `"dreaming-2026-04-21"`

  - `"thinking-token-count-2026-05-13"`

  - `"server-side-fallback-2026-06-01"`

  - `"server-side-fallback-2026-07-01"`

  - `"fallback-credit-2026-06-01"`

  - `"fallback-credit-2026-07-01"`

  - `"agent-memory-2026-07-22"`

  - `"mid-conversation-tool-changes-2026-07-01"`

  - `"compact-2026-01-12"`

  - `"computer-use-2025-11-24"`

  - `"mcp-tunnels-2026-06-22"`

  - `"structured-outputs-2025-11-13"`

  - `"task-budgets-2026-03-13"`

  - `"thinking-display-updates-2026-08-18"`

  - `"mid-conversation-output-config-2026-07-01"`

  - `"thinking-binding-controls-2026-08-01"`

  - `"mid-conversation-system-clear-at-2026-08-21"`

  - `"compact-2026-09-04"`

  - `"inline-tools-2026-09-15"`

  - `"mcp-client-2026-09-15"`

  - `"ce-plugins-2026-09-01"`

  - `"spend-limit-reads-2026-09-26"`

  - `"telemetry-destinations-2026-08-11"`

  - `"webhooks-2026-10-07"`

  - `"admin-user-sign-out-2026-10-08"`

  - `"message-threads-2026-08-12"`

  - `"analytics-usage-cost-2026-08-24"`

  - `"experimental-claude-tag-2026-10-21"`

  - `"admin-ip-allowlist-2026-10-22"`

  - `"ce-claude-code-managed-settings-2026-10-06"`

  - `"ce-connectors-2026-09-16"`

  - `"ce-project-tags-2026-10-09"`

  - `"efs-2026-10-01"`

  - `"google-managed-data-controls-2026-09-01"`

  - `"mcp-client-2026-11-21"`

  - `"platform-efs-attestation-2026-11-05"`

  - `"resumption-2026-10-08"`

  - `"thinking-display-titles-2026-12-01"`

  - `"user-profiles-billing-2026-10-01"`

- `"anthropic-workspace-id": optional string`

  Optional header to select the Workspace for this request. The value is a Workspace ID (for example, `wrkspc_011CZkZaBF1tNoB5wlCeusgy`).

  Only needed for credentials that can act on more than one Workspace. A credential that belongs to a specific Workspace may omit it; if sent, it must match that Workspace.

#### Body parameters (form-data)

- `"files[]": array of file`

  Files to upload for the skill.

  All files must be in the same top-level directory and must include a SKILL.md file at the root of that directory.

- `display_name: optional string or null`

  Human-readable, single-line label for the Skill. Maximum 255 characters.
  Always set: derived from the SKILL.md frontmatter `name` when omitted at
  creation. Not unique.

#### Returns

- `BetaSkill object`

  - `type: "skill"`

    Object type.

    For Skills, this is always `"skill"`.

    default: skill

  - `id: string`

    Unique identifier for the skill.

    The format and length of IDs may change over time.

  - `created_at: string`

    ISO 8601 timestamp of when the skill was created.

    format: date-time

  - `display_name: string`

    Human-readable, single-line label for the Skill. Maximum 255 characters.
    Always set: derived from the SKILL.md frontmatter `name` when omitted at
    creation. Not unique.

  - `latest_version_id: string`

    ID of the newest Skill Version — what `latest` references resolve to. Always set: a Skill holds at least one version.

  - `source: BetaSkillSource`

    Where the Skill comes from.

    Possible values:

    * `"custom"`: authored by the platform user; private to their workspace
    * `"anthropic"`: published by Anthropic; shared and read-only
    * `"anthropic_example"`: Anthropic-published sample Skill
    * `"plugin"`: resolved from an installed plugin

    - `type: "custom" or "anthropic" or "anthropic_example" or "plugin"`

      Where the Skill comes from.

      Possible values:

      * `"custom"`: authored by the platform user; private to their workspace
      * `"anthropic"`: published by Anthropic; shared and read-only
      * `"anthropic_example"`: Anthropic-published sample Skill
      * `"plugin"`: resolved from an installed plugin

      - `"custom"`

      - `"anthropic"`

      - `"anthropic_example"`

      - `"plugin"`

  - `updated_at: string`

    ISO 8601 timestamp of when the skill was last updated.

    format: date-time

#### Errors

Any method can also return the general [HTTP errors](https://platform.claude.com/docs/en/api/errors?sdk=http).

Each code below is the value of `error.details.error_code` in the response body.

- `claude_code_key_creator_not_member` (HTTP status 400)

  The API key belongs to the Claude Code workspace, and the user who created it is no longer a member of the organization or of that workspace.

- `cmek_key_disabled` (HTTP status 400)

  The workspace's customer-managed encryption key is disabled or revoked. Re-enable the key, then retry.

- `cmek_key_network_blocked` (HTTP status 400)

  The key management service's network access controls blocked the request to the workspace's customer-managed encryption key. The key itself may be healthy.

- `organization_on_hold` (HTTP status 400)

  Anthropic has disabled the organization for trust and safety reasons. An organization disabled for any other reason, such as billing, does not get this code. `appeal_url`, when present, is where the organization can appeal.

- `storage_quota_exceeded` (HTTP status 400)

  The organization's file storage quota is exhausted. Delete files to free up space, then retry the upload.

- `cmek_context_unavailable` (HTTP status 503)

  The workspace's encryption settings could not be read, so the request was refused. Retry in a few minutes.

#### Example

```bash
curl https://api.anthropic.com/v1/skills \
    -H 'Content-Type: multipart/form-data' \
    -H 'anthropic-version: 2026-10-21' \
    -H "Authorization: Bearer $ANTHROPIC_API_KEY" \
    -F 'files[]=@/path/to/file'
```

##### Response (200)

```json
{
  "id": "skill_01JAbcdefghijklmnopqrstuvw",
  "created_at": "2024-10-30T23:58:27.427722Z",
  "display_name": "display_name",
  "latest_version_id": "latest_version_id",
  "source": {
    "type": "custom"
  },
  "type": "skill",
  "updated_at": "2024-10-30T23:58:27.427722Z"
}
```

#### Example (Claude Platform on AWS)

```bash
curl https://aws-external-anthropic.$AWS_REGION.api.aws/v1/skills \
    -H 'Content-Type: multipart/form-data' \
    -H 'anthropic-version: 2026-10-21' \
    -H "Authorization: Bearer $ANTHROPIC_AWS_API_KEY" \
    -H "anthropic-workspace-id: $ANTHROPIC_AWS_WORKSPACE_ID" \
    -F 'files[]=@/path/to/file'
```

#### Example (Google Cloud, Anthropic managed)

```bash
curl https://claude.googleapis.com/v1/projects/$ANTHROPIC_GOOGLE_CLOUD_PROJECT/locations/global/workspaces/$ANTHROPIC_GOOGLE_CLOUD_WORKSPACE_ID/invoke/v1/skills \
    -H 'Content-Type: multipart/form-data' \
    -H 'anthropic-version: 2026-10-21' \
    -H "Authorization: Bearer $(gcloud auth application-default print-access-token)" \
    -F 'files[]=@/path/to/file'
```

#### Example (Microsoft Foundry)

```bash
curl https://$ANTHROPIC_FOUNDRY_RESOURCE.services.ai.azure.com/anthropic/v1/skills \
    -H 'Content-Type: multipart/form-data' \
    -H 'anthropic-version: 2026-10-21' \
    -H "api-key: $ANTHROPIC_FOUNDRY_API_KEY" \
    -F 'files[]=@/path/to/file'
```

### List Skills

**GET** `/v1/skills`

List Skills

#### Query parameters

- `limit: optional number`

  Number of results to return per page.

  Ranges from `1` to `1000`. Defaults to `20`.

  default: 20, minimum: 1, maximum: 1000

- `page: optional string`

  Pagination token for fetching a specific page of results.

  Pass the value from a previous response's `next_page` field to get the next page of results.

- `source: optional string`

  Filter skills by source.

  If provided, only skills from the specified source will be returned:

  * `"custom"`: only return user-created skills
  * `"anthropic"`: only return Anthropic-created skills

#### Headers

- `"anthropic-version": optional string`

  The version of the Claude API you want to use.

  Read more about versioning and our version history [here](https://platform.claude.com/docs/en/api/versioning?sdk=http).

- `"anthropic-beta": optional array of AnthropicBeta`

  Optional header to specify the beta version(s) you want to use.

  - `string`

  - `"computer-use-2024-10-22"`

  - `"computer-use-2025-01-24"`

  - `"output-128k-2025-02-19"`

  - `"mcp-client-2025-04-04"`

  - `"mcp-client-2025-11-20"`

  - `"dev-full-thinking-2025-05-14"`

  - `"interleaved-thinking-2025-05-14"`

  - `"code-execution-2025-05-22"`

  - `"context-1m-2025-08-07"`

  - `"context-management-2025-06-27"`

  - `"model-context-window-exceeded-2025-08-26"`

  - `"fast-mode-2026-02-01"`

  - `"output-300k-2026-03-24"`

  - `"user-profiles-2026-03-24"`

  - `"user-profiles-2026-08-18"`

  - `"user-profiles-2026-09-04"`

  - `"advisor-tool-2026-03-01"`

  - `"managed-agents-2026-04-01"`

  - `"dreaming-2026-04-21"`

  - `"thinking-token-count-2026-05-13"`

  - `"server-side-fallback-2026-06-01"`

  - `"server-side-fallback-2026-07-01"`

  - `"fallback-credit-2026-06-01"`

  - `"fallback-credit-2026-07-01"`

  - `"agent-memory-2026-07-22"`

  - `"mid-conversation-tool-changes-2026-07-01"`

  - `"compact-2026-01-12"`

  - `"computer-use-2025-11-24"`

  - `"mcp-tunnels-2026-06-22"`

  - `"structured-outputs-2025-11-13"`

  - `"task-budgets-2026-03-13"`

  - `"thinking-display-updates-2026-08-18"`

  - `"mid-conversation-output-config-2026-07-01"`

  - `"thinking-binding-controls-2026-08-01"`

  - `"mid-conversation-system-clear-at-2026-08-21"`

  - `"compact-2026-09-04"`

  - `"inline-tools-2026-09-15"`

  - `"mcp-client-2026-09-15"`

  - `"ce-plugins-2026-09-01"`

  - `"spend-limit-reads-2026-09-26"`

  - `"telemetry-destinations-2026-08-11"`

  - `"webhooks-2026-10-07"`

  - `"admin-user-sign-out-2026-10-08"`

  - `"message-threads-2026-08-12"`

  - `"analytics-usage-cost-2026-08-24"`

  - `"experimental-claude-tag-2026-10-21"`

  - `"admin-ip-allowlist-2026-10-22"`

  - `"ce-claude-code-managed-settings-2026-10-06"`

  - `"ce-connectors-2026-09-16"`

  - `"ce-project-tags-2026-10-09"`

  - `"efs-2026-10-01"`

  - `"google-managed-data-controls-2026-09-01"`

  - `"mcp-client-2026-11-21"`

  - `"platform-efs-attestation-2026-11-05"`

  - `"resumption-2026-10-08"`

  - `"thinking-display-titles-2026-12-01"`

  - `"user-profiles-billing-2026-10-01"`

- `"anthropic-workspace-id": optional string`

  Optional header to select the Workspace for this request. The value is a Workspace ID (for example, `wrkspc_011CZkZaBF1tNoB5wlCeusgy`).

  Only needed for credentials that can act on more than one Workspace. A credential that belongs to a specific Workspace may omit it; if sent, it must match that Workspace.

#### Returns

- `data: array of BetaSkill`

  List of skills.

  - `type: "skill"`

    Object type.

    For Skills, this is always `"skill"`.

    default: skill

  - `id: string`

    Unique identifier for the skill.

    The format and length of IDs may change over time.

  - `created_at: string`

    ISO 8601 timestamp of when the skill was created.

    format: date-time

  - `display_name: string`

    Human-readable, single-line label for the Skill. Maximum 255 characters.
    Always set: derived from the SKILL.md frontmatter `name` when omitted at
    creation. Not unique.

  - `latest_version_id: string`

    ID of the newest Skill Version — what `latest` references resolve to. Always set: a Skill holds at least one version.

  - `source: BetaSkillSource`

    Where the Skill comes from.

    Possible values:

    * `"custom"`: authored by the platform user; private to their workspace
    * `"anthropic"`: published by Anthropic; shared and read-only
    * `"anthropic_example"`: Anthropic-published sample Skill
    * `"plugin"`: resolved from an installed plugin

    - `type: "custom" or "anthropic" or "anthropic_example" or "plugin"`

      Where the Skill comes from.

      Possible values:

      * `"custom"`: authored by the platform user; private to their workspace
      * `"anthropic"`: published by Anthropic; shared and read-only
      * `"anthropic_example"`: Anthropic-published sample Skill
      * `"plugin"`: resolved from an installed plugin

      - `"custom"`

      - `"anthropic"`

      - `"anthropic_example"`

      - `"plugin"`

  - `updated_at: string`

    ISO 8601 timestamp of when the skill was last updated.

    format: date-time

- `next_page: string or null`

  Token for fetching the next page of results.

  If `null`, there are no more results available. Pass this value to the `page` parameter in the next request to get the next page.

#### Errors

Any method can also return the general [HTTP errors](https://platform.claude.com/docs/en/api/errors?sdk=http).

Each code below is the value of `error.details.error_code` in the response body.

- `claude_code_key_creator_not_member` (HTTP status 400)

  The API key belongs to the Claude Code workspace, and the user who created it is no longer a member of the organization or of that workspace.

- `organization_on_hold` (HTTP status 400)

  Anthropic has disabled the organization for trust and safety reasons. An organization disabled for any other reason, such as billing, does not get this code. `appeal_url`, when present, is where the organization can appeal.

#### Example

```bash
curl https://api.anthropic.com/v1/skills \
    -H 'anthropic-version: 2026-10-21' \
    -H "Authorization: Bearer $ANTHROPIC_API_KEY"
```

##### Response (200)

```json
{
  "data": [
    {
      "id": "skill_01JAbcdefghijklmnopqrstuvw",
      "created_at": "2024-10-30T23:58:27.427722Z",
      "display_name": "display_name",
      "latest_version_id": "latest_version_id",
      "source": {
        "type": "custom"
      },
      "type": "skill",
      "updated_at": "2024-10-30T23:58:27.427722Z"
    }
  ],
  "next_page": "next_page"
}
```

#### Example (Claude Platform on AWS)

```bash
curl https://aws-external-anthropic.$AWS_REGION.api.aws/v1/skills \
    -H 'anthropic-version: 2026-10-21' \
    --aws-sigv4 "aws:amz:$AWS_REGION:aws-external-anthropic" \
    --user "$AWS_ACCESS_KEY_ID:$AWS_SECRET_ACCESS_KEY" \
    -H "x-amz-security-token: $AWS_SESSION_TOKEN" \
    -H "anthropic-workspace-id: $ANTHROPIC_AWS_WORKSPACE_ID"
```

#### Example (Google Cloud, Anthropic managed)

```bash
curl https://claude.googleapis.com/v1/projects/$ANTHROPIC_GOOGLE_CLOUD_PROJECT/locations/global/workspaces/$ANTHROPIC_GOOGLE_CLOUD_WORKSPACE_ID/invoke/v1/skills \
    -H 'anthropic-version: 2026-10-21' \
    -H "Authorization: Bearer $(gcloud auth application-default print-access-token)"
```

#### Example (Microsoft Foundry)

```bash
curl https://$ANTHROPIC_FOUNDRY_RESOURCE.services.ai.azure.com/anthropic/v1/skills \
    -H 'anthropic-version: 2026-10-21' \
    -H "api-key: $ANTHROPIC_FOUNDRY_API_KEY"
```

### Get Skill

**GET** `/v1/skills/{skill_id}`

Get Skill

#### Path parameters

- `skill_id: string`

  Unique identifier for the skill.

  The format and length of IDs may change over time.

#### Headers

- `"anthropic-version": optional string`

  The version of the Claude API you want to use.

  Read more about versioning and our version history [here](https://platform.claude.com/docs/en/api/versioning?sdk=http).

- `"anthropic-beta": optional array of AnthropicBeta`

  Optional header to specify the beta version(s) you want to use.

  - `string`

  - `"computer-use-2024-10-22"`

  - `"computer-use-2025-01-24"`

  - `"output-128k-2025-02-19"`

  - `"mcp-client-2025-04-04"`

  - `"mcp-client-2025-11-20"`

  - `"dev-full-thinking-2025-05-14"`

  - `"interleaved-thinking-2025-05-14"`

  - `"code-execution-2025-05-22"`

  - `"context-1m-2025-08-07"`

  - `"context-management-2025-06-27"`

  - `"model-context-window-exceeded-2025-08-26"`

  - `"fast-mode-2026-02-01"`

  - `"output-300k-2026-03-24"`

  - `"user-profiles-2026-03-24"`

  - `"user-profiles-2026-08-18"`

  - `"user-profiles-2026-09-04"`

  - `"advisor-tool-2026-03-01"`

  - `"managed-agents-2026-04-01"`

  - `"dreaming-2026-04-21"`

  - `"thinking-token-count-2026-05-13"`

  - `"server-side-fallback-2026-06-01"`

  - `"server-side-fallback-2026-07-01"`

  - `"fallback-credit-2026-06-01"`

  - `"fallback-credit-2026-07-01"`

  - `"agent-memory-2026-07-22"`

  - `"mid-conversation-tool-changes-2026-07-01"`

  - `"compact-2026-01-12"`

  - `"computer-use-2025-11-24"`

  - `"mcp-tunnels-2026-06-22"`

  - `"structured-outputs-2025-11-13"`

  - `"task-budgets-2026-03-13"`

  - `"thinking-display-updates-2026-08-18"`

  - `"mid-conversation-output-config-2026-07-01"`

  - `"thinking-binding-controls-2026-08-01"`

  - `"mid-conversation-system-clear-at-2026-08-21"`

  - `"compact-2026-09-04"`

  - `"inline-tools-2026-09-15"`

  - `"mcp-client-2026-09-15"`

  - `"ce-plugins-2026-09-01"`

  - `"spend-limit-reads-2026-09-26"`

  - `"telemetry-destinations-2026-08-11"`

  - `"webhooks-2026-10-07"`

  - `"admin-user-sign-out-2026-10-08"`

  - `"message-threads-2026-08-12"`

  - `"analytics-usage-cost-2026-08-24"`

  - `"experimental-claude-tag-2026-10-21"`

  - `"admin-ip-allowlist-2026-10-22"`

  - `"ce-claude-code-managed-settings-2026-10-06"`

  - `"ce-connectors-2026-09-16"`

  - `"ce-project-tags-2026-10-09"`

  - `"efs-2026-10-01"`

  - `"google-managed-data-controls-2026-09-01"`

  - `"mcp-client-2026-11-21"`

  - `"platform-efs-attestation-2026-11-05"`

  - `"resumption-2026-10-08"`

  - `"thinking-display-titles-2026-12-01"`

  - `"user-profiles-billing-2026-10-01"`

- `"anthropic-workspace-id": optional string`

  Optional header to select the Workspace for this request. The value is a Workspace ID (for example, `wrkspc_011CZkZaBF1tNoB5wlCeusgy`).

  Only needed for credentials that can act on more than one Workspace. A credential that belongs to a specific Workspace may omit it; if sent, it must match that Workspace.

#### Returns

- `BetaSkill object`

  - `type: "skill"`

    Object type.

    For Skills, this is always `"skill"`.

    default: skill

  - `id: string`

    Unique identifier for the skill.

    The format and length of IDs may change over time.

  - `created_at: string`

    ISO 8601 timestamp of when the skill was created.

    format: date-time

  - `display_name: string`

    Human-readable, single-line label for the Skill. Maximum 255 characters.
    Always set: derived from the SKILL.md frontmatter `name` when omitted at
    creation. Not unique.

  - `latest_version_id: string`

    ID of the newest Skill Version — what `latest` references resolve to. Always set: a Skill holds at least one version.

  - `source: BetaSkillSource`

    Where the Skill comes from.

    Possible values:

    * `"custom"`: authored by the platform user; private to their workspace
    * `"anthropic"`: published by Anthropic; shared and read-only
    * `"anthropic_example"`: Anthropic-published sample Skill
    * `"plugin"`: resolved from an installed plugin

    - `type: "custom" or "anthropic" or "anthropic_example" or "plugin"`

      Where the Skill comes from.

      Possible values:

      * `"custom"`: authored by the platform user; private to their workspace
      * `"anthropic"`: published by Anthropic; shared and read-only
      * `"anthropic_example"`: Anthropic-published sample Skill
      * `"plugin"`: resolved from an installed plugin

      - `"custom"`

      - `"anthropic"`

      - `"anthropic_example"`

      - `"plugin"`

  - `updated_at: string`

    ISO 8601 timestamp of when the skill was last updated.

    format: date-time

#### Errors

Any method can also return the general [HTTP errors](https://platform.claude.com/docs/en/api/errors?sdk=http).

Each code below is the value of `error.details.error_code` in the response body.

- `claude_code_key_creator_not_member` (HTTP status 400)

  The API key belongs to the Claude Code workspace, and the user who created it is no longer a member of the organization or of that workspace.

- `organization_on_hold` (HTTP status 400)

  Anthropic has disabled the organization for trust and safety reasons. An organization disabled for any other reason, such as billing, does not get this code. `appeal_url`, when present, is where the organization can appeal.

#### Example

```bash
curl https://api.anthropic.com/v1/skills/$SKILL_ID \
    -H 'anthropic-version: 2026-10-21' \
    -H "Authorization: Bearer $ANTHROPIC_API_KEY"
```

##### Response (200)

```json
{
  "id": "skill_01JAbcdefghijklmnopqrstuvw",
  "created_at": "2024-10-30T23:58:27.427722Z",
  "display_name": "display_name",
  "latest_version_id": "latest_version_id",
  "source": {
    "type": "custom"
  },
  "type": "skill",
  "updated_at": "2024-10-30T23:58:27.427722Z"
}
```

#### Example (Claude Platform on AWS)

```bash
curl https://aws-external-anthropic.$AWS_REGION.api.aws/v1/skills/$SKILL_ID \
    -H 'anthropic-version: 2026-10-21' \
    --aws-sigv4 "aws:amz:$AWS_REGION:aws-external-anthropic" \
    --user "$AWS_ACCESS_KEY_ID:$AWS_SECRET_ACCESS_KEY" \
    -H "x-amz-security-token: $AWS_SESSION_TOKEN" \
    -H "anthropic-workspace-id: $ANTHROPIC_AWS_WORKSPACE_ID"
```

#### Example (Google Cloud, Anthropic managed)

```bash
curl https://claude.googleapis.com/v1/projects/$ANTHROPIC_GOOGLE_CLOUD_PROJECT/locations/global/workspaces/$ANTHROPIC_GOOGLE_CLOUD_WORKSPACE_ID/invoke/v1/skills/$SKILL_ID \
    -H 'anthropic-version: 2026-10-21' \
    -H "Authorization: Bearer $(gcloud auth application-default print-access-token)"
```

#### Example (Microsoft Foundry)

```bash
curl https://$ANTHROPIC_FOUNDRY_RESOURCE.services.ai.azure.com/anthropic/v1/skills/$SKILL_ID \
    -H 'anthropic-version: 2026-10-21' \
    -H "api-key: $ANTHROPIC_FOUNDRY_API_KEY"
```

### Delete Skill

**DELETE** `/v1/skills/{skill_id}`

Delete Skill

#### Path parameters

- `skill_id: string`

  Unique identifier for the skill.

  The format and length of IDs may change over time.

#### Headers

- `"anthropic-version": optional string`

  The version of the Claude API you want to use.

  Read more about versioning and our version history [here](https://platform.claude.com/docs/en/api/versioning?sdk=http).

- `"anthropic-beta": optional array of AnthropicBeta`

  Optional header to specify the beta version(s) you want to use.

  - `string`

  - `"computer-use-2024-10-22"`

  - `"computer-use-2025-01-24"`

  - `"output-128k-2025-02-19"`

  - `"mcp-client-2025-04-04"`

  - `"mcp-client-2025-11-20"`

  - `"dev-full-thinking-2025-05-14"`

  - `"interleaved-thinking-2025-05-14"`

  - `"code-execution-2025-05-22"`

  - `"context-1m-2025-08-07"`

  - `"context-management-2025-06-27"`

  - `"model-context-window-exceeded-2025-08-26"`

  - `"fast-mode-2026-02-01"`

  - `"output-300k-2026-03-24"`

  - `"user-profiles-2026-03-24"`

  - `"user-profiles-2026-08-18"`

  - `"user-profiles-2026-09-04"`

  - `"advisor-tool-2026-03-01"`

  - `"managed-agents-2026-04-01"`

  - `"dreaming-2026-04-21"`

  - `"thinking-token-count-2026-05-13"`

  - `"server-side-fallback-2026-06-01"`

  - `"server-side-fallback-2026-07-01"`

  - `"fallback-credit-2026-06-01"`

  - `"fallback-credit-2026-07-01"`

  - `"agent-memory-2026-07-22"`

  - `"mid-conversation-tool-changes-2026-07-01"`

  - `"compact-2026-01-12"`

  - `"computer-use-2025-11-24"`

  - `"mcp-tunnels-2026-06-22"`

  - `"structured-outputs-2025-11-13"`

  - `"task-budgets-2026-03-13"`

  - `"thinking-display-updates-2026-08-18"`

  - `"mid-conversation-output-config-2026-07-01"`

  - `"thinking-binding-controls-2026-08-01"`

  - `"mid-conversation-system-clear-at-2026-08-21"`

  - `"compact-2026-09-04"`

  - `"inline-tools-2026-09-15"`

  - `"mcp-client-2026-09-15"`

  - `"ce-plugins-2026-09-01"`

  - `"spend-limit-reads-2026-09-26"`

  - `"telemetry-destinations-2026-08-11"`

  - `"webhooks-2026-10-07"`

  - `"admin-user-sign-out-2026-10-08"`

  - `"message-threads-2026-08-12"`

  - `"analytics-usage-cost-2026-08-24"`

  - `"experimental-claude-tag-2026-10-21"`

  - `"admin-ip-allowlist-2026-10-22"`

  - `"ce-claude-code-managed-settings-2026-10-06"`

  - `"ce-connectors-2026-09-16"`

  - `"ce-project-tags-2026-10-09"`

  - `"efs-2026-10-01"`

  - `"google-managed-data-controls-2026-09-01"`

  - `"mcp-client-2026-11-21"`

  - `"platform-efs-attestation-2026-11-05"`

  - `"resumption-2026-10-08"`

  - `"thinking-display-titles-2026-12-01"`

  - `"user-profiles-billing-2026-10-01"`

- `"anthropic-workspace-id": optional string`

  Optional header to select the Workspace for this request. The value is a Workspace ID (for example, `wrkspc_011CZkZaBF1tNoB5wlCeusgy`).

  Only needed for credentials that can act on more than one Workspace. A credential that belongs to a specific Workspace may omit it; if sent, it must match that Workspace.

#### Returns

- `BetaDeletedSkill object`

  - `type: "skill_deleted"`

    Deleted object type.

    For Skills, this is always `"skill_deleted"`.

    default: skill_deleted

  - `skill_id: string`

    ID of the deleted Skill.

  - `id: string`

    **Deprecated**: Use `skill_id` instead; `id` always has the same value.

    Unique identifier for the skill.

    The format and length of IDs may change over time.

#### Errors

Any method can also return the general [HTTP errors](https://platform.claude.com/docs/en/api/errors?sdk=http).

Each code below is the value of `error.details.error_code` in the response body.

- `claude_code_key_creator_not_member` (HTTP status 400)

  The API key belongs to the Claude Code workspace, and the user who created it is no longer a member of the organization or of that workspace.

- `organization_on_hold` (HTTP status 400)

  Anthropic has disabled the organization for trust and safety reasons. An organization disabled for any other reason, such as billing, does not get this code. `appeal_url`, when present, is where the organization can appeal.

#### Example

```bash
curl https://api.anthropic.com/v1/skills/$SKILL_ID \
    -X DELETE \
    -H 'anthropic-version: 2026-10-21' \
    -H "Authorization: Bearer $ANTHROPIC_API_KEY"
```

##### Response (200)

```json
{
  "id": "skill_01JAbcdefghijklmnopqrstuvw",
  "skill_id": "skill_01JAbcdefghijklmnopqrstuvw",
  "type": "skill_deleted"
}
```

#### Example (Claude Platform on AWS)

```bash
curl https://aws-external-anthropic.$AWS_REGION.api.aws/v1/skills/$SKILL_ID \
    -X DELETE \
    -H 'anthropic-version: 2026-10-21' \
    --aws-sigv4 "aws:amz:$AWS_REGION:aws-external-anthropic" \
    --user "$AWS_ACCESS_KEY_ID:$AWS_SECRET_ACCESS_KEY" \
    -H "x-amz-security-token: $AWS_SESSION_TOKEN" \
    -H "anthropic-workspace-id: $ANTHROPIC_AWS_WORKSPACE_ID"
```

#### Example (Google Cloud, Anthropic managed)

```bash
curl https://claude.googleapis.com/v1/projects/$ANTHROPIC_GOOGLE_CLOUD_PROJECT/locations/global/workspaces/$ANTHROPIC_GOOGLE_CLOUD_WORKSPACE_ID/invoke/v1/skills/$SKILL_ID \
    -X DELETE \
    -H 'anthropic-version: 2026-10-21' \
    -H "Authorization: Bearer $(gcloud auth application-default print-access-token)"
```

#### Example (Microsoft Foundry)

```bash
curl https://$ANTHROPIC_FOUNDRY_RESOURCE.services.ai.azure.com/anthropic/v1/skills/$SKILL_ID \
    -X DELETE \
    -H 'anthropic-version: 2026-10-21' \
    -H "api-key: $ANTHROPIC_FOUNDRY_API_KEY"
```

## Beta › Skills › Versions

### Create Skill Version

**POST** `/v1/skills/{skill_id}/versions`

Create Skill Version

#### Path parameters

- `skill_id: string`

  Unique identifier for the skill.

  The format and length of IDs may change over time.

#### Headers

- `"anthropic-version": optional string`

  The version of the Claude API you want to use.

  Read more about versioning and our version history [here](https://platform.claude.com/docs/en/api/versioning?sdk=http).

- `"anthropic-beta": optional array of AnthropicBeta`

  Optional header to specify the beta version(s) you want to use.

  - `string`

  - `"computer-use-2024-10-22"`

  - `"computer-use-2025-01-24"`

  - `"output-128k-2025-02-19"`

  - `"mcp-client-2025-04-04"`

  - `"mcp-client-2025-11-20"`

  - `"dev-full-thinking-2025-05-14"`

  - `"interleaved-thinking-2025-05-14"`

  - `"code-execution-2025-05-22"`

  - `"context-1m-2025-08-07"`

  - `"context-management-2025-06-27"`

  - `"model-context-window-exceeded-2025-08-26"`

  - `"fast-mode-2026-02-01"`

  - `"output-300k-2026-03-24"`

  - `"user-profiles-2026-03-24"`

  - `"user-profiles-2026-08-18"`

  - `"user-profiles-2026-09-04"`

  - `"advisor-tool-2026-03-01"`

  - `"managed-agents-2026-04-01"`

  - `"dreaming-2026-04-21"`

  - `"thinking-token-count-2026-05-13"`

  - `"server-side-fallback-2026-06-01"`

  - `"server-side-fallback-2026-07-01"`

  - `"fallback-credit-2026-06-01"`

  - `"fallback-credit-2026-07-01"`

  - `"agent-memory-2026-07-22"`

  - `"mid-conversation-tool-changes-2026-07-01"`

  - `"compact-2026-01-12"`

  - `"computer-use-2025-11-24"`

  - `"mcp-tunnels-2026-06-22"`

  - `"structured-outputs-2025-11-13"`

  - `"task-budgets-2026-03-13"`

  - `"thinking-display-updates-2026-08-18"`

  - `"mid-conversation-output-config-2026-07-01"`

  - `"thinking-binding-controls-2026-08-01"`

  - `"mid-conversation-system-clear-at-2026-08-21"`

  - `"compact-2026-09-04"`

  - `"inline-tools-2026-09-15"`

  - `"mcp-client-2026-09-15"`

  - `"ce-plugins-2026-09-01"`

  - `"spend-limit-reads-2026-09-26"`

  - `"telemetry-destinations-2026-08-11"`

  - `"webhooks-2026-10-07"`

  - `"admin-user-sign-out-2026-10-08"`

  - `"message-threads-2026-08-12"`

  - `"analytics-usage-cost-2026-08-24"`

  - `"experimental-claude-tag-2026-10-21"`

  - `"admin-ip-allowlist-2026-10-22"`

  - `"ce-claude-code-managed-settings-2026-10-06"`

  - `"ce-connectors-2026-09-16"`

  - `"ce-project-tags-2026-10-09"`

  - `"efs-2026-10-01"`

  - `"google-managed-data-controls-2026-09-01"`

  - `"mcp-client-2026-11-21"`

  - `"platform-efs-attestation-2026-11-05"`

  - `"resumption-2026-10-08"`

  - `"thinking-display-titles-2026-12-01"`

  - `"user-profiles-billing-2026-10-01"`

- `"anthropic-workspace-id": optional string`

  Optional header to select the Workspace for this request. The value is a Workspace ID (for example, `wrkspc_011CZkZaBF1tNoB5wlCeusgy`).

  Only needed for credentials that can act on more than one Workspace. A credential that belongs to a specific Workspace may omit it; if sent, it must match that Workspace.

#### Body parameters (form-data)

- `"files[]": array of file`

  Files to upload for the skill.

  All files must be in the same top-level directory and must include a SKILL.md file at the root of that directory.

#### Returns

- `BetaSkillVersion object`

  - `type: "skill_version"`

    Object type.

    For Skill Versions, this is always `"skill_version"`.

    default: skill_version

  - `id: string`

    Unique identifier for this Skill Version. The id addresses the version in
    paths and pins it in references.

  - `created_at: string`

    ISO 8601 timestamp of when the skill was created.

    format: date-time

  - `description: string`

    Description of the skill version.

    This is extracted from the SKILL.md file in the skill upload.

  - `name: string`

    The Skill's immutable kebab-case slug, set at creation from the first
    upload's SKILL.md frontmatter `name` (or its enclosing directory). Every
    later upload must resolve to the same value. Also the top-level directory
    of the Skill's mounted files and the base name of a downloaded archive.

  - `skill_id: string`

    Unique identifier for the skill.

    The format and length of IDs may change over time.

#### Errors

Any method can also return the general [HTTP errors](https://platform.claude.com/docs/en/api/errors?sdk=http).

Each code below is the value of `error.details.error_code` in the response body.

- `claude_code_key_creator_not_member` (HTTP status 400)

  The API key belongs to the Claude Code workspace, and the user who created it is no longer a member of the organization or of that workspace.

- `cmek_key_disabled` (HTTP status 400)

  The workspace's customer-managed encryption key is disabled or revoked. Re-enable the key, then retry.

- `cmek_key_network_blocked` (HTTP status 400)

  The key management service's network access controls blocked the request to the workspace's customer-managed encryption key. The key itself may be healthy.

- `organization_on_hold` (HTTP status 400)

  Anthropic has disabled the organization for trust and safety reasons. An organization disabled for any other reason, such as billing, does not get this code. `appeal_url`, when present, is where the organization can appeal.

- `storage_quota_exceeded` (HTTP status 400)

  The organization's file storage quota is exhausted. Delete files to free up space, then retry the upload.

- `cmek_context_unavailable` (HTTP status 503)

  The workspace's encryption settings could not be read, so the request was refused. Retry in a few minutes.

#### Example

```bash
curl https://api.anthropic.com/v1/skills/$SKILL_ID/versions \
    -H 'Content-Type: multipart/form-data' \
    -H 'anthropic-version: 2026-10-21' \
    -H "Authorization: Bearer $ANTHROPIC_API_KEY" \
    -F 'files[]=@/path/to/file'
```

##### Response (200)

```json
{
  "id": "id",
  "created_at": "2024-10-30T23:58:27.427722Z",
  "description": "description",
  "name": "name",
  "skill_id": "skill_01JAbcdefghijklmnopqrstuvw",
  "type": "skill_version"
}
```

#### Example (Claude Platform on AWS)

```bash
curl https://aws-external-anthropic.$AWS_REGION.api.aws/v1/skills/$SKILL_ID/versions \
    -H 'Content-Type: multipart/form-data' \
    -H 'anthropic-version: 2026-10-21' \
    -H "Authorization: Bearer $ANTHROPIC_AWS_API_KEY" \
    -H "anthropic-workspace-id: $ANTHROPIC_AWS_WORKSPACE_ID" \
    -F 'files[]=@/path/to/file'
```

#### Example (Google Cloud, Anthropic managed)

```bash
curl https://claude.googleapis.com/v1/projects/$ANTHROPIC_GOOGLE_CLOUD_PROJECT/locations/global/workspaces/$ANTHROPIC_GOOGLE_CLOUD_WORKSPACE_ID/invoke/v1/skills/$SKILL_ID/versions \
    -H 'Content-Type: multipart/form-data' \
    -H 'anthropic-version: 2026-10-21' \
    -H "Authorization: Bearer $(gcloud auth application-default print-access-token)" \
    -F 'files[]=@/path/to/file'
```

#### Example (Microsoft Foundry)

```bash
curl https://$ANTHROPIC_FOUNDRY_RESOURCE.services.ai.azure.com/anthropic/v1/skills/$SKILL_ID/versions \
    -H 'Content-Type: multipart/form-data' \
    -H 'anthropic-version: 2026-10-21' \
    -H "api-key: $ANTHROPIC_FOUNDRY_API_KEY" \
    -F 'files[]=@/path/to/file'
```

### List Skill Versions

**GET** `/v1/skills/{skill_id}/versions`

List Skill Versions

#### Path parameters

- `skill_id: string`

  Unique identifier for the skill.

  The format and length of IDs may change over time.

#### Query parameters

- `limit: optional number`

  Number of results to return per page.

  Ranges from `1` to `1000`. Defaults to `20`.

  default: 20, minimum: 1, maximum: 1000

- `page: optional string`

  Optionally set to the `next_page` token from the previous response.

#### Headers

- `"anthropic-version": optional string`

  The version of the Claude API you want to use.

  Read more about versioning and our version history [here](https://platform.claude.com/docs/en/api/versioning?sdk=http).

- `"anthropic-beta": optional array of AnthropicBeta`

  Optional header to specify the beta version(s) you want to use.

  - `string`

  - `"computer-use-2024-10-22"`

  - `"computer-use-2025-01-24"`

  - `"output-128k-2025-02-19"`

  - `"mcp-client-2025-04-04"`

  - `"mcp-client-2025-11-20"`

  - `"dev-full-thinking-2025-05-14"`

  - `"interleaved-thinking-2025-05-14"`

  - `"code-execution-2025-05-22"`

  - `"context-1m-2025-08-07"`

  - `"context-management-2025-06-27"`

  - `"model-context-window-exceeded-2025-08-26"`

  - `"fast-mode-2026-02-01"`

  - `"output-300k-2026-03-24"`

  - `"user-profiles-2026-03-24"`

  - `"user-profiles-2026-08-18"`

  - `"user-profiles-2026-09-04"`

  - `"advisor-tool-2026-03-01"`

  - `"managed-agents-2026-04-01"`

  - `"dreaming-2026-04-21"`

  - `"thinking-token-count-2026-05-13"`

  - `"server-side-fallback-2026-06-01"`

  - `"server-side-fallback-2026-07-01"`

  - `"fallback-credit-2026-06-01"`

  - `"fallback-credit-2026-07-01"`

  - `"agent-memory-2026-07-22"`

  - `"mid-conversation-tool-changes-2026-07-01"`

  - `"compact-2026-01-12"`

  - `"computer-use-2025-11-24"`

  - `"mcp-tunnels-2026-06-22"`

  - `"structured-outputs-2025-11-13"`

  - `"task-budgets-2026-03-13"`

  - `"thinking-display-updates-2026-08-18"`

  - `"mid-conversation-output-config-2026-07-01"`

  - `"thinking-binding-controls-2026-08-01"`

  - `"mid-conversation-system-clear-at-2026-08-21"`

  - `"compact-2026-09-04"`

  - `"inline-tools-2026-09-15"`

  - `"mcp-client-2026-09-15"`

  - `"ce-plugins-2026-09-01"`

  - `"spend-limit-reads-2026-09-26"`

  - `"telemetry-destinations-2026-08-11"`

  - `"webhooks-2026-10-07"`

  - `"admin-user-sign-out-2026-10-08"`

  - `"message-threads-2026-08-12"`

  - `"analytics-usage-cost-2026-08-24"`

  - `"experimental-claude-tag-2026-10-21"`

  - `"admin-ip-allowlist-2026-10-22"`

  - `"ce-claude-code-managed-settings-2026-10-06"`

  - `"ce-connectors-2026-09-16"`

  - `"ce-project-tags-2026-10-09"`

  - `"efs-2026-10-01"`

  - `"google-managed-data-controls-2026-09-01"`

  - `"mcp-client-2026-11-21"`

  - `"platform-efs-attestation-2026-11-05"`

  - `"resumption-2026-10-08"`

  - `"thinking-display-titles-2026-12-01"`

  - `"user-profiles-billing-2026-10-01"`

- `"anthropic-workspace-id": optional string`

  Optional header to select the Workspace for this request. The value is a Workspace ID (for example, `wrkspc_011CZkZaBF1tNoB5wlCeusgy`).

  Only needed for credentials that can act on more than one Workspace. A credential that belongs to a specific Workspace may omit it; if sent, it must match that Workspace.

#### Returns

- `data: array of BetaSkillVersion`

  List of skills.

  - `type: "skill_version"`

    Object type.

    For Skill Versions, this is always `"skill_version"`.

    default: skill_version

  - `id: string`

    Unique identifier for this Skill Version. The id addresses the version in
    paths and pins it in references.

  - `created_at: string`

    ISO 8601 timestamp of when the skill was created.

    format: date-time

  - `description: string`

    Description of the skill version.

    This is extracted from the SKILL.md file in the skill upload.

  - `name: string`

    The Skill's immutable kebab-case slug, set at creation from the first
    upload's SKILL.md frontmatter `name` (or its enclosing directory). Every
    later upload must resolve to the same value. Also the top-level directory
    of the Skill's mounted files and the base name of a downloaded archive.

  - `skill_id: string`

    Unique identifier for the skill.

    The format and length of IDs may change over time.

- `next_page: string or null`

  Token for fetching the next page of results.

  If `null`, there are no more results available. Pass this value to the `page` parameter in the next request to get the next page.

#### Errors

Any method can also return the general [HTTP errors](https://platform.claude.com/docs/en/api/errors?sdk=http).

Each code below is the value of `error.details.error_code` in the response body.

- `claude_code_key_creator_not_member` (HTTP status 400)

  The API key belongs to the Claude Code workspace, and the user who created it is no longer a member of the organization or of that workspace.

- `organization_on_hold` (HTTP status 400)

  Anthropic has disabled the organization for trust and safety reasons. An organization disabled for any other reason, such as billing, does not get this code. `appeal_url`, when present, is where the organization can appeal.

#### Example

```bash
curl https://api.anthropic.com/v1/skills/$SKILL_ID/versions \
    -H 'anthropic-version: 2026-10-21' \
    -H "Authorization: Bearer $ANTHROPIC_API_KEY"
```

##### Response (200)

```json
{
  "data": [
    {
      "id": "id",
      "created_at": "2024-10-30T23:58:27.427722Z",
      "description": "description",
      "name": "name",
      "skill_id": "skill_01JAbcdefghijklmnopqrstuvw",
      "type": "skill_version"
    }
  ],
  "next_page": "next_page"
}
```

#### Example (Claude Platform on AWS)

```bash
curl https://aws-external-anthropic.$AWS_REGION.api.aws/v1/skills/$SKILL_ID/versions \
    -H 'anthropic-version: 2026-10-21' \
    --aws-sigv4 "aws:amz:$AWS_REGION:aws-external-anthropic" \
    --user "$AWS_ACCESS_KEY_ID:$AWS_SECRET_ACCESS_KEY" \
    -H "x-amz-security-token: $AWS_SESSION_TOKEN" \
    -H "anthropic-workspace-id: $ANTHROPIC_AWS_WORKSPACE_ID"
```

#### Example (Google Cloud, Anthropic managed)

```bash
curl https://claude.googleapis.com/v1/projects/$ANTHROPIC_GOOGLE_CLOUD_PROJECT/locations/global/workspaces/$ANTHROPIC_GOOGLE_CLOUD_WORKSPACE_ID/invoke/v1/skills/$SKILL_ID/versions \
    -H 'anthropic-version: 2026-10-21' \
    -H "Authorization: Bearer $(gcloud auth application-default print-access-token)"
```

#### Example (Microsoft Foundry)

```bash
curl https://$ANTHROPIC_FOUNDRY_RESOURCE.services.ai.azure.com/anthropic/v1/skills/$SKILL_ID/versions \
    -H 'anthropic-version: 2026-10-21' \
    -H "api-key: $ANTHROPIC_FOUNDRY_API_KEY"
```

### Download Skill Version Content

**GET** `/v1/skills/{skill_id}/versions/{version}/content`

Download a skill version's content as a zip archive.

#### Path parameters

- `skill_id: string`

  Unique identifier for the skill.

  The format and length of IDs may change over time.

- `version: string`

  Identifies the skill version by its version ID.

  Requests carrying the `skills-2025-10-02` beta header address versions by their Unix epoch timestamp instead (e.g., "1759178010641129").

#### Headers

- `"anthropic-version": optional string`

  The version of the Claude API you want to use.

  Read more about versioning and our version history [here](https://platform.claude.com/docs/en/api/versioning?sdk=http).

- `"anthropic-beta": optional array of AnthropicBeta`

  Optional header to specify the beta version(s) you want to use.

  - `string`

  - `"computer-use-2024-10-22"`

  - `"computer-use-2025-01-24"`

  - `"output-128k-2025-02-19"`

  - `"mcp-client-2025-04-04"`

  - `"mcp-client-2025-11-20"`

  - `"dev-full-thinking-2025-05-14"`

  - `"interleaved-thinking-2025-05-14"`

  - `"code-execution-2025-05-22"`

  - `"context-1m-2025-08-07"`

  - `"context-management-2025-06-27"`

  - `"model-context-window-exceeded-2025-08-26"`

  - `"fast-mode-2026-02-01"`

  - `"output-300k-2026-03-24"`

  - `"user-profiles-2026-03-24"`

  - `"user-profiles-2026-08-18"`

  - `"user-profiles-2026-09-04"`

  - `"advisor-tool-2026-03-01"`

  - `"managed-agents-2026-04-01"`

  - `"dreaming-2026-04-21"`

  - `"thinking-token-count-2026-05-13"`

  - `"server-side-fallback-2026-06-01"`

  - `"server-side-fallback-2026-07-01"`

  - `"fallback-credit-2026-06-01"`

  - `"fallback-credit-2026-07-01"`

  - `"agent-memory-2026-07-22"`

  - `"mid-conversation-tool-changes-2026-07-01"`

  - `"compact-2026-01-12"`

  - `"computer-use-2025-11-24"`

  - `"mcp-tunnels-2026-06-22"`

  - `"structured-outputs-2025-11-13"`

  - `"task-budgets-2026-03-13"`

  - `"thinking-display-updates-2026-08-18"`

  - `"mid-conversation-output-config-2026-07-01"`

  - `"thinking-binding-controls-2026-08-01"`

  - `"mid-conversation-system-clear-at-2026-08-21"`

  - `"compact-2026-09-04"`

  - `"inline-tools-2026-09-15"`

  - `"mcp-client-2026-09-15"`

  - `"ce-plugins-2026-09-01"`

  - `"spend-limit-reads-2026-09-26"`

  - `"telemetry-destinations-2026-08-11"`

  - `"webhooks-2026-10-07"`

  - `"admin-user-sign-out-2026-10-08"`

  - `"message-threads-2026-08-12"`

  - `"analytics-usage-cost-2026-08-24"`

  - `"experimental-claude-tag-2026-10-21"`

  - `"admin-ip-allowlist-2026-10-22"`

  - `"ce-claude-code-managed-settings-2026-10-06"`

  - `"ce-connectors-2026-09-16"`

  - `"ce-project-tags-2026-10-09"`

  - `"efs-2026-10-01"`

  - `"google-managed-data-controls-2026-09-01"`

  - `"mcp-client-2026-11-21"`

  - `"platform-efs-attestation-2026-11-05"`

  - `"resumption-2026-10-08"`

  - `"thinking-display-titles-2026-12-01"`

  - `"user-profiles-billing-2026-10-01"`

- `"anthropic-workspace-id": optional string`

  Optional header to select the Workspace for this request. The value is a Workspace ID (for example, `wrkspc_011CZkZaBF1tNoB5wlCeusgy`).

  Only needed for credentials that can act on more than one Workspace. A credential that belongs to a specific Workspace may omit it; if sent, it must match that Workspace.

#### Example

```bash
curl https://api.anthropic.com/v1/skills/$SKILL_ID/versions/$VERSION/content \
    -H 'anthropic-version: 2026-10-21' \
    -H "Authorization: Bearer $ANTHROPIC_API_KEY"
```

#### Example (Claude Platform on AWS)

```bash
curl https://aws-external-anthropic.$AWS_REGION.api.aws/v1/skills/$SKILL_ID/versions/$VERSION/content \
    -H 'anthropic-version: 2026-10-21' \
    --aws-sigv4 "aws:amz:$AWS_REGION:aws-external-anthropic" \
    --user "$AWS_ACCESS_KEY_ID:$AWS_SECRET_ACCESS_KEY" \
    -H "x-amz-security-token: $AWS_SESSION_TOKEN" \
    -H "anthropic-workspace-id: $ANTHROPIC_AWS_WORKSPACE_ID"
```

#### Example (Google Cloud, Anthropic managed)

```bash
curl https://claude.googleapis.com/v1/projects/$ANTHROPIC_GOOGLE_CLOUD_PROJECT/locations/global/workspaces/$ANTHROPIC_GOOGLE_CLOUD_WORKSPACE_ID/invoke/v1/skills/$SKILL_ID/versions/$VERSION/content \
    -H 'anthropic-version: 2026-10-21' \
    -H "Authorization: Bearer $(gcloud auth application-default print-access-token)"
```

#### Example (Microsoft Foundry)

```bash
curl https://$ANTHROPIC_FOUNDRY_RESOURCE.services.ai.azure.com/anthropic/v1/skills/$SKILL_ID/versions/$VERSION/content \
    -H 'anthropic-version: 2026-10-21' \
    -H "api-key: $ANTHROPIC_FOUNDRY_API_KEY"
```

### Get Skill Version

**GET** `/v1/skills/{skill_id}/versions/{version}`

Get Skill Version

#### Path parameters

- `skill_id: string`

  Unique identifier for the skill.

  The format and length of IDs may change over time.

- `version: string`

  Identifies the skill version: a version ID, or the literal `latest` for the skill's most recent version.

  Requests carrying the `skills-2025-10-02` beta header address versions by their Unix epoch timestamp instead (e.g., "1759178010641129").

#### Headers

- `"anthropic-version": optional string`

  The version of the Claude API you want to use.

  Read more about versioning and our version history [here](https://platform.claude.com/docs/en/api/versioning?sdk=http).

- `"anthropic-beta": optional array of AnthropicBeta`

  Optional header to specify the beta version(s) you want to use.

  - `string`

  - `"computer-use-2024-10-22"`

  - `"computer-use-2025-01-24"`

  - `"output-128k-2025-02-19"`

  - `"mcp-client-2025-04-04"`

  - `"mcp-client-2025-11-20"`

  - `"dev-full-thinking-2025-05-14"`

  - `"interleaved-thinking-2025-05-14"`

  - `"code-execution-2025-05-22"`

  - `"context-1m-2025-08-07"`

  - `"context-management-2025-06-27"`

  - `"model-context-window-exceeded-2025-08-26"`

  - `"fast-mode-2026-02-01"`

  - `"output-300k-2026-03-24"`

  - `"user-profiles-2026-03-24"`

  - `"user-profiles-2026-08-18"`

  - `"user-profiles-2026-09-04"`

  - `"advisor-tool-2026-03-01"`

  - `"managed-agents-2026-04-01"`

  - `"dreaming-2026-04-21"`

  - `"thinking-token-count-2026-05-13"`

  - `"server-side-fallback-2026-06-01"`

  - `"server-side-fallback-2026-07-01"`

  - `"fallback-credit-2026-06-01"`

  - `"fallback-credit-2026-07-01"`

  - `"agent-memory-2026-07-22"`

  - `"mid-conversation-tool-changes-2026-07-01"`

  - `"compact-2026-01-12"`

  - `"computer-use-2025-11-24"`

  - `"mcp-tunnels-2026-06-22"`

  - `"structured-outputs-2025-11-13"`

  - `"task-budgets-2026-03-13"`

  - `"thinking-display-updates-2026-08-18"`

  - `"mid-conversation-output-config-2026-07-01"`

  - `"thinking-binding-controls-2026-08-01"`

  - `"mid-conversation-system-clear-at-2026-08-21"`

  - `"compact-2026-09-04"`

  - `"inline-tools-2026-09-15"`

  - `"mcp-client-2026-09-15"`

  - `"ce-plugins-2026-09-01"`

  - `"spend-limit-reads-2026-09-26"`

  - `"telemetry-destinations-2026-08-11"`

  - `"webhooks-2026-10-07"`

  - `"admin-user-sign-out-2026-10-08"`

  - `"message-threads-2026-08-12"`

  - `"analytics-usage-cost-2026-08-24"`

  - `"experimental-claude-tag-2026-10-21"`

  - `"admin-ip-allowlist-2026-10-22"`

  - `"ce-claude-code-managed-settings-2026-10-06"`

  - `"ce-connectors-2026-09-16"`

  - `"ce-project-tags-2026-10-09"`

  - `"efs-2026-10-01"`

  - `"google-managed-data-controls-2026-09-01"`

  - `"mcp-client-2026-11-21"`

  - `"platform-efs-attestation-2026-11-05"`

  - `"resumption-2026-10-08"`

  - `"thinking-display-titles-2026-12-01"`

  - `"user-profiles-billing-2026-10-01"`

- `"anthropic-workspace-id": optional string`

  Optional header to select the Workspace for this request. The value is a Workspace ID (for example, `wrkspc_011CZkZaBF1tNoB5wlCeusgy`).

  Only needed for credentials that can act on more than one Workspace. A credential that belongs to a specific Workspace may omit it; if sent, it must match that Workspace.

#### Returns

- `BetaSkillVersion object`

  - `type: "skill_version"`

    Object type.

    For Skill Versions, this is always `"skill_version"`.

    default: skill_version

  - `id: string`

    Unique identifier for this Skill Version. The id addresses the version in
    paths and pins it in references.

  - `created_at: string`

    ISO 8601 timestamp of when the skill was created.

    format: date-time

  - `description: string`

    Description of the skill version.

    This is extracted from the SKILL.md file in the skill upload.

  - `name: string`

    The Skill's immutable kebab-case slug, set at creation from the first
    upload's SKILL.md frontmatter `name` (or its enclosing directory). Every
    later upload must resolve to the same value. Also the top-level directory
    of the Skill's mounted files and the base name of a downloaded archive.

  - `skill_id: string`

    Unique identifier for the skill.

    The format and length of IDs may change over time.

#### Errors

Any method can also return the general [HTTP errors](https://platform.claude.com/docs/en/api/errors?sdk=http).

Each code below is the value of `error.details.error_code` in the response body.

- `claude_code_key_creator_not_member` (HTTP status 400)

  The API key belongs to the Claude Code workspace, and the user who created it is no longer a member of the organization or of that workspace.

- `organization_on_hold` (HTTP status 400)

  Anthropic has disabled the organization for trust and safety reasons. An organization disabled for any other reason, such as billing, does not get this code. `appeal_url`, when present, is where the organization can appeal.

#### Example

```bash
curl https://api.anthropic.com/v1/skills/$SKILL_ID/versions/$VERSION \
    -H 'anthropic-version: 2026-10-21' \
    -H "Authorization: Bearer $ANTHROPIC_API_KEY"
```

##### Response (200)

```json
{
  "id": "id",
  "created_at": "2024-10-30T23:58:27.427722Z",
  "description": "description",
  "name": "name",
  "skill_id": "skill_01JAbcdefghijklmnopqrstuvw",
  "type": "skill_version"
}
```

#### Example (Claude Platform on AWS)

```bash
curl https://aws-external-anthropic.$AWS_REGION.api.aws/v1/skills/$SKILL_ID/versions/$VERSION \
    -H 'anthropic-version: 2026-10-21' \
    --aws-sigv4 "aws:amz:$AWS_REGION:aws-external-anthropic" \
    --user "$AWS_ACCESS_KEY_ID:$AWS_SECRET_ACCESS_KEY" \
    -H "x-amz-security-token: $AWS_SESSION_TOKEN" \
    -H "anthropic-workspace-id: $ANTHROPIC_AWS_WORKSPACE_ID"
```

#### Example (Google Cloud, Anthropic managed)

```bash
curl https://claude.googleapis.com/v1/projects/$ANTHROPIC_GOOGLE_CLOUD_PROJECT/locations/global/workspaces/$ANTHROPIC_GOOGLE_CLOUD_WORKSPACE_ID/invoke/v1/skills/$SKILL_ID/versions/$VERSION \
    -H 'anthropic-version: 2026-10-21' \
    -H "Authorization: Bearer $(gcloud auth application-default print-access-token)"
```

#### Example (Microsoft Foundry)

```bash
curl https://$ANTHROPIC_FOUNDRY_RESOURCE.services.ai.azure.com/anthropic/v1/skills/$SKILL_ID/versions/$VERSION \
    -H 'anthropic-version: 2026-10-21' \
    -H "api-key: $ANTHROPIC_FOUNDRY_API_KEY"
```

### Delete Skill Version

**DELETE** `/v1/skills/{skill_id}/versions/{version}`

Delete Skill Version

#### Path parameters

- `skill_id: string`

  Unique identifier for the skill.

  The format and length of IDs may change over time.

- `version: string`

  Identifies the skill version by its version ID.

  Requests carrying the `skills-2025-10-02` beta header address versions by their Unix epoch timestamp instead (e.g., "1759178010641129").

#### Headers

- `"anthropic-version": optional string`

  The version of the Claude API you want to use.

  Read more about versioning and our version history [here](https://platform.claude.com/docs/en/api/versioning?sdk=http).

- `"anthropic-beta": optional array of AnthropicBeta`

  Optional header to specify the beta version(s) you want to use.

  - `string`

  - `"computer-use-2024-10-22"`

  - `"computer-use-2025-01-24"`

  - `"output-128k-2025-02-19"`

  - `"mcp-client-2025-04-04"`

  - `"mcp-client-2025-11-20"`

  - `"dev-full-thinking-2025-05-14"`

  - `"interleaved-thinking-2025-05-14"`

  - `"code-execution-2025-05-22"`

  - `"context-1m-2025-08-07"`

  - `"context-management-2025-06-27"`

  - `"model-context-window-exceeded-2025-08-26"`

  - `"fast-mode-2026-02-01"`

  - `"output-300k-2026-03-24"`

  - `"user-profiles-2026-03-24"`

  - `"user-profiles-2026-08-18"`

  - `"user-profiles-2026-09-04"`

  - `"advisor-tool-2026-03-01"`

  - `"managed-agents-2026-04-01"`

  - `"dreaming-2026-04-21"`

  - `"thinking-token-count-2026-05-13"`

  - `"server-side-fallback-2026-06-01"`

  - `"server-side-fallback-2026-07-01"`

  - `"fallback-credit-2026-06-01"`

  - `"fallback-credit-2026-07-01"`

  - `"agent-memory-2026-07-22"`

  - `"mid-conversation-tool-changes-2026-07-01"`

  - `"compact-2026-01-12"`

  - `"computer-use-2025-11-24"`

  - `"mcp-tunnels-2026-06-22"`

  - `"structured-outputs-2025-11-13"`

  - `"task-budgets-2026-03-13"`

  - `"thinking-display-updates-2026-08-18"`

  - `"mid-conversation-output-config-2026-07-01"`

  - `"thinking-binding-controls-2026-08-01"`

  - `"mid-conversation-system-clear-at-2026-08-21"`

  - `"compact-2026-09-04"`

  - `"inline-tools-2026-09-15"`

  - `"mcp-client-2026-09-15"`

  - `"ce-plugins-2026-09-01"`

  - `"spend-limit-reads-2026-09-26"`

  - `"telemetry-destinations-2026-08-11"`

  - `"webhooks-2026-10-07"`

  - `"admin-user-sign-out-2026-10-08"`

  - `"message-threads-2026-08-12"`

  - `"analytics-usage-cost-2026-08-24"`

  - `"experimental-claude-tag-2026-10-21"`

  - `"admin-ip-allowlist-2026-10-22"`

  - `"ce-claude-code-managed-settings-2026-10-06"`

  - `"ce-connectors-2026-09-16"`

  - `"ce-project-tags-2026-10-09"`

  - `"efs-2026-10-01"`

  - `"google-managed-data-controls-2026-09-01"`

  - `"mcp-client-2026-11-21"`

  - `"platform-efs-attestation-2026-11-05"`

  - `"resumption-2026-10-08"`

  - `"thinking-display-titles-2026-12-01"`

  - `"user-profiles-billing-2026-10-01"`

- `"anthropic-workspace-id": optional string`

  Optional header to select the Workspace for this request. The value is a Workspace ID (for example, `wrkspc_011CZkZaBF1tNoB5wlCeusgy`).

  Only needed for credentials that can act on more than one Workspace. A credential that belongs to a specific Workspace may omit it; if sent, it must match that Workspace.

#### Returns

- `BetaDeletedSkillVersion object`

  - `type: "skill_version_deleted"`

    Deleted object type.

    For Skill Versions, this is always `"skill_version_deleted"`.

    default: skill_version_deleted

  - `skill_version_id: string`

    ID of the deleted Skill Version.

  - `id: string`

    **Deprecated**: Use `skill_version_id` instead; `id` always has the same value.

    Unique identifier for this Skill Version. The id addresses the version in
    paths and pins it in references.

#### Errors

Any method can also return the general [HTTP errors](https://platform.claude.com/docs/en/api/errors?sdk=http).

Each code below is the value of `error.details.error_code` in the response body.

- `claude_code_key_creator_not_member` (HTTP status 400)

  The API key belongs to the Claude Code workspace, and the user who created it is no longer a member of the organization or of that workspace.

- `organization_on_hold` (HTTP status 400)

  Anthropic has disabled the organization for trust and safety reasons. An organization disabled for any other reason, such as billing, does not get this code. `appeal_url`, when present, is where the organization can appeal.

#### Example

```bash
curl https://api.anthropic.com/v1/skills/$SKILL_ID/versions/$VERSION \
    -X DELETE \
    -H 'anthropic-version: 2026-10-21' \
    -H "Authorization: Bearer $ANTHROPIC_API_KEY"
```

##### Response (200)

```json
{
  "id": "id",
  "skill_version_id": "skill_version_id",
  "type": "skill_version_deleted"
}
```

#### Example (Claude Platform on AWS)

```bash
curl https://aws-external-anthropic.$AWS_REGION.api.aws/v1/skills/$SKILL_ID/versions/$VERSION \
    -X DELETE \
    -H 'anthropic-version: 2026-10-21' \
    --aws-sigv4 "aws:amz:$AWS_REGION:aws-external-anthropic" \
    --user "$AWS_ACCESS_KEY_ID:$AWS_SECRET_ACCESS_KEY" \
    -H "x-amz-security-token: $AWS_SESSION_TOKEN" \
    -H "anthropic-workspace-id: $ANTHROPIC_AWS_WORKSPACE_ID"
```

#### Example (Google Cloud, Anthropic managed)

```bash
curl https://claude.googleapis.com/v1/projects/$ANTHROPIC_GOOGLE_CLOUD_PROJECT/locations/global/workspaces/$ANTHROPIC_GOOGLE_CLOUD_WORKSPACE_ID/invoke/v1/skills/$SKILL_ID/versions/$VERSION \
    -X DELETE \
    -H 'anthropic-version: 2026-10-21' \
    -H "Authorization: Bearer $(gcloud auth application-default print-access-token)"
```

#### Example (Microsoft Foundry)

```bash
curl https://$ANTHROPIC_FOUNDRY_RESOURCE.services.ai.azure.com/anthropic/v1/skills/$SKILL_ID/versions/$VERSION \
    -X DELETE \
    -H 'anthropic-version: 2026-10-21' \
    -H "api-key: $ANTHROPIC_FOUNDRY_API_KEY"
```

## Beta › User Profiles

Register the end customers that your platform serves, so each request can name who it's for. To get started, see the [User profiles guide](https://platform.claude.com/docs/en/manage-claude/user-profiles?sdk=http).

### Create User Profile

**POST** `/v1/user_profiles`

Register one of your end customers and get the ID to send on the requests you make for them.

See the [User profiles guide](https://platform.claude.com/docs/en/manage-claude/user-profiles?sdk=http#create-a-profile-for-each-end-customer) for what to send.

#### Headers

- `"anthropic-version": optional string`

  The version of the Claude API you want to use.

  Read more about versioning and our version history [here](https://platform.claude.com/docs/en/api/versioning?sdk=http).

- `"anthropic-beta": optional array of AnthropicBeta`

  Optional header to specify the beta version(s) you want to use.

  - `string`

  - `"computer-use-2024-10-22"`

  - `"computer-use-2025-01-24"`

  - `"output-128k-2025-02-19"`

  - `"mcp-client-2025-04-04"`

  - `"mcp-client-2025-11-20"`

  - `"dev-full-thinking-2025-05-14"`

  - `"interleaved-thinking-2025-05-14"`

  - `"code-execution-2025-05-22"`

  - `"context-1m-2025-08-07"`

  - `"context-management-2025-06-27"`

  - `"model-context-window-exceeded-2025-08-26"`

  - `"fast-mode-2026-02-01"`

  - `"output-300k-2026-03-24"`

  - `"user-profiles-2026-03-24"`

  - `"user-profiles-2026-08-18"`

  - `"user-profiles-2026-09-04"`

  - `"advisor-tool-2026-03-01"`

  - `"managed-agents-2026-04-01"`

  - `"dreaming-2026-04-21"`

  - `"thinking-token-count-2026-05-13"`

  - `"server-side-fallback-2026-06-01"`

  - `"server-side-fallback-2026-07-01"`

  - `"fallback-credit-2026-06-01"`

  - `"fallback-credit-2026-07-01"`

  - `"agent-memory-2026-07-22"`

  - `"mid-conversation-tool-changes-2026-07-01"`

  - `"compact-2026-01-12"`

  - `"computer-use-2025-11-24"`

  - `"mcp-tunnels-2026-06-22"`

  - `"structured-outputs-2025-11-13"`

  - `"task-budgets-2026-03-13"`

  - `"thinking-display-updates-2026-08-18"`

  - `"mid-conversation-output-config-2026-07-01"`

  - `"thinking-binding-controls-2026-08-01"`

  - `"mid-conversation-system-clear-at-2026-08-21"`

  - `"compact-2026-09-04"`

  - `"inline-tools-2026-09-15"`

  - `"mcp-client-2026-09-15"`

  - `"ce-plugins-2026-09-01"`

  - `"spend-limit-reads-2026-09-26"`

  - `"telemetry-destinations-2026-08-11"`

  - `"webhooks-2026-10-07"`

  - `"admin-user-sign-out-2026-10-08"`

  - `"message-threads-2026-08-12"`

  - `"analytics-usage-cost-2026-08-24"`

  - `"experimental-claude-tag-2026-10-21"`

  - `"admin-ip-allowlist-2026-10-22"`

  - `"ce-claude-code-managed-settings-2026-10-06"`

  - `"ce-connectors-2026-09-16"`

  - `"ce-project-tags-2026-10-09"`

  - `"efs-2026-10-01"`

  - `"google-managed-data-controls-2026-09-01"`

  - `"mcp-client-2026-11-21"`

  - `"platform-efs-attestation-2026-11-05"`

  - `"resumption-2026-10-08"`

  - `"thinking-display-titles-2026-12-01"`

  - `"user-profiles-billing-2026-10-01"`

- `"anthropic-workspace-id": optional string`

  Optional header to select the Workspace for this request. The value is a Workspace ID (for example, `wrkspc_011CZkZaBF1tNoB5wlCeusgy`).

  Only needed for credentials that can act on more than one Workspace. A credential that belongs to a specific Workspace may omit it; if sent, it must match that Workspace.

#### Body parameters

- `access_type: optional "application" or "passthrough"`

  How the platform uses the API for this entity. `application` (default): the profile represents an individual end-user of the platform's product. `passthrough`: the profile identifies a company the platform resells Claude access to.

  - `"application"`

    The user profile represents an individual end-user of a product that the platform builds on the API. New profiles get this value by default.

  - `"passthrough"`

    The user profile represents a company that the platform resells Claude access to.

- `external_user_details: optional BetaUserProfileExternalUserDetailsParams`

  Details about the entity this profile represents, as the platform states them. Every field is optional. Not accepted under the legacy `user-profiles-2026-03-24` and `user-profiles-2026-08-18` beta headers, which take the top-level `external_id` (and, under `user-profiles-2026-08-18`, `external_user_onboarded_at`) instead.

  - `account_status: optional "active" or "suspended" or "blocked" or null`

    The status of the entity's account on the platform: `active`, `suspended` or `blocked`.

    - `"active"`

      The platform has neither restricted nor barred the account of the entity that the user profile represents.

    - `"suspended"`

      The platform has restricted the account of the entity that the user profile represents and may restore it.

    - `"blocked"`

      The platform has barred the account of the entity that the user profile represents.

  - `country: optional string or null`

    The country of the entity (not of the platform), as the platform determines it: an ISO 3166-1 alpha-2 code in upper case, for example `US`. Only the form, two uppercase ASCII letters, is checked.

    pattern: ^[A-Z]{2}$

  - `email_hash: optional string or null`

    A hash of the entity's email address, computed by the platform. Anthropic treats it as an opaque string and does not prescribe the hash function. 1 to 255 characters.

    minLength: 1, maxLength: 255

  - `entity_type: optional "individual" or "business" or "non_profit" or "government" or null`

    What kind of entity the profile represents: `individual`, `business`, `non_profit` or `government`.

    - `"individual"`

    - `"business"`

    - `"non_profit"`

    - `"government"`

  - `name_hash: optional string or null`

    A hash of the entity's name, computed by the platform. Anthropic treats it as an opaque string and does not prescribe the hash function. 1 to 255 characters.

    minLength: 1, maxLength: 255

  - `onboarded_at: optional string`

    When the entity opened its account with the platform, in RFC 3339 format: for an `application` profile, when the end-user signed up; for a `passthrough` profile, when the company became the platform's customer. Must be a complete timestamp no more than 1 minute in the future.

    format: date-time

  - `reference_id: optional string or null`

    The platform's own reference for the entity, for example the key of the end-user's row in the platform's database. Not interpreted by Anthropic and not enforced unique. 1 to 255 characters.

    minLength: 1, maxLength: 255

- `metadata: optional map[string]`

  Free-form key-value data to attach to this user profile. Maximum 16 keys, with keys up to 64 characters and values up to 512 characters. Values must be non-empty strings.

- `name: optional string or null`

  Optional for all profiles. Real-world name of the entity this profile represents (company or individual); for a company the platform resells Claude access to (`access_type` `passthrough`), that company's name where known. Maximum 255 characters.

  minLength: 1, maxLength: 255

- `policy_attestations: optional map[BetaUserProfilePolicyAttestationParams]`

  Policy attestations to record on the new profile, keyed by attestation key (for example `efs_edc_20261119`). Each value says how the platform established the attestation. A key sent with `null` records nothing. Keys must be attestation keys that Anthropic has published; any other key is rejected. Needs the `platform-efs-attestation-2026-11-05` beta header, and only platforms that Anthropic has approved for this can send it.

  - `BetaUserProfilePolicyAttestationListMatch object`

    The platform found the end customer in a version of the attestation key's eligibility list.

    - `type: "list"`

    - `eligibility_list_id: string`

      ID of the version of the attestation key's eligibility list in which the platform found the end customer, prefixed `elst_`.

  - `BetaUserProfilePolicyAttestationDefinition object`

    The platform itself applied the definition in the attestation key's policy. Only platforms that Anthropic has approved to apply the definition themselves may use this type. Others use `list`.

    - `type: "policy"`

#### Returns

- `BetaUserProfile object`

  A record of an entity that the platform serves through the API, such as an end-user of the platform's product or a company that the platform resells Claude access to.

  A Messages, Message Batches or token counting request can send a profile's `id` in the `anthropic-user-profile-id` header to attribute the request to that entity.

  - `type: "user_profile"`

    Object type. Always `user_profile`.

  - `id: string`

    Unique identifier for this user profile, prefixed `uprof_`.

  - `access_type: "application" or "passthrough"`

    How the platform uses the API for this entity: `application` (default) or `passthrough`. Absent under the legacy `user-profiles-2026-03-24` beta header.

    - `"application"`

      The user profile represents an individual end-user of a product that the platform builds on the API. New profiles get this value by default.

    - `"passthrough"`

      The user profile represents a company that the platform resells Claude access to.

  - `created_at: string`

    When this user profile was created, in RFC 3339 format.

    format: date-time

  - `enforcement_actions: array of BetaUserProfileEnforcementAction`

    The enforcement actions open on this profile; empty when none is open. Absent under the `user-profiles-2026-09-04` and earlier beta headers.

    - `BetaUserProfileEnforcementActionRestriction object`

      Anthropic has limited how it serves the end user until the action is resolved. The end user may still be served in part.

      - `type: "restriction"`

      - `id: string`

        The action's ID (`enac_...`), stable while the action is open.

      - `action: BetaUserProfileEnforcementActionNextStep or null`

        The next step on the action: `verify` or `null`. `verify`: the end user can clear it now by passing an identity check. `null`: there is nothing the end user can do now to clear it, including while Anthropic reviews an identity check the end user submitted.

      - `expires_at: string or null`

        When the action ends on its own, in RFC 3339 format; it stops showing once this time has passed. `null` when it has no end date, and always `null` when `reason` is `account_compromise`.

        format: date-time

      - `opened_at: string`

        When Anthropic opened the action, in RFC 3339 format.

        format: date-time

      - `reason: BetaUserProfileEnforcementActionReason`

        Why Anthropic placed the limit: `unsupported_region`, `fraud_or_abuse`, `high_harm`, `usage_policy_violation`, `account_compromise` or `unspecified`.

        - `"unsupported_region"`

        - `"fraud_or_abuse"`

        - `"high_harm"`

        - `"usage_policy_violation"`

        - `"account_compromise"`

        - `"unspecified"`

    - `BetaUserProfileEnforcementActionBan object`

      Anthropic has stopped serving the end user where the ban applies and does not plan to serve them there again.

      - `type: "ban"`

      - `id: string`

        The action's ID (`enac_...`), stable while the action is open.

      - `action: BetaUserProfileEnforcementActionNextStep or null`

        Always `null`: the end user cannot clear a ban.

      - `expires_at: string or null`

        Always `null`: a ban has no end date.

        format: date-time

      - `opened_at: string`

        When Anthropic opened the action, in RFC 3339 format.

        format: date-time

      - `reason: BetaUserProfileEnforcementActionReason`

        Why Anthropic placed the limit: `unsupported_region`, `fraud_or_abuse`, `high_harm`, `usage_policy_violation`, `account_compromise` or `unspecified`.

  - `enforcement_status: BetaUserProfileEnforcementStatus`

    Anthropic's enforcement status of this profile, from its open enforcement actions and any identity check under review, by the first rule that applies: `banned` while any open action is a `ban`; `pending` while a restriction that an identity check can clear is open, the end user has submitted that check, Anthropic's review of it has not ended, and no open action's `reason` is `account_compromise`; `restricted` while any action is open; `unrestricted` while none is. Absent under the `user-profiles-2026-09-04` and earlier beta headers.

    - `"unrestricted"`

    - `"pending"`

    - `"restricted"`

    - `"banned"`

  - `external_user_details: BetaUserProfileExternalUserDetails`

    Details about the entity this profile represents, as the platform states them; not verified by Anthropic. Every field is present, `null` until the platform supplies a value. Absent under the legacy `user-profiles-2026-03-24` and `user-profiles-2026-08-18` beta headers, which serve `reference_id` as the top-level `external_id` and, under `user-profiles-2026-08-18`, `onboarded_at` as `external_user_onboarded_at`.

    - `account_status: "active" or "suspended" or "blocked" or null`

      The status of the entity's account on the platform: `active`, `suspended` or `blocked`. `null` until the platform supplies one.

      - `"active"`

        The platform has neither restricted nor barred the account of the entity that the user profile represents.

      - `"suspended"`

        The platform has restricted the account of the entity that the user profile represents and may restore it.

      - `"blocked"`

        The platform has barred the account of the entity that the user profile represents.

    - `country: string or null`

      The country the platform associates with the entity, as an ISO 3166-1 alpha-2 code. `null` until the platform supplies one.

    - `email_hash: string or null`

      The platform-computed hash of the entity's email address. `null` until the platform supplies one.

    - `entity_type: "individual" or "business" or "non_profit" or "government" or null`

      What kind of entity the profile represents: `individual`, `business`, `non_profit` or `government`. `null` until the platform supplies one.

      - `"individual"`

      - `"business"`

      - `"non_profit"`

      - `"government"`

    - `name_hash: string or null`

      The platform-computed hash of the entity's name. `null` until the platform supplies one.

    - `onboarded_at: string or null`

      When the entity opened its account with the platform, as stated by the platform, in RFC 3339 format (UTC). `null` until the platform supplies one.

      format: date-time

    - `reference_id: string or null`

      The platform's own reference for the entity. `null` until the platform supplies one.

  - `metadata: map[string]`

    Arbitrary key-value metadata. Maximum 16 pairs, keys up to 64 chars, values up to 512 chars.

  - `name: string or null`

    Real-world name of the entity this profile represents (company or individual). For a company the platform resells Claude access to (`access_type` `passthrough`) this is that company's name. `null` until the platform supplies one.

  - `policy_attestations: map[BetaUserProfilePolicyAttestation]`

    Policy attestations recorded on this profile, keyed by attestation key (for example `efs_edc_20261119`). Each value says how the platform established the attestation. Send the `platform-efs-attestation-2026-11-05` beta header to read these; without that header this can be `{}` whatever the profile holds.

    - `BetaUserProfilePolicyAttestationListMatch object`

      The platform found the end customer in a version of the attestation key's eligibility list.

      - `type: "list"`

      - `eligibility_list_id: string`

        ID of the version of the attestation key's eligibility list in which the platform found the end customer, prefixed `elst_`.

    - `BetaUserProfilePolicyAttestationDefinition object`

      The platform itself applied the definition in the attestation key's policy. Only platforms that Anthropic has approved to apply the definition themselves may use this type. Others use `list`.

      - `type: "policy"`

    - `BetaUserProfilePolicyAttestationUnspecified object`

      The attestation was recorded without saying how it was established.

      - `type: "unspecified"`

  - `programs: BetaUserProfilePrograms`

    The profile's standing in each Anthropic program, such as the Cyber Verification Program. Present when the request sends no user-profiles beta header; absent under the `user-profiles-2026-09-04` and earlier beta headers, which serve `trust_grants` instead.

    - `cyber: BetaUserProfileCyberProgram or null`

      The profile's standing in the Cyber Verification Program. `null` when the profile has no status in it. Only retrieving the profile gives the full answer: a list or update response can show `null`, or a status other than `active`, for a profile that reads `active` when retrieved.

      - `requirements: BetaUserProfileCyberRequirements or null`

        What a request that names the profile must allow to get the relaxed safeguards of every `active` tier. `null` when no tier is `active`, and wherever `tiers` is `{}`.

        - `data_retention: boolean`

          Whether Anthropic must be able to retain the request's inference data.

        - `human_review: boolean`

          Whether Anthropic personnel must be allowed to review the data retained from the request.

      - `status: BetaUserProfileProgramStatus`

        `active` when at least one tier is `active`, or when the profile has the program's access to earlier models. That access is not a tier: a profile that has it alone reads `active` with every tier `inactive`, or with `tiers` `{}` on a response that does not report tiers. When nothing is `active`, `pending` means that an application or enrollment is under review, or that what Anthropic approved does not yet apply to this profile, and `rejected` means that the application or enrollment was declined.

        - `"active"`

          The profile is in the program.

        - `"pending"`

          The profile is not in the program yet, and something is still awaited.

        - `"rejected"`

          The profile is not in the program and nothing is awaited: Anthropic has declined, or has withdrawn an earlier approval.

      - `tiers: map[BetaUserProfileCyberTier]`

        The program's tiers, keyed by tier: `a` (Specialized Access), `b` (Red Team Access) and `c` (Defense Access). A response reports either every tier or none. When it reports them, as retrieving the profile normally does, every tier has a key, whether or not it applies to the profile. When it does not, as in the list of user profiles, `tiers` is `{}`, which does not mean that the tiers are inactive. No tier implies another, so read the tier you need. Anthropic may add tiers; ignore a key you do not recognize.

        - `status: "active" or "inactive"`

          `active` when the tier applies to the profile, otherwise `inactive`. The response does not say why a tier is `inactive`: it can be in review, declined, withdrawn, never applied for, or approved but not applied to this profile.

          - `"active"`

          - `"inactive"`

    - `efs: BetaUserProfileEfsProgram or null`

      The profile's standing in Enterprise Frontier Safeguards. `null` unless the platform's attestation for the program is in place on this profile, or the entity it represents has applied to the program. A list of user profiles does not report this program: there it reads `null` for every profile, so retrieve the profile to read it.

      - `features: map[BetaUserProfileEfsFeature]`

        The program's features, keyed by feature: `data_retention_exemption` (use of models that normally require data retention, without the data being retained), `cmek` (customer-managed encryption keys) and `storage` (customer-owned storage). Every feature that the caller's organization may read has a key, whether or not it is approved; a missing key does not mean that the feature is inactive. Anthropic may add features; ignore a key you do not recognize.

        - `status: "active" or "inactive"`

          `active` when Anthropic has approved the entity the profile represents to use the feature, otherwise `inactive`. `active` does not mean that the feature is set up or switched on, which is a separate step.

          - `"active"`

          - `"inactive"`

      - `status: BetaUserProfileProgramStatus`

        Anthropic's decision on the entity the profile represents: `pending` while it is awaited, `active` once Anthropic has approved the entity for the program, or `rejected` once Anthropic has declined or has removed the entity from the program. `active` does not mean that any one feature is approved: read the feature you need in `features`.

  - `updated_at: string`

    When this user profile was last modified, in RFC 3339 format. It normally also updates shortly after Anthropic gives the profile an approval or withdraws one. Other changes to the statuses that Anthropic reports do not always update it, so read the status itself rather than watching this timestamp.

    format: date-time

#### Example

```bash
curl https://api.anthropic.com/v1/user_profiles \
    -H 'Content-Type: application/json' \
    -H 'anthropic-version: 2026-10-21' \
    -H "Authorization: Bearer $ANTHROPIC_API_KEY" \
    -d '{
          "external_user_details": {
            "account_status": "active",
            "country": "US",
            "entity_type": "business",
            "onboarded_at": "2024-11-02T08:15:00Z",
            "reference_id": "user_12345"
          },
          "metadata": {},
          "name": "Example User"
        }'
```

##### Response (200)

```json
{
  "id": "uprof_011CZkZCu8hGbp5mYRQgUmz9",
  "access_type": "application",
  "created_at": "2026-03-15T10:00:00Z",
  "enforcement_actions": [],
  "enforcement_status": "unrestricted",
  "external_user_details": {
    "account_status": "active",
    "country": "US",
    "email_hash": null,
    "entity_type": "business",
    "name_hash": null,
    "onboarded_at": "2024-11-02T08:15:00Z",
    "reference_id": "user_12345"
  },
  "metadata": {},
  "name": "Example User",
  "policy_attestations": {},
  "programs": {
    "cyber": {
      "requirements": null,
      "status": "active",
      "tiers": {
        "a": {
          "status": "inactive"
        },
        "b": {
          "status": "inactive"
        },
        "c": {
          "status": "inactive"
        }
      }
    },
    "efs": null
  },
  "type": "user_profile",
  "updated_at": "2026-03-15T10:00:00Z"
}
```

#### Example (Claude Platform on AWS)

```bash
curl https://aws-external-anthropic.$AWS_REGION.api.aws/v1/user_profiles \
    -H 'Content-Type: application/json' \
    -H 'anthropic-version: 2026-10-21' \
    --aws-sigv4 "aws:amz:$AWS_REGION:aws-external-anthropic" \
    --user "$AWS_ACCESS_KEY_ID:$AWS_SECRET_ACCESS_KEY" \
    -H "x-amz-security-token: $AWS_SESSION_TOKEN" \
    -H "anthropic-workspace-id: $ANTHROPIC_AWS_WORKSPACE_ID" \
    -d '{
          "external_user_details": {
            "account_status": "active",
            "country": "US",
            "entity_type": "business",
            "onboarded_at": "2024-11-02T08:15:00Z",
            "reference_id": "user_12345"
          },
          "metadata": {},
          "name": "Example User"
        }'
```

#### Example (Google Cloud, Anthropic managed)

```bash
curl https://claude.googleapis.com/v1/projects/$ANTHROPIC_GOOGLE_CLOUD_PROJECT/locations/global/claudeOrganization/invoke/v1/user_profiles \
    -H 'Content-Type: application/json' \
    -H 'anthropic-version: 2026-10-21' \
    -H "Authorization: Bearer $(gcloud auth application-default print-access-token)" \
    -d '{
          "external_user_details": {
            "account_status": "active",
            "country": "US",
            "entity_type": "business",
            "onboarded_at": "2024-11-02T08:15:00Z",
            "reference_id": "user_12345"
          },
          "metadata": {},
          "name": "Example User"
        }'
```

### List User Profiles

**GET** `/v1/user_profiles`

List the user profiles in your organization, newest first by default.

See the [User profiles guide](https://platform.claude.com/docs/en/manage-claude/user-profiles?sdk=http) for how to set up and manage profiles.

#### Query parameters

- `"enforcement_status[]": optional array of BetaUserProfileEnforcementStatus`

  Return only the user profiles whose `enforcement_status` is one of these values: `unrestricted`, `pending`, `restricted` or `banned`. Repeat the parameter to match any of several. With it set, a page may hold fewer than `limit` profiles, or none, and still carry a `next_page`: the service examines a bounded number of profiles per request, and only a null `next_page` means the listing is complete. Rejected with `invalid_request_error` under the `user-profiles-2026-09-04` and earlier beta headers. Fails with `overloaded_error` when a profile's enforcement actions cannot be read for the moment.

  - `"unrestricted"`

  - `"pending"`

  - `"restricted"`

  - `"banned"`

- `limit: optional number`

  The maximum number of user profiles to return, from 1 to 100. Defaults to 20.

  format: int32, maximum: 100

- `order: optional "asc" or "desc"`

  The sort direction, applied to the field that `order_by` selects. Defaults to `desc`.

  - `"asc"`

    Oldest first when `order_by` is `created_at`, or names in ascending order when `order_by` is `name`.

  - `"desc"`

    Newest first when `order_by` is `created_at`, or names in descending order when `order_by` is `name`. This is the default.

- `order_by: optional "created_at" or "name"`

  The field to sort user profiles by, in the direction that `order` sets. Defaults to `created_at`.

  - `"created_at"`

    Sort by when each user profile was created. This is the default.

  - `"name"`

    Sort by `name`, ignoring the case of ASCII letters. Profiles without a name come last in either direction.

- `page: optional string`

  The cursor for the page to return, taken from `next_page` in a previous response.

  Leave it out to get the first page.

#### Headers

- `"anthropic-version": optional string`

  The version of the Claude API you want to use.

  Read more about versioning and our version history [here](https://platform.claude.com/docs/en/api/versioning?sdk=http).

- `"anthropic-beta": optional array of AnthropicBeta`

  Optional header to specify the beta version(s) you want to use.

  - `string`

  - `"computer-use-2024-10-22"`

  - `"computer-use-2025-01-24"`

  - `"output-128k-2025-02-19"`

  - `"mcp-client-2025-04-04"`

  - `"mcp-client-2025-11-20"`

  - `"dev-full-thinking-2025-05-14"`

  - `"interleaved-thinking-2025-05-14"`

  - `"code-execution-2025-05-22"`

  - `"context-1m-2025-08-07"`

  - `"context-management-2025-06-27"`

  - `"model-context-window-exceeded-2025-08-26"`

  - `"fast-mode-2026-02-01"`

  - `"output-300k-2026-03-24"`

  - `"user-profiles-2026-03-24"`

  - `"user-profiles-2026-08-18"`

  - `"user-profiles-2026-09-04"`

  - `"advisor-tool-2026-03-01"`

  - `"managed-agents-2026-04-01"`

  - `"dreaming-2026-04-21"`

  - `"thinking-token-count-2026-05-13"`

  - `"server-side-fallback-2026-06-01"`

  - `"server-side-fallback-2026-07-01"`

  - `"fallback-credit-2026-06-01"`

  - `"fallback-credit-2026-07-01"`

  - `"agent-memory-2026-07-22"`

  - `"mid-conversation-tool-changes-2026-07-01"`

  - `"compact-2026-01-12"`

  - `"computer-use-2025-11-24"`

  - `"mcp-tunnels-2026-06-22"`

  - `"structured-outputs-2025-11-13"`

  - `"task-budgets-2026-03-13"`

  - `"thinking-display-updates-2026-08-18"`

  - `"mid-conversation-output-config-2026-07-01"`

  - `"thinking-binding-controls-2026-08-01"`

  - `"mid-conversation-system-clear-at-2026-08-21"`

  - `"compact-2026-09-04"`

  - `"inline-tools-2026-09-15"`

  - `"mcp-client-2026-09-15"`

  - `"ce-plugins-2026-09-01"`

  - `"spend-limit-reads-2026-09-26"`

  - `"telemetry-destinations-2026-08-11"`

  - `"webhooks-2026-10-07"`

  - `"admin-user-sign-out-2026-10-08"`

  - `"message-threads-2026-08-12"`

  - `"analytics-usage-cost-2026-08-24"`

  - `"experimental-claude-tag-2026-10-21"`

  - `"admin-ip-allowlist-2026-10-22"`

  - `"ce-claude-code-managed-settings-2026-10-06"`

  - `"ce-connectors-2026-09-16"`

  - `"ce-project-tags-2026-10-09"`

  - `"efs-2026-10-01"`

  - `"google-managed-data-controls-2026-09-01"`

  - `"mcp-client-2026-11-21"`

  - `"platform-efs-attestation-2026-11-05"`

  - `"resumption-2026-10-08"`

  - `"thinking-display-titles-2026-12-01"`

  - `"user-profiles-billing-2026-10-01"`

- `"anthropic-workspace-id": optional string`

  Optional header to select the Workspace for this request. The value is a Workspace ID (for example, `wrkspc_011CZkZaBF1tNoB5wlCeusgy`).

  Only needed for credentials that can act on more than one Workspace. A credential that belongs to a specific Workspace may omit it; if sent, it must match that Workspace.

#### Returns

- `data: array of BetaUserProfile`

  User profiles on this page.

  - `type: "user_profile"`

    Object type. Always `user_profile`.

  - `id: string`

    Unique identifier for this user profile, prefixed `uprof_`.

  - `access_type: "application" or "passthrough"`

    How the platform uses the API for this entity: `application` (default) or `passthrough`. Absent under the legacy `user-profiles-2026-03-24` beta header.

    - `"application"`

      The user profile represents an individual end-user of a product that the platform builds on the API. New profiles get this value by default.

    - `"passthrough"`

      The user profile represents a company that the platform resells Claude access to.

  - `created_at: string`

    When this user profile was created, in RFC 3339 format.

    format: date-time

  - `enforcement_actions: array of BetaUserProfileEnforcementAction`

    The enforcement actions open on this profile; empty when none is open. Absent under the `user-profiles-2026-09-04` and earlier beta headers.

    - `BetaUserProfileEnforcementActionRestriction object`

      Anthropic has limited how it serves the end user until the action is resolved. The end user may still be served in part.

      - `type: "restriction"`

      - `id: string`

        The action's ID (`enac_...`), stable while the action is open.

      - `action: BetaUserProfileEnforcementActionNextStep or null`

        The next step on the action: `verify` or `null`. `verify`: the end user can clear it now by passing an identity check. `null`: there is nothing the end user can do now to clear it, including while Anthropic reviews an identity check the end user submitted.

      - `expires_at: string or null`

        When the action ends on its own, in RFC 3339 format; it stops showing once this time has passed. `null` when it has no end date, and always `null` when `reason` is `account_compromise`.

        format: date-time

      - `opened_at: string`

        When Anthropic opened the action, in RFC 3339 format.

        format: date-time

      - `reason: BetaUserProfileEnforcementActionReason`

        Why Anthropic placed the limit: `unsupported_region`, `fraud_or_abuse`, `high_harm`, `usage_policy_violation`, `account_compromise` or `unspecified`.

        - `"unsupported_region"`

        - `"fraud_or_abuse"`

        - `"high_harm"`

        - `"usage_policy_violation"`

        - `"account_compromise"`

        - `"unspecified"`

    - `BetaUserProfileEnforcementActionBan object`

      Anthropic has stopped serving the end user where the ban applies and does not plan to serve them there again.

      - `type: "ban"`

      - `id: string`

        The action's ID (`enac_...`), stable while the action is open.

      - `action: BetaUserProfileEnforcementActionNextStep or null`

        Always `null`: the end user cannot clear a ban.

      - `expires_at: string or null`

        Always `null`: a ban has no end date.

        format: date-time

      - `opened_at: string`

        When Anthropic opened the action, in RFC 3339 format.

        format: date-time

      - `reason: BetaUserProfileEnforcementActionReason`

        Why Anthropic placed the limit: `unsupported_region`, `fraud_or_abuse`, `high_harm`, `usage_policy_violation`, `account_compromise` or `unspecified`.

  - `enforcement_status: BetaUserProfileEnforcementStatus`

    Anthropic's enforcement status of this profile, from its open enforcement actions and any identity check under review, by the first rule that applies: `banned` while any open action is a `ban`; `pending` while a restriction that an identity check can clear is open, the end user has submitted that check, Anthropic's review of it has not ended, and no open action's `reason` is `account_compromise`; `restricted` while any action is open; `unrestricted` while none is. Absent under the `user-profiles-2026-09-04` and earlier beta headers.

    - `"unrestricted"`

    - `"pending"`

    - `"restricted"`

    - `"banned"`

  - `external_user_details: BetaUserProfileExternalUserDetails`

    Details about the entity this profile represents, as the platform states them; not verified by Anthropic. Every field is present, `null` until the platform supplies a value. Absent under the legacy `user-profiles-2026-03-24` and `user-profiles-2026-08-18` beta headers, which serve `reference_id` as the top-level `external_id` and, under `user-profiles-2026-08-18`, `onboarded_at` as `external_user_onboarded_at`.

    - `account_status: "active" or "suspended" or "blocked" or null`

      The status of the entity's account on the platform: `active`, `suspended` or `blocked`. `null` until the platform supplies one.

      - `"active"`

        The platform has neither restricted nor barred the account of the entity that the user profile represents.

      - `"suspended"`

        The platform has restricted the account of the entity that the user profile represents and may restore it.

      - `"blocked"`

        The platform has barred the account of the entity that the user profile represents.

    - `country: string or null`

      The country the platform associates with the entity, as an ISO 3166-1 alpha-2 code. `null` until the platform supplies one.

    - `email_hash: string or null`

      The platform-computed hash of the entity's email address. `null` until the platform supplies one.

    - `entity_type: "individual" or "business" or "non_profit" or "government" or null`

      What kind of entity the profile represents: `individual`, `business`, `non_profit` or `government`. `null` until the platform supplies one.

      - `"individual"`

      - `"business"`

      - `"non_profit"`

      - `"government"`

    - `name_hash: string or null`

      The platform-computed hash of the entity's name. `null` until the platform supplies one.

    - `onboarded_at: string or null`

      When the entity opened its account with the platform, as stated by the platform, in RFC 3339 format (UTC). `null` until the platform supplies one.

      format: date-time

    - `reference_id: string or null`

      The platform's own reference for the entity. `null` until the platform supplies one.

  - `metadata: map[string]`

    Arbitrary key-value metadata. Maximum 16 pairs, keys up to 64 chars, values up to 512 chars.

  - `name: string or null`

    Real-world name of the entity this profile represents (company or individual). For a company the platform resells Claude access to (`access_type` `passthrough`) this is that company's name. `null` until the platform supplies one.

  - `policy_attestations: map[BetaUserProfilePolicyAttestation]`

    Policy attestations recorded on this profile, keyed by attestation key (for example `efs_edc_20261119`). Each value says how the platform established the attestation. Send the `platform-efs-attestation-2026-11-05` beta header to read these; without that header this can be `{}` whatever the profile holds.

    - `BetaUserProfilePolicyAttestationListMatch object`

      The platform found the end customer in a version of the attestation key's eligibility list.

      - `type: "list"`

      - `eligibility_list_id: string`

        ID of the version of the attestation key's eligibility list in which the platform found the end customer, prefixed `elst_`.

    - `BetaUserProfilePolicyAttestationDefinition object`

      The platform itself applied the definition in the attestation key's policy. Only platforms that Anthropic has approved to apply the definition themselves may use this type. Others use `list`.

      - `type: "policy"`

    - `BetaUserProfilePolicyAttestationUnspecified object`

      The attestation was recorded without saying how it was established.

      - `type: "unspecified"`

  - `programs: BetaUserProfilePrograms`

    The profile's standing in each Anthropic program, such as the Cyber Verification Program. Present when the request sends no user-profiles beta header; absent under the `user-profiles-2026-09-04` and earlier beta headers, which serve `trust_grants` instead.

    - `cyber: BetaUserProfileCyberProgram or null`

      The profile's standing in the Cyber Verification Program. `null` when the profile has no status in it. Only retrieving the profile gives the full answer: a list or update response can show `null`, or a status other than `active`, for a profile that reads `active` when retrieved.

      - `requirements: BetaUserProfileCyberRequirements or null`

        What a request that names the profile must allow to get the relaxed safeguards of every `active` tier. `null` when no tier is `active`, and wherever `tiers` is `{}`.

        - `data_retention: boolean`

          Whether Anthropic must be able to retain the request's inference data.

        - `human_review: boolean`

          Whether Anthropic personnel must be allowed to review the data retained from the request.

      - `status: BetaUserProfileProgramStatus`

        `active` when at least one tier is `active`, or when the profile has the program's access to earlier models. That access is not a tier: a profile that has it alone reads `active` with every tier `inactive`, or with `tiers` `{}` on a response that does not report tiers. When nothing is `active`, `pending` means that an application or enrollment is under review, or that what Anthropic approved does not yet apply to this profile, and `rejected` means that the application or enrollment was declined.

        - `"active"`

          The profile is in the program.

        - `"pending"`

          The profile is not in the program yet, and something is still awaited.

        - `"rejected"`

          The profile is not in the program and nothing is awaited: Anthropic has declined, or has withdrawn an earlier approval.

      - `tiers: map[BetaUserProfileCyberTier]`

        The program's tiers, keyed by tier: `a` (Specialized Access), `b` (Red Team Access) and `c` (Defense Access). A response reports either every tier or none. When it reports them, as retrieving the profile normally does, every tier has a key, whether or not it applies to the profile. When it does not, as in the list of user profiles, `tiers` is `{}`, which does not mean that the tiers are inactive. No tier implies another, so read the tier you need. Anthropic may add tiers; ignore a key you do not recognize.

        - `status: "active" or "inactive"`

          `active` when the tier applies to the profile, otherwise `inactive`. The response does not say why a tier is `inactive`: it can be in review, declined, withdrawn, never applied for, or approved but not applied to this profile.

          - `"active"`

          - `"inactive"`

    - `efs: BetaUserProfileEfsProgram or null`

      The profile's standing in Enterprise Frontier Safeguards. `null` unless the platform's attestation for the program is in place on this profile, or the entity it represents has applied to the program. A list of user profiles does not report this program: there it reads `null` for every profile, so retrieve the profile to read it.

      - `features: map[BetaUserProfileEfsFeature]`

        The program's features, keyed by feature: `data_retention_exemption` (use of models that normally require data retention, without the data being retained), `cmek` (customer-managed encryption keys) and `storage` (customer-owned storage). Every feature that the caller's organization may read has a key, whether or not it is approved; a missing key does not mean that the feature is inactive. Anthropic may add features; ignore a key you do not recognize.

        - `status: "active" or "inactive"`

          `active` when Anthropic has approved the entity the profile represents to use the feature, otherwise `inactive`. `active` does not mean that the feature is set up or switched on, which is a separate step.

          - `"active"`

          - `"inactive"`

      - `status: BetaUserProfileProgramStatus`

        Anthropic's decision on the entity the profile represents: `pending` while it is awaited, `active` once Anthropic has approved the entity for the program, or `rejected` once Anthropic has declined or has removed the entity from the program. `active` does not mean that any one feature is approved: read the feature you need in `features`.

  - `updated_at: string`

    When this user profile was last modified, in RFC 3339 format. It normally also updates shortly after Anthropic gives the profile an approval or withdraws one. Other changes to the statuses that Anthropic reports do not always update it, so read the status itself rather than watching this timestamp.

    format: date-time

- `next_page: string or null`

  Cursor for the next page, or `null` when there are no more results.

#### Example

```bash
curl https://api.anthropic.com/v1/user_profiles \
    -H 'anthropic-version: 2026-10-21' \
    -H "Authorization: Bearer $ANTHROPIC_API_KEY"
```

##### Response (200)

```json
{
  "data": [
    {
      "id": "uprof_011CZkZCu8hGbp5mYRQgUmz9",
      "access_type": "application",
      "created_at": "2026-03-15T10:00:00Z",
      "enforcement_actions": [],
      "enforcement_status": "unrestricted",
      "external_user_details": {
        "account_status": "active",
        "country": "US",
        "email_hash": null,
        "entity_type": "business",
        "name_hash": null,
        "onboarded_at": "2024-11-02T08:15:00Z",
        "reference_id": "user_12345"
      },
      "metadata": {},
      "name": "Example User",
      "policy_attestations": {},
      "programs": {
        "cyber": {
          "requirements": null,
          "status": "active",
          "tiers": {}
        },
        "efs": null
      },
      "type": "user_profile",
      "updated_at": "2026-03-15T10:00:00Z"
    }
  ],
  "next_page": "page_MjAyNS0wNS0xNFQwMDowMDowMFo="
}
```

#### Example (Claude Platform on AWS)

```bash
curl https://aws-external-anthropic.$AWS_REGION.api.aws/v1/user_profiles \
    -H 'anthropic-version: 2026-10-21' \
    --aws-sigv4 "aws:amz:$AWS_REGION:aws-external-anthropic" \
    --user "$AWS_ACCESS_KEY_ID:$AWS_SECRET_ACCESS_KEY" \
    -H "x-amz-security-token: $AWS_SESSION_TOKEN" \
    -H "anthropic-workspace-id: $ANTHROPIC_AWS_WORKSPACE_ID"
```

#### Example (Google Cloud, Anthropic managed)

```bash
curl https://claude.googleapis.com/v1/projects/$ANTHROPIC_GOOGLE_CLOUD_PROJECT/locations/global/claudeOrganization/invoke/v1/user_profiles \
    -H 'anthropic-version: 2026-10-21' \
    -H "Authorization: Bearer $(gcloud auth application-default print-access-token)"
```

### Get User Profile

**GET** `/v1/user_profiles/{user_profile_id}`

Get a user profile by ID to check the details stored for it.

See the [User profiles guide](https://platform.claude.com/docs/en/manage-claude/user-profiles?sdk=http) for how to set up and manage profiles.

#### Path parameters

- `user_profile_id: string`

  The ID of the user profile to get (`uprof_...`).

#### Headers

- `"anthropic-version": optional string`

  The version of the Claude API you want to use.

  Read more about versioning and our version history [here](https://platform.claude.com/docs/en/api/versioning?sdk=http).

- `"anthropic-beta": optional array of AnthropicBeta`

  Optional header to specify the beta version(s) you want to use.

  - `string`

  - `"computer-use-2024-10-22"`

  - `"computer-use-2025-01-24"`

  - `"output-128k-2025-02-19"`

  - `"mcp-client-2025-04-04"`

  - `"mcp-client-2025-11-20"`

  - `"dev-full-thinking-2025-05-14"`

  - `"interleaved-thinking-2025-05-14"`

  - `"code-execution-2025-05-22"`

  - `"context-1m-2025-08-07"`

  - `"context-management-2025-06-27"`

  - `"model-context-window-exceeded-2025-08-26"`

  - `"fast-mode-2026-02-01"`

  - `"output-300k-2026-03-24"`

  - `"user-profiles-2026-03-24"`

  - `"user-profiles-2026-08-18"`

  - `"user-profiles-2026-09-04"`

  - `"advisor-tool-2026-03-01"`

  - `"managed-agents-2026-04-01"`

  - `"dreaming-2026-04-21"`

  - `"thinking-token-count-2026-05-13"`

  - `"server-side-fallback-2026-06-01"`

  - `"server-side-fallback-2026-07-01"`

  - `"fallback-credit-2026-06-01"`

  - `"fallback-credit-2026-07-01"`

  - `"agent-memory-2026-07-22"`

  - `"mid-conversation-tool-changes-2026-07-01"`

  - `"compact-2026-01-12"`

  - `"computer-use-2025-11-24"`

  - `"mcp-tunnels-2026-06-22"`

  - `"structured-outputs-2025-11-13"`

  - `"task-budgets-2026-03-13"`

  - `"thinking-display-updates-2026-08-18"`

  - `"mid-conversation-output-config-2026-07-01"`

  - `"thinking-binding-controls-2026-08-01"`

  - `"mid-conversation-system-clear-at-2026-08-21"`

  - `"compact-2026-09-04"`

  - `"inline-tools-2026-09-15"`

  - `"mcp-client-2026-09-15"`

  - `"ce-plugins-2026-09-01"`

  - `"spend-limit-reads-2026-09-26"`

  - `"telemetry-destinations-2026-08-11"`

  - `"webhooks-2026-10-07"`

  - `"admin-user-sign-out-2026-10-08"`

  - `"message-threads-2026-08-12"`

  - `"analytics-usage-cost-2026-08-24"`

  - `"experimental-claude-tag-2026-10-21"`

  - `"admin-ip-allowlist-2026-10-22"`

  - `"ce-claude-code-managed-settings-2026-10-06"`

  - `"ce-connectors-2026-09-16"`

  - `"ce-project-tags-2026-10-09"`

  - `"efs-2026-10-01"`

  - `"google-managed-data-controls-2026-09-01"`

  - `"mcp-client-2026-11-21"`

  - `"platform-efs-attestation-2026-11-05"`

  - `"resumption-2026-10-08"`

  - `"thinking-display-titles-2026-12-01"`

  - `"user-profiles-billing-2026-10-01"`

- `"anthropic-workspace-id": optional string`

  Optional header to select the Workspace for this request. The value is a Workspace ID (for example, `wrkspc_011CZkZaBF1tNoB5wlCeusgy`).

  Only needed for credentials that can act on more than one Workspace. A credential that belongs to a specific Workspace may omit it; if sent, it must match that Workspace.

#### Returns

- `BetaUserProfile object`

  A record of an entity that the platform serves through the API, such as an end-user of the platform's product or a company that the platform resells Claude access to.

  A Messages, Message Batches or token counting request can send a profile's `id` in the `anthropic-user-profile-id` header to attribute the request to that entity.

  - `type: "user_profile"`

    Object type. Always `user_profile`.

  - `id: string`

    Unique identifier for this user profile, prefixed `uprof_`.

  - `access_type: "application" or "passthrough"`

    How the platform uses the API for this entity: `application` (default) or `passthrough`. Absent under the legacy `user-profiles-2026-03-24` beta header.

    - `"application"`

      The user profile represents an individual end-user of a product that the platform builds on the API. New profiles get this value by default.

    - `"passthrough"`

      The user profile represents a company that the platform resells Claude access to.

  - `created_at: string`

    When this user profile was created, in RFC 3339 format.

    format: date-time

  - `enforcement_actions: array of BetaUserProfileEnforcementAction`

    The enforcement actions open on this profile; empty when none is open. Absent under the `user-profiles-2026-09-04` and earlier beta headers.

    - `BetaUserProfileEnforcementActionRestriction object`

      Anthropic has limited how it serves the end user until the action is resolved. The end user may still be served in part.

      - `type: "restriction"`

      - `id: string`

        The action's ID (`enac_...`), stable while the action is open.

      - `action: BetaUserProfileEnforcementActionNextStep or null`

        The next step on the action: `verify` or `null`. `verify`: the end user can clear it now by passing an identity check. `null`: there is nothing the end user can do now to clear it, including while Anthropic reviews an identity check the end user submitted.

      - `expires_at: string or null`

        When the action ends on its own, in RFC 3339 format; it stops showing once this time has passed. `null` when it has no end date, and always `null` when `reason` is `account_compromise`.

        format: date-time

      - `opened_at: string`

        When Anthropic opened the action, in RFC 3339 format.

        format: date-time

      - `reason: BetaUserProfileEnforcementActionReason`

        Why Anthropic placed the limit: `unsupported_region`, `fraud_or_abuse`, `high_harm`, `usage_policy_violation`, `account_compromise` or `unspecified`.

        - `"unsupported_region"`

        - `"fraud_or_abuse"`

        - `"high_harm"`

        - `"usage_policy_violation"`

        - `"account_compromise"`

        - `"unspecified"`

    - `BetaUserProfileEnforcementActionBan object`

      Anthropic has stopped serving the end user where the ban applies and does not plan to serve them there again.

      - `type: "ban"`

      - `id: string`

        The action's ID (`enac_...`), stable while the action is open.

      - `action: BetaUserProfileEnforcementActionNextStep or null`

        Always `null`: the end user cannot clear a ban.

      - `expires_at: string or null`

        Always `null`: a ban has no end date.

        format: date-time

      - `opened_at: string`

        When Anthropic opened the action, in RFC 3339 format.

        format: date-time

      - `reason: BetaUserProfileEnforcementActionReason`

        Why Anthropic placed the limit: `unsupported_region`, `fraud_or_abuse`, `high_harm`, `usage_policy_violation`, `account_compromise` or `unspecified`.

  - `enforcement_status: BetaUserProfileEnforcementStatus`

    Anthropic's enforcement status of this profile, from its open enforcement actions and any identity check under review, by the first rule that applies: `banned` while any open action is a `ban`; `pending` while a restriction that an identity check can clear is open, the end user has submitted that check, Anthropic's review of it has not ended, and no open action's `reason` is `account_compromise`; `restricted` while any action is open; `unrestricted` while none is. Absent under the `user-profiles-2026-09-04` and earlier beta headers.

    - `"unrestricted"`

    - `"pending"`

    - `"restricted"`

    - `"banned"`

  - `external_user_details: BetaUserProfileExternalUserDetails`

    Details about the entity this profile represents, as the platform states them; not verified by Anthropic. Every field is present, `null` until the platform supplies a value. Absent under the legacy `user-profiles-2026-03-24` and `user-profiles-2026-08-18` beta headers, which serve `reference_id` as the top-level `external_id` and, under `user-profiles-2026-08-18`, `onboarded_at` as `external_user_onboarded_at`.

    - `account_status: "active" or "suspended" or "blocked" or null`

      The status of the entity's account on the platform: `active`, `suspended` or `blocked`. `null` until the platform supplies one.

      - `"active"`

        The platform has neither restricted nor barred the account of the entity that the user profile represents.

      - `"suspended"`

        The platform has restricted the account of the entity that the user profile represents and may restore it.

      - `"blocked"`

        The platform has barred the account of the entity that the user profile represents.

    - `country: string or null`

      The country the platform associates with the entity, as an ISO 3166-1 alpha-2 code. `null` until the platform supplies one.

    - `email_hash: string or null`

      The platform-computed hash of the entity's email address. `null` until the platform supplies one.

    - `entity_type: "individual" or "business" or "non_profit" or "government" or null`

      What kind of entity the profile represents: `individual`, `business`, `non_profit` or `government`. `null` until the platform supplies one.

      - `"individual"`

      - `"business"`

      - `"non_profit"`

      - `"government"`

    - `name_hash: string or null`

      The platform-computed hash of the entity's name. `null` until the platform supplies one.

    - `onboarded_at: string or null`

      When the entity opened its account with the platform, as stated by the platform, in RFC 3339 format (UTC). `null` until the platform supplies one.

      format: date-time

    - `reference_id: string or null`

      The platform's own reference for the entity. `null` until the platform supplies one.

  - `metadata: map[string]`

    Arbitrary key-value metadata. Maximum 16 pairs, keys up to 64 chars, values up to 512 chars.

  - `name: string or null`

    Real-world name of the entity this profile represents (company or individual). For a company the platform resells Claude access to (`access_type` `passthrough`) this is that company's name. `null` until the platform supplies one.

  - `policy_attestations: map[BetaUserProfilePolicyAttestation]`

    Policy attestations recorded on this profile, keyed by attestation key (for example `efs_edc_20261119`). Each value says how the platform established the attestation. Send the `platform-efs-attestation-2026-11-05` beta header to read these; without that header this can be `{}` whatever the profile holds.

    - `BetaUserProfilePolicyAttestationListMatch object`

      The platform found the end customer in a version of the attestation key's eligibility list.

      - `type: "list"`

      - `eligibility_list_id: string`

        ID of the version of the attestation key's eligibility list in which the platform found the end customer, prefixed `elst_`.

    - `BetaUserProfilePolicyAttestationDefinition object`

      The platform itself applied the definition in the attestation key's policy. Only platforms that Anthropic has approved to apply the definition themselves may use this type. Others use `list`.

      - `type: "policy"`

    - `BetaUserProfilePolicyAttestationUnspecified object`

      The attestation was recorded without saying how it was established.

      - `type: "unspecified"`

  - `programs: BetaUserProfilePrograms`

    The profile's standing in each Anthropic program, such as the Cyber Verification Program. Present when the request sends no user-profiles beta header; absent under the `user-profiles-2026-09-04` and earlier beta headers, which serve `trust_grants` instead.

    - `cyber: BetaUserProfileCyberProgram or null`

      The profile's standing in the Cyber Verification Program. `null` when the profile has no status in it. Only retrieving the profile gives the full answer: a list or update response can show `null`, or a status other than `active`, for a profile that reads `active` when retrieved.

      - `requirements: BetaUserProfileCyberRequirements or null`

        What a request that names the profile must allow to get the relaxed safeguards of every `active` tier. `null` when no tier is `active`, and wherever `tiers` is `{}`.

        - `data_retention: boolean`

          Whether Anthropic must be able to retain the request's inference data.

        - `human_review: boolean`

          Whether Anthropic personnel must be allowed to review the data retained from the request.

      - `status: BetaUserProfileProgramStatus`

        `active` when at least one tier is `active`, or when the profile has the program's access to earlier models. That access is not a tier: a profile that has it alone reads `active` with every tier `inactive`, or with `tiers` `{}` on a response that does not report tiers. When nothing is `active`, `pending` means that an application or enrollment is under review, or that what Anthropic approved does not yet apply to this profile, and `rejected` means that the application or enrollment was declined.

        - `"active"`

          The profile is in the program.

        - `"pending"`

          The profile is not in the program yet, and something is still awaited.

        - `"rejected"`

          The profile is not in the program and nothing is awaited: Anthropic has declined, or has withdrawn an earlier approval.

      - `tiers: map[BetaUserProfileCyberTier]`

        The program's tiers, keyed by tier: `a` (Specialized Access), `b` (Red Team Access) and `c` (Defense Access). A response reports either every tier or none. When it reports them, as retrieving the profile normally does, every tier has a key, whether or not it applies to the profile. When it does not, as in the list of user profiles, `tiers` is `{}`, which does not mean that the tiers are inactive. No tier implies another, so read the tier you need. Anthropic may add tiers; ignore a key you do not recognize.

        - `status: "active" or "inactive"`

          `active` when the tier applies to the profile, otherwise `inactive`. The response does not say why a tier is `inactive`: it can be in review, declined, withdrawn, never applied for, or approved but not applied to this profile.

          - `"active"`

          - `"inactive"`

    - `efs: BetaUserProfileEfsProgram or null`

      The profile's standing in Enterprise Frontier Safeguards. `null` unless the platform's attestation for the program is in place on this profile, or the entity it represents has applied to the program. A list of user profiles does not report this program: there it reads `null` for every profile, so retrieve the profile to read it.

      - `features: map[BetaUserProfileEfsFeature]`

        The program's features, keyed by feature: `data_retention_exemption` (use of models that normally require data retention, without the data being retained), `cmek` (customer-managed encryption keys) and `storage` (customer-owned storage). Every feature that the caller's organization may read has a key, whether or not it is approved; a missing key does not mean that the feature is inactive. Anthropic may add features; ignore a key you do not recognize.

        - `status: "active" or "inactive"`

          `active` when Anthropic has approved the entity the profile represents to use the feature, otherwise `inactive`. `active` does not mean that the feature is set up or switched on, which is a separate step.

          - `"active"`

          - `"inactive"`

      - `status: BetaUserProfileProgramStatus`

        Anthropic's decision on the entity the profile represents: `pending` while it is awaited, `active` once Anthropic has approved the entity for the program, or `rejected` once Anthropic has declined or has removed the entity from the program. `active` does not mean that any one feature is approved: read the feature you need in `features`.

  - `updated_at: string`

    When this user profile was last modified, in RFC 3339 format. It normally also updates shortly after Anthropic gives the profile an approval or withdraws one. Other changes to the statuses that Anthropic reports do not always update it, so read the status itself rather than watching this timestamp.

    format: date-time

#### Example

```bash
curl https://api.anthropic.com/v1/user_profiles/$USER_PROFILE_ID \
    -H 'anthropic-version: 2026-10-21' \
    -H "Authorization: Bearer $ANTHROPIC_API_KEY"
```

##### Response (200)

```json
{
  "id": "uprof_011CZkZCu8hGbp5mYRQgUmz9",
  "access_type": "application",
  "created_at": "2026-03-15T10:00:00Z",
  "enforcement_actions": [],
  "enforcement_status": "unrestricted",
  "external_user_details": {
    "account_status": "active",
    "country": "US",
    "email_hash": null,
    "entity_type": "business",
    "name_hash": null,
    "onboarded_at": "2024-11-02T08:15:00Z",
    "reference_id": "user_12345"
  },
  "metadata": {},
  "name": "Example User",
  "policy_attestations": {},
  "programs": {
    "cyber": {
      "requirements": null,
      "status": "active",
      "tiers": {
        "a": {
          "status": "inactive"
        },
        "b": {
          "status": "inactive"
        },
        "c": {
          "status": "inactive"
        }
      }
    },
    "efs": null
  },
  "type": "user_profile",
  "updated_at": "2026-03-15T10:00:00Z"
}
```

#### Example (Claude Platform on AWS)

```bash
curl https://aws-external-anthropic.$AWS_REGION.api.aws/v1/user_profiles/$USER_PROFILE_ID \
    -H 'anthropic-version: 2026-10-21' \
    --aws-sigv4 "aws:amz:$AWS_REGION:aws-external-anthropic" \
    --user "$AWS_ACCESS_KEY_ID:$AWS_SECRET_ACCESS_KEY" \
    -H "x-amz-security-token: $AWS_SESSION_TOKEN" \
    -H "anthropic-workspace-id: $ANTHROPIC_AWS_WORKSPACE_ID"
```

#### Example (Google Cloud, Anthropic managed)

```bash
curl https://claude.googleapis.com/v1/projects/$ANTHROPIC_GOOGLE_CLOUD_PROJECT/locations/global/claudeOrganization/invoke/v1/user_profiles/$USER_PROFILE_ID \
    -H 'anthropic-version: 2026-10-21' \
    -H "Authorization: Bearer $(gcloud auth application-default print-access-token)"
```

### Update User Profile

**POST** `/v1/user_profiles/{user_profile_id}`

Change the details of a user profile, leaving the fields that you don't send as they are.

See the [User profiles guide](https://platform.claude.com/docs/en/manage-claude/user-profiles?sdk=http#update-a-profile) for how each field is updated.

#### Path parameters

- `user_profile_id: string`

  The ID of the user profile to update (`uprof_...`).

#### Headers

- `"anthropic-version": optional string`

  The version of the Claude API you want to use.

  Read more about versioning and our version history [here](https://platform.claude.com/docs/en/api/versioning?sdk=http).

- `"anthropic-beta": optional array of AnthropicBeta`

  Optional header to specify the beta version(s) you want to use.

  - `string`

  - `"computer-use-2024-10-22"`

  - `"computer-use-2025-01-24"`

  - `"output-128k-2025-02-19"`

  - `"mcp-client-2025-04-04"`

  - `"mcp-client-2025-11-20"`

  - `"dev-full-thinking-2025-05-14"`

  - `"interleaved-thinking-2025-05-14"`

  - `"code-execution-2025-05-22"`

  - `"context-1m-2025-08-07"`

  - `"context-management-2025-06-27"`

  - `"model-context-window-exceeded-2025-08-26"`

  - `"fast-mode-2026-02-01"`

  - `"output-300k-2026-03-24"`

  - `"user-profiles-2026-03-24"`

  - `"user-profiles-2026-08-18"`

  - `"user-profiles-2026-09-04"`

  - `"advisor-tool-2026-03-01"`

  - `"managed-agents-2026-04-01"`

  - `"dreaming-2026-04-21"`

  - `"thinking-token-count-2026-05-13"`

  - `"server-side-fallback-2026-06-01"`

  - `"server-side-fallback-2026-07-01"`

  - `"fallback-credit-2026-06-01"`

  - `"fallback-credit-2026-07-01"`

  - `"agent-memory-2026-07-22"`

  - `"mid-conversation-tool-changes-2026-07-01"`

  - `"compact-2026-01-12"`

  - `"computer-use-2025-11-24"`

  - `"mcp-tunnels-2026-06-22"`

  - `"structured-outputs-2025-11-13"`

  - `"task-budgets-2026-03-13"`

  - `"thinking-display-updates-2026-08-18"`

  - `"mid-conversation-output-config-2026-07-01"`

  - `"thinking-binding-controls-2026-08-01"`

  - `"mid-conversation-system-clear-at-2026-08-21"`

  - `"compact-2026-09-04"`

  - `"inline-tools-2026-09-15"`

  - `"mcp-client-2026-09-15"`

  - `"ce-plugins-2026-09-01"`

  - `"spend-limit-reads-2026-09-26"`

  - `"telemetry-destinations-2026-08-11"`

  - `"webhooks-2026-10-07"`

  - `"admin-user-sign-out-2026-10-08"`

  - `"message-threads-2026-08-12"`

  - `"analytics-usage-cost-2026-08-24"`

  - `"experimental-claude-tag-2026-10-21"`

  - `"admin-ip-allowlist-2026-10-22"`

  - `"ce-claude-code-managed-settings-2026-10-06"`

  - `"ce-connectors-2026-09-16"`

  - `"ce-project-tags-2026-10-09"`

  - `"efs-2026-10-01"`

  - `"google-managed-data-controls-2026-09-01"`

  - `"mcp-client-2026-11-21"`

  - `"platform-efs-attestation-2026-11-05"`

  - `"resumption-2026-10-08"`

  - `"thinking-display-titles-2026-12-01"`

  - `"user-profiles-billing-2026-10-01"`

- `"anthropic-workspace-id": optional string`

  Optional header to select the Workspace for this request. The value is a Workspace ID (for example, `wrkspc_011CZkZaBF1tNoB5wlCeusgy`).

  Only needed for credentials that can act on more than one Workspace. A credential that belongs to a specific Workspace may omit it; if sent, it must match that Workspace.

#### Body parameters

- `access_type: optional "application" or "passthrough" or null`

  If present, replaces the stored access type. Omit to leave unchanged.

  - `"application"`

    The user profile represents an individual end-user of a product that the platform builds on the API. New profiles get this value by default.

  - `"passthrough"`

    The user profile represents a company that the platform resells Claude access to.

- `external_user_details: optional BetaUserProfileExternalUserDetailsParams`

  Details about the entity this profile represents, as the platform states them. Each field sent replaces the stored value; omit a field to leave it unchanged. Once set, a value cannot be cleared and `null` is rejected. Not accepted under the legacy `user-profiles-2026-03-24` and `user-profiles-2026-08-18` beta headers.

  - `account_status: optional "active" or "suspended" or "blocked" or null`

    The status of the entity's account on the platform: `active`, `suspended` or `blocked`.

    - `"active"`

      The platform has neither restricted nor barred the account of the entity that the user profile represents.

    - `"suspended"`

      The platform has restricted the account of the entity that the user profile represents and may restore it.

    - `"blocked"`

      The platform has barred the account of the entity that the user profile represents.

  - `country: optional string or null`

    The country of the entity (not of the platform), as the platform determines it: an ISO 3166-1 alpha-2 code in upper case, for example `US`. Only the form, two uppercase ASCII letters, is checked.

    pattern: ^[A-Z]{2}$

  - `email_hash: optional string or null`

    A hash of the entity's email address, computed by the platform. Anthropic treats it as an opaque string and does not prescribe the hash function. 1 to 255 characters.

    minLength: 1, maxLength: 255

  - `entity_type: optional "individual" or "business" or "non_profit" or "government" or null`

    What kind of entity the profile represents: `individual`, `business`, `non_profit` or `government`.

    - `"individual"`

    - `"business"`

    - `"non_profit"`

    - `"government"`

  - `name_hash: optional string or null`

    A hash of the entity's name, computed by the platform. Anthropic treats it as an opaque string and does not prescribe the hash function. 1 to 255 characters.

    minLength: 1, maxLength: 255

  - `onboarded_at: optional string`

    When the entity opened its account with the platform, in RFC 3339 format: for an `application` profile, when the end-user signed up; for a `passthrough` profile, when the company became the platform's customer. Must be a complete timestamp no more than 1 minute in the future.

    format: date-time

  - `reference_id: optional string or null`

    The platform's own reference for the entity, for example the key of the end-user's row in the platform's database. Not interpreted by Anthropic and not enforced unique. 1 to 255 characters.

    minLength: 1, maxLength: 255

- `metadata: optional map[string]`

  Key-value pairs to merge into the stored metadata. Keys provided overwrite existing values. To remove a key, set its value to an empty string. Keys not provided are left unchanged. Maximum 16 keys, with keys up to 64 characters and values up to 512 characters.

- `name: optional string or null`

  If present, replaces the stored name. Omit to leave unchanged. Maximum 255 characters.

  minLength: 1, maxLength: 255

- `policy_attestations: optional map[BetaUserProfilePolicyAttestationParams]`

  Policy attestations to merge into the stored set, keyed by attestation key (for example `efs_edc_20261119`). Each value says how the platform established the attestation, and replaces the stored value whole. A key sent with `null` is withdrawn. Keys not provided are left unchanged. Keys must be attestation keys that Anthropic has published; any other key is rejected. Needs the `platform-efs-attestation-2026-11-05` beta header, and only platforms that Anthropic has approved for this can send it.

  - `BetaUserProfilePolicyAttestationListMatch object`

    The platform found the end customer in a version of the attestation key's eligibility list.

    - `type: "list"`

    - `eligibility_list_id: string`

      ID of the version of the attestation key's eligibility list in which the platform found the end customer, prefixed `elst_`.

  - `BetaUserProfilePolicyAttestationDefinition object`

    The platform itself applied the definition in the attestation key's policy. Only platforms that Anthropic has approved to apply the definition themselves may use this type. Others use `list`.

    - `type: "policy"`

#### Returns

- `BetaUserProfile object`

  A record of an entity that the platform serves through the API, such as an end-user of the platform's product or a company that the platform resells Claude access to.

  A Messages, Message Batches or token counting request can send a profile's `id` in the `anthropic-user-profile-id` header to attribute the request to that entity.

  - `type: "user_profile"`

    Object type. Always `user_profile`.

  - `id: string`

    Unique identifier for this user profile, prefixed `uprof_`.

  - `access_type: "application" or "passthrough"`

    How the platform uses the API for this entity: `application` (default) or `passthrough`. Absent under the legacy `user-profiles-2026-03-24` beta header.

    - `"application"`

      The user profile represents an individual end-user of a product that the platform builds on the API. New profiles get this value by default.

    - `"passthrough"`

      The user profile represents a company that the platform resells Claude access to.

  - `created_at: string`

    When this user profile was created, in RFC 3339 format.

    format: date-time

  - `enforcement_actions: array of BetaUserProfileEnforcementAction`

    The enforcement actions open on this profile; empty when none is open. Absent under the `user-profiles-2026-09-04` and earlier beta headers.

    - `BetaUserProfileEnforcementActionRestriction object`

      Anthropic has limited how it serves the end user until the action is resolved. The end user may still be served in part.

      - `type: "restriction"`

      - `id: string`

        The action's ID (`enac_...`), stable while the action is open.

      - `action: BetaUserProfileEnforcementActionNextStep or null`

        The next step on the action: `verify` or `null`. `verify`: the end user can clear it now by passing an identity check. `null`: there is nothing the end user can do now to clear it, including while Anthropic reviews an identity check the end user submitted.

      - `expires_at: string or null`

        When the action ends on its own, in RFC 3339 format; it stops showing once this time has passed. `null` when it has no end date, and always `null` when `reason` is `account_compromise`.

        format: date-time

      - `opened_at: string`

        When Anthropic opened the action, in RFC 3339 format.

        format: date-time

      - `reason: BetaUserProfileEnforcementActionReason`

        Why Anthropic placed the limit: `unsupported_region`, `fraud_or_abuse`, `high_harm`, `usage_policy_violation`, `account_compromise` or `unspecified`.

        - `"unsupported_region"`

        - `"fraud_or_abuse"`

        - `"high_harm"`

        - `"usage_policy_violation"`

        - `"account_compromise"`

        - `"unspecified"`

    - `BetaUserProfileEnforcementActionBan object`

      Anthropic has stopped serving the end user where the ban applies and does not plan to serve them there again.

      - `type: "ban"`

      - `id: string`

        The action's ID (`enac_...`), stable while the action is open.

      - `action: BetaUserProfileEnforcementActionNextStep or null`

        Always `null`: the end user cannot clear a ban.

      - `expires_at: string or null`

        Always `null`: a ban has no end date.

        format: date-time

      - `opened_at: string`

        When Anthropic opened the action, in RFC 3339 format.

        format: date-time

      - `reason: BetaUserProfileEnforcementActionReason`

        Why Anthropic placed the limit: `unsupported_region`, `fraud_or_abuse`, `high_harm`, `usage_policy_violation`, `account_compromise` or `unspecified`.

  - `enforcement_status: BetaUserProfileEnforcementStatus`

    Anthropic's enforcement status of this profile, from its open enforcement actions and any identity check under review, by the first rule that applies: `banned` while any open action is a `ban`; `pending` while a restriction that an identity check can clear is open, the end user has submitted that check, Anthropic's review of it has not ended, and no open action's `reason` is `account_compromise`; `restricted` while any action is open; `unrestricted` while none is. Absent under the `user-profiles-2026-09-04` and earlier beta headers.

    - `"unrestricted"`

    - `"pending"`

    - `"restricted"`

    - `"banned"`

  - `external_user_details: BetaUserProfileExternalUserDetails`

    Details about the entity this profile represents, as the platform states them; not verified by Anthropic. Every field is present, `null` until the platform supplies a value. Absent under the legacy `user-profiles-2026-03-24` and `user-profiles-2026-08-18` beta headers, which serve `reference_id` as the top-level `external_id` and, under `user-profiles-2026-08-18`, `onboarded_at` as `external_user_onboarded_at`.

    - `account_status: "active" or "suspended" or "blocked" or null`

      The status of the entity's account on the platform: `active`, `suspended` or `blocked`. `null` until the platform supplies one.

      - `"active"`

        The platform has neither restricted nor barred the account of the entity that the user profile represents.

      - `"suspended"`

        The platform has restricted the account of the entity that the user profile represents and may restore it.

      - `"blocked"`

        The platform has barred the account of the entity that the user profile represents.

    - `country: string or null`

      The country the platform associates with the entity, as an ISO 3166-1 alpha-2 code. `null` until the platform supplies one.

    - `email_hash: string or null`

      The platform-computed hash of the entity's email address. `null` until the platform supplies one.

    - `entity_type: "individual" or "business" or "non_profit" or "government" or null`

      What kind of entity the profile represents: `individual`, `business`, `non_profit` or `government`. `null` until the platform supplies one.

      - `"individual"`

      - `"business"`

      - `"non_profit"`

      - `"government"`

    - `name_hash: string or null`

      The platform-computed hash of the entity's name. `null` until the platform supplies one.

    - `onboarded_at: string or null`

      When the entity opened its account with the platform, as stated by the platform, in RFC 3339 format (UTC). `null` until the platform supplies one.

      format: date-time

    - `reference_id: string or null`

      The platform's own reference for the entity. `null` until the platform supplies one.

  - `metadata: map[string]`

    Arbitrary key-value metadata. Maximum 16 pairs, keys up to 64 chars, values up to 512 chars.

  - `name: string or null`

    Real-world name of the entity this profile represents (company or individual). For a company the platform resells Claude access to (`access_type` `passthrough`) this is that company's name. `null` until the platform supplies one.

  - `policy_attestations: map[BetaUserProfilePolicyAttestation]`

    Policy attestations recorded on this profile, keyed by attestation key (for example `efs_edc_20261119`). Each value says how the platform established the attestation. Send the `platform-efs-attestation-2026-11-05` beta header to read these; without that header this can be `{}` whatever the profile holds.

    - `BetaUserProfilePolicyAttestationListMatch object`

      The platform found the end customer in a version of the attestation key's eligibility list.

      - `type: "list"`

      - `eligibility_list_id: string`

        ID of the version of the attestation key's eligibility list in which the platform found the end customer, prefixed `elst_`.

    - `BetaUserProfilePolicyAttestationDefinition object`

      The platform itself applied the definition in the attestation key's policy. Only platforms that Anthropic has approved to apply the definition themselves may use this type. Others use `list`.

      - `type: "policy"`

    - `BetaUserProfilePolicyAttestationUnspecified object`

      The attestation was recorded without saying how it was established.

      - `type: "unspecified"`

  - `programs: BetaUserProfilePrograms`

    The profile's standing in each Anthropic program, such as the Cyber Verification Program. Present when the request sends no user-profiles beta header; absent under the `user-profiles-2026-09-04` and earlier beta headers, which serve `trust_grants` instead.

    - `cyber: BetaUserProfileCyberProgram or null`

      The profile's standing in the Cyber Verification Program. `null` when the profile has no status in it. Only retrieving the profile gives the full answer: a list or update response can show `null`, or a status other than `active`, for a profile that reads `active` when retrieved.

      - `requirements: BetaUserProfileCyberRequirements or null`

        What a request that names the profile must allow to get the relaxed safeguards of every `active` tier. `null` when no tier is `active`, and wherever `tiers` is `{}`.

        - `data_retention: boolean`

          Whether Anthropic must be able to retain the request's inference data.

        - `human_review: boolean`

          Whether Anthropic personnel must be allowed to review the data retained from the request.

      - `status: BetaUserProfileProgramStatus`

        `active` when at least one tier is `active`, or when the profile has the program's access to earlier models. That access is not a tier: a profile that has it alone reads `active` with every tier `inactive`, or with `tiers` `{}` on a response that does not report tiers. When nothing is `active`, `pending` means that an application or enrollment is under review, or that what Anthropic approved does not yet apply to this profile, and `rejected` means that the application or enrollment was declined.

        - `"active"`

          The profile is in the program.

        - `"pending"`

          The profile is not in the program yet, and something is still awaited.

        - `"rejected"`

          The profile is not in the program and nothing is awaited: Anthropic has declined, or has withdrawn an earlier approval.

      - `tiers: map[BetaUserProfileCyberTier]`

        The program's tiers, keyed by tier: `a` (Specialized Access), `b` (Red Team Access) and `c` (Defense Access). A response reports either every tier or none. When it reports them, as retrieving the profile normally does, every tier has a key, whether or not it applies to the profile. When it does not, as in the list of user profiles, `tiers` is `{}`, which does not mean that the tiers are inactive. No tier implies another, so read the tier you need. Anthropic may add tiers; ignore a key you do not recognize.

        - `status: "active" or "inactive"`

          `active` when the tier applies to the profile, otherwise `inactive`. The response does not say why a tier is `inactive`: it can be in review, declined, withdrawn, never applied for, or approved but not applied to this profile.

          - `"active"`

          - `"inactive"`

    - `efs: BetaUserProfileEfsProgram or null`

      The profile's standing in Enterprise Frontier Safeguards. `null` unless the platform's attestation for the program is in place on this profile, or the entity it represents has applied to the program. A list of user profiles does not report this program: there it reads `null` for every profile, so retrieve the profile to read it.

      - `features: map[BetaUserProfileEfsFeature]`

        The program's features, keyed by feature: `data_retention_exemption` (use of models that normally require data retention, without the data being retained), `cmek` (customer-managed encryption keys) and `storage` (customer-owned storage). Every feature that the caller's organization may read has a key, whether or not it is approved; a missing key does not mean that the feature is inactive. Anthropic may add features; ignore a key you do not recognize.

        - `status: "active" or "inactive"`

          `active` when Anthropic has approved the entity the profile represents to use the feature, otherwise `inactive`. `active` does not mean that the feature is set up or switched on, which is a separate step.

          - `"active"`

          - `"inactive"`

      - `status: BetaUserProfileProgramStatus`

        Anthropic's decision on the entity the profile represents: `pending` while it is awaited, `active` once Anthropic has approved the entity for the program, or `rejected` once Anthropic has declined or has removed the entity from the program. `active` does not mean that any one feature is approved: read the feature you need in `features`.

  - `updated_at: string`

    When this user profile was last modified, in RFC 3339 format. It normally also updates shortly after Anthropic gives the profile an approval or withdraws one. Other changes to the statuses that Anthropic reports do not always update it, so read the status itself rather than watching this timestamp.

    format: date-time

#### Example

```bash
curl https://api.anthropic.com/v1/user_profiles/$USER_PROFILE_ID \
    -H 'Content-Type: application/json' \
    -H 'anthropic-version: 2026-10-21' \
    -H "Authorization: Bearer $ANTHROPIC_API_KEY" \
    -d '{
          "external_user_details": {
            "account_status": "suspended"
          }
        }'
```

##### Response (200)

```json
{
  "id": "uprof_011CZkZCu8hGbp5mYRQgUmz9",
  "access_type": "application",
  "created_at": "2026-03-15T10:00:00Z",
  "enforcement_actions": [],
  "enforcement_status": "unrestricted",
  "external_user_details": {
    "account_status": "active",
    "country": "US",
    "email_hash": null,
    "entity_type": "business",
    "name_hash": null,
    "onboarded_at": "2024-11-02T08:15:00Z",
    "reference_id": "user_12345"
  },
  "metadata": {},
  "name": "Example User",
  "policy_attestations": {},
  "programs": {
    "cyber": {
      "requirements": null,
      "status": "active",
      "tiers": {
        "a": {
          "status": "inactive"
        },
        "b": {
          "status": "inactive"
        },
        "c": {
          "status": "inactive"
        }
      }
    },
    "efs": null
  },
  "type": "user_profile",
  "updated_at": "2026-03-15T10:00:00Z"
}
```

#### Example (Claude Platform on AWS)

```bash
curl https://aws-external-anthropic.$AWS_REGION.api.aws/v1/user_profiles/$USER_PROFILE_ID \
    -H 'Content-Type: application/json' \
    -H 'anthropic-version: 2026-10-21' \
    --aws-sigv4 "aws:amz:$AWS_REGION:aws-external-anthropic" \
    --user "$AWS_ACCESS_KEY_ID:$AWS_SECRET_ACCESS_KEY" \
    -H "x-amz-security-token: $AWS_SESSION_TOKEN" \
    -H "anthropic-workspace-id: $ANTHROPIC_AWS_WORKSPACE_ID" \
    -d '{
          "external_user_details": {
            "account_status": "suspended"
          }
        }'
```

#### Example (Google Cloud, Anthropic managed)

```bash
curl https://claude.googleapis.com/v1/projects/$ANTHROPIC_GOOGLE_CLOUD_PROJECT/locations/global/claudeOrganization/invoke/v1/user_profiles/$USER_PROFILE_ID \
    -H 'Content-Type: application/json' \
    -H 'anthropic-version: 2026-10-21' \
    -H "Authorization: Bearer $(gcloud auth application-default print-access-token)" \
    -d '{
          "external_user_details": {
            "account_status": "suspended"
          }
        }'
```

### Delete User Profile

**DELETE** `/v1/user_profiles/{user_profile_id}`

Delete a user profile, for example when the end customer closes their account.

Stop sending the profile's ID first. See the [User profiles guide](https://platform.claude.com/docs/en/manage-claude/user-profiles?sdk=http#delete-a-profile) for what happens after a delete.

#### Path parameters

- `user_profile_id: string`

  The ID of the user profile to delete (`uprof_...`).

#### Headers

- `"anthropic-version": optional string`

  The version of the Claude API you want to use.

  Read more about versioning and our version history [here](https://platform.claude.com/docs/en/api/versioning?sdk=http).

- `"anthropic-beta": optional array of AnthropicBeta`

  Optional header to specify the beta version(s) you want to use.

  - `string`

  - `"computer-use-2024-10-22"`

  - `"computer-use-2025-01-24"`

  - `"output-128k-2025-02-19"`

  - `"mcp-client-2025-04-04"`

  - `"mcp-client-2025-11-20"`

  - `"dev-full-thinking-2025-05-14"`

  - `"interleaved-thinking-2025-05-14"`

  - `"code-execution-2025-05-22"`

  - `"context-1m-2025-08-07"`

  - `"context-management-2025-06-27"`

  - `"model-context-window-exceeded-2025-08-26"`

  - `"fast-mode-2026-02-01"`

  - `"output-300k-2026-03-24"`

  - `"user-profiles-2026-03-24"`

  - `"user-profiles-2026-08-18"`

  - `"user-profiles-2026-09-04"`

  - `"advisor-tool-2026-03-01"`

  - `"managed-agents-2026-04-01"`

  - `"dreaming-2026-04-21"`

  - `"thinking-token-count-2026-05-13"`

  - `"server-side-fallback-2026-06-01"`

  - `"server-side-fallback-2026-07-01"`

  - `"fallback-credit-2026-06-01"`

  - `"fallback-credit-2026-07-01"`

  - `"agent-memory-2026-07-22"`

  - `"mid-conversation-tool-changes-2026-07-01"`

  - `"compact-2026-01-12"`

  - `"computer-use-2025-11-24"`

  - `"mcp-tunnels-2026-06-22"`

  - `"structured-outputs-2025-11-13"`

  - `"task-budgets-2026-03-13"`

  - `"thinking-display-updates-2026-08-18"`

  - `"mid-conversation-output-config-2026-07-01"`

  - `"thinking-binding-controls-2026-08-01"`

  - `"mid-conversation-system-clear-at-2026-08-21"`

  - `"compact-2026-09-04"`

  - `"inline-tools-2026-09-15"`

  - `"mcp-client-2026-09-15"`

  - `"ce-plugins-2026-09-01"`

  - `"spend-limit-reads-2026-09-26"`

  - `"telemetry-destinations-2026-08-11"`

  - `"webhooks-2026-10-07"`

  - `"admin-user-sign-out-2026-10-08"`

  - `"message-threads-2026-08-12"`

  - `"analytics-usage-cost-2026-08-24"`

  - `"experimental-claude-tag-2026-10-21"`

  - `"admin-ip-allowlist-2026-10-22"`

  - `"ce-claude-code-managed-settings-2026-10-06"`

  - `"ce-connectors-2026-09-16"`

  - `"ce-project-tags-2026-10-09"`

  - `"efs-2026-10-01"`

  - `"google-managed-data-controls-2026-09-01"`

  - `"mcp-client-2026-11-21"`

  - `"platform-efs-attestation-2026-11-05"`

  - `"resumption-2026-10-08"`

  - `"thinking-display-titles-2026-12-01"`

  - `"user-profiles-billing-2026-10-01"`

- `"anthropic-workspace-id": optional string`

  Optional header to select the Workspace for this request. The value is a Workspace ID (for example, `wrkspc_011CZkZaBF1tNoB5wlCeusgy`).

  Only needed for credentials that can act on more than one Workspace. A credential that belongs to a specific Workspace may omit it; if sent, it must match that Workspace.

#### Returns

- `BetaDeletedUserProfile object`

  - `type: "user_profile_deleted"`

    Object type. Always `user_profile_deleted`.

  - `user_profile_id: string`

    Identifier of the deleted user profile, prefixed `uprof_`.

  - `id: string`

    **Deprecated**: Use `user_profile_id` instead; `id` always has the same value.

    Identifier of the deleted user profile, prefixed `uprof_`.

#### Example

```bash
curl https://api.anthropic.com/v1/user_profiles/$USER_PROFILE_ID \
    -X DELETE \
    -H 'anthropic-version: 2026-10-21' \
    -H "Authorization: Bearer $ANTHROPIC_API_KEY"
```

##### Response (200)

```json
{
  "id": "uprof_011CZkZCu8hGbp5mYRQgUmz9",
  "type": "user_profile_deleted",
  "user_profile_id": "uprof_011CZkZCu8hGbp5mYRQgUmz9"
}
```

#### Example (Claude Platform on AWS)

```bash
curl https://aws-external-anthropic.$AWS_REGION.api.aws/v1/user_profiles/$USER_PROFILE_ID \
    -X DELETE \
    -H 'anthropic-version: 2026-10-21' \
    --aws-sigv4 "aws:amz:$AWS_REGION:aws-external-anthropic" \
    --user "$AWS_ACCESS_KEY_ID:$AWS_SECRET_ACCESS_KEY" \
    -H "x-amz-security-token: $AWS_SESSION_TOKEN" \
    -H "anthropic-workspace-id: $ANTHROPIC_AWS_WORKSPACE_ID"
```

#### Example (Google Cloud, Anthropic managed)

```bash
curl https://claude.googleapis.com/v1/projects/$ANTHROPIC_GOOGLE_CLOUD_PROJECT/locations/global/claudeOrganization/invoke/v1/user_profiles/$USER_PROFILE_ID \
    -X DELETE \
    -H 'anthropic-version: 2026-10-21' \
    -H "Authorization: Bearer $(gcloud auth application-default print-access-token)"
```

### Create Enrollment URL

**POST** `/v1/user_profiles/{user_profile_id}/enrollment_url`

Create a link that sends the profile's end customer to the Verification Portal from Claude Platform on AWS.

On the Claude API, create an action URL instead. See [Send an end customer a link to the Verification Portal](https://platform.claude.com/docs/en/manage-claude/user-profiles-verification-portal?sdk=http) for when to create the link and what the end customer sees.

#### Path parameters

- `user_profile_id: string`

  The ID of the user profile to create an enrollment URL for (`uprof_...`).

#### Headers

- `"anthropic-version": optional string`

  The version of the Claude API you want to use.

  Read more about versioning and our version history [here](https://platform.claude.com/docs/en/api/versioning?sdk=http).

- `"anthropic-beta": optional array of AnthropicBeta`

  Optional header to specify the beta version(s) you want to use.

  - `string`

  - `"computer-use-2024-10-22"`

  - `"computer-use-2025-01-24"`

  - `"output-128k-2025-02-19"`

  - `"mcp-client-2025-04-04"`

  - `"mcp-client-2025-11-20"`

  - `"dev-full-thinking-2025-05-14"`

  - `"interleaved-thinking-2025-05-14"`

  - `"code-execution-2025-05-22"`

  - `"context-1m-2025-08-07"`

  - `"context-management-2025-06-27"`

  - `"model-context-window-exceeded-2025-08-26"`

  - `"fast-mode-2026-02-01"`

  - `"output-300k-2026-03-24"`

  - `"user-profiles-2026-03-24"`

  - `"user-profiles-2026-08-18"`

  - `"user-profiles-2026-09-04"`

  - `"advisor-tool-2026-03-01"`

  - `"managed-agents-2026-04-01"`

  - `"dreaming-2026-04-21"`

  - `"thinking-token-count-2026-05-13"`

  - `"server-side-fallback-2026-06-01"`

  - `"server-side-fallback-2026-07-01"`

  - `"fallback-credit-2026-06-01"`

  - `"fallback-credit-2026-07-01"`

  - `"agent-memory-2026-07-22"`

  - `"mid-conversation-tool-changes-2026-07-01"`

  - `"compact-2026-01-12"`

  - `"computer-use-2025-11-24"`

  - `"mcp-tunnels-2026-06-22"`

  - `"structured-outputs-2025-11-13"`

  - `"task-budgets-2026-03-13"`

  - `"thinking-display-updates-2026-08-18"`

  - `"mid-conversation-output-config-2026-07-01"`

  - `"thinking-binding-controls-2026-08-01"`

  - `"mid-conversation-system-clear-at-2026-08-21"`

  - `"compact-2026-09-04"`

  - `"inline-tools-2026-09-15"`

  - `"mcp-client-2026-09-15"`

  - `"ce-plugins-2026-09-01"`

  - `"spend-limit-reads-2026-09-26"`

  - `"telemetry-destinations-2026-08-11"`

  - `"webhooks-2026-10-07"`

  - `"admin-user-sign-out-2026-10-08"`

  - `"message-threads-2026-08-12"`

  - `"analytics-usage-cost-2026-08-24"`

  - `"experimental-claude-tag-2026-10-21"`

  - `"admin-ip-allowlist-2026-10-22"`

  - `"ce-claude-code-managed-settings-2026-10-06"`

  - `"ce-connectors-2026-09-16"`

  - `"ce-project-tags-2026-10-09"`

  - `"efs-2026-10-01"`

  - `"google-managed-data-controls-2026-09-01"`

  - `"mcp-client-2026-11-21"`

  - `"platform-efs-attestation-2026-11-05"`

  - `"resumption-2026-10-08"`

  - `"thinking-display-titles-2026-12-01"`

  - `"user-profiles-billing-2026-10-01"`

- `"anthropic-workspace-id": optional string`

  Optional header to select the Workspace for this request. The value is a Workspace ID (for example, `wrkspc_011CZkZaBF1tNoB5wlCeusgy`).

  Only needed for credentials that can act on more than one Workspace. A credential that belongs to a specific Workspace may omit it; if sent, it must match that Workspace.

#### Returns

- `BetaUserProfileEnrollmentURL object`

  A URL to give to the entity that a user profile represents, so that the entity can enroll in a program.

  - `type: "enrollment_url"`

    Object type. Always `enrollment_url`.

  - `expires_at: string`

    When this enrollment URL expires, in RFC 3339 format.

    format: date-time

  - `url: string`

    Enrollment URL to send to the end user. Valid until `expires_at`.

#### Example

```bash
curl https://api.anthropic.com/v1/user_profiles/$USER_PROFILE_ID/enrollment_url \
    -X POST \
    -H 'Content-Length: 0' \
    -H 'anthropic-version: 2026-10-21' \
    -H "Authorization: Bearer $ANTHROPIC_API_KEY"
```

##### Response (200)

```json
{
  "expires_at": "2026-03-15T10:15:00Z",
  "type": "enrollment_url",
  "url": "https://platform.claude.com/user-profiles/enrollment/M3J0bGJxZ2ppMnptbnB1"
}
```

#### Example (Claude Platform on AWS)

```bash
curl https://aws-external-anthropic.$AWS_REGION.api.aws/v1/user_profiles/$USER_PROFILE_ID/enrollment_url \
    -X POST \
    -H 'anthropic-version: 2026-10-21' \
    --aws-sigv4 "aws:amz:$AWS_REGION:aws-external-anthropic" \
    --user "$AWS_ACCESS_KEY_ID:$AWS_SECRET_ACCESS_KEY" \
    -H "x-amz-security-token: $AWS_SESSION_TOKEN" \
    -H "anthropic-workspace-id: $ANTHROPIC_AWS_WORKSPACE_ID"
```

#### Example (Google Cloud, Anthropic managed)

```bash
curl https://claude.googleapis.com/v1/projects/$ANTHROPIC_GOOGLE_CLOUD_PROJECT/locations/global/claudeOrganization/invoke/v1/user_profiles/$USER_PROFILE_ID/enrollment_url \
    -X POST \
    -H 'Content-Length: 0' \
    -H 'anthropic-version: 2026-10-21' \
    -H "Authorization: Bearer $(gcloud auth application-default print-access-token)"
```

## Beta › User Profiles › Action URLs

### Create Action URL

**POST** `/v1/user_profiles/{user_profile_id}/action_urls`

Create a link that sends the profile's end customer to the Verification Portal.

See [Send an end customer a link to the Verification Portal](https://platform.claude.com/docs/en/manage-claude/user-profiles-verification-portal?sdk=http) for when to create the link and what the end customer sees.

#### Path parameters

- `user_profile_id: string`

  The ID of the user profile the action is for (`uprof_...`).

#### Headers

- `"anthropic-version": optional string`

  The version of the Claude API you want to use.

  Read more about versioning and our version history [here](https://platform.claude.com/docs/en/api/versioning?sdk=http).

- `"anthropic-beta": optional array of AnthropicBeta`

  Optional header to specify the beta version(s) you want to use.

  - `string`

  - `"computer-use-2024-10-22"`

  - `"computer-use-2025-01-24"`

  - `"output-128k-2025-02-19"`

  - `"mcp-client-2025-04-04"`

  - `"mcp-client-2025-11-20"`

  - `"dev-full-thinking-2025-05-14"`

  - `"interleaved-thinking-2025-05-14"`

  - `"code-execution-2025-05-22"`

  - `"context-1m-2025-08-07"`

  - `"context-management-2025-06-27"`

  - `"model-context-window-exceeded-2025-08-26"`

  - `"fast-mode-2026-02-01"`

  - `"output-300k-2026-03-24"`

  - `"user-profiles-2026-03-24"`

  - `"user-profiles-2026-08-18"`

  - `"user-profiles-2026-09-04"`

  - `"advisor-tool-2026-03-01"`

  - `"managed-agents-2026-04-01"`

  - `"dreaming-2026-04-21"`

  - `"thinking-token-count-2026-05-13"`

  - `"server-side-fallback-2026-06-01"`

  - `"server-side-fallback-2026-07-01"`

  - `"fallback-credit-2026-06-01"`

  - `"fallback-credit-2026-07-01"`

  - `"agent-memory-2026-07-22"`

  - `"mid-conversation-tool-changes-2026-07-01"`

  - `"compact-2026-01-12"`

  - `"computer-use-2025-11-24"`

  - `"mcp-tunnels-2026-06-22"`

  - `"structured-outputs-2025-11-13"`

  - `"task-budgets-2026-03-13"`

  - `"thinking-display-updates-2026-08-18"`

  - `"mid-conversation-output-config-2026-07-01"`

  - `"thinking-binding-controls-2026-08-01"`

  - `"mid-conversation-system-clear-at-2026-08-21"`

  - `"compact-2026-09-04"`

  - `"inline-tools-2026-09-15"`

  - `"mcp-client-2026-09-15"`

  - `"ce-plugins-2026-09-01"`

  - `"spend-limit-reads-2026-09-26"`

  - `"telemetry-destinations-2026-08-11"`

  - `"webhooks-2026-10-07"`

  - `"admin-user-sign-out-2026-10-08"`

  - `"message-threads-2026-08-12"`

  - `"analytics-usage-cost-2026-08-24"`

  - `"experimental-claude-tag-2026-10-21"`

  - `"admin-ip-allowlist-2026-10-22"`

  - `"ce-claude-code-managed-settings-2026-10-06"`

  - `"ce-connectors-2026-09-16"`

  - `"ce-project-tags-2026-10-09"`

  - `"efs-2026-10-01"`

  - `"google-managed-data-controls-2026-09-01"`

  - `"mcp-client-2026-11-21"`

  - `"platform-efs-attestation-2026-11-05"`

  - `"resumption-2026-10-08"`

  - `"thinking-display-titles-2026-12-01"`

  - `"user-profiles-billing-2026-10-01"`

- `"anthropic-workspace-id": optional string`

  Optional header to select the Workspace for this request. The value is a Workspace ID (for example, `wrkspc_011CZkZaBF1tNoB5wlCeusgy`).

  Only needed for credentials that can act on more than one Workspace. A credential that belongs to a specific Workspace may omit it; if sent, it must match that Workspace.

#### Body parameters

- `action: BetaUserProfileAction`

  The action that the person who opens the URL takes.

  - `BetaUserProfileEnrollEndUserAction object`

    The end-user that the profile represents enrolls in a program.

    - `type: "enroll_end_user"`

#### Returns

- `BetaUserProfileActionURL object`

  A URL to give to the person who takes the requested action.

  - `type: "user_profile_action_url"`

    Object type. Always `user_profile_action_url`.

  - `expires_at: string`

    When the URL stops working, in RFC 3339 format.

    format: date-time

  - `url: string`

    The URL to give to the person who takes the action. Anyone who holds it can open it until `expires_at`.

#### Example

```bash
curl https://api.anthropic.com/v1/user_profiles/$USER_PROFILE_ID/action_urls \
    -H 'Content-Type: application/json' \
    -H 'anthropic-version: 2026-10-21' \
    -H "Authorization: Bearer $ANTHROPIC_API_KEY" \
    -d '{
          "action": {
            "type": "enroll_end_user"
          }
        }'
```

##### Response (200)

```json
{
  "expires_at": "2026-03-15T10:15:00Z",
  "type": "user_profile_action_url",
  "url": "https://platform.claude.com/user-profiles/enrollment/M3J0bGJxZ2ppMnptbnB1"
}
```

#### Example (Google Cloud, Anthropic managed)

```bash
curl https://claude.googleapis.com/v1/projects/$ANTHROPIC_GOOGLE_CLOUD_PROJECT/locations/global/claudeOrganization/invoke/v1/user_profiles/$USER_PROFILE_ID/action_urls \
    -H 'Content-Type: application/json' \
    -H 'anthropic-version: 2026-10-21' \
    -H "Authorization: Bearer $(gcloud auth application-default print-access-token)" \
    -d '{
          "action": {
            "type": "enroll_end_user"
          }
        }'
```

## Beta › User Profiles › Eligibility Lists

### List Eligibility Lists

**GET** `/v1/user_profiles/eligibility_lists`

List the versions of the eligibility list that `policy` names, newest first. To learn whether the newest version has changed from the one you hold, send `limit=1` and compare the `id`. Only platforms that Anthropic has approved for this can call it.

#### Query parameters

- `policy: string`

  The policy attestation key that names the list. A value that names no list returns no versions.

- `limit: optional number`

  The maximum number of versions to return, from 1 to 1000. Defaults to 20.

  format: int32, maximum: 1000

- `page: optional string`

  The cursor for the page to return, taken from `next_page` in a previous response.

  Leave it out to get the first page.

#### Headers

- `"anthropic-version": optional string`

  The version of the Claude API you want to use.

  Read more about versioning and our version history [here](https://platform.claude.com/docs/en/api/versioning?sdk=http).

- `"anthropic-beta": optional array of AnthropicBeta`

  This endpoint is in beta: requests must send `platform-efs-attestation-2026-11-05` in this header.

  - `string`

  - `"computer-use-2024-10-22"`

  - `"computer-use-2025-01-24"`

  - `"output-128k-2025-02-19"`

  - `"mcp-client-2025-04-04"`

  - `"mcp-client-2025-11-20"`

  - `"dev-full-thinking-2025-05-14"`

  - `"interleaved-thinking-2025-05-14"`

  - `"code-execution-2025-05-22"`

  - `"context-1m-2025-08-07"`

  - `"context-management-2025-06-27"`

  - `"model-context-window-exceeded-2025-08-26"`

  - `"fast-mode-2026-02-01"`

  - `"output-300k-2026-03-24"`

  - `"user-profiles-2026-03-24"`

  - `"user-profiles-2026-08-18"`

  - `"user-profiles-2026-09-04"`

  - `"advisor-tool-2026-03-01"`

  - `"managed-agents-2026-04-01"`

  - `"dreaming-2026-04-21"`

  - `"thinking-token-count-2026-05-13"`

  - `"server-side-fallback-2026-06-01"`

  - `"server-side-fallback-2026-07-01"`

  - `"fallback-credit-2026-06-01"`

  - `"fallback-credit-2026-07-01"`

  - `"agent-memory-2026-07-22"`

  - `"mid-conversation-tool-changes-2026-07-01"`

  - `"compact-2026-01-12"`

  - `"computer-use-2025-11-24"`

  - `"mcp-tunnels-2026-06-22"`

  - `"structured-outputs-2025-11-13"`

  - `"task-budgets-2026-03-13"`

  - `"thinking-display-updates-2026-08-18"`

  - `"mid-conversation-output-config-2026-07-01"`

  - `"thinking-binding-controls-2026-08-01"`

  - `"mid-conversation-system-clear-at-2026-08-21"`

  - `"compact-2026-09-04"`

  - `"inline-tools-2026-09-15"`

  - `"mcp-client-2026-09-15"`

  - `"ce-plugins-2026-09-01"`

  - `"spend-limit-reads-2026-09-26"`

  - `"telemetry-destinations-2026-08-11"`

  - `"webhooks-2026-10-07"`

  - `"admin-user-sign-out-2026-10-08"`

  - `"message-threads-2026-08-12"`

  - `"analytics-usage-cost-2026-08-24"`

  - `"experimental-claude-tag-2026-10-21"`

  - `"admin-ip-allowlist-2026-10-22"`

  - `"ce-claude-code-managed-settings-2026-10-06"`

  - `"ce-connectors-2026-09-16"`

  - `"ce-project-tags-2026-10-09"`

  - `"efs-2026-10-01"`

  - `"google-managed-data-controls-2026-09-01"`

  - `"mcp-client-2026-11-21"`

  - `"platform-efs-attestation-2026-11-05"`

  - `"resumption-2026-10-08"`

  - `"thinking-display-titles-2026-12-01"`

  - `"user-profiles-billing-2026-10-01"`

- `"anthropic-workspace-id": optional string`

  Optional header to select the Workspace for this request. The value is a Workspace ID (for example, `wrkspc_011CZkZaBF1tNoB5wlCeusgy`).

  Only needed for credentials that can act on more than one Workspace. A credential that belongs to a specific Workspace may omit it; if sent, it must match that Workspace.

#### Returns

- `data: array of BetaEligibilityList`

  Versions on this page.

  - `type: "eligibility_list"`

    Object type. Always `eligibility_list`.

  - `id: string`

    Unique identifier for this version, prefixed `elst_`. Each version of a list has a new one.

  - `created_at: string`

    When Anthropic published this version, in RFC 3339 format.

    format: date-time

  - `file: BetaEligibilityListFile`

    The length and hash of this version's file, for checking a downloaded copy.

    - `sha256: string`

      The SHA-256 of the file's bytes, as 64 lowercase hexadecimal characters.

    - `size_bytes: number`

      The file's length in bytes.

      format: int32

  - `policy: string`

    The policy attestation key that names this version's list.

- `next_page: string or null`

  Cursor for the next page, or `null` when there are no more results.

#### Errors

Any method can also return the general [HTTP errors](https://platform.claude.com/docs/en/api/errors?sdk=http).

Each code below is the value of `error.details.error_code` in the response body.

- `authorization_check_unavailable` (HTTP status 503)

  One of the organization's approvals from Anthropic could not be read right now, so nothing was done. Retry, after the `Retry-After` delay if the response gives one.

#### Example

```bash
curl -G https://api.anthropic.com/v1/user_profiles/eligibility_lists \
    -H 'anthropic-version: 2026-10-21' \
    -H 'anthropic-beta: platform-efs-attestation-2026-11-05' \
    -H "Authorization: Bearer $ANTHROPIC_API_KEY" \
    -d 'policy=policy'
```

##### Response (200)

```json
{
  "data": [
    {
      "id": "elst_011CZkZEw1jJdr7oATSiWoB2",
      "created_at": "2026-11-20T17:00:00Z",
      "file": {
        "sha256": "9f86d081884c7d659a2feaa0c55ad015a3bf4f1b2b0b822cd15d6c15b0f00a08",
        "size_bytes": 5641440
      },
      "policy": "efs_edc_20261119",
      "type": "eligibility_list"
    }
  ],
  "next_page": "next_page"
}
```

#### Example (Claude Platform on AWS)

```bash
curl -G https://aws-external-anthropic.$AWS_REGION.api.aws/v1/user_profiles/eligibility_lists \
    -H 'anthropic-version: 2026-10-21' \
    -H 'anthropic-beta: platform-efs-attestation-2026-11-05' \
    --aws-sigv4 "aws:amz:$AWS_REGION:aws-external-anthropic" \
    --user "$AWS_ACCESS_KEY_ID:$AWS_SECRET_ACCESS_KEY" \
    -H "x-amz-security-token: $AWS_SESSION_TOKEN" \
    -H "anthropic-workspace-id: $ANTHROPIC_AWS_WORKSPACE_ID" \
    -d 'policy=policy'
```

#### Example (Google Cloud, Anthropic managed)

```bash
curl -G https://claude.googleapis.com/v1/projects/$ANTHROPIC_GOOGLE_CLOUD_PROJECT/locations/global/claudeOrganization/invoke/v1/user_profiles/eligibility_lists \
    -H 'anthropic-version: 2026-10-21' \
    -H 'anthropic-beta: platform-efs-attestation-2026-11-05' \
    -H "Authorization: Bearer $(gcloud auth application-default print-access-token)" \
    -d 'policy=policy'
```

### Get Eligibility List

**GET** `/v1/user_profiles/eligibility_lists/{eligibility_list_id}`

Read one version of an eligibility list. Only platforms that Anthropic has approved for this can call it.

#### Path parameters

- `eligibility_list_id: string`

  The ID of the version to read (`elst_...`).

#### Headers

- `"anthropic-version": optional string`

  The version of the Claude API you want to use.

  Read more about versioning and our version history [here](https://platform.claude.com/docs/en/api/versioning?sdk=http).

- `"anthropic-beta": optional array of AnthropicBeta`

  This endpoint is in beta: requests must send `platform-efs-attestation-2026-11-05` in this header.

  - `string`

  - `"computer-use-2024-10-22"`

  - `"computer-use-2025-01-24"`

  - `"output-128k-2025-02-19"`

  - `"mcp-client-2025-04-04"`

  - `"mcp-client-2025-11-20"`

  - `"dev-full-thinking-2025-05-14"`

  - `"interleaved-thinking-2025-05-14"`

  - `"code-execution-2025-05-22"`

  - `"context-1m-2025-08-07"`

  - `"context-management-2025-06-27"`

  - `"model-context-window-exceeded-2025-08-26"`

  - `"fast-mode-2026-02-01"`

  - `"output-300k-2026-03-24"`

  - `"user-profiles-2026-03-24"`

  - `"user-profiles-2026-08-18"`

  - `"user-profiles-2026-09-04"`

  - `"advisor-tool-2026-03-01"`

  - `"managed-agents-2026-04-01"`

  - `"dreaming-2026-04-21"`

  - `"thinking-token-count-2026-05-13"`

  - `"server-side-fallback-2026-06-01"`

  - `"server-side-fallback-2026-07-01"`

  - `"fallback-credit-2026-06-01"`

  - `"fallback-credit-2026-07-01"`

  - `"agent-memory-2026-07-22"`

  - `"mid-conversation-tool-changes-2026-07-01"`

  - `"compact-2026-01-12"`

  - `"computer-use-2025-11-24"`

  - `"mcp-tunnels-2026-06-22"`

  - `"structured-outputs-2025-11-13"`

  - `"task-budgets-2026-03-13"`

  - `"thinking-display-updates-2026-08-18"`

  - `"mid-conversation-output-config-2026-07-01"`

  - `"thinking-binding-controls-2026-08-01"`

  - `"mid-conversation-system-clear-at-2026-08-21"`

  - `"compact-2026-09-04"`

  - `"inline-tools-2026-09-15"`

  - `"mcp-client-2026-09-15"`

  - `"ce-plugins-2026-09-01"`

  - `"spend-limit-reads-2026-09-26"`

  - `"telemetry-destinations-2026-08-11"`

  - `"webhooks-2026-10-07"`

  - `"admin-user-sign-out-2026-10-08"`

  - `"message-threads-2026-08-12"`

  - `"analytics-usage-cost-2026-08-24"`

  - `"experimental-claude-tag-2026-10-21"`

  - `"admin-ip-allowlist-2026-10-22"`

  - `"ce-claude-code-managed-settings-2026-10-06"`

  - `"ce-connectors-2026-09-16"`

  - `"ce-project-tags-2026-10-09"`

  - `"efs-2026-10-01"`

  - `"google-managed-data-controls-2026-09-01"`

  - `"mcp-client-2026-11-21"`

  - `"platform-efs-attestation-2026-11-05"`

  - `"resumption-2026-10-08"`

  - `"thinking-display-titles-2026-12-01"`

  - `"user-profiles-billing-2026-10-01"`

- `"anthropic-workspace-id": optional string`

  Optional header to select the Workspace for this request. The value is a Workspace ID (for example, `wrkspc_011CZkZaBF1tNoB5wlCeusgy`).

  Only needed for credentials that can act on more than one Workspace. A credential that belongs to a specific Workspace may omit it; if sent, it must match that Workspace.

#### Returns

- `BetaEligibilityList object`

  One version of an eligibility list: the organizations that Anthropic has determined meet the definition in one of its policies. Each version is complete, is one file, and never changes.

  - `type: "eligibility_list"`

    Object type. Always `eligibility_list`.

  - `id: string`

    Unique identifier for this version, prefixed `elst_`. Each version of a list has a new one.

  - `created_at: string`

    When Anthropic published this version, in RFC 3339 format.

    format: date-time

  - `file: BetaEligibilityListFile`

    The length and hash of this version's file, for checking a downloaded copy.

    - `sha256: string`

      The SHA-256 of the file's bytes, as 64 lowercase hexadecimal characters.

    - `size_bytes: number`

      The file's length in bytes.

      format: int32

  - `policy: string`

    The policy attestation key that names this version's list.

#### Errors

Any method can also return the general [HTTP errors](https://platform.claude.com/docs/en/api/errors?sdk=http).

Each code below is the value of `error.details.error_code` in the response body.

- `eligibility_list_not_found` (HTTP status 404)

  No version of an eligibility list that the organization can read has this ID.

- `authorization_check_unavailable` (HTTP status 503)

  One of the organization's approvals from Anthropic could not be read right now, so nothing was done. Retry, after the `Retry-After` delay if the response gives one.

#### Example

```bash
curl https://api.anthropic.com/v1/user_profiles/eligibility_lists/$ELIGIBILITY_LIST_ID \
    -H 'anthropic-version: 2026-10-21' \
    -H 'anthropic-beta: platform-efs-attestation-2026-11-05' \
    -H "Authorization: Bearer $ANTHROPIC_API_KEY"
```

##### Response (200)

```json
{
  "id": "elst_011CZkZEw1jJdr7oATSiWoB2",
  "created_at": "2026-11-20T17:00:00Z",
  "file": {
    "sha256": "9f86d081884c7d659a2feaa0c55ad015a3bf4f1b2b0b822cd15d6c15b0f00a08",
    "size_bytes": 5641440
  },
  "policy": "efs_edc_20261119",
  "type": "eligibility_list"
}
```

#### Example (Claude Platform on AWS)

```bash
curl https://aws-external-anthropic.$AWS_REGION.api.aws/v1/user_profiles/eligibility_lists/$ELIGIBILITY_LIST_ID \
    -H 'anthropic-version: 2026-10-21' \
    -H 'anthropic-beta: platform-efs-attestation-2026-11-05' \
    --aws-sigv4 "aws:amz:$AWS_REGION:aws-external-anthropic" \
    --user "$AWS_ACCESS_KEY_ID:$AWS_SECRET_ACCESS_KEY" \
    -H "x-amz-security-token: $AWS_SESSION_TOKEN" \
    -H "anthropic-workspace-id: $ANTHROPIC_AWS_WORKSPACE_ID"
```

#### Example (Google Cloud, Anthropic managed)

```bash
curl https://claude.googleapis.com/v1/projects/$ANTHROPIC_GOOGLE_CLOUD_PROJECT/locations/global/claudeOrganization/invoke/v1/user_profiles/eligibility_lists/$ELIGIBILITY_LIST_ID \
    -H 'anthropic-version: 2026-10-21' \
    -H 'anthropic-beta: platform-efs-attestation-2026-11-05' \
    -H "Authorization: Bearer $(gcloud auth application-default print-access-token)"
```

### Download Eligibility List

**GET** `/v1/user_profiles/eligibility_lists/{eligibility_list_id}/content`

Download the file of one version of an eligibility list. Compare the copy's length and SHA-256 with the version's `file.size_bytes` and `file.sha256`, and download again if either differs. Only platforms that Anthropic has approved for this can call it.

#### Path parameters

- `eligibility_list_id: string`

  The ID of the version whose file to download (`elst_...`).

#### Headers

- `"anthropic-version": optional string`

  The version of the Claude API you want to use.

  Read more about versioning and our version history [here](https://platform.claude.com/docs/en/api/versioning?sdk=http).

- `"anthropic-beta": optional array of AnthropicBeta`

  This endpoint is in beta: requests must send `platform-efs-attestation-2026-11-05` in this header.

  - `string`

  - `"computer-use-2024-10-22"`

  - `"computer-use-2025-01-24"`

  - `"output-128k-2025-02-19"`

  - `"mcp-client-2025-04-04"`

  - `"mcp-client-2025-11-20"`

  - `"dev-full-thinking-2025-05-14"`

  - `"interleaved-thinking-2025-05-14"`

  - `"code-execution-2025-05-22"`

  - `"context-1m-2025-08-07"`

  - `"context-management-2025-06-27"`

  - `"model-context-window-exceeded-2025-08-26"`

  - `"fast-mode-2026-02-01"`

  - `"output-300k-2026-03-24"`

  - `"user-profiles-2026-03-24"`

  - `"user-profiles-2026-08-18"`

  - `"user-profiles-2026-09-04"`

  - `"advisor-tool-2026-03-01"`

  - `"managed-agents-2026-04-01"`

  - `"dreaming-2026-04-21"`

  - `"thinking-token-count-2026-05-13"`

  - `"server-side-fallback-2026-06-01"`

  - `"server-side-fallback-2026-07-01"`

  - `"fallback-credit-2026-06-01"`

  - `"fallback-credit-2026-07-01"`

  - `"agent-memory-2026-07-22"`

  - `"mid-conversation-tool-changes-2026-07-01"`

  - `"compact-2026-01-12"`

  - `"computer-use-2025-11-24"`

  - `"mcp-tunnels-2026-06-22"`

  - `"structured-outputs-2025-11-13"`

  - `"task-budgets-2026-03-13"`

  - `"thinking-display-updates-2026-08-18"`

  - `"mid-conversation-output-config-2026-07-01"`

  - `"thinking-binding-controls-2026-08-01"`

  - `"mid-conversation-system-clear-at-2026-08-21"`

  - `"compact-2026-09-04"`

  - `"inline-tools-2026-09-15"`

  - `"mcp-client-2026-09-15"`

  - `"ce-plugins-2026-09-01"`

  - `"spend-limit-reads-2026-09-26"`

  - `"telemetry-destinations-2026-08-11"`

  - `"webhooks-2026-10-07"`

  - `"admin-user-sign-out-2026-10-08"`

  - `"message-threads-2026-08-12"`

  - `"analytics-usage-cost-2026-08-24"`

  - `"experimental-claude-tag-2026-10-21"`

  - `"admin-ip-allowlist-2026-10-22"`

  - `"ce-claude-code-managed-settings-2026-10-06"`

  - `"ce-connectors-2026-09-16"`

  - `"ce-project-tags-2026-10-09"`

  - `"efs-2026-10-01"`

  - `"google-managed-data-controls-2026-09-01"`

  - `"mcp-client-2026-11-21"`

  - `"platform-efs-attestation-2026-11-05"`

  - `"resumption-2026-10-08"`

  - `"thinking-display-titles-2026-12-01"`

  - `"user-profiles-billing-2026-10-01"`

- `"anthropic-workspace-id": optional string`

  Optional header to select the Workspace for this request. The value is a Workspace ID (for example, `wrkspc_011CZkZaBF1tNoB5wlCeusgy`).

  Only needed for credentials that can act on more than one Workspace. A credential that belongs to a specific Workspace may omit it; if sent, it must match that Workspace.

#### Errors

Any method can also return the general [HTTP errors](https://platform.claude.com/docs/en/api/errors?sdk=http).

Each code below is the value of `error.details.error_code` in the response body.

- `eligibility_list_file_retired` (HTTP status 404)

  The version's file has been retired. List the versions again and download the newest.

- `eligibility_list_not_found` (HTTP status 404)

  No version of an eligibility list that the organization can read has this ID.

- `authorization_check_unavailable` (HTTP status 503)

  One of the organization's approvals from Anthropic could not be read right now, so nothing was done. Retry, after the `Retry-After` delay if the response gives one.

#### Example

```bash
curl https://api.anthropic.com/v1/user_profiles/eligibility_lists/$ELIGIBILITY_LIST_ID/content \
    -H 'anthropic-version: 2026-10-21' \
    -H 'anthropic-beta: platform-efs-attestation-2026-11-05' \
    -H "Authorization: Bearer $ANTHROPIC_API_KEY"
```

#### Example (Claude Platform on AWS)

```bash
curl https://aws-external-anthropic.$AWS_REGION.api.aws/v1/user_profiles/eligibility_lists/$ELIGIBILITY_LIST_ID/content \
    -H 'anthropic-version: 2026-10-21' \
    -H 'anthropic-beta: platform-efs-attestation-2026-11-05' \
    --aws-sigv4 "aws:amz:$AWS_REGION:aws-external-anthropic" \
    --user "$AWS_ACCESS_KEY_ID:$AWS_SECRET_ACCESS_KEY" \
    -H "x-amz-security-token: $AWS_SESSION_TOKEN" \
    -H "anthropic-workspace-id: $ANTHROPIC_AWS_WORKSPACE_ID"
```

#### Example (Google Cloud, Anthropic managed)

```bash
curl https://claude.googleapis.com/v1/projects/$ANTHROPIC_GOOGLE_CLOUD_PROJECT/locations/global/claudeOrganization/invoke/v1/user_profiles/eligibility_lists/$ELIGIBILITY_LIST_ID/content \
    -H 'anthropic-version: 2026-10-21' \
    -H 'anthropic-beta: platform-efs-attestation-2026-11-05' \
    -H "Authorization: Bearer $(gcloud auth application-default print-access-token)"
```

## Beta › User Profiles › Providers › Google › Data Controls

### Get Google-Managed Data Controls

**GET** `/v1/user_profiles/{user_profile_id}/providers/google/data_controls`

Get the profile's encryption keys and storage buckets for Claude on Google Cloud's Agent Platform, with each region's status.

#### Path parameters

- `user_profile_id: string`

  The ID of the user profile whose Google-managed data controls to retrieve (`uprof_...`).

#### Headers

- `"anthropic-version": optional string`

  The version of the Claude API you want to use.

  Read more about versioning and our version history [here](https://platform.claude.com/docs/en/api/versioning?sdk=http).

- `"anthropic-beta": optional array of AnthropicBeta`

  This endpoint is in beta: requests must send `google-managed-data-controls-2026-09-01` in this header.

  - `string`

  - `"computer-use-2024-10-22"`

  - `"computer-use-2025-01-24"`

  - `"output-128k-2025-02-19"`

  - `"mcp-client-2025-04-04"`

  - `"mcp-client-2025-11-20"`

  - `"dev-full-thinking-2025-05-14"`

  - `"interleaved-thinking-2025-05-14"`

  - `"code-execution-2025-05-22"`

  - `"context-1m-2025-08-07"`

  - `"context-management-2025-06-27"`

  - `"model-context-window-exceeded-2025-08-26"`

  - `"fast-mode-2026-02-01"`

  - `"output-300k-2026-03-24"`

  - `"user-profiles-2026-03-24"`

  - `"user-profiles-2026-08-18"`

  - `"user-profiles-2026-09-04"`

  - `"advisor-tool-2026-03-01"`

  - `"managed-agents-2026-04-01"`

  - `"dreaming-2026-04-21"`

  - `"thinking-token-count-2026-05-13"`

  - `"server-side-fallback-2026-06-01"`

  - `"server-side-fallback-2026-07-01"`

  - `"fallback-credit-2026-06-01"`

  - `"fallback-credit-2026-07-01"`

  - `"agent-memory-2026-07-22"`

  - `"mid-conversation-tool-changes-2026-07-01"`

  - `"compact-2026-01-12"`

  - `"computer-use-2025-11-24"`

  - `"mcp-tunnels-2026-06-22"`

  - `"structured-outputs-2025-11-13"`

  - `"task-budgets-2026-03-13"`

  - `"thinking-display-updates-2026-08-18"`

  - `"mid-conversation-output-config-2026-07-01"`

  - `"thinking-binding-controls-2026-08-01"`

  - `"mid-conversation-system-clear-at-2026-08-21"`

  - `"compact-2026-09-04"`

  - `"inline-tools-2026-09-15"`

  - `"mcp-client-2026-09-15"`

  - `"ce-plugins-2026-09-01"`

  - `"spend-limit-reads-2026-09-26"`

  - `"telemetry-destinations-2026-08-11"`

  - `"webhooks-2026-10-07"`

  - `"admin-user-sign-out-2026-10-08"`

  - `"message-threads-2026-08-12"`

  - `"analytics-usage-cost-2026-08-24"`

  - `"experimental-claude-tag-2026-10-21"`

  - `"admin-ip-allowlist-2026-10-22"`

  - `"ce-claude-code-managed-settings-2026-10-06"`

  - `"ce-connectors-2026-09-16"`

  - `"ce-project-tags-2026-10-09"`

  - `"efs-2026-10-01"`

  - `"google-managed-data-controls-2026-09-01"`

  - `"mcp-client-2026-11-21"`

  - `"platform-efs-attestation-2026-11-05"`

  - `"resumption-2026-10-08"`

  - `"thinking-display-titles-2026-12-01"`

  - `"user-profiles-billing-2026-10-01"`

- `"anthropic-workspace-id": optional string`

  Optional header to select the Workspace for this request. The value is a Workspace ID (for example, `wrkspc_011CZkZaBF1tNoB5wlCeusgy`).

  Only needed for credentials that can act on more than one Workspace. A credential that belongs to a specific Workspace may omit it; if sent, it must match that Workspace.

#### Returns

- `BetaGoogleManagedDataControls object`

  A user profile's encryption key and storage bucket settings for Claude on Google Cloud's Agent Platform. Every user profile has one of these objects. You can read and update it, but not create or delete it. Keys and buckets are set for each region. A request's region depends on the Google endpoint it is sent to: `us` is the US multi-region endpoint and the regional endpoint of every location whose name starts with `us-`, `eu` is the EU multi-region endpoint and the regional endpoint of every location whose name starts with `europe-`, `sg` is the `asia-southeast1` regional endpoint, and `global` is the global endpoint, wherever Google serves the request. Anthropic may add regions.

  - `type: "google_managed_data_controls"`

    Object type. Always `google_managed_data_controls`.

  - `bucket_label_value: string`

    The label value that every bucket set up for this profile must have. It never changes.

  - `cmek: BetaGoogleManagedCMEKControl`

    The customer-managed encryption key control: the key in the end customer's Google Cloud KMS that is set for each region.

    - `BetaGoogleManagedCMEKDisabled object`

      The control is off and has no keys.

      - `type: "disabled"`

      - `retired_keys: array of BetaGoogleManagedRetiredKey`

        Keys that a region has retired, earliest `expires_at` first.

        - `expires_at: string`

          When this entry is removed, in RFC 3339 format.

          format: date-time

        - `external_key_id: string`

          The ID of the retired External Key (`ekey_...`).

        - `region: string`

          The code of the region that retired the key.

    - `BetaGoogleManagedCMEKEnabled object`

      The control is on and has a key for at least one region.

      - `type: "enabled"`

      - `external_key_ids: map[string]`

        The ID of the External Key configured for each region (`ekey_...`), keyed by region code. A region with no key is left out.

      - `retired_keys: array of BetaGoogleManagedRetiredKey`

        Keys that a region has retired, earliest `expires_at` first.

        - `expires_at: string`

          When this entry is removed, in RFC 3339 format.

          format: date-time

        - `external_key_id: string`

          The ID of the retired External Key (`ekey_...`).

        - `region: string`

          The code of the region that retired the key.

      - `status: map[BetaGoogleManagedCMEKRegionStatus]`

        Each region's status for the control, keyed by region code. A region that your organization is not offered may have no entry, and Anthropic may add regions.

        - `BetaGoogleManagedCMEKRegionNotConfigured object`

          No key is set for this region.

          - `type: "not_configured"`

          - `effective_external_key_id: string or null`

            The ID of the External Key that the region applies now (`ekey_...`). While a replacement key is `pending` or `failed`, this is the previous key. `null` when the region applies no key.

        - `BetaGoogleManagedCMEKRegionPending object`

          The region is validating the configured key, or the key has passed validation and the region has not started to apply it.

          - `type: "pending"`

          - `effective_external_key_id: string or null`

            The ID of the External Key that the region applies now (`ekey_...`). While a replacement key is `pending` or `failed`, this is the previous key. `null` when the region applies no key.

          - `error: string or null`

            Why the latest validation attempt failed. `null` when no attempt has failed.

        - `BetaGoogleManagedCMEKRegionActive object`

          The configured key passed validation, and the region applies it.

          - `type: "active"`

          - `effective_external_key_id: string or null`

            The ID of the External Key that the region applies now (`ekey_...`). While a replacement key is `pending` or `failed`, this is the previous key. `null` when the region applies no key.

          - `error: string or null`

            Why Google Cloud KMS refused the region's latest use of the key. `null` when the region has no refusal to report. A `null` does not mean that the key works.

          - `last_checked_at: string or null`

            When the region last got a successful answer from Google Cloud KMS for the key, in RFC 3339 format. `null` when it has none to report.

            format: date-time

          - `validated_at: string`

            When the status last became `active`, in RFC 3339 format.

            format: date-time

        - `BetaGoogleManagedCMEKRegionFailed object`

          The region stopped retrying validation before the configured key passed. To restart validation, send the region a key again. It can be the same key.

          - `type: "failed"`

          - `effective_external_key_id: string or null`

            The ID of the External Key that the region applies now (`ekey_...`). While a replacement key is `pending` or `failed`, this is the previous key. `null` when the region applies no key.

          - `error: string`

            Why the region cannot use the configured key.

        - `BetaGoogleManagedCMEKRegionSuspended object`

          Anthropic has withdrawn or paused its approval of customer-managed keys for this profile, so the region does not apply the control.

          - `type: "suspended"`

          - `effective_external_key_id: string or null`

            The ID of the External Key that the region applies now (`ekey_...`). While a replacement key is `pending` or `failed`, this is the previous key. `null` when the region applies no key.

  - `storage: BetaGoogleManagedStorageControl`

    The customer-owned storage control: the end customer's Cloud Storage bucket that is set for each region.

    - `BetaGoogleManagedStorageDisabled object`

      The control is off and has no buckets.

      - `type: "disabled"`

      - `retired_buckets: array of BetaGoogleManagedRetiredBucket`

        Buckets that a region has retired, earliest `expires_at` first.

        - `bucket_name: string`

          The bucket's Cloud Storage name.

        - `expires_at: string`

          When this entry is removed, in RFC 3339 format.

          format: date-time

        - `project_number: string`

          The number of the Google Cloud project that holds the bucket, in decimal.

        - `region: string`

          The code of the region that retired the bucket.

    - `BetaGoogleManagedStorageEnabled object`

      The control is on and has a bucket for at least one region.

      - `type: "enabled"`

      - `buckets: map[BetaGoogleManagedStorageBucket]`

        The bucket configured for each region, keyed by region code. A region with no bucket is left out.

        - `bucket_name: string`

          The bucket's Cloud Storage name.

        - `kms_key_name: string or null`

          The resource name of the Cloud KMS key that the bucket encrypts objects under by default. `null` until the region has confirmed the bucket, and when the bucket has no default key.

        - `location: string or null`

          The bucket's location, as Cloud Storage reports it. `null` until the region has confirmed the bucket.

        - `project_id: string or null`

          The ID of the project that holds the bucket. `null` until the region has confirmed the bucket.

        - `project_number: string`

          The number of the Google Cloud project that holds the bucket, in decimal.

      - `retired_buckets: array of BetaGoogleManagedRetiredBucket`

        Buckets that a region has retired, earliest `expires_at` first.

        - `bucket_name: string`

          The bucket's Cloud Storage name.

        - `expires_at: string`

          When this entry is removed, in RFC 3339 format.

          format: date-time

        - `project_number: string`

          The number of the Google Cloud project that holds the bucket, in decimal.

        - `region: string`

          The code of the region that retired the bucket.

      - `status: map[BetaGoogleManagedStorageRegionStatus]`

        Each region's status for the control, keyed by region code. A region that your organization is not offered may have no entry, and Anthropic may add regions.

        - `BetaGoogleManagedStorageRegionNotConfigured object`

          No bucket is set for this region.

          - `type: "not_configured"`

          - `effective_bucket: BetaGoogleManagedBucketReference or null`

            The bucket that the region applies now. While a replacement bucket is `pending` or `failed`, this is the previous bucket. `null` when the region applies no bucket.

            - `bucket_name: string`

              The bucket's Cloud Storage name.

            - `project_number: string`

              The number of the Google Cloud project that holds the bucket, in decimal.

        - `BetaGoogleManagedStorageRegionPending object`

          The region is verifying the configured bucket.

          - `type: "pending"`

          - `effective_bucket: BetaGoogleManagedBucketReference or null`

            The bucket that the region applies now. While a replacement bucket is `pending` or `failed`, this is the previous bucket. `null` when the region applies no bucket.

          - `failed_checks: array of BetaGoogleManagedStorageFailedCheck`

            The checks that the latest reported verification attempt failed. Empty when none has failed.

            - `check: "label_mismatch" or "location_mismatch" or "encryption" or 8 more`

              Which check failed, such as `label_mismatch` or `grant_mismatch`. Anthropic may add values.

              - `"label_mismatch"`

              - `"location_mismatch"`

              - `"encryption"`

              - `"versioning"`

              - `"bucket_settings"`

              - `"lifecycle_rules"`

              - `"deletion_policy"`

              - `"grant_mismatch"`

              - `"kms_key_refused"`

              - `"probe_failed"`

              - `"project_not_verified"`

            - `message: string`

              What failed and, where the end customer can fix it, what to change.

            - `role: "ingest" or "read" or "maintenance" or 2 more or null`

              On a check about one of the accounts that Anthropic uses to reach the bucket, that account's kind of access, such as `ingest`. `null` on any other check. Anthropic may add values.

              - `"ingest"`

              - `"read"`

              - `"maintenance"`

              - `"media_erasure"`

              - `"verify"`

        - `BetaGoogleManagedStorageRegionActive object`

          The configured bucket passed verification, and the region applies it.

          - `type: "active"`

          - `effective_bucket: BetaGoogleManagedBucketReference or null`

            The bucket that the region applies now. While a replacement bucket is `pending` or `failed`, this is the previous bucket. `null` when the region applies no bucket.

          - `failed_checks: array of BetaGoogleManagedStorageFailedCheck`

            The checks that the latest reported daily verification failed. Empty when it passed.

            - `check: "label_mismatch" or "location_mismatch" or "encryption" or 8 more`

              Which check failed, such as `label_mismatch` or `grant_mismatch`. Anthropic may add values.

            - `message: string`

              What failed and, where the end customer can fix it, what to change.

            - `role: "ingest" or "read" or "maintenance" or 2 more or null`

              On a check about one of the accounts that Anthropic uses to reach the bucket, that account's kind of access, such as `ingest`. `null` on any other check. Anthropic may add values.

          - `validated_at: string`

            When the status last became `active`, in RFC 3339 format.

            format: date-time

        - `BetaGoogleManagedStorageRegionFailed object`

          The region stopped retrying verification before the configured bucket passed. To restart verification, send the region a bucket again. It can be the same bucket.

          - `type: "failed"`

          - `effective_bucket: BetaGoogleManagedBucketReference or null`

            The bucket that the region applies now. While a replacement bucket is `pending` or `failed`, this is the previous bucket. `null` when the region applies no bucket.

          - `failed_checks: array of BetaGoogleManagedStorageFailedCheck`

            The checks that the last reported verification attempt failed.

            - `check: "label_mismatch" or "location_mismatch" or "encryption" or 8 more`

              Which check failed, such as `label_mismatch` or `grant_mismatch`. Anthropic may add values.

            - `message: string`

              What failed and, where the end customer can fix it, what to change.

            - `role: "ingest" or "read" or "maintenance" or 2 more or null`

              On a check about one of the accounts that Anthropic uses to reach the bucket, that account's kind of access, such as `ingest`. `null` on any other check. Anthropic may add values.

        - `BetaGoogleManagedStorageRegionSuspended object`

          Anthropic has withdrawn or paused its approval of customer-owned storage for this profile, so the region does not apply the control.

          - `type: "suspended"`

          - `effective_bucket: BetaGoogleManagedBucketReference or null`

            The bucket that the region applies now. While a replacement bucket is `pending` or `failed`, this is the previous bucket. `null` when the region applies no bucket.

  - `updated_at: string`

    When an update last changed a control, or a region's status last changed, in RFC 3339 format. A region that starts or stops reading `suspended`, a change to `last_checked_at` alone, and the removal of a retired entry do not count.

    format: date-time

  - `user_profile_id: string`

    The ID of the user profile that these controls belong to (`uprof_...`).

#### Example

```bash
curl https://api.anthropic.com/v1/user_profiles/$USER_PROFILE_ID/providers/google/data_controls \
    -H 'anthropic-version: 2026-10-21' \
    -H 'anthropic-beta: user-profiles-2026-09-04,google-managed-data-controls-2026-09-01' \
    -H "Authorization: Bearer $ANTHROPIC_API_KEY"
```

##### Response (200)

```json
{
  "bucket_label_value": "2f6d8c3a-91b4-4e57-8a0c-d5e1f7b3a924",
  "cmek": {
    "retired_keys": [
      {
        "expires_at": "2026-09-29T09:14:03Z",
        "external_key_id": "ekey_01SDCCSbTxrXDpWc1phhtcfK",
        "region": "us"
      }
    ],
    "type": "disabled"
  },
  "storage": {
    "retired_buckets": [],
    "type": "disabled"
  },
  "type": "google_managed_data_controls",
  "updated_at": "2026-08-30T09:14:03Z",
  "user_profile_id": "uprof_011CZkZCu8hGbp5mYRQgUmz9"
}
```

### Update Google-Managed Data Controls

**POST** `/v1/user_profiles/{user_profile_id}/providers/google/data_controls`

Turn a control on or off, or change the key or bucket set for a region. Controls and regions that you leave out stay as they are.

#### Path parameters

- `user_profile_id: string`

  The ID of the user profile whose Google-managed data controls to update (`uprof_...`).

#### Headers

- `"anthropic-version": optional string`

  The version of the Claude API you want to use.

  Read more about versioning and our version history [here](https://platform.claude.com/docs/en/api/versioning?sdk=http).

- `"anthropic-beta": optional array of AnthropicBeta`

  This endpoint is in beta: requests must send `google-managed-data-controls-2026-09-01` in this header.

  - `string`

  - `"computer-use-2024-10-22"`

  - `"computer-use-2025-01-24"`

  - `"output-128k-2025-02-19"`

  - `"mcp-client-2025-04-04"`

  - `"mcp-client-2025-11-20"`

  - `"dev-full-thinking-2025-05-14"`

  - `"interleaved-thinking-2025-05-14"`

  - `"code-execution-2025-05-22"`

  - `"context-1m-2025-08-07"`

  - `"context-management-2025-06-27"`

  - `"model-context-window-exceeded-2025-08-26"`

  - `"fast-mode-2026-02-01"`

  - `"output-300k-2026-03-24"`

  - `"user-profiles-2026-03-24"`

  - `"user-profiles-2026-08-18"`

  - `"user-profiles-2026-09-04"`

  - `"advisor-tool-2026-03-01"`

  - `"managed-agents-2026-04-01"`

  - `"dreaming-2026-04-21"`

  - `"thinking-token-count-2026-05-13"`

  - `"server-side-fallback-2026-06-01"`

  - `"server-side-fallback-2026-07-01"`

  - `"fallback-credit-2026-06-01"`

  - `"fallback-credit-2026-07-01"`

  - `"agent-memory-2026-07-22"`

  - `"mid-conversation-tool-changes-2026-07-01"`

  - `"compact-2026-01-12"`

  - `"computer-use-2025-11-24"`

  - `"mcp-tunnels-2026-06-22"`

  - `"structured-outputs-2025-11-13"`

  - `"task-budgets-2026-03-13"`

  - `"thinking-display-updates-2026-08-18"`

  - `"mid-conversation-output-config-2026-07-01"`

  - `"thinking-binding-controls-2026-08-01"`

  - `"mid-conversation-system-clear-at-2026-08-21"`

  - `"compact-2026-09-04"`

  - `"inline-tools-2026-09-15"`

  - `"mcp-client-2026-09-15"`

  - `"ce-plugins-2026-09-01"`

  - `"spend-limit-reads-2026-09-26"`

  - `"telemetry-destinations-2026-08-11"`

  - `"webhooks-2026-10-07"`

  - `"admin-user-sign-out-2026-10-08"`

  - `"message-threads-2026-08-12"`

  - `"analytics-usage-cost-2026-08-24"`

  - `"experimental-claude-tag-2026-10-21"`

  - `"admin-ip-allowlist-2026-10-22"`

  - `"ce-claude-code-managed-settings-2026-10-06"`

  - `"ce-connectors-2026-09-16"`

  - `"ce-project-tags-2026-10-09"`

  - `"efs-2026-10-01"`

  - `"google-managed-data-controls-2026-09-01"`

  - `"mcp-client-2026-11-21"`

  - `"platform-efs-attestation-2026-11-05"`

  - `"resumption-2026-10-08"`

  - `"thinking-display-titles-2026-12-01"`

  - `"user-profiles-billing-2026-10-01"`

- `"anthropic-workspace-id": optional string`

  Optional header to select the Workspace for this request. The value is a Workspace ID (for example, `wrkspc_011CZkZaBF1tNoB5wlCeusgy`).

  Only needed for credentials that can act on more than one Workspace. A credential that belongs to a specific Workspace may omit it; if sent, it must match that Workspace.

#### Body parameters

- `cmek: optional BetaGoogleManagedCMEKControlParams`

  The customer-managed encryption key control. Leave it out to keep the control as it is. Send `cmek`, `storage`, or both.

  - `BetaGoogleManagedCMEKDisabledParams object`

    Turns the control off and removes every region's key.

    - `type: "disabled"`

  - `BetaGoogleManagedCMEKEnabledParams object`

    Turns the control on, or changes its keys while it is on.

    - `type: "enabled"`

    - `external_key_ids: optional map[string] or null`

      The External Key to use in each region, keyed by region code, such as `us` or `eu`. An External Key ID (`ekey_...`) sets that region's key, `null` removes it, and a region you leave out keeps its key. While the control is on, at least one region must have a key.

- `storage: optional BetaGoogleManagedStorageControlParams`

  The customer-owned storage control. Leave it out to keep the control as it is. Send `cmek`, `storage`, or both.

  - `BetaGoogleManagedStorageDisabledParams object`

    Turns the control off and removes every region's bucket.

    - `type: "disabled"`

  - `BetaGoogleManagedStorageEnabledParams object`

    Turns the control on, or changes its buckets while it is on.

    - `type: "enabled"`

    - `buckets: optional map[BetaGoogleManagedBucketReference]`

      The bucket to use in each region, keyed by region code, such as `us` or `eu`. An object with `project_number` and `bucket_name` sets that region's bucket, `null` removes it, and a region you leave out keeps its bucket. A bucket can serve only one region. While the control is on, at least one region must have a bucket.

      - `bucket_name: string`

        The bucket's Cloud Storage name.

      - `project_number: string`

        The number of the Google Cloud project that holds the bucket, in decimal.

#### Returns

- `BetaGoogleManagedDataControls object`

  A user profile's encryption key and storage bucket settings for Claude on Google Cloud's Agent Platform. Every user profile has one of these objects. You can read and update it, but not create or delete it. Keys and buckets are set for each region. A request's region depends on the Google endpoint it is sent to: `us` is the US multi-region endpoint and the regional endpoint of every location whose name starts with `us-`, `eu` is the EU multi-region endpoint and the regional endpoint of every location whose name starts with `europe-`, `sg` is the `asia-southeast1` regional endpoint, and `global` is the global endpoint, wherever Google serves the request. Anthropic may add regions.

  - `type: "google_managed_data_controls"`

    Object type. Always `google_managed_data_controls`.

  - `bucket_label_value: string`

    The label value that every bucket set up for this profile must have. It never changes.

  - `cmek: BetaGoogleManagedCMEKControl`

    The customer-managed encryption key control: the key in the end customer's Google Cloud KMS that is set for each region.

    - `BetaGoogleManagedCMEKDisabled object`

      The control is off and has no keys.

      - `type: "disabled"`

      - `retired_keys: array of BetaGoogleManagedRetiredKey`

        Keys that a region has retired, earliest `expires_at` first.

        - `expires_at: string`

          When this entry is removed, in RFC 3339 format.

          format: date-time

        - `external_key_id: string`

          The ID of the retired External Key (`ekey_...`).

        - `region: string`

          The code of the region that retired the key.

    - `BetaGoogleManagedCMEKEnabled object`

      The control is on and has a key for at least one region.

      - `type: "enabled"`

      - `external_key_ids: map[string]`

        The ID of the External Key configured for each region (`ekey_...`), keyed by region code. A region with no key is left out.

      - `retired_keys: array of BetaGoogleManagedRetiredKey`

        Keys that a region has retired, earliest `expires_at` first.

        - `expires_at: string`

          When this entry is removed, in RFC 3339 format.

          format: date-time

        - `external_key_id: string`

          The ID of the retired External Key (`ekey_...`).

        - `region: string`

          The code of the region that retired the key.

      - `status: map[BetaGoogleManagedCMEKRegionStatus]`

        Each region's status for the control, keyed by region code. A region that your organization is not offered may have no entry, and Anthropic may add regions.

        - `BetaGoogleManagedCMEKRegionNotConfigured object`

          No key is set for this region.

          - `type: "not_configured"`

          - `effective_external_key_id: string or null`

            The ID of the External Key that the region applies now (`ekey_...`). While a replacement key is `pending` or `failed`, this is the previous key. `null` when the region applies no key.

        - `BetaGoogleManagedCMEKRegionPending object`

          The region is validating the configured key, or the key has passed validation and the region has not started to apply it.

          - `type: "pending"`

          - `effective_external_key_id: string or null`

            The ID of the External Key that the region applies now (`ekey_...`). While a replacement key is `pending` or `failed`, this is the previous key. `null` when the region applies no key.

          - `error: string or null`

            Why the latest validation attempt failed. `null` when no attempt has failed.

        - `BetaGoogleManagedCMEKRegionActive object`

          The configured key passed validation, and the region applies it.

          - `type: "active"`

          - `effective_external_key_id: string or null`

            The ID of the External Key that the region applies now (`ekey_...`). While a replacement key is `pending` or `failed`, this is the previous key. `null` when the region applies no key.

          - `error: string or null`

            Why Google Cloud KMS refused the region's latest use of the key. `null` when the region has no refusal to report. A `null` does not mean that the key works.

          - `last_checked_at: string or null`

            When the region last got a successful answer from Google Cloud KMS for the key, in RFC 3339 format. `null` when it has none to report.

            format: date-time

          - `validated_at: string`

            When the status last became `active`, in RFC 3339 format.

            format: date-time

        - `BetaGoogleManagedCMEKRegionFailed object`

          The region stopped retrying validation before the configured key passed. To restart validation, send the region a key again. It can be the same key.

          - `type: "failed"`

          - `effective_external_key_id: string or null`

            The ID of the External Key that the region applies now (`ekey_...`). While a replacement key is `pending` or `failed`, this is the previous key. `null` when the region applies no key.

          - `error: string`

            Why the region cannot use the configured key.

        - `BetaGoogleManagedCMEKRegionSuspended object`

          Anthropic has withdrawn or paused its approval of customer-managed keys for this profile, so the region does not apply the control.

          - `type: "suspended"`

          - `effective_external_key_id: string or null`

            The ID of the External Key that the region applies now (`ekey_...`). While a replacement key is `pending` or `failed`, this is the previous key. `null` when the region applies no key.

  - `storage: BetaGoogleManagedStorageControl`

    The customer-owned storage control: the end customer's Cloud Storage bucket that is set for each region.

    - `BetaGoogleManagedStorageDisabled object`

      The control is off and has no buckets.

      - `type: "disabled"`

      - `retired_buckets: array of BetaGoogleManagedRetiredBucket`

        Buckets that a region has retired, earliest `expires_at` first.

        - `bucket_name: string`

          The bucket's Cloud Storage name.

        - `expires_at: string`

          When this entry is removed, in RFC 3339 format.

          format: date-time

        - `project_number: string`

          The number of the Google Cloud project that holds the bucket, in decimal.

        - `region: string`

          The code of the region that retired the bucket.

    - `BetaGoogleManagedStorageEnabled object`

      The control is on and has a bucket for at least one region.

      - `type: "enabled"`

      - `buckets: map[BetaGoogleManagedStorageBucket]`

        The bucket configured for each region, keyed by region code. A region with no bucket is left out.

        - `bucket_name: string`

          The bucket's Cloud Storage name.

        - `kms_key_name: string or null`

          The resource name of the Cloud KMS key that the bucket encrypts objects under by default. `null` until the region has confirmed the bucket, and when the bucket has no default key.

        - `location: string or null`

          The bucket's location, as Cloud Storage reports it. `null` until the region has confirmed the bucket.

        - `project_id: string or null`

          The ID of the project that holds the bucket. `null` until the region has confirmed the bucket.

        - `project_number: string`

          The number of the Google Cloud project that holds the bucket, in decimal.

      - `retired_buckets: array of BetaGoogleManagedRetiredBucket`

        Buckets that a region has retired, earliest `expires_at` first.

        - `bucket_name: string`

          The bucket's Cloud Storage name.

        - `expires_at: string`

          When this entry is removed, in RFC 3339 format.

          format: date-time

        - `project_number: string`

          The number of the Google Cloud project that holds the bucket, in decimal.

        - `region: string`

          The code of the region that retired the bucket.

      - `status: map[BetaGoogleManagedStorageRegionStatus]`

        Each region's status for the control, keyed by region code. A region that your organization is not offered may have no entry, and Anthropic may add regions.

        - `BetaGoogleManagedStorageRegionNotConfigured object`

          No bucket is set for this region.

          - `type: "not_configured"`

          - `effective_bucket: BetaGoogleManagedBucketReference or null`

            The bucket that the region applies now. While a replacement bucket is `pending` or `failed`, this is the previous bucket. `null` when the region applies no bucket.

            - `bucket_name: string`

              The bucket's Cloud Storage name.

            - `project_number: string`

              The number of the Google Cloud project that holds the bucket, in decimal.

        - `BetaGoogleManagedStorageRegionPending object`

          The region is verifying the configured bucket.

          - `type: "pending"`

          - `effective_bucket: BetaGoogleManagedBucketReference or null`

            The bucket that the region applies now. While a replacement bucket is `pending` or `failed`, this is the previous bucket. `null` when the region applies no bucket.

          - `failed_checks: array of BetaGoogleManagedStorageFailedCheck`

            The checks that the latest reported verification attempt failed. Empty when none has failed.

            - `check: "label_mismatch" or "location_mismatch" or "encryption" or 8 more`

              Which check failed, such as `label_mismatch` or `grant_mismatch`. Anthropic may add values.

              - `"label_mismatch"`

              - `"location_mismatch"`

              - `"encryption"`

              - `"versioning"`

              - `"bucket_settings"`

              - `"lifecycle_rules"`

              - `"deletion_policy"`

              - `"grant_mismatch"`

              - `"kms_key_refused"`

              - `"probe_failed"`

              - `"project_not_verified"`

            - `message: string`

              What failed and, where the end customer can fix it, what to change.

            - `role: "ingest" or "read" or "maintenance" or 2 more or null`

              On a check about one of the accounts that Anthropic uses to reach the bucket, that account's kind of access, such as `ingest`. `null` on any other check. Anthropic may add values.

              - `"ingest"`

              - `"read"`

              - `"maintenance"`

              - `"media_erasure"`

              - `"verify"`

        - `BetaGoogleManagedStorageRegionActive object`

          The configured bucket passed verification, and the region applies it.

          - `type: "active"`

          - `effective_bucket: BetaGoogleManagedBucketReference or null`

            The bucket that the region applies now. While a replacement bucket is `pending` or `failed`, this is the previous bucket. `null` when the region applies no bucket.

          - `failed_checks: array of BetaGoogleManagedStorageFailedCheck`

            The checks that the latest reported daily verification failed. Empty when it passed.

            - `check: "label_mismatch" or "location_mismatch" or "encryption" or 8 more`

              Which check failed, such as `label_mismatch` or `grant_mismatch`. Anthropic may add values.

            - `message: string`

              What failed and, where the end customer can fix it, what to change.

            - `role: "ingest" or "read" or "maintenance" or 2 more or null`

              On a check about one of the accounts that Anthropic uses to reach the bucket, that account's kind of access, such as `ingest`. `null` on any other check. Anthropic may add values.

          - `validated_at: string`

            When the status last became `active`, in RFC 3339 format.

            format: date-time

        - `BetaGoogleManagedStorageRegionFailed object`

          The region stopped retrying verification before the configured bucket passed. To restart verification, send the region a bucket again. It can be the same bucket.

          - `type: "failed"`

          - `effective_bucket: BetaGoogleManagedBucketReference or null`

            The bucket that the region applies now. While a replacement bucket is `pending` or `failed`, this is the previous bucket. `null` when the region applies no bucket.

          - `failed_checks: array of BetaGoogleManagedStorageFailedCheck`

            The checks that the last reported verification attempt failed.

            - `check: "label_mismatch" or "location_mismatch" or "encryption" or 8 more`

              Which check failed, such as `label_mismatch` or `grant_mismatch`. Anthropic may add values.

            - `message: string`

              What failed and, where the end customer can fix it, what to change.

            - `role: "ingest" or "read" or "maintenance" or 2 more or null`

              On a check about one of the accounts that Anthropic uses to reach the bucket, that account's kind of access, such as `ingest`. `null` on any other check. Anthropic may add values.

        - `BetaGoogleManagedStorageRegionSuspended object`

          Anthropic has withdrawn or paused its approval of customer-owned storage for this profile, so the region does not apply the control.

          - `type: "suspended"`

          - `effective_bucket: BetaGoogleManagedBucketReference or null`

            The bucket that the region applies now. While a replacement bucket is `pending` or `failed`, this is the previous bucket. `null` when the region applies no bucket.

  - `updated_at: string`

    When an update last changed a control, or a region's status last changed, in RFC 3339 format. A region that starts or stops reading `suspended`, a change to `last_checked_at` alone, and the removal of a retired entry do not count.

    format: date-time

  - `user_profile_id: string`

    The ID of the user profile that these controls belong to (`uprof_...`).

#### Example

```bash
curl https://api.anthropic.com/v1/user_profiles/$USER_PROFILE_ID/providers/google/data_controls \
    -H 'Content-Type: application/json' \
    -H 'anthropic-version: 2026-10-21' \
    -H 'anthropic-beta: user-profiles-2026-09-04,google-managed-data-controls-2026-09-01' \
    -H "Authorization: Bearer $ANTHROPIC_API_KEY" \
    -d '{
          "cmek": {
            "type": "enabled",
            "external_key_ids": {
              "us": "ekey_01SDCCSbTxrXDpWc1phhtcfK"
            }
          }
        }'
```

##### Response (200)

```json
{
  "bucket_label_value": "2f6d8c3a-91b4-4e57-8a0c-d5e1f7b3a924",
  "cmek": {
    "retired_keys": [
      {
        "expires_at": "2026-09-29T09:14:03Z",
        "external_key_id": "ekey_01SDCCSbTxrXDpWc1phhtcfK",
        "region": "us"
      }
    ],
    "type": "disabled"
  },
  "storage": {
    "retired_buckets": [],
    "type": "disabled"
  },
  "type": "google_managed_data_controls",
  "updated_at": "2026-08-30T09:14:03Z",
  "user_profile_id": "uprof_011CZkZCu8hGbp5mYRQgUmz9"
}
```

## Beta › Dreams

### Create a Dream

**POST** `/v1/dreams`

Start an asynchronous job that uses past sessions to produce a reorganized version of a memory store and get back the dream to poll for the result.

By default the dream writes its result to a new memory store and doesn't change the input memory store. The response has `status` set to `pending` and an empty `outputs` array. Poll the dream until `status` is `completed`, `failed`, or `canceled`.

See the [Dreams guide](https://platform.claude.com/docs/en/managed-agents/dreams?sdk=http#create-a-dream) to learn more about creating dreams.

#### Headers

- `"anthropic-version": optional string`

  The version of the Claude API you want to use.

  Read more about versioning and our version history [here](https://platform.claude.com/docs/en/api/versioning?sdk=http).

- `"anthropic-beta": optional array of AnthropicBeta`

  This endpoint is in beta: requests must send `dreaming-2026-04-21` in this header.

  - `string`

  - `"computer-use-2024-10-22"`

  - `"computer-use-2025-01-24"`

  - `"output-128k-2025-02-19"`

  - `"mcp-client-2025-04-04"`

  - `"mcp-client-2025-11-20"`

  - `"dev-full-thinking-2025-05-14"`

  - `"interleaved-thinking-2025-05-14"`

  - `"code-execution-2025-05-22"`

  - `"context-1m-2025-08-07"`

  - `"context-management-2025-06-27"`

  - `"model-context-window-exceeded-2025-08-26"`

  - `"fast-mode-2026-02-01"`

  - `"output-300k-2026-03-24"`

  - `"user-profiles-2026-03-24"`

  - `"user-profiles-2026-08-18"`

  - `"user-profiles-2026-09-04"`

  - `"advisor-tool-2026-03-01"`

  - `"managed-agents-2026-04-01"`

  - `"dreaming-2026-04-21"`

  - `"thinking-token-count-2026-05-13"`

  - `"server-side-fallback-2026-06-01"`

  - `"server-side-fallback-2026-07-01"`

  - `"fallback-credit-2026-06-01"`

  - `"fallback-credit-2026-07-01"`

  - `"agent-memory-2026-07-22"`

  - `"mid-conversation-tool-changes-2026-07-01"`

  - `"compact-2026-01-12"`

  - `"computer-use-2025-11-24"`

  - `"mcp-tunnels-2026-06-22"`

  - `"structured-outputs-2025-11-13"`

  - `"task-budgets-2026-03-13"`

  - `"thinking-display-updates-2026-08-18"`

  - `"mid-conversation-output-config-2026-07-01"`

  - `"thinking-binding-controls-2026-08-01"`

  - `"mid-conversation-system-clear-at-2026-08-21"`

  - `"compact-2026-09-04"`

  - `"inline-tools-2026-09-15"`

  - `"mcp-client-2026-09-15"`

  - `"ce-plugins-2026-09-01"`

  - `"spend-limit-reads-2026-09-26"`

  - `"telemetry-destinations-2026-08-11"`

  - `"webhooks-2026-10-07"`

  - `"admin-user-sign-out-2026-10-08"`

  - `"message-threads-2026-08-12"`

  - `"analytics-usage-cost-2026-08-24"`

  - `"experimental-claude-tag-2026-10-21"`

  - `"admin-ip-allowlist-2026-10-22"`

  - `"ce-claude-code-managed-settings-2026-10-06"`

  - `"ce-connectors-2026-09-16"`

  - `"ce-project-tags-2026-10-09"`

  - `"efs-2026-10-01"`

  - `"google-managed-data-controls-2026-09-01"`

  - `"mcp-client-2026-11-21"`

  - `"platform-efs-attestation-2026-11-05"`

  - `"resumption-2026-10-08"`

  - `"thinking-display-titles-2026-12-01"`

  - `"user-profiles-billing-2026-10-01"`

- `"anthropic-workspace-id": optional string`

  Optional header to select the Workspace for this request. The value is a Workspace ID (for example, `wrkspc_011CZkZaBF1tNoB5wlCeusgy`).

  Only needed for credentials that can act on more than one Workspace. A credential that belongs to a specific Workspace may omit it; if sent, it must match that Workspace.

#### Body parameters

- `inputs: array of BetaDreamInput`

  The memory store and sessions for the dream to read, as exactly one `memory_store` entry and exactly one `sessions` entry.

  - `BetaDreamMemoryStoreInput object`

    The memory store that a dream reads, given as an entry in `inputs`.

    With `output_behavior` set to `update_existing`, the dream writes its result into this memory store. Otherwise the dream doesn't change it.

    - `type: "memory_store"`

    - `memory_store_id: string`

      The ID of the memory store for the dream to read (`memstore_...`).

      The memory store must be in the same workspace as the dream and must not be archived.

      minLength: 1

  - `BetaDreamSessionsInput object`

    The sessions that a dream reads, given as an entry in `inputs`.

    - `type: "sessions"`

    - `session_ids: array of string`

      The IDs of the sessions whose transcripts the dream reads (`sesn_...`).

      Give 1 to 100 IDs, with no duplicates. Each session must be in the same workspace as the dream. Responses list the IDs in sorted order.

- `model: string or BetaDreamModelConfigParam`

  The model that runs a dream, given as a model ID or as an object with `id` and `speed`.

  In the object form, `speed` can only be `standard`.

  The [Availability section of the Dreams guide](https://platform.claude.com/docs/en/managed-agents/dreams?sdk=http#feature-availability) lists the supported models.

  - `string`

  - `BetaDreamModelConfigParam object`

    The object form of `model` in a request to create a dream.

    - `id: string`

      The ID of the model to run the dream with.

      The ID can be 1 to 256 characters long.

      The [Availability section of the Dreams guide](https://platform.claude.com/docs/en/managed-agents/dreams?sdk=http#feature-availability) lists the supported models.

      minLength: 1, maxLength: 256

    - `speed: optional "standard" or "fast" or null`

      How fast the model generates output for the dream. Defaults to `standard`.

      Dreams accept only `standard`.

      - `"standard"`

      - `"fast"`

- `instructions: optional string or null`

  Guidance that steers how the dream reads the sessions and organizes the output memory store, from 1 to 4,096 characters.

  See the [Dreams guide](https://platform.claude.com/docs/en/managed-agents/dreams?sdk=http#steer-with-instructions) for what kinds of instructions work well.

  minLength: 1, maxLength: 4096

- `output_behavior: optional BetaOutputBehavior`

  Which memory store a dream writes its result to. Defaults to `create_new` when left out of a create request.

  - `BetaOutputBehaviorCreateNew object`

    Write the result to a new memory store that starts as a copy of the input memory store. This is the default.

    The new memory store is in the same workspace as the dream. The dream doesn't change the input memory store.

    - `type: "create_new"`

  - `BetaOutputBehaviorUpdateExisting object`

    Write the result into the input memory store instead of a new memory store.

    The credential must be allowed to write memory stores, or the request returns a 403 error. While another `update_existing` dream on the same memory store hasn't fully stopped, the request returns a 409 error.

    - `type: "update_existing"`

    - `memory_store_id: string`

      The ID of the memory store for the dream to write its result to (`memstore_...`). It must be the memory store in the `memory_store` entry of `inputs`.

      minLength: 1

#### Returns

- `BetaDream object`

  An asynchronous job that reads a memory store and past sessions, then writes a reorganized version of that memory store.

  By default the dream writes its result to a new memory store and doesn't change the input memory store. With `output_behavior` set to `update_existing`, it writes its result into the input memory store instead.

  The Dreams API is in research preview: the request and response shapes are volatile and may change without the deprecation period that applies to stable endpoints.

  See the [Dreams guide](https://platform.claude.com/docs/en/managed-agents/dreams?sdk=http#how-it-works) for what a dream reads and produces.

  - `type: "dream"`

  - `id: string`

    The unique ID of the dream (`drm_...`).

  - `archived_at: string or null`

    When the dream was archived, in RFC 3339, or `null` if it hasn't been archived.

    format: date-time

  - `created_at: string`

    When the dream was created, in RFC 3339.

    Lists of dreams are sorted by this time, newest first.

    format: date-time

  - `ended_at: string or null`

    When the dream reached `completed`, `failed`, or `canceled`, in RFC 3339, or `null` if it is still `pending` or `running`.

    format: date-time

  - `error: BetaDreamErrorObject or null`

    Why the dream failed, or `null` if `status` isn't `failed`.

    - `type: string`

      A code for why the dream failed, such as `timeout` or `internal_error`.

      The [Dreams guide](https://platform.claude.com/docs/en/managed-agents/dreams?sdk=http#errors) lists common error codes and when they occur.

    - `message: string`

      A human-readable explanation of why the dream failed.

  - `inputs: array of BetaDreamInput`

    The sources that the dream reads, from the request that created it.

    - `BetaDreamMemoryStoreInput object`

      The memory store that a dream reads, given as an entry in `inputs`.

      With `output_behavior` set to `update_existing`, the dream writes its result into this memory store. Otherwise the dream doesn't change it.

      - `type: "memory_store"`

      - `memory_store_id: string`

        The ID of the memory store for the dream to read (`memstore_...`).

        The memory store must be in the same workspace as the dream and must not be archived.

        minLength: 1

    - `BetaDreamSessionsInput object`

      The sessions that a dream reads, given as an entry in `inputs`.

      - `type: "sessions"`

      - `session_ids: array of string`

        The IDs of the sessions whose transcripts the dream reads (`sesn_...`).

        Give 1 to 100 IDs, with no duplicates. Each session must be in the same workspace as the dream. Responses list the IDs in sorted order.

  - `instructions: string or null`

    The guidance given when the dream was created, or `null` if none was given.

  - `model: BetaDreamModelConfig`

    The model that runs a dream, from the request that created it.

    The dream uses this model for all of its work. The response always gives the model as an object, even if the request gave only a model ID.

    - `id: string`

      The ID of the model that runs the dream, as given in the request that created it.

      minLength: 1, maxLength: 256

    - `speed: optional "standard" or "fast"`

      How fast the model generates output for the dream. Always `standard`.

      - `"standard"`

      - `"fast"`

  - `output_behavior: BetaOutputBehavior`

    Where the dream writes its result, as set in the request that created the dream. If that request left out `output_behavior`, the dream used the `create_new` behavior.

    - `BetaOutputBehaviorCreateNew object`

      Write the result to a new memory store that starts as a copy of the input memory store. This is the default.

      The new memory store is in the same workspace as the dream. The dream doesn't change the input memory store.

      - `type: "create_new"`

    - `BetaOutputBehaviorUpdateExisting object`

      Write the result into the input memory store instead of a new memory store.

      The credential must be allowed to write memory stores, or the request returns a 403 error. While another `update_existing` dream on the same memory store hasn't fully stopped, the request returns a 409 error.

      - `type: "update_existing"`

      - `memory_store_id: string`

        The ID of the memory store for the dream to write its result to (`memstore_...`). It must be the memory store in the `memory_store` entry of `inputs`.

        minLength: 1

  - `outputs: array of BetaDreamOutput`

    The memory store that holds the dream's result, as a one-item array, or an empty array until the dream records that memory store.

    The array is empty while the dream is `pending` and for a short time after it starts `running`. It can stay empty if the dream fails or is canceled before then. The memory store holds the complete result only once `status` is `completed`.

    See the [Dreams guide](https://platform.claude.com/docs/en/managed-agents/dreams?sdk=http#use-the-output) for how to review and use the result.

    - `type: "memory_store"`

    - `memory_store_id: string`

      The ID of the memory store that the dream writes its result to (`memstore_...`).

      With `output_behavior` set to `create_new`, this is a new memory store. With `update_existing`, it is the input memory store.

  - `session_id: string or null`

    The ID of the session that runs the dream (`sesn_...`), or `null` if that session hasn't started.

    Stream that session's events to follow what the dream reads and writes.

    See the [Dreams guide](https://platform.claude.com/docs/en/managed-agents/dreams?sdk=http#watch-the-pipeline-run) for how to watch a running dream.

  - `status: BetaDreamStatus`

    Where a dream is in its lifecycle.

    `completed`, `failed`, and `canceled` are final: once a dream has one of these statuses, its status doesn't change again.

    See the [Dreams guide](https://platform.claude.com/docs/en/managed-agents/dreams?sdk=http#lifecycle) for what each status means.

    - `"pending"`

      The dream is waiting to start and hasn't read its inputs yet.

      `outputs` is empty and every `usage` count is zero.

    - `"running"`

      The dream is reading its inputs and writing its result.

      `usage` updates while the dream has this status.

    - `"completed"`

      The dream finished and its output memory store holds the complete result.

    - `"failed"`

      The dream stopped with an error, which `error` describes.

      If `outputs` references a memory store, that memory store keeps what the dream wrote before it stopped.

    - `"canceled"`

      A cancel request stopped the dream before it reached `completed` or `failed`.

      If `outputs` references a memory store, that memory store keeps what the dream wrote. `usage` can keep changing after the cancel.

  - `usage: BetaDreamUsage`

    The dream's token counts, which stop changing once its `status` is `completed` or `failed`. After a cancel, they can keep changing.

    - `cache_creation_input_tokens: number`

      The dream's input tokens that were written to the prompt cache, for both the 5-minute and 1-hour cache durations.

      format: int32

    - `cache_read_input_tokens: number`

      The dream's input tokens that were read from the prompt cache.

      format: int32

    - `input_tokens: number`

      The dream's input tokens that weren't read from or written to the prompt cache.

      format: int32

    - `output_tokens: number`

      The tokens that the model generated for the dream.

      format: int32

#### Example

```bash
curl https://api.anthropic.com/v1/dreams \
    -H 'Content-Type: application/json' \
    -H 'anthropic-version: 2026-10-21' \
    -H 'anthropic-beta: dreaming-2026-04-21' \
    -H "Authorization: Bearer $ANTHROPIC_API_KEY" \
    -d '{
          "inputs": [
            {
              "memory_store_id": "x",
              "type": "memory_store"
            }
          ],
          "model": "string"
        }'
```

##### Response (200)

```json
{
  "id": "id",
  "archived_at": "2019-12-27T18:11:19.117Z",
  "created_at": "2019-12-27T18:11:19.117Z",
  "ended_at": "2019-12-27T18:11:19.117Z",
  "error": {
    "message": "message",
    "type": "type"
  },
  "inputs": [
    {
      "memory_store_id": "x",
      "type": "memory_store"
    }
  ],
  "instructions": "instructions",
  "model": {
    "id": "x",
    "speed": "standard"
  },
  "output_behavior": {
    "type": "create_new"
  },
  "outputs": [
    {
      "memory_store_id": "memory_store_id",
      "type": "memory_store"
    }
  ],
  "session_id": "session_id",
  "status": "pending",
  "type": "dream",
  "usage": {
    "cache_creation_input_tokens": 0,
    "cache_read_input_tokens": 0,
    "input_tokens": 0,
    "output_tokens": 0
  }
}
```

#### Example (Claude Platform on AWS)

```bash
curl https://aws-external-anthropic.$AWS_REGION.api.aws/v1/dreams \
    -H 'Content-Type: application/json' \
    -H 'anthropic-version: 2026-10-21' \
    -H 'anthropic-beta: dreaming-2026-04-21' \
    --aws-sigv4 "aws:amz:$AWS_REGION:aws-external-anthropic" \
    --user "$AWS_ACCESS_KEY_ID:$AWS_SECRET_ACCESS_KEY" \
    -H "x-amz-security-token: $AWS_SESSION_TOKEN" \
    -H "anthropic-workspace-id: $ANTHROPIC_AWS_WORKSPACE_ID" \
    -d '{
          "inputs": [
            {
              "memory_store_id": "x",
              "type": "memory_store"
            }
          ],
          "model": "string"
        }'
```

#### Example (Google Cloud, Anthropic managed)

```bash
curl https://claude.googleapis.com/v1/projects/$ANTHROPIC_GOOGLE_CLOUD_PROJECT/locations/global/workspaces/$ANTHROPIC_GOOGLE_CLOUD_WORKSPACE_ID/invoke/v1/dreams \
    -H 'Content-Type: application/json' \
    -H 'anthropic-version: 2026-10-21' \
    -H 'anthropic-beta: dreaming-2026-04-21' \
    -H "Authorization: Bearer $(gcloud auth application-default print-access-token)" \
    -d '{
          "inputs": [
            {
              "memory_store_id": "x",
              "type": "memory_store"
            }
          ],
          "model": "string"
        }'
```

### List Dreams

**GET** `/v1/dreams`

List the dreams in the workspace, newest first.

Archived dreams are left out unless `include_archived` is `true`.

See the [Dreams guide](https://platform.claude.com/docs/en/managed-agents/dreams?sdk=http#list-dreams) for how to page through dreams.

#### Query parameters

- `"created_at[gt]": optional string`

  Return only dreams created after this time (exclusive), in RFC 3339.

  format: date-time

- `"created_at[lt]": optional string`

  Return only dreams created before this time (exclusive), in RFC 3339.

  format: date-time

- `include_archived: optional boolean`

  Whether to include archived dreams. Defaults to `false`.

- `limit: optional number`

  The maximum number of dreams to return, from 1 to 100. Defaults to 20.

  format: int32, maximum: 100

- `page: optional string`

  The cursor for the page to return, taken from `next_page` in a previous response.

  Leave it out to get the first page.

- `"statuses[]": optional array of BetaDreamStatus`

  Return only dreams that have one of these statuses.

  Repeat the parameter to give more than one status. Leave it out to return dreams of every status.

  - `"pending"`

    The dream is waiting to start and hasn't read its inputs yet.

    `outputs` is empty and every `usage` count is zero.

  - `"running"`

    The dream is reading its inputs and writing its result.

    `usage` updates while the dream has this status.

  - `"completed"`

    The dream finished and its output memory store holds the complete result.

  - `"failed"`

    The dream stopped with an error, which `error` describes.

    If `outputs` references a memory store, that memory store keeps what the dream wrote before it stopped.

  - `"canceled"`

    A cancel request stopped the dream before it reached `completed` or `failed`.

    If `outputs` references a memory store, that memory store keeps what the dream wrote. `usage` can keep changing after the cancel.

#### Headers

- `"anthropic-version": optional string`

  The version of the Claude API you want to use.

  Read more about versioning and our version history [here](https://platform.claude.com/docs/en/api/versioning?sdk=http).

- `"anthropic-beta": optional array of AnthropicBeta`

  This endpoint is in beta: requests must send `dreaming-2026-04-21` in this header.

  - `string`

  - `"computer-use-2024-10-22"`

  - `"computer-use-2025-01-24"`

  - `"output-128k-2025-02-19"`

  - `"mcp-client-2025-04-04"`

  - `"mcp-client-2025-11-20"`

  - `"dev-full-thinking-2025-05-14"`

  - `"interleaved-thinking-2025-05-14"`

  - `"code-execution-2025-05-22"`

  - `"context-1m-2025-08-07"`

  - `"context-management-2025-06-27"`

  - `"model-context-window-exceeded-2025-08-26"`

  - `"fast-mode-2026-02-01"`

  - `"output-300k-2026-03-24"`

  - `"user-profiles-2026-03-24"`

  - `"user-profiles-2026-08-18"`

  - `"user-profiles-2026-09-04"`

  - `"advisor-tool-2026-03-01"`

  - `"managed-agents-2026-04-01"`

  - `"dreaming-2026-04-21"`

  - `"thinking-token-count-2026-05-13"`

  - `"server-side-fallback-2026-06-01"`

  - `"server-side-fallback-2026-07-01"`

  - `"fallback-credit-2026-06-01"`

  - `"fallback-credit-2026-07-01"`

  - `"agent-memory-2026-07-22"`

  - `"mid-conversation-tool-changes-2026-07-01"`

  - `"compact-2026-01-12"`

  - `"computer-use-2025-11-24"`

  - `"mcp-tunnels-2026-06-22"`

  - `"structured-outputs-2025-11-13"`

  - `"task-budgets-2026-03-13"`

  - `"thinking-display-updates-2026-08-18"`

  - `"mid-conversation-output-config-2026-07-01"`

  - `"thinking-binding-controls-2026-08-01"`

  - `"mid-conversation-system-clear-at-2026-08-21"`

  - `"compact-2026-09-04"`

  - `"inline-tools-2026-09-15"`

  - `"mcp-client-2026-09-15"`

  - `"ce-plugins-2026-09-01"`

  - `"spend-limit-reads-2026-09-26"`

  - `"telemetry-destinations-2026-08-11"`

  - `"webhooks-2026-10-07"`

  - `"admin-user-sign-out-2026-10-08"`

  - `"message-threads-2026-08-12"`

  - `"analytics-usage-cost-2026-08-24"`

  - `"experimental-claude-tag-2026-10-21"`

  - `"admin-ip-allowlist-2026-10-22"`

  - `"ce-claude-code-managed-settings-2026-10-06"`

  - `"ce-connectors-2026-09-16"`

  - `"ce-project-tags-2026-10-09"`

  - `"efs-2026-10-01"`

  - `"google-managed-data-controls-2026-09-01"`

  - `"mcp-client-2026-11-21"`

  - `"platform-efs-attestation-2026-11-05"`

  - `"resumption-2026-10-08"`

  - `"thinking-display-titles-2026-12-01"`

  - `"user-profiles-billing-2026-10-01"`

- `"anthropic-workspace-id": optional string`

  Optional header to select the Workspace for this request. The value is a Workspace ID (for example, `wrkspc_011CZkZaBF1tNoB5wlCeusgy`).

  Only needed for credentials that can act on more than one Workspace. A credential that belongs to a specific Workspace may omit it; if sent, it must match that Workspace.

#### Returns

- `data: array of BetaDream`

  The dreams on this page, newest first.

  - `type: "dream"`

  - `id: string`

    The unique ID of the dream (`drm_...`).

  - `archived_at: string or null`

    When the dream was archived, in RFC 3339, or `null` if it hasn't been archived.

    format: date-time

  - `created_at: string`

    When the dream was created, in RFC 3339.

    Lists of dreams are sorted by this time, newest first.

    format: date-time

  - `ended_at: string or null`

    When the dream reached `completed`, `failed`, or `canceled`, in RFC 3339, or `null` if it is still `pending` or `running`.

    format: date-time

  - `error: BetaDreamErrorObject or null`

    Why the dream failed, or `null` if `status` isn't `failed`.

    - `type: string`

      A code for why the dream failed, such as `timeout` or `internal_error`.

      The [Dreams guide](https://platform.claude.com/docs/en/managed-agents/dreams?sdk=http#errors) lists common error codes and when they occur.

    - `message: string`

      A human-readable explanation of why the dream failed.

  - `inputs: array of BetaDreamInput`

    The sources that the dream reads, from the request that created it.

    - `BetaDreamMemoryStoreInput object`

      The memory store that a dream reads, given as an entry in `inputs`.

      With `output_behavior` set to `update_existing`, the dream writes its result into this memory store. Otherwise the dream doesn't change it.

      - `type: "memory_store"`

      - `memory_store_id: string`

        The ID of the memory store for the dream to read (`memstore_...`).

        The memory store must be in the same workspace as the dream and must not be archived.

        minLength: 1

    - `BetaDreamSessionsInput object`

      The sessions that a dream reads, given as an entry in `inputs`.

      - `type: "sessions"`

      - `session_ids: array of string`

        The IDs of the sessions whose transcripts the dream reads (`sesn_...`).

        Give 1 to 100 IDs, with no duplicates. Each session must be in the same workspace as the dream. Responses list the IDs in sorted order.

  - `instructions: string or null`

    The guidance given when the dream was created, or `null` if none was given.

  - `model: BetaDreamModelConfig`

    The model that runs a dream, from the request that created it.

    The dream uses this model for all of its work. The response always gives the model as an object, even if the request gave only a model ID.

    - `id: string`

      The ID of the model that runs the dream, as given in the request that created it.

      minLength: 1, maxLength: 256

    - `speed: optional "standard" or "fast"`

      How fast the model generates output for the dream. Always `standard`.

      - `"standard"`

      - `"fast"`

  - `output_behavior: BetaOutputBehavior`

    Where the dream writes its result, as set in the request that created the dream. If that request left out `output_behavior`, the dream used the `create_new` behavior.

    - `BetaOutputBehaviorCreateNew object`

      Write the result to a new memory store that starts as a copy of the input memory store. This is the default.

      The new memory store is in the same workspace as the dream. The dream doesn't change the input memory store.

      - `type: "create_new"`

    - `BetaOutputBehaviorUpdateExisting object`

      Write the result into the input memory store instead of a new memory store.

      The credential must be allowed to write memory stores, or the request returns a 403 error. While another `update_existing` dream on the same memory store hasn't fully stopped, the request returns a 409 error.

      - `type: "update_existing"`

      - `memory_store_id: string`

        The ID of the memory store for the dream to write its result to (`memstore_...`). It must be the memory store in the `memory_store` entry of `inputs`.

        minLength: 1

  - `outputs: array of BetaDreamOutput`

    The memory store that holds the dream's result, as a one-item array, or an empty array until the dream records that memory store.

    The array is empty while the dream is `pending` and for a short time after it starts `running`. It can stay empty if the dream fails or is canceled before then. The memory store holds the complete result only once `status` is `completed`.

    See the [Dreams guide](https://platform.claude.com/docs/en/managed-agents/dreams?sdk=http#use-the-output) for how to review and use the result.

    - `type: "memory_store"`

    - `memory_store_id: string`

      The ID of the memory store that the dream writes its result to (`memstore_...`).

      With `output_behavior` set to `create_new`, this is a new memory store. With `update_existing`, it is the input memory store.

  - `session_id: string or null`

    The ID of the session that runs the dream (`sesn_...`), or `null` if that session hasn't started.

    Stream that session's events to follow what the dream reads and writes.

    See the [Dreams guide](https://platform.claude.com/docs/en/managed-agents/dreams?sdk=http#watch-the-pipeline-run) for how to watch a running dream.

  - `status: BetaDreamStatus`

    Where a dream is in its lifecycle.

    `completed`, `failed`, and `canceled` are final: once a dream has one of these statuses, its status doesn't change again.

    See the [Dreams guide](https://platform.claude.com/docs/en/managed-agents/dreams?sdk=http#lifecycle) for what each status means.

    - `"pending"`

      The dream is waiting to start and hasn't read its inputs yet.

      `outputs` is empty and every `usage` count is zero.

    - `"running"`

      The dream is reading its inputs and writing its result.

      `usage` updates while the dream has this status.

    - `"completed"`

      The dream finished and its output memory store holds the complete result.

    - `"failed"`

      The dream stopped with an error, which `error` describes.

      If `outputs` references a memory store, that memory store keeps what the dream wrote before it stopped.

    - `"canceled"`

      A cancel request stopped the dream before it reached `completed` or `failed`.

      If `outputs` references a memory store, that memory store keeps what the dream wrote. `usage` can keep changing after the cancel.

  - `usage: BetaDreamUsage`

    The dream's token counts, which stop changing once its `status` is `completed` or `failed`. After a cancel, they can keep changing.

    - `cache_creation_input_tokens: number`

      The dream's input tokens that were written to the prompt cache, for both the 5-minute and 1-hour cache durations.

      format: int32

    - `cache_read_input_tokens: number`

      The dream's input tokens that were read from the prompt cache.

      format: int32

    - `input_tokens: number`

      The dream's input tokens that weren't read from or written to the prompt cache.

      format: int32

    - `output_tokens: number`

      The tokens that the model generated for the dream.

      format: int32

- `next_page: string or null`

  The cursor for the next page, or `null` if this is the last page.

  Pass it as `page` to get the next page.

#### Example

```bash
curl https://api.anthropic.com/v1/dreams \
    -H 'anthropic-version: 2026-10-21' \
    -H 'anthropic-beta: dreaming-2026-04-21' \
    -H "Authorization: Bearer $ANTHROPIC_API_KEY"
```

##### Response (200)

```json
{
  "data": [
    {
      "id": "id",
      "archived_at": "2019-12-27T18:11:19.117Z",
      "created_at": "2019-12-27T18:11:19.117Z",
      "ended_at": "2019-12-27T18:11:19.117Z",
      "error": {
        "message": "message",
        "type": "type"
      },
      "inputs": [
        {
          "memory_store_id": "x",
          "type": "memory_store"
        }
      ],
      "instructions": "instructions",
      "model": {
        "id": "x",
        "speed": "standard"
      },
      "output_behavior": {
        "type": "create_new"
      },
      "outputs": [
        {
          "memory_store_id": "memory_store_id",
          "type": "memory_store"
        }
      ],
      "session_id": "session_id",
      "status": "pending",
      "type": "dream",
      "usage": {
        "cache_creation_input_tokens": 0,
        "cache_read_input_tokens": 0,
        "input_tokens": 0,
        "output_tokens": 0
      }
    }
  ],
  "next_page": "next_page"
}
```

#### Example (Claude Platform on AWS)

```bash
curl https://aws-external-anthropic.$AWS_REGION.api.aws/v1/dreams \
    -H 'anthropic-version: 2026-10-21' \
    -H 'anthropic-beta: dreaming-2026-04-21' \
    --aws-sigv4 "aws:amz:$AWS_REGION:aws-external-anthropic" \
    --user "$AWS_ACCESS_KEY_ID:$AWS_SECRET_ACCESS_KEY" \
    -H "x-amz-security-token: $AWS_SESSION_TOKEN" \
    -H "anthropic-workspace-id: $ANTHROPIC_AWS_WORKSPACE_ID"
```

#### Example (Google Cloud, Anthropic managed)

```bash
curl https://claude.googleapis.com/v1/projects/$ANTHROPIC_GOOGLE_CLOUD_PROJECT/locations/global/workspaces/$ANTHROPIC_GOOGLE_CLOUD_WORKSPACE_ID/invoke/v1/dreams \
    -H 'anthropic-version: 2026-10-21' \
    -H 'anthropic-beta: dreaming-2026-04-21' \
    -H "Authorization: Bearer $(gcloud auth application-default print-access-token)"
```

### Get a Dream

**GET** `/v1/dreams/{dream_id}`

Get a dream by ID to check its status, output memory store, and token usage.

Archived dreams are returned too.

See the [Dreams guide](https://platform.claude.com/docs/en/managed-agents/dreams?sdk=http#track-progress) for how to poll a dream and what each status means.

#### Path parameters

- `dream_id: string`

  The ID of the dream to get (`drm_...`).

#### Headers

- `"anthropic-version": optional string`

  The version of the Claude API you want to use.

  Read more about versioning and our version history [here](https://platform.claude.com/docs/en/api/versioning?sdk=http).

- `"anthropic-beta": optional array of AnthropicBeta`

  This endpoint is in beta: requests must send `dreaming-2026-04-21` in this header.

  - `string`

  - `"computer-use-2024-10-22"`

  - `"computer-use-2025-01-24"`

  - `"output-128k-2025-02-19"`

  - `"mcp-client-2025-04-04"`

  - `"mcp-client-2025-11-20"`

  - `"dev-full-thinking-2025-05-14"`

  - `"interleaved-thinking-2025-05-14"`

  - `"code-execution-2025-05-22"`

  - `"context-1m-2025-08-07"`

  - `"context-management-2025-06-27"`

  - `"model-context-window-exceeded-2025-08-26"`

  - `"fast-mode-2026-02-01"`

  - `"output-300k-2026-03-24"`

  - `"user-profiles-2026-03-24"`

  - `"user-profiles-2026-08-18"`

  - `"user-profiles-2026-09-04"`

  - `"advisor-tool-2026-03-01"`

  - `"managed-agents-2026-04-01"`

  - `"dreaming-2026-04-21"`

  - `"thinking-token-count-2026-05-13"`

  - `"server-side-fallback-2026-06-01"`

  - `"server-side-fallback-2026-07-01"`

  - `"fallback-credit-2026-06-01"`

  - `"fallback-credit-2026-07-01"`

  - `"agent-memory-2026-07-22"`

  - `"mid-conversation-tool-changes-2026-07-01"`

  - `"compact-2026-01-12"`

  - `"computer-use-2025-11-24"`

  - `"mcp-tunnels-2026-06-22"`

  - `"structured-outputs-2025-11-13"`

  - `"task-budgets-2026-03-13"`

  - `"thinking-display-updates-2026-08-18"`

  - `"mid-conversation-output-config-2026-07-01"`

  - `"thinking-binding-controls-2026-08-01"`

  - `"mid-conversation-system-clear-at-2026-08-21"`

  - `"compact-2026-09-04"`

  - `"inline-tools-2026-09-15"`

  - `"mcp-client-2026-09-15"`

  - `"ce-plugins-2026-09-01"`

  - `"spend-limit-reads-2026-09-26"`

  - `"telemetry-destinations-2026-08-11"`

  - `"webhooks-2026-10-07"`

  - `"admin-user-sign-out-2026-10-08"`

  - `"message-threads-2026-08-12"`

  - `"analytics-usage-cost-2026-08-24"`

  - `"experimental-claude-tag-2026-10-21"`

  - `"admin-ip-allowlist-2026-10-22"`

  - `"ce-claude-code-managed-settings-2026-10-06"`

  - `"ce-connectors-2026-09-16"`

  - `"ce-project-tags-2026-10-09"`

  - `"efs-2026-10-01"`

  - `"google-managed-data-controls-2026-09-01"`

  - `"mcp-client-2026-11-21"`

  - `"platform-efs-attestation-2026-11-05"`

  - `"resumption-2026-10-08"`

  - `"thinking-display-titles-2026-12-01"`

  - `"user-profiles-billing-2026-10-01"`

- `"anthropic-workspace-id": optional string`

  Optional header to select the Workspace for this request. The value is a Workspace ID (for example, `wrkspc_011CZkZaBF1tNoB5wlCeusgy`).

  Only needed for credentials that can act on more than one Workspace. A credential that belongs to a specific Workspace may omit it; if sent, it must match that Workspace.

#### Returns

- `BetaDream object`

  An asynchronous job that reads a memory store and past sessions, then writes a reorganized version of that memory store.

  By default the dream writes its result to a new memory store and doesn't change the input memory store. With `output_behavior` set to `update_existing`, it writes its result into the input memory store instead.

  The Dreams API is in research preview: the request and response shapes are volatile and may change without the deprecation period that applies to stable endpoints.

  See the [Dreams guide](https://platform.claude.com/docs/en/managed-agents/dreams?sdk=http#how-it-works) for what a dream reads and produces.

  - `type: "dream"`

  - `id: string`

    The unique ID of the dream (`drm_...`).

  - `archived_at: string or null`

    When the dream was archived, in RFC 3339, or `null` if it hasn't been archived.

    format: date-time

  - `created_at: string`

    When the dream was created, in RFC 3339.

    Lists of dreams are sorted by this time, newest first.

    format: date-time

  - `ended_at: string or null`

    When the dream reached `completed`, `failed`, or `canceled`, in RFC 3339, or `null` if it is still `pending` or `running`.

    format: date-time

  - `error: BetaDreamErrorObject or null`

    Why the dream failed, or `null` if `status` isn't `failed`.

    - `type: string`

      A code for why the dream failed, such as `timeout` or `internal_error`.

      The [Dreams guide](https://platform.claude.com/docs/en/managed-agents/dreams?sdk=http#errors) lists common error codes and when they occur.

    - `message: string`

      A human-readable explanation of why the dream failed.

  - `inputs: array of BetaDreamInput`

    The sources that the dream reads, from the request that created it.

    - `BetaDreamMemoryStoreInput object`

      The memory store that a dream reads, given as an entry in `inputs`.

      With `output_behavior` set to `update_existing`, the dream writes its result into this memory store. Otherwise the dream doesn't change it.

      - `type: "memory_store"`

      - `memory_store_id: string`

        The ID of the memory store for the dream to read (`memstore_...`).

        The memory store must be in the same workspace as the dream and must not be archived.

        minLength: 1

    - `BetaDreamSessionsInput object`

      The sessions that a dream reads, given as an entry in `inputs`.

      - `type: "sessions"`

      - `session_ids: array of string`

        The IDs of the sessions whose transcripts the dream reads (`sesn_...`).

        Give 1 to 100 IDs, with no duplicates. Each session must be in the same workspace as the dream. Responses list the IDs in sorted order.

  - `instructions: string or null`

    The guidance given when the dream was created, or `null` if none was given.

  - `model: BetaDreamModelConfig`

    The model that runs a dream, from the request that created it.

    The dream uses this model for all of its work. The response always gives the model as an object, even if the request gave only a model ID.

    - `id: string`

      The ID of the model that runs the dream, as given in the request that created it.

      minLength: 1, maxLength: 256

    - `speed: optional "standard" or "fast"`

      How fast the model generates output for the dream. Always `standard`.

      - `"standard"`

      - `"fast"`

  - `output_behavior: BetaOutputBehavior`

    Where the dream writes its result, as set in the request that created the dream. If that request left out `output_behavior`, the dream used the `create_new` behavior.

    - `BetaOutputBehaviorCreateNew object`

      Write the result to a new memory store that starts as a copy of the input memory store. This is the default.

      The new memory store is in the same workspace as the dream. The dream doesn't change the input memory store.

      - `type: "create_new"`

    - `BetaOutputBehaviorUpdateExisting object`

      Write the result into the input memory store instead of a new memory store.

      The credential must be allowed to write memory stores, or the request returns a 403 error. While another `update_existing` dream on the same memory store hasn't fully stopped, the request returns a 409 error.

      - `type: "update_existing"`

      - `memory_store_id: string`

        The ID of the memory store for the dream to write its result to (`memstore_...`). It must be the memory store in the `memory_store` entry of `inputs`.

        minLength: 1

  - `outputs: array of BetaDreamOutput`

    The memory store that holds the dream's result, as a one-item array, or an empty array until the dream records that memory store.

    The array is empty while the dream is `pending` and for a short time after it starts `running`. It can stay empty if the dream fails or is canceled before then. The memory store holds the complete result only once `status` is `completed`.

    See the [Dreams guide](https://platform.claude.com/docs/en/managed-agents/dreams?sdk=http#use-the-output) for how to review and use the result.

    - `type: "memory_store"`

    - `memory_store_id: string`

      The ID of the memory store that the dream writes its result to (`memstore_...`).

      With `output_behavior` set to `create_new`, this is a new memory store. With `update_existing`, it is the input memory store.

  - `session_id: string or null`

    The ID of the session that runs the dream (`sesn_...`), or `null` if that session hasn't started.

    Stream that session's events to follow what the dream reads and writes.

    See the [Dreams guide](https://platform.claude.com/docs/en/managed-agents/dreams?sdk=http#watch-the-pipeline-run) for how to watch a running dream.

  - `status: BetaDreamStatus`

    Where a dream is in its lifecycle.

    `completed`, `failed`, and `canceled` are final: once a dream has one of these statuses, its status doesn't change again.

    See the [Dreams guide](https://platform.claude.com/docs/en/managed-agents/dreams?sdk=http#lifecycle) for what each status means.

    - `"pending"`

      The dream is waiting to start and hasn't read its inputs yet.

      `outputs` is empty and every `usage` count is zero.

    - `"running"`

      The dream is reading its inputs and writing its result.

      `usage` updates while the dream has this status.

    - `"completed"`

      The dream finished and its output memory store holds the complete result.

    - `"failed"`

      The dream stopped with an error, which `error` describes.

      If `outputs` references a memory store, that memory store keeps what the dream wrote before it stopped.

    - `"canceled"`

      A cancel request stopped the dream before it reached `completed` or `failed`.

      If `outputs` references a memory store, that memory store keeps what the dream wrote. `usage` can keep changing after the cancel.

  - `usage: BetaDreamUsage`

    The dream's token counts, which stop changing once its `status` is `completed` or `failed`. After a cancel, they can keep changing.

    - `cache_creation_input_tokens: number`

      The dream's input tokens that were written to the prompt cache, for both the 5-minute and 1-hour cache durations.

      format: int32

    - `cache_read_input_tokens: number`

      The dream's input tokens that were read from the prompt cache.

      format: int32

    - `input_tokens: number`

      The dream's input tokens that weren't read from or written to the prompt cache.

      format: int32

    - `output_tokens: number`

      The tokens that the model generated for the dream.

      format: int32

#### Example

```bash
curl https://api.anthropic.com/v1/dreams/$DREAM_ID \
    -H 'anthropic-version: 2026-10-21' \
    -H 'anthropic-beta: dreaming-2026-04-21' \
    -H "Authorization: Bearer $ANTHROPIC_API_KEY"
```

##### Response (200)

```json
{
  "id": "id",
  "archived_at": "2019-12-27T18:11:19.117Z",
  "created_at": "2019-12-27T18:11:19.117Z",
  "ended_at": "2019-12-27T18:11:19.117Z",
  "error": {
    "message": "message",
    "type": "type"
  },
  "inputs": [
    {
      "memory_store_id": "x",
      "type": "memory_store"
    }
  ],
  "instructions": "instructions",
  "model": {
    "id": "x",
    "speed": "standard"
  },
  "output_behavior": {
    "type": "create_new"
  },
  "outputs": [
    {
      "memory_store_id": "memory_store_id",
      "type": "memory_store"
    }
  ],
  "session_id": "session_id",
  "status": "pending",
  "type": "dream",
  "usage": {
    "cache_creation_input_tokens": 0,
    "cache_read_input_tokens": 0,
    "input_tokens": 0,
    "output_tokens": 0
  }
}
```

#### Example (Claude Platform on AWS)

```bash
curl https://aws-external-anthropic.$AWS_REGION.api.aws/v1/dreams/$DREAM_ID \
    -H 'anthropic-version: 2026-10-21' \
    -H 'anthropic-beta: dreaming-2026-04-21' \
    --aws-sigv4 "aws:amz:$AWS_REGION:aws-external-anthropic" \
    --user "$AWS_ACCESS_KEY_ID:$AWS_SECRET_ACCESS_KEY" \
    -H "x-amz-security-token: $AWS_SESSION_TOKEN" \
    -H "anthropic-workspace-id: $ANTHROPIC_AWS_WORKSPACE_ID"
```

#### Example (Google Cloud, Anthropic managed)

```bash
curl https://claude.googleapis.com/v1/projects/$ANTHROPIC_GOOGLE_CLOUD_PROJECT/locations/global/workspaces/$ANTHROPIC_GOOGLE_CLOUD_WORKSPACE_ID/invoke/v1/dreams/$DREAM_ID \
    -H 'anthropic-version: 2026-10-21' \
    -H 'anthropic-beta: dreaming-2026-04-21' \
    -H "Authorization: Bearer $(gcloud auth application-default print-access-token)"
```

### Cancel a Dream

**POST** `/v1/dreams/{dream_id}/cancel`

Stop a `pending` or `running` dream.

The response shows `status` as `canceled`, unless the dream reached `completed` or `failed` first. `usage` can keep changing after the response. Canceling a `canceled` dream returns it unchanged. Canceling a `completed` or `failed` dream returns a 400 error.

See the [Dreams guide](https://platform.claude.com/docs/en/managed-agents/dreams?sdk=http#cancel-a-dream) to learn more about canceling dreams.

#### Path parameters

- `dream_id: string`

  The ID of the dream to cancel (`drm_...`).

#### Headers

- `"anthropic-version": optional string`

  The version of the Claude API you want to use.

  Read more about versioning and our version history [here](https://platform.claude.com/docs/en/api/versioning?sdk=http).

- `"anthropic-beta": optional array of AnthropicBeta`

  This endpoint is in beta: requests must send `dreaming-2026-04-21` in this header.

  - `string`

  - `"computer-use-2024-10-22"`

  - `"computer-use-2025-01-24"`

  - `"output-128k-2025-02-19"`

  - `"mcp-client-2025-04-04"`

  - `"mcp-client-2025-11-20"`

  - `"dev-full-thinking-2025-05-14"`

  - `"interleaved-thinking-2025-05-14"`

  - `"code-execution-2025-05-22"`

  - `"context-1m-2025-08-07"`

  - `"context-management-2025-06-27"`

  - `"model-context-window-exceeded-2025-08-26"`

  - `"fast-mode-2026-02-01"`

  - `"output-300k-2026-03-24"`

  - `"user-profiles-2026-03-24"`

  - `"user-profiles-2026-08-18"`

  - `"user-profiles-2026-09-04"`

  - `"advisor-tool-2026-03-01"`

  - `"managed-agents-2026-04-01"`

  - `"dreaming-2026-04-21"`

  - `"thinking-token-count-2026-05-13"`

  - `"server-side-fallback-2026-06-01"`

  - `"server-side-fallback-2026-07-01"`

  - `"fallback-credit-2026-06-01"`

  - `"fallback-credit-2026-07-01"`

  - `"agent-memory-2026-07-22"`

  - `"mid-conversation-tool-changes-2026-07-01"`

  - `"compact-2026-01-12"`

  - `"computer-use-2025-11-24"`

  - `"mcp-tunnels-2026-06-22"`

  - `"structured-outputs-2025-11-13"`

  - `"task-budgets-2026-03-13"`

  - `"thinking-display-updates-2026-08-18"`

  - `"mid-conversation-output-config-2026-07-01"`

  - `"thinking-binding-controls-2026-08-01"`

  - `"mid-conversation-system-clear-at-2026-08-21"`

  - `"compact-2026-09-04"`

  - `"inline-tools-2026-09-15"`

  - `"mcp-client-2026-09-15"`

  - `"ce-plugins-2026-09-01"`

  - `"spend-limit-reads-2026-09-26"`

  - `"telemetry-destinations-2026-08-11"`

  - `"webhooks-2026-10-07"`

  - `"admin-user-sign-out-2026-10-08"`

  - `"message-threads-2026-08-12"`

  - `"analytics-usage-cost-2026-08-24"`

  - `"experimental-claude-tag-2026-10-21"`

  - `"admin-ip-allowlist-2026-10-22"`

  - `"ce-claude-code-managed-settings-2026-10-06"`

  - `"ce-connectors-2026-09-16"`

  - `"ce-project-tags-2026-10-09"`

  - `"efs-2026-10-01"`

  - `"google-managed-data-controls-2026-09-01"`

  - `"mcp-client-2026-11-21"`

  - `"platform-efs-attestation-2026-11-05"`

  - `"resumption-2026-10-08"`

  - `"thinking-display-titles-2026-12-01"`

  - `"user-profiles-billing-2026-10-01"`

- `"anthropic-workspace-id": optional string`

  Optional header to select the Workspace for this request. The value is a Workspace ID (for example, `wrkspc_011CZkZaBF1tNoB5wlCeusgy`).

  Only needed for credentials that can act on more than one Workspace. A credential that belongs to a specific Workspace may omit it; if sent, it must match that Workspace.

#### Returns

- `BetaDream object`

  An asynchronous job that reads a memory store and past sessions, then writes a reorganized version of that memory store.

  By default the dream writes its result to a new memory store and doesn't change the input memory store. With `output_behavior` set to `update_existing`, it writes its result into the input memory store instead.

  The Dreams API is in research preview: the request and response shapes are volatile and may change without the deprecation period that applies to stable endpoints.

  See the [Dreams guide](https://platform.claude.com/docs/en/managed-agents/dreams?sdk=http#how-it-works) for what a dream reads and produces.

  - `type: "dream"`

  - `id: string`

    The unique ID of the dream (`drm_...`).

  - `archived_at: string or null`

    When the dream was archived, in RFC 3339, or `null` if it hasn't been archived.

    format: date-time

  - `created_at: string`

    When the dream was created, in RFC 3339.

    Lists of dreams are sorted by this time, newest first.

    format: date-time

  - `ended_at: string or null`

    When the dream reached `completed`, `failed`, or `canceled`, in RFC 3339, or `null` if it is still `pending` or `running`.

    format: date-time

  - `error: BetaDreamErrorObject or null`

    Why the dream failed, or `null` if `status` isn't `failed`.

    - `type: string`

      A code for why the dream failed, such as `timeout` or `internal_error`.

      The [Dreams guide](https://platform.claude.com/docs/en/managed-agents/dreams?sdk=http#errors) lists common error codes and when they occur.

    - `message: string`

      A human-readable explanation of why the dream failed.

  - `inputs: array of BetaDreamInput`

    The sources that the dream reads, from the request that created it.

    - `BetaDreamMemoryStoreInput object`

      The memory store that a dream reads, given as an entry in `inputs`.

      With `output_behavior` set to `update_existing`, the dream writes its result into this memory store. Otherwise the dream doesn't change it.

      - `type: "memory_store"`

      - `memory_store_id: string`

        The ID of the memory store for the dream to read (`memstore_...`).

        The memory store must be in the same workspace as the dream and must not be archived.

        minLength: 1

    - `BetaDreamSessionsInput object`

      The sessions that a dream reads, given as an entry in `inputs`.

      - `type: "sessions"`

      - `session_ids: array of string`

        The IDs of the sessions whose transcripts the dream reads (`sesn_...`).

        Give 1 to 100 IDs, with no duplicates. Each session must be in the same workspace as the dream. Responses list the IDs in sorted order.

  - `instructions: string or null`

    The guidance given when the dream was created, or `null` if none was given.

  - `model: BetaDreamModelConfig`

    The model that runs a dream, from the request that created it.

    The dream uses this model for all of its work. The response always gives the model as an object, even if the request gave only a model ID.

    - `id: string`

      The ID of the model that runs the dream, as given in the request that created it.

      minLength: 1, maxLength: 256

    - `speed: optional "standard" or "fast"`

      How fast the model generates output for the dream. Always `standard`.

      - `"standard"`

      - `"fast"`

  - `output_behavior: BetaOutputBehavior`

    Where the dream writes its result, as set in the request that created the dream. If that request left out `output_behavior`, the dream used the `create_new` behavior.

    - `BetaOutputBehaviorCreateNew object`

      Write the result to a new memory store that starts as a copy of the input memory store. This is the default.

      The new memory store is in the same workspace as the dream. The dream doesn't change the input memory store.

      - `type: "create_new"`

    - `BetaOutputBehaviorUpdateExisting object`

      Write the result into the input memory store instead of a new memory store.

      The credential must be allowed to write memory stores, or the request returns a 403 error. While another `update_existing` dream on the same memory store hasn't fully stopped, the request returns a 409 error.

      - `type: "update_existing"`

      - `memory_store_id: string`

        The ID of the memory store for the dream to write its result to (`memstore_...`). It must be the memory store in the `memory_store` entry of `inputs`.

        minLength: 1

  - `outputs: array of BetaDreamOutput`

    The memory store that holds the dream's result, as a one-item array, or an empty array until the dream records that memory store.

    The array is empty while the dream is `pending` and for a short time after it starts `running`. It can stay empty if the dream fails or is canceled before then. The memory store holds the complete result only once `status` is `completed`.

    See the [Dreams guide](https://platform.claude.com/docs/en/managed-agents/dreams?sdk=http#use-the-output) for how to review and use the result.

    - `type: "memory_store"`

    - `memory_store_id: string`

      The ID of the memory store that the dream writes its result to (`memstore_...`).

      With `output_behavior` set to `create_new`, this is a new memory store. With `update_existing`, it is the input memory store.

  - `session_id: string or null`

    The ID of the session that runs the dream (`sesn_...`), or `null` if that session hasn't started.

    Stream that session's events to follow what the dream reads and writes.

    See the [Dreams guide](https://platform.claude.com/docs/en/managed-agents/dreams?sdk=http#watch-the-pipeline-run) for how to watch a running dream.

  - `status: BetaDreamStatus`

    Where a dream is in its lifecycle.

    `completed`, `failed`, and `canceled` are final: once a dream has one of these statuses, its status doesn't change again.

    See the [Dreams guide](https://platform.claude.com/docs/en/managed-agents/dreams?sdk=http#lifecycle) for what each status means.

    - `"pending"`

      The dream is waiting to start and hasn't read its inputs yet.

      `outputs` is empty and every `usage` count is zero.

    - `"running"`

      The dream is reading its inputs and writing its result.

      `usage` updates while the dream has this status.

    - `"completed"`

      The dream finished and its output memory store holds the complete result.

    - `"failed"`

      The dream stopped with an error, which `error` describes.

      If `outputs` references a memory store, that memory store keeps what the dream wrote before it stopped.

    - `"canceled"`

      A cancel request stopped the dream before it reached `completed` or `failed`.

      If `outputs` references a memory store, that memory store keeps what the dream wrote. `usage` can keep changing after the cancel.

  - `usage: BetaDreamUsage`

    The dream's token counts, which stop changing once its `status` is `completed` or `failed`. After a cancel, they can keep changing.

    - `cache_creation_input_tokens: number`

      The dream's input tokens that were written to the prompt cache, for both the 5-minute and 1-hour cache durations.

      format: int32

    - `cache_read_input_tokens: number`

      The dream's input tokens that were read from the prompt cache.

      format: int32

    - `input_tokens: number`

      The dream's input tokens that weren't read from or written to the prompt cache.

      format: int32

    - `output_tokens: number`

      The tokens that the model generated for the dream.

      format: int32

#### Example

```bash
curl https://api.anthropic.com/v1/dreams/$DREAM_ID/cancel \
    -X POST \
    -H 'Content-Length: 0' \
    -H 'anthropic-version: 2026-10-21' \
    -H 'anthropic-beta: dreaming-2026-04-21' \
    -H "Authorization: Bearer $ANTHROPIC_API_KEY"
```

##### Response (200)

```json
{
  "id": "id",
  "archived_at": "2019-12-27T18:11:19.117Z",
  "created_at": "2019-12-27T18:11:19.117Z",
  "ended_at": "2019-12-27T18:11:19.117Z",
  "error": {
    "message": "message",
    "type": "type"
  },
  "inputs": [
    {
      "memory_store_id": "x",
      "type": "memory_store"
    }
  ],
  "instructions": "instructions",
  "model": {
    "id": "x",
    "speed": "standard"
  },
  "output_behavior": {
    "type": "create_new"
  },
  "outputs": [
    {
      "memory_store_id": "memory_store_id",
      "type": "memory_store"
    }
  ],
  "session_id": "session_id",
  "status": "pending",
  "type": "dream",
  "usage": {
    "cache_creation_input_tokens": 0,
    "cache_read_input_tokens": 0,
    "input_tokens": 0,
    "output_tokens": 0
  }
}
```

#### Example (Claude Platform on AWS)

```bash
curl https://aws-external-anthropic.$AWS_REGION.api.aws/v1/dreams/$DREAM_ID/cancel \
    -X POST \
    -H 'anthropic-version: 2026-10-21' \
    -H 'anthropic-beta: dreaming-2026-04-21' \
    --aws-sigv4 "aws:amz:$AWS_REGION:aws-external-anthropic" \
    --user "$AWS_ACCESS_KEY_ID:$AWS_SECRET_ACCESS_KEY" \
    -H "x-amz-security-token: $AWS_SESSION_TOKEN" \
    -H "anthropic-workspace-id: $ANTHROPIC_AWS_WORKSPACE_ID"
```

#### Example (Google Cloud, Anthropic managed)

```bash
curl https://claude.googleapis.com/v1/projects/$ANTHROPIC_GOOGLE_CLOUD_PROJECT/locations/global/workspaces/$ANTHROPIC_GOOGLE_CLOUD_WORKSPACE_ID/invoke/v1/dreams/$DREAM_ID/cancel \
    -X POST \
    -H 'Content-Length: 0' \
    -H 'anthropic-version: 2026-10-21' \
    -H 'anthropic-beta: dreaming-2026-04-21' \
    -H "Authorization: Bearer $(gcloud auth application-default print-access-token)"
```

### Archive a Dream

**POST** `/v1/dreams/{dream_id}/archive`

Hide a `completed`, `failed`, or `canceled` dream from the default list of dreams.

Archiving a `pending` or `running` dream returns a 400 error, so cancel it first. Archiving an archived dream returns it unchanged. An archived dream can still be fetched by ID. Archiving can't be undone.

See the [Dreams guide](https://platform.claude.com/docs/en/managed-agents/dreams?sdk=http#archive-a-dream) to learn more about archiving dreams.

#### Path parameters

- `dream_id: string`

  The ID of the dream to archive (`drm_...`).

#### Headers

- `"anthropic-version": optional string`

  The version of the Claude API you want to use.

  Read more about versioning and our version history [here](https://platform.claude.com/docs/en/api/versioning?sdk=http).

- `"anthropic-beta": optional array of AnthropicBeta`

  This endpoint is in beta: requests must send `dreaming-2026-04-21` in this header.

  - `string`

  - `"computer-use-2024-10-22"`

  - `"computer-use-2025-01-24"`

  - `"output-128k-2025-02-19"`

  - `"mcp-client-2025-04-04"`

  - `"mcp-client-2025-11-20"`

  - `"dev-full-thinking-2025-05-14"`

  - `"interleaved-thinking-2025-05-14"`

  - `"code-execution-2025-05-22"`

  - `"context-1m-2025-08-07"`

  - `"context-management-2025-06-27"`

  - `"model-context-window-exceeded-2025-08-26"`

  - `"fast-mode-2026-02-01"`

  - `"output-300k-2026-03-24"`

  - `"user-profiles-2026-03-24"`

  - `"user-profiles-2026-08-18"`

  - `"user-profiles-2026-09-04"`

  - `"advisor-tool-2026-03-01"`

  - `"managed-agents-2026-04-01"`

  - `"dreaming-2026-04-21"`

  - `"thinking-token-count-2026-05-13"`

  - `"server-side-fallback-2026-06-01"`

  - `"server-side-fallback-2026-07-01"`

  - `"fallback-credit-2026-06-01"`

  - `"fallback-credit-2026-07-01"`

  - `"agent-memory-2026-07-22"`

  - `"mid-conversation-tool-changes-2026-07-01"`

  - `"compact-2026-01-12"`

  - `"computer-use-2025-11-24"`

  - `"mcp-tunnels-2026-06-22"`

  - `"structured-outputs-2025-11-13"`

  - `"task-budgets-2026-03-13"`

  - `"thinking-display-updates-2026-08-18"`

  - `"mid-conversation-output-config-2026-07-01"`

  - `"thinking-binding-controls-2026-08-01"`

  - `"mid-conversation-system-clear-at-2026-08-21"`

  - `"compact-2026-09-04"`

  - `"inline-tools-2026-09-15"`

  - `"mcp-client-2026-09-15"`

  - `"ce-plugins-2026-09-01"`

  - `"spend-limit-reads-2026-09-26"`

  - `"telemetry-destinations-2026-08-11"`

  - `"webhooks-2026-10-07"`

  - `"admin-user-sign-out-2026-10-08"`

  - `"message-threads-2026-08-12"`

  - `"analytics-usage-cost-2026-08-24"`

  - `"experimental-claude-tag-2026-10-21"`

  - `"admin-ip-allowlist-2026-10-22"`

  - `"ce-claude-code-managed-settings-2026-10-06"`

  - `"ce-connectors-2026-09-16"`

  - `"ce-project-tags-2026-10-09"`

  - `"efs-2026-10-01"`

  - `"google-managed-data-controls-2026-09-01"`

  - `"mcp-client-2026-11-21"`

  - `"platform-efs-attestation-2026-11-05"`

  - `"resumption-2026-10-08"`

  - `"thinking-display-titles-2026-12-01"`

  - `"user-profiles-billing-2026-10-01"`

- `"anthropic-workspace-id": optional string`

  Optional header to select the Workspace for this request. The value is a Workspace ID (for example, `wrkspc_011CZkZaBF1tNoB5wlCeusgy`).

  Only needed for credentials that can act on more than one Workspace. A credential that belongs to a specific Workspace may omit it; if sent, it must match that Workspace.

#### Returns

- `BetaDream object`

  An asynchronous job that reads a memory store and past sessions, then writes a reorganized version of that memory store.

  By default the dream writes its result to a new memory store and doesn't change the input memory store. With `output_behavior` set to `update_existing`, it writes its result into the input memory store instead.

  The Dreams API is in research preview: the request and response shapes are volatile and may change without the deprecation period that applies to stable endpoints.

  See the [Dreams guide](https://platform.claude.com/docs/en/managed-agents/dreams?sdk=http#how-it-works) for what a dream reads and produces.

  - `type: "dream"`

  - `id: string`

    The unique ID of the dream (`drm_...`).

  - `archived_at: string or null`

    When the dream was archived, in RFC 3339, or `null` if it hasn't been archived.

    format: date-time

  - `created_at: string`

    When the dream was created, in RFC 3339.

    Lists of dreams are sorted by this time, newest first.

    format: date-time

  - `ended_at: string or null`

    When the dream reached `completed`, `failed`, or `canceled`, in RFC 3339, or `null` if it is still `pending` or `running`.

    format: date-time

  - `error: BetaDreamErrorObject or null`

    Why the dream failed, or `null` if `status` isn't `failed`.

    - `type: string`

      A code for why the dream failed, such as `timeout` or `internal_error`.

      The [Dreams guide](https://platform.claude.com/docs/en/managed-agents/dreams?sdk=http#errors) lists common error codes and when they occur.

    - `message: string`

      A human-readable explanation of why the dream failed.

  - `inputs: array of BetaDreamInput`

    The sources that the dream reads, from the request that created it.

    - `BetaDreamMemoryStoreInput object`

      The memory store that a dream reads, given as an entry in `inputs`.

      With `output_behavior` set to `update_existing`, the dream writes its result into this memory store. Otherwise the dream doesn't change it.

      - `type: "memory_store"`

      - `memory_store_id: string`

        The ID of the memory store for the dream to read (`memstore_...`).

        The memory store must be in the same workspace as the dream and must not be archived.

        minLength: 1

    - `BetaDreamSessionsInput object`

      The sessions that a dream reads, given as an entry in `inputs`.

      - `type: "sessions"`

      - `session_ids: array of string`

        The IDs of the sessions whose transcripts the dream reads (`sesn_...`).

        Give 1 to 100 IDs, with no duplicates. Each session must be in the same workspace as the dream. Responses list the IDs in sorted order.

  - `instructions: string or null`

    The guidance given when the dream was created, or `null` if none was given.

  - `model: BetaDreamModelConfig`

    The model that runs a dream, from the request that created it.

    The dream uses this model for all of its work. The response always gives the model as an object, even if the request gave only a model ID.

    - `id: string`

      The ID of the model that runs the dream, as given in the request that created it.

      minLength: 1, maxLength: 256

    - `speed: optional "standard" or "fast"`

      How fast the model generates output for the dream. Always `standard`.

      - `"standard"`

      - `"fast"`

  - `output_behavior: BetaOutputBehavior`

    Where the dream writes its result, as set in the request that created the dream. If that request left out `output_behavior`, the dream used the `create_new` behavior.

    - `BetaOutputBehaviorCreateNew object`

      Write the result to a new memory store that starts as a copy of the input memory store. This is the default.

      The new memory store is in the same workspace as the dream. The dream doesn't change the input memory store.

      - `type: "create_new"`

    - `BetaOutputBehaviorUpdateExisting object`

      Write the result into the input memory store instead of a new memory store.

      The credential must be allowed to write memory stores, or the request returns a 403 error. While another `update_existing` dream on the same memory store hasn't fully stopped, the request returns a 409 error.

      - `type: "update_existing"`

      - `memory_store_id: string`

        The ID of the memory store for the dream to write its result to (`memstore_...`). It must be the memory store in the `memory_store` entry of `inputs`.

        minLength: 1

  - `outputs: array of BetaDreamOutput`

    The memory store that holds the dream's result, as a one-item array, or an empty array until the dream records that memory store.

    The array is empty while the dream is `pending` and for a short time after it starts `running`. It can stay empty if the dream fails or is canceled before then. The memory store holds the complete result only once `status` is `completed`.

    See the [Dreams guide](https://platform.claude.com/docs/en/managed-agents/dreams?sdk=http#use-the-output) for how to review and use the result.

    - `type: "memory_store"`

    - `memory_store_id: string`

      The ID of the memory store that the dream writes its result to (`memstore_...`).

      With `output_behavior` set to `create_new`, this is a new memory store. With `update_existing`, it is the input memory store.

  - `session_id: string or null`

    The ID of the session that runs the dream (`sesn_...`), or `null` if that session hasn't started.

    Stream that session's events to follow what the dream reads and writes.

    See the [Dreams guide](https://platform.claude.com/docs/en/managed-agents/dreams?sdk=http#watch-the-pipeline-run) for how to watch a running dream.

  - `status: BetaDreamStatus`

    Where a dream is in its lifecycle.

    `completed`, `failed`, and `canceled` are final: once a dream has one of these statuses, its status doesn't change again.

    See the [Dreams guide](https://platform.claude.com/docs/en/managed-agents/dreams?sdk=http#lifecycle) for what each status means.

    - `"pending"`

      The dream is waiting to start and hasn't read its inputs yet.

      `outputs` is empty and every `usage` count is zero.

    - `"running"`

      The dream is reading its inputs and writing its result.

      `usage` updates while the dream has this status.

    - `"completed"`

      The dream finished and its output memory store holds the complete result.

    - `"failed"`

      The dream stopped with an error, which `error` describes.

      If `outputs` references a memory store, that memory store keeps what the dream wrote before it stopped.

    - `"canceled"`

      A cancel request stopped the dream before it reached `completed` or `failed`.

      If `outputs` references a memory store, that memory store keeps what the dream wrote. `usage` can keep changing after the cancel.

  - `usage: BetaDreamUsage`

    The dream's token counts, which stop changing once its `status` is `completed` or `failed`. After a cancel, they can keep changing.

    - `cache_creation_input_tokens: number`

      The dream's input tokens that were written to the prompt cache, for both the 5-minute and 1-hour cache durations.

      format: int32

    - `cache_read_input_tokens: number`

      The dream's input tokens that were read from the prompt cache.

      format: int32

    - `input_tokens: number`

      The dream's input tokens that weren't read from or written to the prompt cache.

      format: int32

    - `output_tokens: number`

      The tokens that the model generated for the dream.

      format: int32

#### Example

```bash
curl https://api.anthropic.com/v1/dreams/$DREAM_ID/archive \
    -X POST \
    -H 'Content-Length: 0' \
    -H 'anthropic-version: 2026-10-21' \
    -H 'anthropic-beta: dreaming-2026-04-21' \
    -H "Authorization: Bearer $ANTHROPIC_API_KEY"
```

##### Response (200)

```json
{
  "id": "id",
  "archived_at": "2019-12-27T18:11:19.117Z",
  "created_at": "2019-12-27T18:11:19.117Z",
  "ended_at": "2019-12-27T18:11:19.117Z",
  "error": {
    "message": "message",
    "type": "type"
  },
  "inputs": [
    {
      "memory_store_id": "x",
      "type": "memory_store"
    }
  ],
  "instructions": "instructions",
  "model": {
    "id": "x",
    "speed": "standard"
  },
  "output_behavior": {
    "type": "create_new"
  },
  "outputs": [
    {
      "memory_store_id": "memory_store_id",
      "type": "memory_store"
    }
  ],
  "session_id": "session_id",
  "status": "pending",
  "type": "dream",
  "usage": {
    "cache_creation_input_tokens": 0,
    "cache_read_input_tokens": 0,
    "input_tokens": 0,
    "output_tokens": 0
  }
}
```

#### Example (Claude Platform on AWS)

```bash
curl https://aws-external-anthropic.$AWS_REGION.api.aws/v1/dreams/$DREAM_ID/archive \
    -X POST \
    -H 'anthropic-version: 2026-10-21' \
    -H 'anthropic-beta: dreaming-2026-04-21' \
    --aws-sigv4 "aws:amz:$AWS_REGION:aws-external-anthropic" \
    --user "$AWS_ACCESS_KEY_ID:$AWS_SECRET_ACCESS_KEY" \
    -H "x-amz-security-token: $AWS_SESSION_TOKEN" \
    -H "anthropic-workspace-id: $ANTHROPIC_AWS_WORKSPACE_ID"
```

#### Example (Google Cloud, Anthropic managed)

```bash
curl https://claude.googleapis.com/v1/projects/$ANTHROPIC_GOOGLE_CLOUD_PROJECT/locations/global/workspaces/$ANTHROPIC_GOOGLE_CLOUD_WORKSPACE_ID/invoke/v1/dreams/$DREAM_ID/archive \
    -X POST \
    -H 'Content-Length: 0' \
    -H 'anthropic-version: 2026-10-21' \
    -H 'anthropic-beta: dreaming-2026-04-21' \
    -H "Authorization: Bearer $(gcloud auth application-default print-access-token)"
```

## Beta › Tunnels

### Create Tunnel

**POST** `/v1/tunnels`

The Tunnels API is in research preview. It requires the `anthropic-beta: mcp-tunnels-2026-06-22` header and may change without a deprecation period. It supersedes the Admin API endpoints at `/v1/organizations/tunnels`, which remain available during a migration window.

Creates a tunnel. Creation allocates a fresh hostname and provisions the tunnel; it is not idempotent. The new tunnel rejects MCP traffic until at least one CA certificate is added.

#### Headers

- `"anthropic-version": optional string`

  The version of the Claude API you want to use.

  Read more about versioning and our version history [here](https://platform.claude.com/docs/en/api/versioning?sdk=http).

- `"anthropic-beta": optional array of AnthropicBeta`

  This endpoint is in beta: requests must send `mcp-tunnels-2026-06-22` in this header.

  - `string`

  - `"computer-use-2024-10-22"`

  - `"computer-use-2025-01-24"`

  - `"output-128k-2025-02-19"`

  - `"mcp-client-2025-04-04"`

  - `"mcp-client-2025-11-20"`

  - `"dev-full-thinking-2025-05-14"`

  - `"interleaved-thinking-2025-05-14"`

  - `"code-execution-2025-05-22"`

  - `"context-1m-2025-08-07"`

  - `"context-management-2025-06-27"`

  - `"model-context-window-exceeded-2025-08-26"`

  - `"fast-mode-2026-02-01"`

  - `"output-300k-2026-03-24"`

  - `"user-profiles-2026-03-24"`

  - `"user-profiles-2026-08-18"`

  - `"user-profiles-2026-09-04"`

  - `"advisor-tool-2026-03-01"`

  - `"managed-agents-2026-04-01"`

  - `"dreaming-2026-04-21"`

  - `"thinking-token-count-2026-05-13"`

  - `"server-side-fallback-2026-06-01"`

  - `"server-side-fallback-2026-07-01"`

  - `"fallback-credit-2026-06-01"`

  - `"fallback-credit-2026-07-01"`

  - `"agent-memory-2026-07-22"`

  - `"mid-conversation-tool-changes-2026-07-01"`

  - `"compact-2026-01-12"`

  - `"computer-use-2025-11-24"`

  - `"mcp-tunnels-2026-06-22"`

  - `"structured-outputs-2025-11-13"`

  - `"task-budgets-2026-03-13"`

  - `"thinking-display-updates-2026-08-18"`

  - `"mid-conversation-output-config-2026-07-01"`

  - `"thinking-binding-controls-2026-08-01"`

  - `"mid-conversation-system-clear-at-2026-08-21"`

  - `"compact-2026-09-04"`

  - `"inline-tools-2026-09-15"`

  - `"mcp-client-2026-09-15"`

  - `"ce-plugins-2026-09-01"`

  - `"spend-limit-reads-2026-09-26"`

  - `"telemetry-destinations-2026-08-11"`

  - `"webhooks-2026-10-07"`

  - `"admin-user-sign-out-2026-10-08"`

  - `"message-threads-2026-08-12"`

  - `"analytics-usage-cost-2026-08-24"`

  - `"experimental-claude-tag-2026-10-21"`

  - `"admin-ip-allowlist-2026-10-22"`

  - `"ce-claude-code-managed-settings-2026-10-06"`

  - `"ce-connectors-2026-09-16"`

  - `"ce-project-tags-2026-10-09"`

  - `"efs-2026-10-01"`

  - `"google-managed-data-controls-2026-09-01"`

  - `"mcp-client-2026-11-21"`

  - `"platform-efs-attestation-2026-11-05"`

  - `"resumption-2026-10-08"`

  - `"thinking-display-titles-2026-12-01"`

  - `"user-profiles-billing-2026-10-01"`

- `"anthropic-workspace-id": optional string`

  Optional header to select the Workspace for this request. The value is a Workspace ID (for example, `wrkspc_011CZkZaBF1tNoB5wlCeusgy`).

  Only needed for credentials that can act on more than one Workspace. A credential that belongs to a specific Workspace may omit it; if sent, it must match that Workspace.

#### Body parameters

- `display_name: optional string or null`

  Optional human-readable name for the tunnel (1-255 characters).

  minLength: 1, maxLength: 255

#### Returns

- `BetaTunnel object`

  An MCP tunnel.

  - `type: "tunnel"`

  - `id: string`

    Unique identifier for the tunnel, prefixed with `tnl_`.

  - `archived_at: string or null`

    RFC 3339 datetime string indicating when the tunnel was archived. Null if it is not archived.

    format: date-time

  - `created_at: string`

    RFC 3339 datetime string indicating when the tunnel was created.

    format: date-time

  - `display_name: string or null`

    Human-readable name for the tunnel (1-255 characters). Null if unset or withheld.

  - `domain: string`

    Anthropic-assigned hostname for the tunnel. MCP server URLs whose host is a subdomain of this value are routed through the tunnel. Globally unique and never reused, even after the tunnel is archived.

#### Example

```bash
curl https://api.anthropic.com/v1/tunnels \
    -H 'Content-Type: application/json' \
    -H 'anthropic-version: 2026-10-21' \
    -H 'anthropic-beta: mcp-tunnels-2026-06-22' \
    -H "Authorization: Bearer $ANTHROPIC_API_KEY" \
    -d '{
          "display_name": "Internal MCP servers"
        }'
```

##### Response (200)

```json
{
  "id": "id",
  "archived_at": "2019-12-27T18:11:19.117Z",
  "created_at": "2019-12-27T18:11:19.117Z",
  "display_name": "display_name",
  "domain": "domain",
  "type": "tunnel"
}
```

### Get Tunnel

**GET** `/v1/tunnels/{tunnel_id}`

The Tunnels API is in research preview. It requires the `anthropic-beta: mcp-tunnels-2026-06-22` header and may change without a deprecation period. It supersedes the Admin API endpoints at `/v1/organizations/tunnels`, which remain available during a migration window.

Fetches a tunnel by ID.

#### Path parameters

- `tunnel_id: string`

  ID of the tunnel (`tnl_...`).

#### Headers

- `"anthropic-version": optional string`

  The version of the Claude API you want to use.

  Read more about versioning and our version history [here](https://platform.claude.com/docs/en/api/versioning?sdk=http).

- `"anthropic-beta": optional array of AnthropicBeta`

  This endpoint is in beta: requests must send `mcp-tunnels-2026-06-22` in this header.

  - `string`

  - `"computer-use-2024-10-22"`

  - `"computer-use-2025-01-24"`

  - `"output-128k-2025-02-19"`

  - `"mcp-client-2025-04-04"`

  - `"mcp-client-2025-11-20"`

  - `"dev-full-thinking-2025-05-14"`

  - `"interleaved-thinking-2025-05-14"`

  - `"code-execution-2025-05-22"`

  - `"context-1m-2025-08-07"`

  - `"context-management-2025-06-27"`

  - `"model-context-window-exceeded-2025-08-26"`

  - `"fast-mode-2026-02-01"`

  - `"output-300k-2026-03-24"`

  - `"user-profiles-2026-03-24"`

  - `"user-profiles-2026-08-18"`

  - `"user-profiles-2026-09-04"`

  - `"advisor-tool-2026-03-01"`

  - `"managed-agents-2026-04-01"`

  - `"dreaming-2026-04-21"`

  - `"thinking-token-count-2026-05-13"`

  - `"server-side-fallback-2026-06-01"`

  - `"server-side-fallback-2026-07-01"`

  - `"fallback-credit-2026-06-01"`

  - `"fallback-credit-2026-07-01"`

  - `"agent-memory-2026-07-22"`

  - `"mid-conversation-tool-changes-2026-07-01"`

  - `"compact-2026-01-12"`

  - `"computer-use-2025-11-24"`

  - `"mcp-tunnels-2026-06-22"`

  - `"structured-outputs-2025-11-13"`

  - `"task-budgets-2026-03-13"`

  - `"thinking-display-updates-2026-08-18"`

  - `"mid-conversation-output-config-2026-07-01"`

  - `"thinking-binding-controls-2026-08-01"`

  - `"mid-conversation-system-clear-at-2026-08-21"`

  - `"compact-2026-09-04"`

  - `"inline-tools-2026-09-15"`

  - `"mcp-client-2026-09-15"`

  - `"ce-plugins-2026-09-01"`

  - `"spend-limit-reads-2026-09-26"`

  - `"telemetry-destinations-2026-08-11"`

  - `"webhooks-2026-10-07"`

  - `"admin-user-sign-out-2026-10-08"`

  - `"message-threads-2026-08-12"`

  - `"analytics-usage-cost-2026-08-24"`

  - `"experimental-claude-tag-2026-10-21"`

  - `"admin-ip-allowlist-2026-10-22"`

  - `"ce-claude-code-managed-settings-2026-10-06"`

  - `"ce-connectors-2026-09-16"`

  - `"ce-project-tags-2026-10-09"`

  - `"efs-2026-10-01"`

  - `"google-managed-data-controls-2026-09-01"`

  - `"mcp-client-2026-11-21"`

  - `"platform-efs-attestation-2026-11-05"`

  - `"resumption-2026-10-08"`

  - `"thinking-display-titles-2026-12-01"`

  - `"user-profiles-billing-2026-10-01"`

- `"anthropic-workspace-id": optional string`

  Optional header to select the Workspace for this request. The value is a Workspace ID (for example, `wrkspc_011CZkZaBF1tNoB5wlCeusgy`).

  Only needed for credentials that can act on more than one Workspace. A credential that belongs to a specific Workspace may omit it; if sent, it must match that Workspace.

#### Returns

- `BetaTunnel object`

  An MCP tunnel.

  - `type: "tunnel"`

  - `id: string`

    Unique identifier for the tunnel, prefixed with `tnl_`.

  - `archived_at: string or null`

    RFC 3339 datetime string indicating when the tunnel was archived. Null if it is not archived.

    format: date-time

  - `created_at: string`

    RFC 3339 datetime string indicating when the tunnel was created.

    format: date-time

  - `display_name: string or null`

    Human-readable name for the tunnel (1-255 characters). Null if unset or withheld.

  - `domain: string`

    Anthropic-assigned hostname for the tunnel. MCP server URLs whose host is a subdomain of this value are routed through the tunnel. Globally unique and never reused, even after the tunnel is archived.

#### Example

```bash
curl https://api.anthropic.com/v1/tunnels/$TUNNEL_ID \
    -H 'anthropic-version: 2026-10-21' \
    -H 'anthropic-beta: mcp-tunnels-2026-06-22' \
    -H "Authorization: Bearer $ANTHROPIC_API_KEY"
```

##### Response (200)

```json
{
  "id": "id",
  "archived_at": "2019-12-27T18:11:19.117Z",
  "created_at": "2019-12-27T18:11:19.117Z",
  "display_name": "display_name",
  "domain": "domain",
  "type": "tunnel"
}
```

### List Tunnels

**GET** `/v1/tunnels`

The Tunnels API is in research preview. It requires the `anthropic-beta: mcp-tunnels-2026-06-22` header and may change without a deprecation period. It supersedes the Admin API endpoints at `/v1/organizations/tunnels`, which remain available during a migration window.

Lists tunnels. Results are ordered by creation time, newest first; archived tunnels are excluded unless include_archived is set.

#### Query parameters

- `include_archived: optional boolean`

  Whether to include archived tunnels in the results. Defaults to false.

- `limit: optional number`

  Maximum number of tunnels to return per page. Defaults to 20, maximum 1000.

  format: int32, maximum: 1000

- `page: optional string`

  Opaque pagination cursor from a previous `list_tunnels` response.

#### Headers

- `"anthropic-version": optional string`

  The version of the Claude API you want to use.

  Read more about versioning and our version history [here](https://platform.claude.com/docs/en/api/versioning?sdk=http).

- `"anthropic-beta": optional array of AnthropicBeta`

  This endpoint is in beta: requests must send `mcp-tunnels-2026-06-22` in this header.

  - `string`

  - `"computer-use-2024-10-22"`

  - `"computer-use-2025-01-24"`

  - `"output-128k-2025-02-19"`

  - `"mcp-client-2025-04-04"`

  - `"mcp-client-2025-11-20"`

  - `"dev-full-thinking-2025-05-14"`

  - `"interleaved-thinking-2025-05-14"`

  - `"code-execution-2025-05-22"`

  - `"context-1m-2025-08-07"`

  - `"context-management-2025-06-27"`

  - `"model-context-window-exceeded-2025-08-26"`

  - `"fast-mode-2026-02-01"`

  - `"output-300k-2026-03-24"`

  - `"user-profiles-2026-03-24"`

  - `"user-profiles-2026-08-18"`

  - `"user-profiles-2026-09-04"`

  - `"advisor-tool-2026-03-01"`

  - `"managed-agents-2026-04-01"`

  - `"dreaming-2026-04-21"`

  - `"thinking-token-count-2026-05-13"`

  - `"server-side-fallback-2026-06-01"`

  - `"server-side-fallback-2026-07-01"`

  - `"fallback-credit-2026-06-01"`

  - `"fallback-credit-2026-07-01"`

  - `"agent-memory-2026-07-22"`

  - `"mid-conversation-tool-changes-2026-07-01"`

  - `"compact-2026-01-12"`

  - `"computer-use-2025-11-24"`

  - `"mcp-tunnels-2026-06-22"`

  - `"structured-outputs-2025-11-13"`

  - `"task-budgets-2026-03-13"`

  - `"thinking-display-updates-2026-08-18"`

  - `"mid-conversation-output-config-2026-07-01"`

  - `"thinking-binding-controls-2026-08-01"`

  - `"mid-conversation-system-clear-at-2026-08-21"`

  - `"compact-2026-09-04"`

  - `"inline-tools-2026-09-15"`

  - `"mcp-client-2026-09-15"`

  - `"ce-plugins-2026-09-01"`

  - `"spend-limit-reads-2026-09-26"`

  - `"telemetry-destinations-2026-08-11"`

  - `"webhooks-2026-10-07"`

  - `"admin-user-sign-out-2026-10-08"`

  - `"message-threads-2026-08-12"`

  - `"analytics-usage-cost-2026-08-24"`

  - `"experimental-claude-tag-2026-10-21"`

  - `"admin-ip-allowlist-2026-10-22"`

  - `"ce-claude-code-managed-settings-2026-10-06"`

  - `"ce-connectors-2026-09-16"`

  - `"ce-project-tags-2026-10-09"`

  - `"efs-2026-10-01"`

  - `"google-managed-data-controls-2026-09-01"`

  - `"mcp-client-2026-11-21"`

  - `"platform-efs-attestation-2026-11-05"`

  - `"resumption-2026-10-08"`

  - `"thinking-display-titles-2026-12-01"`

  - `"user-profiles-billing-2026-10-01"`

- `"anthropic-workspace-id": optional string`

  Optional header to select the Workspace for this request. The value is a Workspace ID (for example, `wrkspc_011CZkZaBF1tNoB5wlCeusgy`).

  Only needed for credentials that can act on more than one Workspace. A credential that belongs to a specific Workspace may omit it; if sent, it must match that Workspace.

#### Returns

- `data: array of BetaTunnel`

  List of tunnels, ordered by created_at descending.

  - `type: "tunnel"`

  - `id: string`

    Unique identifier for the tunnel, prefixed with `tnl_`.

  - `archived_at: string or null`

    RFC 3339 datetime string indicating when the tunnel was archived. Null if it is not archived.

    format: date-time

  - `created_at: string`

    RFC 3339 datetime string indicating when the tunnel was created.

    format: date-time

  - `display_name: string or null`

    Human-readable name for the tunnel (1-255 characters). Null if unset or withheld.

  - `domain: string`

    Anthropic-assigned hostname for the tunnel. MCP server URLs whose host is a subdomain of this value are routed through the tunnel. Globally unique and never reused, even after the tunnel is archived.

- `next_page: string or null`

  Pagination cursor for the next page, or null if no more results.

#### Example

```bash
curl https://api.anthropic.com/v1/tunnels \
    -H 'anthropic-version: 2026-10-21' \
    -H 'anthropic-beta: mcp-tunnels-2026-06-22' \
    -H "Authorization: Bearer $ANTHROPIC_API_KEY"
```

##### Response (200)

```json
{
  "data": [
    {
      "id": "id",
      "archived_at": "2019-12-27T18:11:19.117Z",
      "created_at": "2019-12-27T18:11:19.117Z",
      "display_name": "display_name",
      "domain": "domain",
      "type": "tunnel"
    }
  ],
  "next_page": "next_page"
}
```

### Archive Tunnel

**POST** `/v1/tunnels/{tunnel_id}/archive`

The Tunnels API is in research preview. It requires the `anthropic-beta: mcp-tunnels-2026-06-22` header and may change without a deprecation period. It supersedes the Admin API endpoints at `/v1/organizations/tunnels`, which remain available during a migration window.

Archives a tunnel. Archival is irreversible: every non-archived certificate on the tunnel is archived in the same operation, the hostname is retired and never re-allocated, and the tunnel token is invalidated. Retrying against an already-archived tunnel changes nothing and returns the tunnel.

#### Path parameters

- `tunnel_id: string`

  ID of the tunnel (`tnl_...`).

#### Headers

- `"anthropic-version": optional string`

  The version of the Claude API you want to use.

  Read more about versioning and our version history [here](https://platform.claude.com/docs/en/api/versioning?sdk=http).

- `"anthropic-beta": optional array of AnthropicBeta`

  This endpoint is in beta: requests must send `mcp-tunnels-2026-06-22` in this header.

  - `string`

  - `"computer-use-2024-10-22"`

  - `"computer-use-2025-01-24"`

  - `"output-128k-2025-02-19"`

  - `"mcp-client-2025-04-04"`

  - `"mcp-client-2025-11-20"`

  - `"dev-full-thinking-2025-05-14"`

  - `"interleaved-thinking-2025-05-14"`

  - `"code-execution-2025-05-22"`

  - `"context-1m-2025-08-07"`

  - `"context-management-2025-06-27"`

  - `"model-context-window-exceeded-2025-08-26"`

  - `"fast-mode-2026-02-01"`

  - `"output-300k-2026-03-24"`

  - `"user-profiles-2026-03-24"`

  - `"user-profiles-2026-08-18"`

  - `"user-profiles-2026-09-04"`

  - `"advisor-tool-2026-03-01"`

  - `"managed-agents-2026-04-01"`

  - `"dreaming-2026-04-21"`

  - `"thinking-token-count-2026-05-13"`

  - `"server-side-fallback-2026-06-01"`

  - `"server-side-fallback-2026-07-01"`

  - `"fallback-credit-2026-06-01"`

  - `"fallback-credit-2026-07-01"`

  - `"agent-memory-2026-07-22"`

  - `"mid-conversation-tool-changes-2026-07-01"`

  - `"compact-2026-01-12"`

  - `"computer-use-2025-11-24"`

  - `"mcp-tunnels-2026-06-22"`

  - `"structured-outputs-2025-11-13"`

  - `"task-budgets-2026-03-13"`

  - `"thinking-display-updates-2026-08-18"`

  - `"mid-conversation-output-config-2026-07-01"`

  - `"thinking-binding-controls-2026-08-01"`

  - `"mid-conversation-system-clear-at-2026-08-21"`

  - `"compact-2026-09-04"`

  - `"inline-tools-2026-09-15"`

  - `"mcp-client-2026-09-15"`

  - `"ce-plugins-2026-09-01"`

  - `"spend-limit-reads-2026-09-26"`

  - `"telemetry-destinations-2026-08-11"`

  - `"webhooks-2026-10-07"`

  - `"admin-user-sign-out-2026-10-08"`

  - `"message-threads-2026-08-12"`

  - `"analytics-usage-cost-2026-08-24"`

  - `"experimental-claude-tag-2026-10-21"`

  - `"admin-ip-allowlist-2026-10-22"`

  - `"ce-claude-code-managed-settings-2026-10-06"`

  - `"ce-connectors-2026-09-16"`

  - `"ce-project-tags-2026-10-09"`

  - `"efs-2026-10-01"`

  - `"google-managed-data-controls-2026-09-01"`

  - `"mcp-client-2026-11-21"`

  - `"platform-efs-attestation-2026-11-05"`

  - `"resumption-2026-10-08"`

  - `"thinking-display-titles-2026-12-01"`

  - `"user-profiles-billing-2026-10-01"`

- `"anthropic-workspace-id": optional string`

  Optional header to select the Workspace for this request. The value is a Workspace ID (for example, `wrkspc_011CZkZaBF1tNoB5wlCeusgy`).

  Only needed for credentials that can act on more than one Workspace. A credential that belongs to a specific Workspace may omit it; if sent, it must match that Workspace.

#### Returns

- `BetaTunnel object`

  An MCP tunnel.

  - `type: "tunnel"`

  - `id: string`

    Unique identifier for the tunnel, prefixed with `tnl_`.

  - `archived_at: string or null`

    RFC 3339 datetime string indicating when the tunnel was archived. Null if it is not archived.

    format: date-time

  - `created_at: string`

    RFC 3339 datetime string indicating when the tunnel was created.

    format: date-time

  - `display_name: string or null`

    Human-readable name for the tunnel (1-255 characters). Null if unset or withheld.

  - `domain: string`

    Anthropic-assigned hostname for the tunnel. MCP server URLs whose host is a subdomain of this value are routed through the tunnel. Globally unique and never reused, even after the tunnel is archived.

#### Example

```bash
curl https://api.anthropic.com/v1/tunnels/$TUNNEL_ID/archive \
    -X POST \
    -H 'Content-Length: 0' \
    -H 'anthropic-version: 2026-10-21' \
    -H 'anthropic-beta: mcp-tunnels-2026-06-22' \
    -H "Authorization: Bearer $ANTHROPIC_API_KEY"
```

##### Response (200)

```json
{
  "id": "id",
  "archived_at": "2019-12-27T18:11:19.117Z",
  "created_at": "2019-12-27T18:11:19.117Z",
  "display_name": "display_name",
  "domain": "domain",
  "type": "tunnel"
}
```

### Reveal Tunnel Token

**POST** `/v1/tunnels/{tunnel_id}/reveal_token`

The Tunnels API is in research preview. It requires the `anthropic-beta: mcp-tunnels-2026-06-22` header and may change without a deprecation period. It supersedes the Admin API endpoints at `/v1/organizations/tunnels`, which remain available during a migration window.

Reveals a tunnel's connector token. The value is fetched live on each call; Anthropic does not store it. Repeated calls return the same value until the token is rotated. Exposed as POST so the token does not appear in intermediary access logs.

#### Path parameters

- `tunnel_id: string`

  ID of the tunnel (`tnl_...`).

#### Headers

- `"anthropic-version": optional string`

  The version of the Claude API you want to use.

  Read more about versioning and our version history [here](https://platform.claude.com/docs/en/api/versioning?sdk=http).

- `"anthropic-beta": optional array of AnthropicBeta`

  This endpoint is in beta: requests must send `mcp-tunnels-2026-06-22` in this header.

  - `string`

  - `"computer-use-2024-10-22"`

  - `"computer-use-2025-01-24"`

  - `"output-128k-2025-02-19"`

  - `"mcp-client-2025-04-04"`

  - `"mcp-client-2025-11-20"`

  - `"dev-full-thinking-2025-05-14"`

  - `"interleaved-thinking-2025-05-14"`

  - `"code-execution-2025-05-22"`

  - `"context-1m-2025-08-07"`

  - `"context-management-2025-06-27"`

  - `"model-context-window-exceeded-2025-08-26"`

  - `"fast-mode-2026-02-01"`

  - `"output-300k-2026-03-24"`

  - `"user-profiles-2026-03-24"`

  - `"user-profiles-2026-08-18"`

  - `"user-profiles-2026-09-04"`

  - `"advisor-tool-2026-03-01"`

  - `"managed-agents-2026-04-01"`

  - `"dreaming-2026-04-21"`

  - `"thinking-token-count-2026-05-13"`

  - `"server-side-fallback-2026-06-01"`

  - `"server-side-fallback-2026-07-01"`

  - `"fallback-credit-2026-06-01"`

  - `"fallback-credit-2026-07-01"`

  - `"agent-memory-2026-07-22"`

  - `"mid-conversation-tool-changes-2026-07-01"`

  - `"compact-2026-01-12"`

  - `"computer-use-2025-11-24"`

  - `"mcp-tunnels-2026-06-22"`

  - `"structured-outputs-2025-11-13"`

  - `"task-budgets-2026-03-13"`

  - `"thinking-display-updates-2026-08-18"`

  - `"mid-conversation-output-config-2026-07-01"`

  - `"thinking-binding-controls-2026-08-01"`

  - `"mid-conversation-system-clear-at-2026-08-21"`

  - `"compact-2026-09-04"`

  - `"inline-tools-2026-09-15"`

  - `"mcp-client-2026-09-15"`

  - `"ce-plugins-2026-09-01"`

  - `"spend-limit-reads-2026-09-26"`

  - `"telemetry-destinations-2026-08-11"`

  - `"webhooks-2026-10-07"`

  - `"admin-user-sign-out-2026-10-08"`

  - `"message-threads-2026-08-12"`

  - `"analytics-usage-cost-2026-08-24"`

  - `"experimental-claude-tag-2026-10-21"`

  - `"admin-ip-allowlist-2026-10-22"`

  - `"ce-claude-code-managed-settings-2026-10-06"`

  - `"ce-connectors-2026-09-16"`

  - `"ce-project-tags-2026-10-09"`

  - `"efs-2026-10-01"`

  - `"google-managed-data-controls-2026-09-01"`

  - `"mcp-client-2026-11-21"`

  - `"platform-efs-attestation-2026-11-05"`

  - `"resumption-2026-10-08"`

  - `"thinking-display-titles-2026-12-01"`

  - `"user-profiles-billing-2026-10-01"`

- `"anthropic-workspace-id": optional string`

  Optional header to select the Workspace for this request. The value is a Workspace ID (for example, `wrkspc_011CZkZaBF1tNoB5wlCeusgy`).

  Only needed for credentials that can act on more than one Workspace. A credential that belongs to a specific Workspace may omit it; if sent, it must match that Workspace.

#### Returns

- `BetaTunnelToken object`

  A tunnel's connector token.

  - `type: "tunnel_token"`

  - `id: string`

    Stable identifier for the current token value. Changes when the token is rotated.

  - `tunnel_token: string`

    The connector token used to run the tunnel. Treat as a credential.

#### Example

```bash
curl https://api.anthropic.com/v1/tunnels/$TUNNEL_ID/reveal_token \
    -X POST \
    -H 'Content-Length: 0' \
    -H 'anthropic-version: 2026-10-21' \
    -H 'anthropic-beta: mcp-tunnels-2026-06-22' \
    -H "Authorization: Bearer $ANTHROPIC_API_KEY"
```

##### Response (200)

```json
{
  "id": "id",
  "tunnel_token": "tunnel_token",
  "type": "tunnel_token"
}
```

### Rotate Tunnel Token

**POST** `/v1/tunnels/{tunnel_id}/rotate_token`

The Tunnels API is in research preview. It requires the `anthropic-beta: mcp-tunnels-2026-06-22` header and may change without a deprecation period. It supersedes the Admin API endpoints at `/v1/organizations/tunnels`, which remain available during a migration window.

Rotates a tunnel's connector token. Rotation invalidates the current token for new connections and returns a fresh value; established connections are not severed. A connector restarted after rotation must use the new value.

#### Path parameters

- `tunnel_id: string`

  ID of the tunnel (`tnl_...`).

#### Headers

- `"anthropic-version": optional string`

  The version of the Claude API you want to use.

  Read more about versioning and our version history [here](https://platform.claude.com/docs/en/api/versioning?sdk=http).

- `"anthropic-beta": optional array of AnthropicBeta`

  This endpoint is in beta: requests must send `mcp-tunnels-2026-06-22` in this header.

  - `string`

  - `"computer-use-2024-10-22"`

  - `"computer-use-2025-01-24"`

  - `"output-128k-2025-02-19"`

  - `"mcp-client-2025-04-04"`

  - `"mcp-client-2025-11-20"`

  - `"dev-full-thinking-2025-05-14"`

  - `"interleaved-thinking-2025-05-14"`

  - `"code-execution-2025-05-22"`

  - `"context-1m-2025-08-07"`

  - `"context-management-2025-06-27"`

  - `"model-context-window-exceeded-2025-08-26"`

  - `"fast-mode-2026-02-01"`

  - `"output-300k-2026-03-24"`

  - `"user-profiles-2026-03-24"`

  - `"user-profiles-2026-08-18"`

  - `"user-profiles-2026-09-04"`

  - `"advisor-tool-2026-03-01"`

  - `"managed-agents-2026-04-01"`

  - `"dreaming-2026-04-21"`

  - `"thinking-token-count-2026-05-13"`

  - `"server-side-fallback-2026-06-01"`

  - `"server-side-fallback-2026-07-01"`

  - `"fallback-credit-2026-06-01"`

  - `"fallback-credit-2026-07-01"`

  - `"agent-memory-2026-07-22"`

  - `"mid-conversation-tool-changes-2026-07-01"`

  - `"compact-2026-01-12"`

  - `"computer-use-2025-11-24"`

  - `"mcp-tunnels-2026-06-22"`

  - `"structured-outputs-2025-11-13"`

  - `"task-budgets-2026-03-13"`

  - `"thinking-display-updates-2026-08-18"`

  - `"mid-conversation-output-config-2026-07-01"`

  - `"thinking-binding-controls-2026-08-01"`

  - `"mid-conversation-system-clear-at-2026-08-21"`

  - `"compact-2026-09-04"`

  - `"inline-tools-2026-09-15"`

  - `"mcp-client-2026-09-15"`

  - `"ce-plugins-2026-09-01"`

  - `"spend-limit-reads-2026-09-26"`

  - `"telemetry-destinations-2026-08-11"`

  - `"webhooks-2026-10-07"`

  - `"admin-user-sign-out-2026-10-08"`

  - `"message-threads-2026-08-12"`

  - `"analytics-usage-cost-2026-08-24"`

  - `"experimental-claude-tag-2026-10-21"`

  - `"admin-ip-allowlist-2026-10-22"`

  - `"ce-claude-code-managed-settings-2026-10-06"`

  - `"ce-connectors-2026-09-16"`

  - `"ce-project-tags-2026-10-09"`

  - `"efs-2026-10-01"`

  - `"google-managed-data-controls-2026-09-01"`

  - `"mcp-client-2026-11-21"`

  - `"platform-efs-attestation-2026-11-05"`

  - `"resumption-2026-10-08"`

  - `"thinking-display-titles-2026-12-01"`

  - `"user-profiles-billing-2026-10-01"`

- `"anthropic-workspace-id": optional string`

  Optional header to select the Workspace for this request. The value is a Workspace ID (for example, `wrkspc_011CZkZaBF1tNoB5wlCeusgy`).

  Only needed for credentials that can act on more than one Workspace. A credential that belongs to a specific Workspace may omit it; if sent, it must match that Workspace.

#### Body parameters

- `reason: optional string or null`

  Optional free-text reason for the rotation, recorded for audit.

  maxLength: 1024

#### Returns

- `BetaTunnelToken object`

  A tunnel's connector token.

  - `type: "tunnel_token"`

  - `id: string`

    Stable identifier for the current token value. Changes when the token is rotated.

  - `tunnel_token: string`

    The connector token used to run the tunnel. Treat as a credential.

#### Example

```bash
curl https://api.anthropic.com/v1/tunnels/$TUNNEL_ID/rotate_token \
    -H 'Content-Type: application/json' \
    -H 'anthropic-version: 2026-10-21' \
    -H 'anthropic-beta: mcp-tunnels-2026-06-22' \
    -H "Authorization: Bearer $ANTHROPIC_API_KEY" \
    -d '{}'
```

##### Response (200)

```json
{
  "id": "id",
  "tunnel_token": "tunnel_token",
  "type": "tunnel_token"
}
```

## Beta › Tunnels › Certificates

### Create Tunnel Certificate

**POST** `/v1/tunnels/{tunnel_id}/certificates`

The Tunnels API is in research preview. It requires the `anthropic-beta: mcp-tunnels-2026-06-22` header and may change without a deprecation period. It supersedes the Admin API endpoints at `/v1/organizations/tunnels`, which remain available during a migration window.

Registers a public CA certificate on a tunnel. Anthropic verifies the gateway's server certificate against this CA when it terminates the inner TLS session. A tunnel holds at most two non-archived certificates.

#### Path parameters

- `tunnel_id: string`

  ID of the tunnel (`tnl_...`).

#### Headers

- `"anthropic-version": optional string`

  The version of the Claude API you want to use.

  Read more about versioning and our version history [here](https://platform.claude.com/docs/en/api/versioning?sdk=http).

- `"anthropic-beta": optional array of AnthropicBeta`

  This endpoint is in beta: requests must send `mcp-tunnels-2026-06-22` in this header.

  - `string`

  - `"computer-use-2024-10-22"`

  - `"computer-use-2025-01-24"`

  - `"output-128k-2025-02-19"`

  - `"mcp-client-2025-04-04"`

  - `"mcp-client-2025-11-20"`

  - `"dev-full-thinking-2025-05-14"`

  - `"interleaved-thinking-2025-05-14"`

  - `"code-execution-2025-05-22"`

  - `"context-1m-2025-08-07"`

  - `"context-management-2025-06-27"`

  - `"model-context-window-exceeded-2025-08-26"`

  - `"fast-mode-2026-02-01"`

  - `"output-300k-2026-03-24"`

  - `"user-profiles-2026-03-24"`

  - `"user-profiles-2026-08-18"`

  - `"user-profiles-2026-09-04"`

  - `"advisor-tool-2026-03-01"`

  - `"managed-agents-2026-04-01"`

  - `"dreaming-2026-04-21"`

  - `"thinking-token-count-2026-05-13"`

  - `"server-side-fallback-2026-06-01"`

  - `"server-side-fallback-2026-07-01"`

  - `"fallback-credit-2026-06-01"`

  - `"fallback-credit-2026-07-01"`

  - `"agent-memory-2026-07-22"`

  - `"mid-conversation-tool-changes-2026-07-01"`

  - `"compact-2026-01-12"`

  - `"computer-use-2025-11-24"`

  - `"mcp-tunnels-2026-06-22"`

  - `"structured-outputs-2025-11-13"`

  - `"task-budgets-2026-03-13"`

  - `"thinking-display-updates-2026-08-18"`

  - `"mid-conversation-output-config-2026-07-01"`

  - `"thinking-binding-controls-2026-08-01"`

  - `"mid-conversation-system-clear-at-2026-08-21"`

  - `"compact-2026-09-04"`

  - `"inline-tools-2026-09-15"`

  - `"mcp-client-2026-09-15"`

  - `"ce-plugins-2026-09-01"`

  - `"spend-limit-reads-2026-09-26"`

  - `"telemetry-destinations-2026-08-11"`

  - `"webhooks-2026-10-07"`

  - `"admin-user-sign-out-2026-10-08"`

  - `"message-threads-2026-08-12"`

  - `"analytics-usage-cost-2026-08-24"`

  - `"experimental-claude-tag-2026-10-21"`

  - `"admin-ip-allowlist-2026-10-22"`

  - `"ce-claude-code-managed-settings-2026-10-06"`

  - `"ce-connectors-2026-09-16"`

  - `"ce-project-tags-2026-10-09"`

  - `"efs-2026-10-01"`

  - `"google-managed-data-controls-2026-09-01"`

  - `"mcp-client-2026-11-21"`

  - `"platform-efs-attestation-2026-11-05"`

  - `"resumption-2026-10-08"`

  - `"thinking-display-titles-2026-12-01"`

  - `"user-profiles-billing-2026-10-01"`

- `"anthropic-workspace-id": optional string`

  Optional header to select the Workspace for this request. The value is a Workspace ID (for example, `wrkspc_011CZkZaBF1tNoB5wlCeusgy`).

  Only needed for credentials that can act on more than one Workspace. A credential that belongs to a specific Workspace may omit it; if sent, it must match that Workspace.

#### Body parameters

- `ca_certificate_pem: string`

  PEM-encoded X.509 CA certificate. Must contain exactly one certificate and no private-key material. Maximum 8KB.

  maxLength: 8192

#### Returns

- `BetaTunnelCertificate object`

  A CA certificate attached to a tunnel.

  - `type: "tunnel_certificate"`

  - `id: string`

    Unique identifier for the certificate, prefixed with `tcrt_`.

  - `archived_at: string or null`

    RFC 3339 datetime string indicating when the certificate was archived. Null if it is still in the trusted set.

    format: date-time

  - `created_at: string`

    RFC 3339 datetime string indicating when the certificate was registered.

    format: date-time

  - `expires_at: string or null`

    RFC 3339 datetime string indicating when the certificate expires, or `null` if it does not expire.

    format: date-time

  - `fingerprint: string`

    Lowercase hex SHA-256 fingerprint of the certificate's DER encoding.

  - `tunnel_id: string`

    ID of the tunnel the certificate is registered against.

#### Example

```bash
curl https://api.anthropic.com/v1/tunnels/$TUNNEL_ID/certificates \
    -H 'Content-Type: application/json' \
    -H 'anthropic-version: 2026-10-21' \
    -H 'anthropic-beta: mcp-tunnels-2026-06-22' \
    -H "Authorization: Bearer $ANTHROPIC_API_KEY" \
    -d '{
          "ca_certificate_pem": "ca_certificate_pem"
        }'
```

##### Response (200)

```json
{
  "id": "id",
  "archived_at": "2019-12-27T18:11:19.117Z",
  "created_at": "2019-12-27T18:11:19.117Z",
  "expires_at": "2019-12-27T18:11:19.117Z",
  "fingerprint": "fingerprint",
  "tunnel_id": "tunnel_id",
  "type": "tunnel_certificate"
}
```

### Get Tunnel Certificate

**GET** `/v1/tunnels/{tunnel_id}/certificates/{certificate_id}`

The Tunnels API is in research preview. It requires the `anthropic-beta: mcp-tunnels-2026-06-22` header and may change without a deprecation period. It supersedes the Admin API endpoints at `/v1/organizations/tunnels`, which remain available during a migration window.

Fetches a tunnel certificate by ID.

#### Path parameters

- `tunnel_id: string`

  ID of the tunnel (`tnl_...`).

- `certificate_id: string`

  ID of the certificate (`tcrt_...`).

#### Headers

- `"anthropic-version": optional string`

  The version of the Claude API you want to use.

  Read more about versioning and our version history [here](https://platform.claude.com/docs/en/api/versioning?sdk=http).

- `"anthropic-beta": optional array of AnthropicBeta`

  This endpoint is in beta: requests must send `mcp-tunnels-2026-06-22` in this header.

  - `string`

  - `"computer-use-2024-10-22"`

  - `"computer-use-2025-01-24"`

  - `"output-128k-2025-02-19"`

  - `"mcp-client-2025-04-04"`

  - `"mcp-client-2025-11-20"`

  - `"dev-full-thinking-2025-05-14"`

  - `"interleaved-thinking-2025-05-14"`

  - `"code-execution-2025-05-22"`

  - `"context-1m-2025-08-07"`

  - `"context-management-2025-06-27"`

  - `"model-context-window-exceeded-2025-08-26"`

  - `"fast-mode-2026-02-01"`

  - `"output-300k-2026-03-24"`

  - `"user-profiles-2026-03-24"`

  - `"user-profiles-2026-08-18"`

  - `"user-profiles-2026-09-04"`

  - `"advisor-tool-2026-03-01"`

  - `"managed-agents-2026-04-01"`

  - `"dreaming-2026-04-21"`

  - `"thinking-token-count-2026-05-13"`

  - `"server-side-fallback-2026-06-01"`

  - `"server-side-fallback-2026-07-01"`

  - `"fallback-credit-2026-06-01"`

  - `"fallback-credit-2026-07-01"`

  - `"agent-memory-2026-07-22"`

  - `"mid-conversation-tool-changes-2026-07-01"`

  - `"compact-2026-01-12"`

  - `"computer-use-2025-11-24"`

  - `"mcp-tunnels-2026-06-22"`

  - `"structured-outputs-2025-11-13"`

  - `"task-budgets-2026-03-13"`

  - `"thinking-display-updates-2026-08-18"`

  - `"mid-conversation-output-config-2026-07-01"`

  - `"thinking-binding-controls-2026-08-01"`

  - `"mid-conversation-system-clear-at-2026-08-21"`

  - `"compact-2026-09-04"`

  - `"inline-tools-2026-09-15"`

  - `"mcp-client-2026-09-15"`

  - `"ce-plugins-2026-09-01"`

  - `"spend-limit-reads-2026-09-26"`

  - `"telemetry-destinations-2026-08-11"`

  - `"webhooks-2026-10-07"`

  - `"admin-user-sign-out-2026-10-08"`

  - `"message-threads-2026-08-12"`

  - `"analytics-usage-cost-2026-08-24"`

  - `"experimental-claude-tag-2026-10-21"`

  - `"admin-ip-allowlist-2026-10-22"`

  - `"ce-claude-code-managed-settings-2026-10-06"`

  - `"ce-connectors-2026-09-16"`

  - `"ce-project-tags-2026-10-09"`

  - `"efs-2026-10-01"`

  - `"google-managed-data-controls-2026-09-01"`

  - `"mcp-client-2026-11-21"`

  - `"platform-efs-attestation-2026-11-05"`

  - `"resumption-2026-10-08"`

  - `"thinking-display-titles-2026-12-01"`

  - `"user-profiles-billing-2026-10-01"`

- `"anthropic-workspace-id": optional string`

  Optional header to select the Workspace for this request. The value is a Workspace ID (for example, `wrkspc_011CZkZaBF1tNoB5wlCeusgy`).

  Only needed for credentials that can act on more than one Workspace. A credential that belongs to a specific Workspace may omit it; if sent, it must match that Workspace.

#### Returns

- `BetaTunnelCertificate object`

  A CA certificate attached to a tunnel.

  - `type: "tunnel_certificate"`

  - `id: string`

    Unique identifier for the certificate, prefixed with `tcrt_`.

  - `archived_at: string or null`

    RFC 3339 datetime string indicating when the certificate was archived. Null if it is still in the trusted set.

    format: date-time

  - `created_at: string`

    RFC 3339 datetime string indicating when the certificate was registered.

    format: date-time

  - `expires_at: string or null`

    RFC 3339 datetime string indicating when the certificate expires, or `null` if it does not expire.

    format: date-time

  - `fingerprint: string`

    Lowercase hex SHA-256 fingerprint of the certificate's DER encoding.

  - `tunnel_id: string`

    ID of the tunnel the certificate is registered against.

#### Example

```bash
curl https://api.anthropic.com/v1/tunnels/$TUNNEL_ID/certificates/$CERTIFICATE_ID \
    -H 'anthropic-version: 2026-10-21' \
    -H 'anthropic-beta: mcp-tunnels-2026-06-22' \
    -H "Authorization: Bearer $ANTHROPIC_API_KEY"
```

##### Response (200)

```json
{
  "id": "id",
  "archived_at": "2019-12-27T18:11:19.117Z",
  "created_at": "2019-12-27T18:11:19.117Z",
  "expires_at": "2019-12-27T18:11:19.117Z",
  "fingerprint": "fingerprint",
  "tunnel_id": "tunnel_id",
  "type": "tunnel_certificate"
}
```

### List Tunnel Certificates

**GET** `/v1/tunnels/{tunnel_id}/certificates`

The Tunnels API is in research preview. It requires the `anthropic-beta: mcp-tunnels-2026-06-22` header and may change without a deprecation period. It supersedes the Admin API endpoints at `/v1/organizations/tunnels`, which remain available during a migration window.

Lists the certificates registered on a tunnel. Archived certificates are excluded unless include_archived is set.

#### Path parameters

- `tunnel_id: string`

  ID of the tunnel (`tnl_...`).

#### Query parameters

- `include_archived: optional boolean`

  Whether to include archived certificates in the results. Defaults to false.

- `limit: optional number`

  Maximum number of certificates to return per page. Defaults to 20, maximum 1000.

  format: int32, maximum: 1000

- `page: optional string`

  Opaque pagination cursor from a previous `list_tunnel_certificates` response.

#### Headers

- `"anthropic-version": optional string`

  The version of the Claude API you want to use.

  Read more about versioning and our version history [here](https://platform.claude.com/docs/en/api/versioning?sdk=http).

- `"anthropic-beta": optional array of AnthropicBeta`

  This endpoint is in beta: requests must send `mcp-tunnels-2026-06-22` in this header.

  - `string`

  - `"computer-use-2024-10-22"`

  - `"computer-use-2025-01-24"`

  - `"output-128k-2025-02-19"`

  - `"mcp-client-2025-04-04"`

  - `"mcp-client-2025-11-20"`

  - `"dev-full-thinking-2025-05-14"`

  - `"interleaved-thinking-2025-05-14"`

  - `"code-execution-2025-05-22"`

  - `"context-1m-2025-08-07"`

  - `"context-management-2025-06-27"`

  - `"model-context-window-exceeded-2025-08-26"`

  - `"fast-mode-2026-02-01"`

  - `"output-300k-2026-03-24"`

  - `"user-profiles-2026-03-24"`

  - `"user-profiles-2026-08-18"`

  - `"user-profiles-2026-09-04"`

  - `"advisor-tool-2026-03-01"`

  - `"managed-agents-2026-04-01"`

  - `"dreaming-2026-04-21"`

  - `"thinking-token-count-2026-05-13"`

  - `"server-side-fallback-2026-06-01"`

  - `"server-side-fallback-2026-07-01"`

  - `"fallback-credit-2026-06-01"`

  - `"fallback-credit-2026-07-01"`

  - `"agent-memory-2026-07-22"`

  - `"mid-conversation-tool-changes-2026-07-01"`

  - `"compact-2026-01-12"`

  - `"computer-use-2025-11-24"`

  - `"mcp-tunnels-2026-06-22"`

  - `"structured-outputs-2025-11-13"`

  - `"task-budgets-2026-03-13"`

  - `"thinking-display-updates-2026-08-18"`

  - `"mid-conversation-output-config-2026-07-01"`

  - `"thinking-binding-controls-2026-08-01"`

  - `"mid-conversation-system-clear-at-2026-08-21"`

  - `"compact-2026-09-04"`

  - `"inline-tools-2026-09-15"`

  - `"mcp-client-2026-09-15"`

  - `"ce-plugins-2026-09-01"`

  - `"spend-limit-reads-2026-09-26"`

  - `"telemetry-destinations-2026-08-11"`

  - `"webhooks-2026-10-07"`

  - `"admin-user-sign-out-2026-10-08"`

  - `"message-threads-2026-08-12"`

  - `"analytics-usage-cost-2026-08-24"`

  - `"experimental-claude-tag-2026-10-21"`

  - `"admin-ip-allowlist-2026-10-22"`

  - `"ce-claude-code-managed-settings-2026-10-06"`

  - `"ce-connectors-2026-09-16"`

  - `"ce-project-tags-2026-10-09"`

  - `"efs-2026-10-01"`

  - `"google-managed-data-controls-2026-09-01"`

  - `"mcp-client-2026-11-21"`

  - `"platform-efs-attestation-2026-11-05"`

  - `"resumption-2026-10-08"`

  - `"thinking-display-titles-2026-12-01"`

  - `"user-profiles-billing-2026-10-01"`

- `"anthropic-workspace-id": optional string`

  Optional header to select the Workspace for this request. The value is a Workspace ID (for example, `wrkspc_011CZkZaBF1tNoB5wlCeusgy`).

  Only needed for credentials that can act on more than one Workspace. A credential that belongs to a specific Workspace may omit it; if sent, it must match that Workspace.

#### Returns

- `data: array of BetaTunnelCertificate`

  List of certificates, ordered by created_at descending.

  - `type: "tunnel_certificate"`

  - `id: string`

    Unique identifier for the certificate, prefixed with `tcrt_`.

  - `archived_at: string or null`

    RFC 3339 datetime string indicating when the certificate was archived. Null if it is still in the trusted set.

    format: date-time

  - `created_at: string`

    RFC 3339 datetime string indicating when the certificate was registered.

    format: date-time

  - `expires_at: string or null`

    RFC 3339 datetime string indicating when the certificate expires, or `null` if it does not expire.

    format: date-time

  - `fingerprint: string`

    Lowercase hex SHA-256 fingerprint of the certificate's DER encoding.

  - `tunnel_id: string`

    ID of the tunnel the certificate is registered against.

- `next_page: string or null`

  Pagination cursor for the next page, or null if no more results.

#### Example

```bash
curl https://api.anthropic.com/v1/tunnels/$TUNNEL_ID/certificates \
    -H 'anthropic-version: 2026-10-21' \
    -H 'anthropic-beta: mcp-tunnels-2026-06-22' \
    -H "Authorization: Bearer $ANTHROPIC_API_KEY"
```

##### Response (200)

```json
{
  "data": [
    {
      "id": "id",
      "archived_at": "2019-12-27T18:11:19.117Z",
      "created_at": "2019-12-27T18:11:19.117Z",
      "expires_at": "2019-12-27T18:11:19.117Z",
      "fingerprint": "fingerprint",
      "tunnel_id": "tunnel_id",
      "type": "tunnel_certificate"
    }
  ],
  "next_page": "next_page"
}
```

### Archive Tunnel Certificate

**POST** `/v1/tunnels/{tunnel_id}/certificates/{certificate_id}/archive`

The Tunnels API is in research preview. It requires the `anthropic-beta: mcp-tunnels-2026-06-22` header and may change without a deprecation period. It supersedes the Admin API endpoints at `/v1/organizations/tunnels`, which remain available during a migration window.

Archives a tunnel certificate, removing it from the set Anthropic trusts for the tunnel. The certificate record is retained. Archiving the last non-archived certificate is permitted; the tunnel rejects MCP traffic until a new certificate is added.

#### Path parameters

- `tunnel_id: string`

  ID of the tunnel (`tnl_...`).

- `certificate_id: string`

  ID of the certificate to archive (`tcrt_...`).

#### Headers

- `"anthropic-version": optional string`

  The version of the Claude API you want to use.

  Read more about versioning and our version history [here](https://platform.claude.com/docs/en/api/versioning?sdk=http).

- `"anthropic-beta": optional array of AnthropicBeta`

  This endpoint is in beta: requests must send `mcp-tunnels-2026-06-22` in this header.

  - `string`

  - `"computer-use-2024-10-22"`

  - `"computer-use-2025-01-24"`

  - `"output-128k-2025-02-19"`

  - `"mcp-client-2025-04-04"`

  - `"mcp-client-2025-11-20"`

  - `"dev-full-thinking-2025-05-14"`

  - `"interleaved-thinking-2025-05-14"`

  - `"code-execution-2025-05-22"`

  - `"context-1m-2025-08-07"`

  - `"context-management-2025-06-27"`

  - `"model-context-window-exceeded-2025-08-26"`

  - `"fast-mode-2026-02-01"`

  - `"output-300k-2026-03-24"`

  - `"user-profiles-2026-03-24"`

  - `"user-profiles-2026-08-18"`

  - `"user-profiles-2026-09-04"`

  - `"advisor-tool-2026-03-01"`

  - `"managed-agents-2026-04-01"`

  - `"dreaming-2026-04-21"`

  - `"thinking-token-count-2026-05-13"`

  - `"server-side-fallback-2026-06-01"`

  - `"server-side-fallback-2026-07-01"`

  - `"fallback-credit-2026-06-01"`

  - `"fallback-credit-2026-07-01"`

  - `"agent-memory-2026-07-22"`

  - `"mid-conversation-tool-changes-2026-07-01"`

  - `"compact-2026-01-12"`

  - `"computer-use-2025-11-24"`

  - `"mcp-tunnels-2026-06-22"`

  - `"structured-outputs-2025-11-13"`

  - `"task-budgets-2026-03-13"`

  - `"thinking-display-updates-2026-08-18"`

  - `"mid-conversation-output-config-2026-07-01"`

  - `"thinking-binding-controls-2026-08-01"`

  - `"mid-conversation-system-clear-at-2026-08-21"`

  - `"compact-2026-09-04"`

  - `"inline-tools-2026-09-15"`

  - `"mcp-client-2026-09-15"`

  - `"ce-plugins-2026-09-01"`

  - `"spend-limit-reads-2026-09-26"`

  - `"telemetry-destinations-2026-08-11"`

  - `"webhooks-2026-10-07"`

  - `"admin-user-sign-out-2026-10-08"`

  - `"message-threads-2026-08-12"`

  - `"analytics-usage-cost-2026-08-24"`

  - `"experimental-claude-tag-2026-10-21"`

  - `"admin-ip-allowlist-2026-10-22"`

  - `"ce-claude-code-managed-settings-2026-10-06"`

  - `"ce-connectors-2026-09-16"`

  - `"ce-project-tags-2026-10-09"`

  - `"efs-2026-10-01"`

  - `"google-managed-data-controls-2026-09-01"`

  - `"mcp-client-2026-11-21"`

  - `"platform-efs-attestation-2026-11-05"`

  - `"resumption-2026-10-08"`

  - `"thinking-display-titles-2026-12-01"`

  - `"user-profiles-billing-2026-10-01"`

- `"anthropic-workspace-id": optional string`

  Optional header to select the Workspace for this request. The value is a Workspace ID (for example, `wrkspc_011CZkZaBF1tNoB5wlCeusgy`).

  Only needed for credentials that can act on more than one Workspace. A credential that belongs to a specific Workspace may omit it; if sent, it must match that Workspace.

#### Returns

- `BetaTunnelCertificate object`

  A CA certificate attached to a tunnel.

  - `type: "tunnel_certificate"`

  - `id: string`

    Unique identifier for the certificate, prefixed with `tcrt_`.

  - `archived_at: string or null`

    RFC 3339 datetime string indicating when the certificate was archived. Null if it is still in the trusted set.

    format: date-time

  - `created_at: string`

    RFC 3339 datetime string indicating when the certificate was registered.

    format: date-time

  - `expires_at: string or null`

    RFC 3339 datetime string indicating when the certificate expires, or `null` if it does not expire.

    format: date-time

  - `fingerprint: string`

    Lowercase hex SHA-256 fingerprint of the certificate's DER encoding.

  - `tunnel_id: string`

    ID of the tunnel the certificate is registered against.

#### Example

```bash
curl https://api.anthropic.com/v1/tunnels/$TUNNEL_ID/certificates/$CERTIFICATE_ID/archive \
    -X POST \
    -H 'Content-Length: 0' \
    -H 'anthropic-version: 2026-10-21' \
    -H 'anthropic-beta: mcp-tunnels-2026-06-22' \
    -H "Authorization: Bearer $ANTHROPIC_API_KEY"
```

##### Response (200)

```json
{
  "id": "id",
  "archived_at": "2019-12-27T18:11:19.117Z",
  "created_at": "2019-12-27T18:11:19.117Z",
  "expires_at": "2019-12-27T18:11:19.117Z",
  "fingerprint": "fingerprint",
  "tunnel_id": "tunnel_id",
  "type": "tunnel_certificate"
}
```

## Beta › Compliance › Review › Cases

### List Review Cases

**GET** `/v1/compliance/review/cases`

List the review cases of every organization that the API key can reach, newest first by default. Both open and closed cases are returned unless `status` is set.

To sync, store the largest `updated_at` you have read, and send it as the at-or-after filter on `updated_at`, sorted by `updated_at` ascending. That finds new cases, newly closed cases, and cases with a new notice. Read every page, match results by `id`, and store the new largest value after the last page.

A request with the `anthropic-user-profile-id` header and no `user_profile_id` parameter returns a 400 error.

An Admin API key with the `read:compliance_review_cases` scope can call this endpoint.

#### Query parameters

- `"created_at[gt]": optional string`

  Return only cases whose `created_at` is after this time.

  format: date-time

- `"created_at[gte]": optional string`

  Return only cases whose `created_at` is at or after this time.

  format: date-time

- `"created_at[lt]": optional string`

  Return only cases whose `created_at` is before this time.

  format: date-time

- `"created_at[lte]": optional string`

  Return only cases whose `created_at` is at or before this time.

  format: date-time

- `limit: optional number`

  Number of cases to return per page, between 1 and 100. Defaults to 20.

  format: int32

- `order: optional BetaComplianceReviewOrder`

  Sort direction, by `order_by` and then by `id`. Defaults to `desc`.

  - `"asc"`

    Oldest first.

  - `"desc"`

    Newest first.

- `order_by: optional BetaComplianceReviewCaseOrderBy`

  The field to sort by. Defaults to `created_at`.

  - `"created_at"`

    Sort by when Anthropic sent the case.

  - `"updated_at"`

    Sort by when the case last changed.

- `page: optional string`

  Opaque cursor from a previous response's `next_page`. Leave it out to get the first page. A cursor works only with the filters and sort order of the request that returned it.

- `status: optional BetaComplianceReviewCaseStatusFilter`

  Return only cases with this status. Leave it out to get both open and closed cases.

  - `"open"`

    Cases that Anthropic is waiting for a response to.

  - `"closed"`

    Cases that Anthropic has stopped waiting on.

- `"updated_at[gt]": optional string`

  Return only cases whose `updated_at` is after this time.

  format: date-time

- `"updated_at[gte]": optional string`

  Return cases whose `updated_at` is at or after this time. Cases slightly older than this time are also returned, so that a sync misses no change.

  format: date-time

- `"updated_at[lt]": optional string`

  Return only cases whose `updated_at` is before this time.

  format: date-time

- `"updated_at[lte]": optional string`

  Return only cases whose `updated_at` is at or before this time.

  format: date-time

- `user_profile_id: optional string`

  Return only cases where a message's `user_profile_id` is this ID, including cases that also have messages of other user profiles. A case stops matching once its messages' `user_profile_id` is null. An ID that matches no reachable case returns no cases. A request that sends the `anthropic-user-profile-id` header without this parameter returns a 400 error.

#### Headers

- `"anthropic-version": optional string`

  The version of the Claude API you want to use.

  Read more about versioning and our version history [here](https://platform.claude.com/docs/en/api/versioning?sdk=http).

- `"anthropic-beta": optional array of AnthropicBeta`

  Optional header to specify the beta version(s) you want to use.

  - `string`

  - `"computer-use-2024-10-22"`

  - `"computer-use-2025-01-24"`

  - `"output-128k-2025-02-19"`

  - `"mcp-client-2025-04-04"`

  - `"mcp-client-2025-11-20"`

  - `"dev-full-thinking-2025-05-14"`

  - `"interleaved-thinking-2025-05-14"`

  - `"code-execution-2025-05-22"`

  - `"context-1m-2025-08-07"`

  - `"context-management-2025-06-27"`

  - `"model-context-window-exceeded-2025-08-26"`

  - `"fast-mode-2026-02-01"`

  - `"output-300k-2026-03-24"`

  - `"user-profiles-2026-03-24"`

  - `"user-profiles-2026-08-18"`

  - `"user-profiles-2026-09-04"`

  - `"advisor-tool-2026-03-01"`

  - `"managed-agents-2026-04-01"`

  - `"dreaming-2026-04-21"`

  - `"thinking-token-count-2026-05-13"`

  - `"server-side-fallback-2026-06-01"`

  - `"server-side-fallback-2026-07-01"`

  - `"fallback-credit-2026-06-01"`

  - `"fallback-credit-2026-07-01"`

  - `"agent-memory-2026-07-22"`

  - `"mid-conversation-tool-changes-2026-07-01"`

  - `"compact-2026-01-12"`

  - `"computer-use-2025-11-24"`

  - `"mcp-tunnels-2026-06-22"`

  - `"structured-outputs-2025-11-13"`

  - `"task-budgets-2026-03-13"`

  - `"thinking-display-updates-2026-08-18"`

  - `"mid-conversation-output-config-2026-07-01"`

  - `"thinking-binding-controls-2026-08-01"`

  - `"mid-conversation-system-clear-at-2026-08-21"`

  - `"compact-2026-09-04"`

  - `"inline-tools-2026-09-15"`

  - `"mcp-client-2026-09-15"`

  - `"ce-plugins-2026-09-01"`

  - `"spend-limit-reads-2026-09-26"`

  - `"telemetry-destinations-2026-08-11"`

  - `"webhooks-2026-10-07"`

  - `"admin-user-sign-out-2026-10-08"`

  - `"message-threads-2026-08-12"`

  - `"analytics-usage-cost-2026-08-24"`

  - `"experimental-claude-tag-2026-10-21"`

  - `"admin-ip-allowlist-2026-10-22"`

  - `"ce-claude-code-managed-settings-2026-10-06"`

  - `"ce-connectors-2026-09-16"`

  - `"ce-project-tags-2026-10-09"`

  - `"efs-2026-10-01"`

  - `"google-managed-data-controls-2026-09-01"`

  - `"mcp-client-2026-11-21"`

  - `"platform-efs-attestation-2026-11-05"`

  - `"resumption-2026-10-08"`

  - `"thinking-display-titles-2026-12-01"`

  - `"user-profiles-billing-2026-10-01"`

#### Returns

- `data: array of BetaComplianceReviewCase`

  The cases on this page.

  - `type: "compliance_review_case"`

    The object type, always `compliance_review_case`.

  - `id: string`

    The unique ID of the case (`rvc_...`).

  - `created_at: string`

    When Anthropic sent the case. The time you have to respond starts here.

    format: date-time

  - `enforcement_actions: array of BetaComplianceReviewCaseAction`

    The enforcement actions that Anthropic recorded on the case, oldest first. Anthropic can add actions after sending the case. An action will stay in the list even if Anthropic lifts it.

    - `BetaComplianceReviewRefusalAction object`

      At least one listed message ended in a refusal.

      - `type: "refusal"`

    - `BetaComplianceReviewWarningLetterAction object`

      Anthropic emailed the organization a warning.

      - `type: "warning_letter"`

    - `BetaComplianceReviewOrganizationBannedAction object`

      Anthropic suspended the whole organization.

      - `type: "organization_banned"`

  - `organization_id: string`

    The UUID of the organization that sent the flagged messages, which the case belongs to.

  - `policy_categories: array of BetaComplianceReviewPolicyCategory`

    Anthropic's labels for why the messages were flagged, such as `cyber` or `fraud`. There is at least one. New values can appear, so accept a value that you don't know.

    - `"cyber"`

    - `"bio"`

    - `"chem"`

    - `"radnuc"`

    - `"cgw"`

    - `"mgw"`

    - `"io"`

    - `"fraud"`

    - `"violent_extremism"`

    - `"surveillance"`

    - `"human_exploitation"`

    - `"self_harm"`

    - `"adult_content"`

    - `"reasoning_extraction"`

    - `"frontier_llm"`

    - `"compromised_key"`

    - `"benign"`

    - `"other"`

    - `"undetermined"`

  - `status: BetaComplianceReviewCaseStatus`

    Whether Anthropic is still waiting for a response.

    - `BetaComplianceReviewCaseOpen object`

      Anthropic is waiting for a response to the case.

      - `type: "open"`

    - `BetaComplianceReviewCaseClosed object`

      Anthropic has stopped waiting for a response. A closed case stays closed.

      - `type: "closed"`

      - `reason: BetaComplianceReviewCaseCloseReason`

        Why the case closed. It doesn't change afterwards.

        - `type: "responded" or "window_ended" or "ended_by_anthropic"`

          `responded` means that Anthropic recorded a response. `window_ended` means that the time to respond ended with no response. `ended_by_anthropic` means that Anthropic ended the case before that time was over. New values can appear, so accept a value that you don't know.

          - `"responded"`

          - `"window_ended"`

          - `"ended_by_anthropic"`

  - `transcripts: array of BetaComplianceReviewTranscript`

    The flagged messages. There is at least one, and the list isn't paginated.

    - `item_id: string`

      The ID of the flagged message.

    - `user_profile_id: string or null`

      The ID of the user profile that the message belongs to. Null when the message belongs to none, or when the profile can no longer be looked up.

  - `updated_at: string`

    When the case last changed. It changes when Anthropic sends the case, when the case closes, and when Anthropic sends a notice about the case.

    format: date-time

  - `workspace_id: string or null`

    The ID of the workspace that sent the flagged messages (`wrkspc_...`). Null when the messages have no workspace, and it can be null for the default workspace.

  - `enforcement_action: BetaComplianceReviewEnforcementAction or null`

    **Deprecated**: Use `enforcement_actions` instead. It also lists warnings and bans.

    The case's refusal. Null when no refusal applied to the case. This field never has another type.

    - `BetaComplianceReviewRefusalAction object`

      At least one listed message ended in a refusal.

- `next_page: string or null`

  Cursor for the next page. Null on the last page. A page can be short or empty while this is set.

#### Example

```bash
curl https://api.anthropic.com/v1/compliance/review/cases \
    -H 'anthropic-version: 2026-10-21' \
    -H "Authorization: Bearer $ANTHROPIC_API_KEY"
```

##### Response (200)

```json
{
  "data": [
    {
      "id": "id",
      "created_at": "2019-12-27T18:11:19.117Z",
      "enforcement_action": {
        "type": "refusal"
      },
      "enforcement_actions": [
        {
          "type": "refusal"
        }
      ],
      "organization_id": "organization_id",
      "policy_categories": [
        "cyber"
      ],
      "status": {
        "type": "open"
      },
      "transcripts": [
        {
          "item_id": "item_id",
          "user_profile_id": "user_profile_id"
        }
      ],
      "type": "compliance_review_case",
      "updated_at": "2019-12-27T18:11:19.117Z",
      "workspace_id": "workspace_id"
    }
  ],
  "next_page": "next_page"
}
```

#### Example (Claude Platform on AWS)

```bash
curl https://aws-external-anthropic.$AWS_REGION.api.aws/v1/compliance/review/cases \
    -H 'anthropic-version: 2026-10-21' \
    --aws-sigv4 "aws:amz:$AWS_REGION:aws-external-anthropic" \
    --user "$AWS_ACCESS_KEY_ID:$AWS_SECRET_ACCESS_KEY" \
    -H "x-amz-security-token: $AWS_SESSION_TOKEN" \
    -H "anthropic-workspace-id: $ANTHROPIC_AWS_WORKSPACE_ID"
```

#### Example (Google Cloud, Anthropic managed)

```bash
curl https://claude.googleapis.com/v1/projects/$ANTHROPIC_GOOGLE_CLOUD_PROJECT/locations/global/claudeOrganization/invoke/v1/compliance/review/cases \
    -H 'anthropic-version: 2026-10-21' \
    -H "Authorization: Bearer $(gcloud auth application-default print-access-token)"
```

### Get Review Case

**GET** `/v1/compliance/review/cases/{case_id}`

Read one review case.

A case that the API key can't reach, or that Anthropic hasn't sent, returns the same 404 as a case that doesn't exist.

An Admin API key with the `read:compliance_review_cases` scope can call this endpoint.

#### Path parameters

- `case_id: string`

  The ID of the case (`rvc_...`).

#### Headers

- `"anthropic-version": optional string`

  The version of the Claude API you want to use.

  Read more about versioning and our version history [here](https://platform.claude.com/docs/en/api/versioning?sdk=http).

- `"anthropic-beta": optional array of AnthropicBeta`

  Optional header to specify the beta version(s) you want to use.

  - `string`

  - `"computer-use-2024-10-22"`

  - `"computer-use-2025-01-24"`

  - `"output-128k-2025-02-19"`

  - `"mcp-client-2025-04-04"`

  - `"mcp-client-2025-11-20"`

  - `"dev-full-thinking-2025-05-14"`

  - `"interleaved-thinking-2025-05-14"`

  - `"code-execution-2025-05-22"`

  - `"context-1m-2025-08-07"`

  - `"context-management-2025-06-27"`

  - `"model-context-window-exceeded-2025-08-26"`

  - `"fast-mode-2026-02-01"`

  - `"output-300k-2026-03-24"`

  - `"user-profiles-2026-03-24"`

  - `"user-profiles-2026-08-18"`

  - `"user-profiles-2026-09-04"`

  - `"advisor-tool-2026-03-01"`

  - `"managed-agents-2026-04-01"`

  - `"dreaming-2026-04-21"`

  - `"thinking-token-count-2026-05-13"`

  - `"server-side-fallback-2026-06-01"`

  - `"server-side-fallback-2026-07-01"`

  - `"fallback-credit-2026-06-01"`

  - `"fallback-credit-2026-07-01"`

  - `"agent-memory-2026-07-22"`

  - `"mid-conversation-tool-changes-2026-07-01"`

  - `"compact-2026-01-12"`

  - `"computer-use-2025-11-24"`

  - `"mcp-tunnels-2026-06-22"`

  - `"structured-outputs-2025-11-13"`

  - `"task-budgets-2026-03-13"`

  - `"thinking-display-updates-2026-08-18"`

  - `"mid-conversation-output-config-2026-07-01"`

  - `"thinking-binding-controls-2026-08-01"`

  - `"mid-conversation-system-clear-at-2026-08-21"`

  - `"compact-2026-09-04"`

  - `"inline-tools-2026-09-15"`

  - `"mcp-client-2026-09-15"`

  - `"ce-plugins-2026-09-01"`

  - `"spend-limit-reads-2026-09-26"`

  - `"telemetry-destinations-2026-08-11"`

  - `"webhooks-2026-10-07"`

  - `"admin-user-sign-out-2026-10-08"`

  - `"message-threads-2026-08-12"`

  - `"analytics-usage-cost-2026-08-24"`

  - `"experimental-claude-tag-2026-10-21"`

  - `"admin-ip-allowlist-2026-10-22"`

  - `"ce-claude-code-managed-settings-2026-10-06"`

  - `"ce-connectors-2026-09-16"`

  - `"ce-project-tags-2026-10-09"`

  - `"efs-2026-10-01"`

  - `"google-managed-data-controls-2026-09-01"`

  - `"mcp-client-2026-11-21"`

  - `"platform-efs-attestation-2026-11-05"`

  - `"resumption-2026-10-08"`

  - `"thinking-display-titles-2026-12-01"`

  - `"user-profiles-billing-2026-10-01"`

#### Returns

- `BetaComplianceReviewCase object`

  A record of an organization's messages that Anthropic flagged and sent to the organization to review. It lists the messages by ID and doesn't include their content.

  - `type: "compliance_review_case"`

    The object type, always `compliance_review_case`.

  - `id: string`

    The unique ID of the case (`rvc_...`).

  - `created_at: string`

    When Anthropic sent the case. The time you have to respond starts here.

    format: date-time

  - `enforcement_actions: array of BetaComplianceReviewCaseAction`

    The enforcement actions that Anthropic recorded on the case, oldest first. Anthropic can add actions after sending the case. An action will stay in the list even if Anthropic lifts it.

    - `BetaComplianceReviewRefusalAction object`

      At least one listed message ended in a refusal.

      - `type: "refusal"`

    - `BetaComplianceReviewWarningLetterAction object`

      Anthropic emailed the organization a warning.

      - `type: "warning_letter"`

    - `BetaComplianceReviewOrganizationBannedAction object`

      Anthropic suspended the whole organization.

      - `type: "organization_banned"`

  - `organization_id: string`

    The UUID of the organization that sent the flagged messages, which the case belongs to.

  - `policy_categories: array of BetaComplianceReviewPolicyCategory`

    Anthropic's labels for why the messages were flagged, such as `cyber` or `fraud`. There is at least one. New values can appear, so accept a value that you don't know.

    - `"cyber"`

    - `"bio"`

    - `"chem"`

    - `"radnuc"`

    - `"cgw"`

    - `"mgw"`

    - `"io"`

    - `"fraud"`

    - `"violent_extremism"`

    - `"surveillance"`

    - `"human_exploitation"`

    - `"self_harm"`

    - `"adult_content"`

    - `"reasoning_extraction"`

    - `"frontier_llm"`

    - `"compromised_key"`

    - `"benign"`

    - `"other"`

    - `"undetermined"`

  - `status: BetaComplianceReviewCaseStatus`

    Whether Anthropic is still waiting for a response.

    - `BetaComplianceReviewCaseOpen object`

      Anthropic is waiting for a response to the case.

      - `type: "open"`

    - `BetaComplianceReviewCaseClosed object`

      Anthropic has stopped waiting for a response. A closed case stays closed.

      - `type: "closed"`

      - `reason: BetaComplianceReviewCaseCloseReason`

        Why the case closed. It doesn't change afterwards.

        - `type: "responded" or "window_ended" or "ended_by_anthropic"`

          `responded` means that Anthropic recorded a response. `window_ended` means that the time to respond ended with no response. `ended_by_anthropic` means that Anthropic ended the case before that time was over. New values can appear, so accept a value that you don't know.

          - `"responded"`

          - `"window_ended"`

          - `"ended_by_anthropic"`

  - `transcripts: array of BetaComplianceReviewTranscript`

    The flagged messages. There is at least one, and the list isn't paginated.

    - `item_id: string`

      The ID of the flagged message.

    - `user_profile_id: string or null`

      The ID of the user profile that the message belongs to. Null when the message belongs to none, or when the profile can no longer be looked up.

  - `updated_at: string`

    When the case last changed. It changes when Anthropic sends the case, when the case closes, and when Anthropic sends a notice about the case.

    format: date-time

  - `workspace_id: string or null`

    The ID of the workspace that sent the flagged messages (`wrkspc_...`). Null when the messages have no workspace, and it can be null for the default workspace.

  - `enforcement_action: BetaComplianceReviewEnforcementAction or null`

    **Deprecated**: Use `enforcement_actions` instead. It also lists warnings and bans.

    The case's refusal. Null when no refusal applied to the case. This field never has another type.

    - `BetaComplianceReviewRefusalAction object`

      At least one listed message ended in a refusal.

#### Example

```bash
curl https://api.anthropic.com/v1/compliance/review/cases/$CASE_ID \
    -H 'anthropic-version: 2026-10-21' \
    -H "Authorization: Bearer $ANTHROPIC_API_KEY"
```

##### Response (200)

```json
{
  "id": "id",
  "created_at": "2019-12-27T18:11:19.117Z",
  "enforcement_action": {
    "type": "refusal"
  },
  "enforcement_actions": [
    {
      "type": "refusal"
    }
  ],
  "organization_id": "organization_id",
  "policy_categories": [
    "cyber"
  ],
  "status": {
    "type": "open"
  },
  "transcripts": [
    {
      "item_id": "item_id",
      "user_profile_id": "user_profile_id"
    }
  ],
  "type": "compliance_review_case",
  "updated_at": "2019-12-27T18:11:19.117Z",
  "workspace_id": "workspace_id"
}
```

#### Example (Claude Platform on AWS)

```bash
curl https://aws-external-anthropic.$AWS_REGION.api.aws/v1/compliance/review/cases/$CASE_ID \
    -H 'anthropic-version: 2026-10-21' \
    --aws-sigv4 "aws:amz:$AWS_REGION:aws-external-anthropic" \
    --user "$AWS_ACCESS_KEY_ID:$AWS_SECRET_ACCESS_KEY" \
    -H "x-amz-security-token: $AWS_SESSION_TOKEN" \
    -H "anthropic-workspace-id: $ANTHROPIC_AWS_WORKSPACE_ID"
```

#### Example (Google Cloud, Anthropic managed)

```bash
curl https://claude.googleapis.com/v1/projects/$ANTHROPIC_GOOGLE_CLOUD_PROJECT/locations/global/claudeOrganization/invoke/v1/compliance/review/cases/$CASE_ID \
    -H 'anthropic-version: 2026-10-21' \
    -H "Authorization: Bearer $(gcloud auth application-default print-access-token)"
```

### Respond to Review Case

**POST** `/v1/compliance/review/cases/{case_id}/respond`

Send your conclusion on a review case. A response closes the case, and a closed case can't be reopened.

Only the first response counts. A request is safe to send again: if the closed case has a response with the same field values, in any list order, the API returns 200 and changes nothing. If the closed case has a different response, or none, the API returns a 400 with `case_closed` in `error.details.error_code`.

If your end customer reviews this case instead of you, the API returns a 403 with `case_reviewed_by_end_customer` in `error.details.error_code`.

An Admin API key with the `write:compliance_review_cases` scope can call this endpoint.

#### Path parameters

- `case_id: string`

  The ID of the case (`rvc_...`).

#### Headers

- `"anthropic-version": optional string`

  The version of the Claude API you want to use.

  Read more about versioning and our version history [here](https://platform.claude.com/docs/en/api/versioning?sdk=http).

- `"anthropic-beta": optional array of AnthropicBeta`

  Optional header to specify the beta version(s) you want to use.

  - `string`

  - `"computer-use-2024-10-22"`

  - `"computer-use-2025-01-24"`

  - `"output-128k-2025-02-19"`

  - `"mcp-client-2025-04-04"`

  - `"mcp-client-2025-11-20"`

  - `"dev-full-thinking-2025-05-14"`

  - `"interleaved-thinking-2025-05-14"`

  - `"code-execution-2025-05-22"`

  - `"context-1m-2025-08-07"`

  - `"context-management-2025-06-27"`

  - `"model-context-window-exceeded-2025-08-26"`

  - `"fast-mode-2026-02-01"`

  - `"output-300k-2026-03-24"`

  - `"user-profiles-2026-03-24"`

  - `"user-profiles-2026-08-18"`

  - `"user-profiles-2026-09-04"`

  - `"advisor-tool-2026-03-01"`

  - `"managed-agents-2026-04-01"`

  - `"dreaming-2026-04-21"`

  - `"thinking-token-count-2026-05-13"`

  - `"server-side-fallback-2026-06-01"`

  - `"server-side-fallback-2026-07-01"`

  - `"fallback-credit-2026-06-01"`

  - `"fallback-credit-2026-07-01"`

  - `"agent-memory-2026-07-22"`

  - `"mid-conversation-tool-changes-2026-07-01"`

  - `"compact-2026-01-12"`

  - `"computer-use-2025-11-24"`

  - `"mcp-tunnels-2026-06-22"`

  - `"structured-outputs-2025-11-13"`

  - `"task-budgets-2026-03-13"`

  - `"thinking-display-updates-2026-08-18"`

  - `"mid-conversation-output-config-2026-07-01"`

  - `"thinking-binding-controls-2026-08-01"`

  - `"mid-conversation-system-clear-at-2026-08-21"`

  - `"compact-2026-09-04"`

  - `"inline-tools-2026-09-15"`

  - `"mcp-client-2026-09-15"`

  - `"ce-plugins-2026-09-01"`

  - `"spend-limit-reads-2026-09-26"`

  - `"telemetry-destinations-2026-08-11"`

  - `"webhooks-2026-10-07"`

  - `"admin-user-sign-out-2026-10-08"`

  - `"message-threads-2026-08-12"`

  - `"analytics-usage-cost-2026-08-24"`

  - `"experimental-claude-tag-2026-10-21"`

  - `"admin-ip-allowlist-2026-10-22"`

  - `"ce-claude-code-managed-settings-2026-10-06"`

  - `"ce-connectors-2026-09-16"`

  - `"ce-project-tags-2026-10-09"`

  - `"efs-2026-10-01"`

  - `"google-managed-data-controls-2026-09-01"`

  - `"mcp-client-2026-11-21"`

  - `"platform-efs-attestation-2026-11-05"`

  - `"resumption-2026-10-08"`

  - `"thinking-display-titles-2026-12-01"`

  - `"user-profiles-billing-2026-10-01"`

#### Body parameters

- `determination: BetaComplianceReviewDetermination`

  Your conclusion on the case as a whole. Anthropic doesn't check it against `verdicts`.

  - `"violation"`

    The messages violated a policy.

  - `"no_violation"`

    The messages violated no policy.

- `policy_categories: optional array of BetaComplianceReviewViolatedPolicyCategory`

  The policy categories that you found were violated. Send one to four with `violation`, and none with `no_violation`. They need not match the case's own. Each value is one of `cyber`, `bio`, `chem`, `radnuc` (radiological or nuclear weapons), `cgw` (conventional weapons), `mgw` (military-grade weapons systems), `io` (influence operations), `fraud`, `violent_extremism`, `surveillance`, `human_exploitation`, `self_harm`, `adult_content`, `reasoning_extraction`, `frontier_llm` (use of the model to accelerate frontier AI research and development in restricted ways), `compromised_key` or `other`, and can appear once.

  - `"cyber"`

  - `"bio"`

  - `"chem"`

  - `"radnuc"`

  - `"cgw"`

  - `"mgw"`

  - `"io"`

  - `"fraud"`

  - `"violent_extremism"`

  - `"surveillance"`

  - `"human_exploitation"`

  - `"self_harm"`

  - `"adult_content"`

  - `"reasoning_extraction"`

  - `"frontier_llm"`

  - `"compromised_key"`

  - `"other"`

- `verdicts: optional array of BetaComplianceReviewVerdictParam`

  Your conclusions on individual messages of the case. They need not cover every message, and each `item_id` can appear once.

  - `determination: BetaComplianceReviewDetermination`

    Your conclusion on this message.

  - `item_id: string`

    The `item_id` of one of the case's `transcripts`.

  - `policy_category: optional BetaComplianceReviewViolatedPolicyCategory or null`

    The policy category that this message violated, from the values that the request's `policy_categories` accepts. Optional with `violation`. Leave it out with `no_violation`.

    - `"cyber"`

    - `"bio"`

    - `"chem"`

    - `"radnuc"`

    - `"cgw"`

    - `"mgw"`

    - `"io"`

    - `"fraud"`

    - `"violent_extremism"`

    - `"surveillance"`

    - `"human_exploitation"`

    - `"self_harm"`

    - `"adult_content"`

    - `"reasoning_extraction"`

    - `"frontier_llm"`

    - `"compromised_key"`

    - `"other"`

#### Returns

- `BetaComplianceReviewCase object`

  A record of an organization's messages that Anthropic flagged and sent to the organization to review. It lists the messages by ID and doesn't include their content.

  - `type: "compliance_review_case"`

    The object type, always `compliance_review_case`.

  - `id: string`

    The unique ID of the case (`rvc_...`).

  - `created_at: string`

    When Anthropic sent the case. The time you have to respond starts here.

    format: date-time

  - `enforcement_actions: array of BetaComplianceReviewCaseAction`

    The enforcement actions that Anthropic recorded on the case, oldest first. Anthropic can add actions after sending the case. An action will stay in the list even if Anthropic lifts it.

    - `BetaComplianceReviewRefusalAction object`

      At least one listed message ended in a refusal.

      - `type: "refusal"`

    - `BetaComplianceReviewWarningLetterAction object`

      Anthropic emailed the organization a warning.

      - `type: "warning_letter"`

    - `BetaComplianceReviewOrganizationBannedAction object`

      Anthropic suspended the whole organization.

      - `type: "organization_banned"`

  - `organization_id: string`

    The UUID of the organization that sent the flagged messages, which the case belongs to.

  - `policy_categories: array of BetaComplianceReviewPolicyCategory`

    Anthropic's labels for why the messages were flagged, such as `cyber` or `fraud`. There is at least one. New values can appear, so accept a value that you don't know.

    - `"cyber"`

    - `"bio"`

    - `"chem"`

    - `"radnuc"`

    - `"cgw"`

    - `"mgw"`

    - `"io"`

    - `"fraud"`

    - `"violent_extremism"`

    - `"surveillance"`

    - `"human_exploitation"`

    - `"self_harm"`

    - `"adult_content"`

    - `"reasoning_extraction"`

    - `"frontier_llm"`

    - `"compromised_key"`

    - `"benign"`

    - `"other"`

    - `"undetermined"`

  - `status: BetaComplianceReviewCaseStatus`

    Whether Anthropic is still waiting for a response.

    - `BetaComplianceReviewCaseOpen object`

      Anthropic is waiting for a response to the case.

      - `type: "open"`

    - `BetaComplianceReviewCaseClosed object`

      Anthropic has stopped waiting for a response. A closed case stays closed.

      - `type: "closed"`

      - `reason: BetaComplianceReviewCaseCloseReason`

        Why the case closed. It doesn't change afterwards.

        - `type: "responded" or "window_ended" or "ended_by_anthropic"`

          `responded` means that Anthropic recorded a response. `window_ended` means that the time to respond ended with no response. `ended_by_anthropic` means that Anthropic ended the case before that time was over. New values can appear, so accept a value that you don't know.

          - `"responded"`

          - `"window_ended"`

          - `"ended_by_anthropic"`

  - `transcripts: array of BetaComplianceReviewTranscript`

    The flagged messages. There is at least one, and the list isn't paginated.

    - `item_id: string`

      The ID of the flagged message.

    - `user_profile_id: string or null`

      The ID of the user profile that the message belongs to. Null when the message belongs to none, or when the profile can no longer be looked up.

  - `updated_at: string`

    When the case last changed. It changes when Anthropic sends the case, when the case closes, and when Anthropic sends a notice about the case.

    format: date-time

  - `workspace_id: string or null`

    The ID of the workspace that sent the flagged messages (`wrkspc_...`). Null when the messages have no workspace, and it can be null for the default workspace.

  - `enforcement_action: BetaComplianceReviewEnforcementAction or null`

    **Deprecated**: Use `enforcement_actions` instead. It also lists warnings and bans.

    The case's refusal. Null when no refusal applied to the case. This field never has another type.

    - `BetaComplianceReviewRefusalAction object`

      At least one listed message ended in a refusal.

#### Example

```bash
curl https://api.anthropic.com/v1/compliance/review/cases/$CASE_ID/respond \
    -H 'Content-Type: application/json' \
    -H 'anthropic-version: 2026-10-21' \
    -H "Authorization: Bearer $ANTHROPIC_API_KEY" \
    -d '{
          "determination": "no_violation"
        }'
```

##### Response (200)

```json
{
  "id": "id",
  "created_at": "2019-12-27T18:11:19.117Z",
  "enforcement_action": {
    "type": "refusal"
  },
  "enforcement_actions": [
    {
      "type": "refusal"
    }
  ],
  "organization_id": "organization_id",
  "policy_categories": [
    "cyber"
  ],
  "status": {
    "type": "open"
  },
  "transcripts": [
    {
      "item_id": "item_id",
      "user_profile_id": "user_profile_id"
    }
  ],
  "type": "compliance_review_case",
  "updated_at": "2019-12-27T18:11:19.117Z",
  "workspace_id": "workspace_id"
}
```

#### Example (Claude Platform on AWS)

```bash
curl https://aws-external-anthropic.$AWS_REGION.api.aws/v1/compliance/review/cases/$CASE_ID/respond \
    -H 'Content-Type: application/json' \
    -H 'anthropic-version: 2026-10-21' \
    --aws-sigv4 "aws:amz:$AWS_REGION:aws-external-anthropic" \
    --user "$AWS_ACCESS_KEY_ID:$AWS_SECRET_ACCESS_KEY" \
    -H "x-amz-security-token: $AWS_SESSION_TOKEN" \
    -H "anthropic-workspace-id: $ANTHROPIC_AWS_WORKSPACE_ID" \
    -d '{
          "determination": "no_violation"
        }'
```

#### Example (Google Cloud, Anthropic managed)

```bash
curl https://claude.googleapis.com/v1/projects/$ANTHROPIC_GOOGLE_CLOUD_PROJECT/locations/global/claudeOrganization/invoke/v1/compliance/review/cases/$CASE_ID/respond \
    -H 'Content-Type: application/json' \
    -H 'anthropic-version: 2026-10-21' \
    -H "Authorization: Bearer $(gcloud auth application-default print-access-token)" \
    -d '{
          "determination": "no_violation"
        }'
```

## Beta › Compliance › Review › Notices

### List Review Notices

**GET** `/v1/compliance/review/notices`

List Anthropic's notices to the organizations that the API key can reach, newest first by default. A notice is returned only if the API key can read every case in its `case_ids`.

To poll, store the largest `created_at` you have read, and send it as the at-or-after filter on `created_at`. Read every page, match results by `id`, and store the new largest value after the last page.

An Admin API key with the `read:compliance_review_cases` scope can call this endpoint.

#### Query parameters

- `case_id: optional string`

  Return only notices whose `case_ids` include this case (`rvc_...`). A case that the API key can't read returns an empty list.

- `"created_at[gt]": optional string`

  Return only notices whose `created_at` is after this time.

  format: date-time

- `"created_at[gte]": optional string`

  Return notices whose `created_at` is at or after this time. Notices slightly older than this time are also returned, so that a poll misses no notice.

  format: date-time

- `"created_at[lt]": optional string`

  Return only notices whose `created_at` is before this time.

  format: date-time

- `"created_at[lte]": optional string`

  Return only notices whose `created_at` is at or before this time.

  format: date-time

- `limit: optional number`

  Number of notices to return per page, between 1 and 100. Defaults to 20.

  format: int32

- `order: optional BetaComplianceReviewOrder`

  Sort direction, by `created_at` and then by `id`. Defaults to `desc`.

  - `"asc"`

    Oldest first.

  - `"desc"`

    Newest first.

- `page: optional string`

  Opaque cursor from a previous response's `next_page`. Leave it out to get the first page. A cursor works only with the filters and sort order of the request that returned it.

#### Headers

- `"anthropic-version": optional string`

  The version of the Claude API you want to use.

  Read more about versioning and our version history [here](https://platform.claude.com/docs/en/api/versioning?sdk=http).

- `"anthropic-beta": optional array of AnthropicBeta`

  Optional header to specify the beta version(s) you want to use.

  - `string`

  - `"computer-use-2024-10-22"`

  - `"computer-use-2025-01-24"`

  - `"output-128k-2025-02-19"`

  - `"mcp-client-2025-04-04"`

  - `"mcp-client-2025-11-20"`

  - `"dev-full-thinking-2025-05-14"`

  - `"interleaved-thinking-2025-05-14"`

  - `"code-execution-2025-05-22"`

  - `"context-1m-2025-08-07"`

  - `"context-management-2025-06-27"`

  - `"model-context-window-exceeded-2025-08-26"`

  - `"fast-mode-2026-02-01"`

  - `"output-300k-2026-03-24"`

  - `"user-profiles-2026-03-24"`

  - `"user-profiles-2026-08-18"`

  - `"user-profiles-2026-09-04"`

  - `"advisor-tool-2026-03-01"`

  - `"managed-agents-2026-04-01"`

  - `"dreaming-2026-04-21"`

  - `"thinking-token-count-2026-05-13"`

  - `"server-side-fallback-2026-06-01"`

  - `"server-side-fallback-2026-07-01"`

  - `"fallback-credit-2026-06-01"`

  - `"fallback-credit-2026-07-01"`

  - `"agent-memory-2026-07-22"`

  - `"mid-conversation-tool-changes-2026-07-01"`

  - `"compact-2026-01-12"`

  - `"computer-use-2025-11-24"`

  - `"mcp-tunnels-2026-06-22"`

  - `"structured-outputs-2025-11-13"`

  - `"task-budgets-2026-03-13"`

  - `"thinking-display-updates-2026-08-18"`

  - `"mid-conversation-output-config-2026-07-01"`

  - `"thinking-binding-controls-2026-08-01"`

  - `"mid-conversation-system-clear-at-2026-08-21"`

  - `"compact-2026-09-04"`

  - `"inline-tools-2026-09-15"`

  - `"mcp-client-2026-09-15"`

  - `"ce-plugins-2026-09-01"`

  - `"spend-limit-reads-2026-09-26"`

  - `"telemetry-destinations-2026-08-11"`

  - `"webhooks-2026-10-07"`

  - `"admin-user-sign-out-2026-10-08"`

  - `"message-threads-2026-08-12"`

  - `"analytics-usage-cost-2026-08-24"`

  - `"experimental-claude-tag-2026-10-21"`

  - `"admin-ip-allowlist-2026-10-22"`

  - `"ce-claude-code-managed-settings-2026-10-06"`

  - `"ce-connectors-2026-09-16"`

  - `"ce-project-tags-2026-10-09"`

  - `"efs-2026-10-01"`

  - `"google-managed-data-controls-2026-09-01"`

  - `"mcp-client-2026-11-21"`

  - `"platform-efs-attestation-2026-11-05"`

  - `"resumption-2026-10-08"`

  - `"thinking-display-titles-2026-12-01"`

  - `"user-profiles-billing-2026-10-01"`

#### Returns

- `data: array of BetaComplianceReviewNotice`

  The notices on this page.

  - `type: "compliance_review_notice"`

    The object type, always `compliance_review_notice`.

  - `id: string`

    The unique ID of the notice (`rvn_...`).

  - `case_ids: array of string`

    The IDs of the cases that the notice is about (`rvc_...`). Empty when the notice is about the whole organization.

  - `created_at: string`

    When Anthropic sent the notice.

    format: date-time

  - `kind: BetaComplianceReviewNoticeKind`

    What kind of notice this is.

    - `BetaComplianceReviewNoticeKindResponseRequested object`

      Anthropic asks you to respond to the cases in the notice's `case_ids`.

      - `type: "response_requested"`

    - `BetaComplianceReviewNoticeKindWarning object`

      Anthropic warns the organization. If the notice needs an answer, its `message` explains how to reply.

      - `type: "warning"`

    - `BetaComplianceReviewNoticeKindQuestion object`

      Anthropic asks the organization a question. The notice's `message` explains how to reply.

      - `type: "question"`

    - `BetaComplianceReviewNoticeKindActionTaken object`

      Anthropic took an action, such as a suspension. If the notice needs an answer, its `message` explains how to reply.

      - `type: "action_taken"`

      - `action: BetaComplianceReviewNoticeAction`

        The action that Anthropic took.

        - `BetaComplianceReviewWarningLetterAction object`

          Anthropic emailed the organization a warning.

          - `type: "warning_letter"`

        - `BetaComplianceReviewOrganizationBannedAction object`

          Anthropic suspended the whole organization.

          - `type: "organization_banned"`

        - `BetaComplianceReviewOtherAction object`

          Only the notice's `message` names the action.

          - `type: "other"`

  - `message: string`

    The text of the notice.

  - `organization_id: string`

    The UUID of the organization that the notice is for.

  - `respond_by: string or null`

    The time by which Anthropic asks for an answer. Null when there is no deadline. Missing it changes nothing on a case, and the time to respond to a case can end before it.

    format: date-time

- `next_page: string or null`

  Cursor for the next page. Null on the last page.

#### Example

```bash
curl https://api.anthropic.com/v1/compliance/review/notices \
    -H 'anthropic-version: 2026-10-21' \
    -H "Authorization: Bearer $ANTHROPIC_API_KEY"
```

##### Response (200)

```json
{
  "data": [
    {
      "id": "id",
      "case_ids": [
        "string"
      ],
      "created_at": "2019-12-27T18:11:19.117Z",
      "kind": {
        "type": "response_requested"
      },
      "message": "message",
      "organization_id": "organization_id",
      "respond_by": "2019-12-27T18:11:19.117Z",
      "type": "compliance_review_notice"
    }
  ],
  "next_page": "next_page"
}
```

#### Example (Claude Platform on AWS)

```bash
curl https://aws-external-anthropic.$AWS_REGION.api.aws/v1/compliance/review/notices \
    -H 'anthropic-version: 2026-10-21' \
    --aws-sigv4 "aws:amz:$AWS_REGION:aws-external-anthropic" \
    --user "$AWS_ACCESS_KEY_ID:$AWS_SECRET_ACCESS_KEY" \
    -H "x-amz-security-token: $AWS_SESSION_TOKEN" \
    -H "anthropic-workspace-id: $ANTHROPIC_AWS_WORKSPACE_ID"
```

#### Example (Google Cloud, Anthropic managed)

```bash
curl https://claude.googleapis.com/v1/projects/$ANTHROPIC_GOOGLE_CLOUD_PROJECT/locations/global/claudeOrganization/invoke/v1/compliance/review/notices \
    -H 'anthropic-version: 2026-10-21' \
    -H "Authorization: Bearer $(gcloud auth application-default print-access-token)"
```

### Get Review Notice

**GET** `/v1/compliance/review/notices/{notice_id}`

Read one review notice.

A notice that the API key can't list returns the same 404 as a notice that doesn't exist.

An Admin API key with the `read:compliance_review_cases` scope can call this endpoint.

#### Path parameters

- `notice_id: string`

  The ID of the notice (`rvn_...`).

#### Headers

- `"anthropic-version": optional string`

  The version of the Claude API you want to use.

  Read more about versioning and our version history [here](https://platform.claude.com/docs/en/api/versioning?sdk=http).

- `"anthropic-beta": optional array of AnthropicBeta`

  Optional header to specify the beta version(s) you want to use.

  - `string`

  - `"computer-use-2024-10-22"`

  - `"computer-use-2025-01-24"`

  - `"output-128k-2025-02-19"`

  - `"mcp-client-2025-04-04"`

  - `"mcp-client-2025-11-20"`

  - `"dev-full-thinking-2025-05-14"`

  - `"interleaved-thinking-2025-05-14"`

  - `"code-execution-2025-05-22"`

  - `"context-1m-2025-08-07"`

  - `"context-management-2025-06-27"`

  - `"model-context-window-exceeded-2025-08-26"`

  - `"fast-mode-2026-02-01"`

  - `"output-300k-2026-03-24"`

  - `"user-profiles-2026-03-24"`

  - `"user-profiles-2026-08-18"`

  - `"user-profiles-2026-09-04"`

  - `"advisor-tool-2026-03-01"`

  - `"managed-agents-2026-04-01"`

  - `"dreaming-2026-04-21"`

  - `"thinking-token-count-2026-05-13"`

  - `"server-side-fallback-2026-06-01"`

  - `"server-side-fallback-2026-07-01"`

  - `"fallback-credit-2026-06-01"`

  - `"fallback-credit-2026-07-01"`

  - `"agent-memory-2026-07-22"`

  - `"mid-conversation-tool-changes-2026-07-01"`

  - `"compact-2026-01-12"`

  - `"computer-use-2025-11-24"`

  - `"mcp-tunnels-2026-06-22"`

  - `"structured-outputs-2025-11-13"`

  - `"task-budgets-2026-03-13"`

  - `"thinking-display-updates-2026-08-18"`

  - `"mid-conversation-output-config-2026-07-01"`

  - `"thinking-binding-controls-2026-08-01"`

  - `"mid-conversation-system-clear-at-2026-08-21"`

  - `"compact-2026-09-04"`

  - `"inline-tools-2026-09-15"`

  - `"mcp-client-2026-09-15"`

  - `"ce-plugins-2026-09-01"`

  - `"spend-limit-reads-2026-09-26"`

  - `"telemetry-destinations-2026-08-11"`

  - `"webhooks-2026-10-07"`

  - `"admin-user-sign-out-2026-10-08"`

  - `"message-threads-2026-08-12"`

  - `"analytics-usage-cost-2026-08-24"`

  - `"experimental-claude-tag-2026-10-21"`

  - `"admin-ip-allowlist-2026-10-22"`

  - `"ce-claude-code-managed-settings-2026-10-06"`

  - `"ce-connectors-2026-09-16"`

  - `"ce-project-tags-2026-10-09"`

  - `"efs-2026-10-01"`

  - `"google-managed-data-controls-2026-09-01"`

  - `"mcp-client-2026-11-21"`

  - `"platform-efs-attestation-2026-11-05"`

  - `"resumption-2026-10-08"`

  - `"thinking-display-titles-2026-12-01"`

  - `"user-profiles-billing-2026-10-01"`

#### Returns

- `BetaComplianceReviewNotice object`

  A message from Anthropic to an organization about its review cases or about the organization as a whole, such as a request to respond by a date, a warning, or a question. A notice doesn't change after Anthropic sends it.

  - `type: "compliance_review_notice"`

    The object type, always `compliance_review_notice`.

  - `id: string`

    The unique ID of the notice (`rvn_...`).

  - `case_ids: array of string`

    The IDs of the cases that the notice is about (`rvc_...`). Empty when the notice is about the whole organization.

  - `created_at: string`

    When Anthropic sent the notice.

    format: date-time

  - `kind: BetaComplianceReviewNoticeKind`

    What kind of notice this is.

    - `BetaComplianceReviewNoticeKindResponseRequested object`

      Anthropic asks you to respond to the cases in the notice's `case_ids`.

      - `type: "response_requested"`

    - `BetaComplianceReviewNoticeKindWarning object`

      Anthropic warns the organization. If the notice needs an answer, its `message` explains how to reply.

      - `type: "warning"`

    - `BetaComplianceReviewNoticeKindQuestion object`

      Anthropic asks the organization a question. The notice's `message` explains how to reply.

      - `type: "question"`

    - `BetaComplianceReviewNoticeKindActionTaken object`

      Anthropic took an action, such as a suspension. If the notice needs an answer, its `message` explains how to reply.

      - `type: "action_taken"`

      - `action: BetaComplianceReviewNoticeAction`

        The action that Anthropic took.

        - `BetaComplianceReviewWarningLetterAction object`

          Anthropic emailed the organization a warning.

          - `type: "warning_letter"`

        - `BetaComplianceReviewOrganizationBannedAction object`

          Anthropic suspended the whole organization.

          - `type: "organization_banned"`

        - `BetaComplianceReviewOtherAction object`

          Only the notice's `message` names the action.

          - `type: "other"`

  - `message: string`

    The text of the notice.

  - `organization_id: string`

    The UUID of the organization that the notice is for.

  - `respond_by: string or null`

    The time by which Anthropic asks for an answer. Null when there is no deadline. Missing it changes nothing on a case, and the time to respond to a case can end before it.

    format: date-time

#### Example

```bash
curl https://api.anthropic.com/v1/compliance/review/notices/$NOTICE_ID \
    -H 'anthropic-version: 2026-10-21' \
    -H "Authorization: Bearer $ANTHROPIC_API_KEY"
```

##### Response (200)

```json
{
  "id": "id",
  "case_ids": [
    "string"
  ],
  "created_at": "2019-12-27T18:11:19.117Z",
  "kind": {
    "type": "response_requested"
  },
  "message": "message",
  "organization_id": "organization_id",
  "respond_by": "2019-12-27T18:11:19.117Z",
  "type": "compliance_review_notice"
}
```

## Beta › Compliance › Review › Items

### Get Review Item

**GET** `/v1/compliance/review/items/{item_id}`

Get a message that Anthropic flagged for your organization to review, including its request and response. If the message was recorded with a user profile, send the profile's ID in the `anthropic-user-profile-id` header.

In a Claude Console organization, use an OAuth token with the `flagged_messages:read` scope. The token's user or service account must have the Admin role.

A Compliance Access Key needs the `read:compliance_review_items` scope. A key of a parent organization, or of an organization under one, can use `read:compliance_user_data` or `read:org_audit` instead.

A 404 means the message doesn't exist, isn't flagged or can't be read with your credential. Flagged messages may also return a 404 if they're outside your credential's organization or belong to your end customer's user profile or Workspace.

A 400 may include one of these codes in `error.details.error_code`:

- `cmek_key_disabled`, `storage_bucket_unreadable` or `customer_storage_refusal_unattributed` means access to your encryption key or storage bucket was refused.
- `api_key_not_restricted_to_organization` means your API key covers all organizations under a parent that has the Compliance API turned off. Create a new key in the organization where your current key was created, which has the Compliance API on. Choose "Only this organization" if you see that option.

#### Path parameters

- `item_id: string`

  The ID of the item. For a message, its ID as the client received it or as a review case lists it, such as `msg_...`.

#### Headers

- `"anthropic-version": optional string`

  The version of the Claude API you want to use.

  Read more about versioning and our version history [here](https://platform.claude.com/docs/en/api/versioning?sdk=http).

- `"anthropic-beta": optional array of AnthropicBeta`

  Optional header to specify the beta version(s) you want to use.

  - `string`

  - `"computer-use-2024-10-22"`

  - `"computer-use-2025-01-24"`

  - `"output-128k-2025-02-19"`

  - `"mcp-client-2025-04-04"`

  - `"mcp-client-2025-11-20"`

  - `"dev-full-thinking-2025-05-14"`

  - `"interleaved-thinking-2025-05-14"`

  - `"code-execution-2025-05-22"`

  - `"context-1m-2025-08-07"`

  - `"context-management-2025-06-27"`

  - `"model-context-window-exceeded-2025-08-26"`

  - `"fast-mode-2026-02-01"`

  - `"output-300k-2026-03-24"`

  - `"user-profiles-2026-03-24"`

  - `"user-profiles-2026-08-18"`

  - `"user-profiles-2026-09-04"`

  - `"advisor-tool-2026-03-01"`

  - `"managed-agents-2026-04-01"`

  - `"dreaming-2026-04-21"`

  - `"thinking-token-count-2026-05-13"`

  - `"server-side-fallback-2026-06-01"`

  - `"server-side-fallback-2026-07-01"`

  - `"fallback-credit-2026-06-01"`

  - `"fallback-credit-2026-07-01"`

  - `"agent-memory-2026-07-22"`

  - `"mid-conversation-tool-changes-2026-07-01"`

  - `"compact-2026-01-12"`

  - `"computer-use-2025-11-24"`

  - `"mcp-tunnels-2026-06-22"`

  - `"structured-outputs-2025-11-13"`

  - `"task-budgets-2026-03-13"`

  - `"thinking-display-updates-2026-08-18"`

  - `"mid-conversation-output-config-2026-07-01"`

  - `"thinking-binding-controls-2026-08-01"`

  - `"mid-conversation-system-clear-at-2026-08-21"`

  - `"compact-2026-09-04"`

  - `"inline-tools-2026-09-15"`

  - `"mcp-client-2026-09-15"`

  - `"ce-plugins-2026-09-01"`

  - `"spend-limit-reads-2026-09-26"`

  - `"telemetry-destinations-2026-08-11"`

  - `"webhooks-2026-10-07"`

  - `"admin-user-sign-out-2026-10-08"`

  - `"message-threads-2026-08-12"`

  - `"analytics-usage-cost-2026-08-24"`

  - `"experimental-claude-tag-2026-10-21"`

  - `"admin-ip-allowlist-2026-10-22"`

  - `"ce-claude-code-managed-settings-2026-10-06"`

  - `"ce-connectors-2026-09-16"`

  - `"ce-project-tags-2026-10-09"`

  - `"efs-2026-10-01"`

  - `"google-managed-data-controls-2026-09-01"`

  - `"mcp-client-2026-11-21"`

  - `"platform-efs-attestation-2026-11-05"`

  - `"resumption-2026-10-08"`

  - `"thinking-display-titles-2026-12-01"`

  - `"user-profiles-billing-2026-10-01"`

- `"anthropic-user-profile-id": optional string`

  The ID of the user profile that the message was recorded with (`uprof_...`). Send it for a message recorded with a user profile, and leave it out for a message recorded with none.

#### Returns

- `BetaComplianceReviewItem object`

  One stored item that the organization it belongs to can read for review.

  - `type: "compliance_review_item"`

    The object type, always `compliance_review_item`.

  - `actor: BetaComplianceReviewActor or null`

    For a message, who it is attributed to. Null when no sender was recorded. New types can appear, so accept a type that you don't know.

    - `BetaComplianceReviewUserActor object`

      A user: the signed-in user who sent the message, the user that the sending API key is linked to, or the creator of a key in a Claude Code Workspace.

      - `type: "user_actor"`

      - `email_address: string or null`

        The user's email address. Set only for a current member of an organization that the API key can read.

      - `user_id: string`

        The ID of the user (`user_...`).

    - `BetaComplianceReviewAPIActor object`

      An API key, when the message is attributed to no user or service account.

      - `type: "api_actor"`

      - `api_key_id: string`

        The ID of the API key (`apikey_...`).

    - `BetaComplianceReviewServiceAccountActor object`

      A service account.

      - `type: "service_account_actor"`

      - `service_account_id: string`

        The ID of the service account (`svac_...`).

    - `BetaComplianceReviewFederatedActor object`

      The cloud identity that sent the message through Claude Models on Google Cloud (Anthropic managed) or Claude Platform on AWS.

      - `type: "federated_actor"`

      - `provider: BetaComplianceReviewFederatedActorProvider`

        The cloud account that the identity called from. New types can appear, so accept a type that you don't know.

        - `BetaComplianceReviewAWSProvider object`

          An AWS account.

          - `type: "aws"`

          - `account_id: string`

            The ID of the AWS account.

          - `signed_principal: string`

            The ARN of the caller's IAM principal, which AWS signed.

        - `BetaComplianceReviewGCPProvider object`

          A Google Cloud project.

          - `type: "gcp"`

          - `project_number: string`

            The number of the Google Cloud project.

      - `subject: string`

        The identity, as its cloud names it. On AWS, the ARN of the caller's session, or of its IAM principal when there is none. The last part of a role session's ARN is the session name, which the caller may have chosen. AWS signed `provider.signed_principal`.

  - `content_expires_at: string`

    Read the item, and save any copy you need, by this time. The item can stop being readable sooner.

    format: date-time

  - `created_at: string`

    For a message, when Anthropic received the call.

    format: date-time

  - `details: BetaComplianceReviewItemDetails`

    What is particular to this kind of item. New types can appear, so accept a type that you don't know.

    - `BetaComplianceReviewMessageDetails object`

      A message sent to Claude.

      - `type: "message"`

      - `content: BetaComplianceReviewMessageContent or null`

        The stored request and response. Null when `content_unavailable_reason` is set. New types can appear, so accept a type that you don't know.

        - `BetaComplianceReviewCreateMessageContent object`

          A request to create a message, and its response.

          - `type: "create_message"`

          - `request: map[unknown]`

            The `POST /v1/messages` request body, without thinking blocks or unpublished fields. For a user's message from an Anthropic app, such as Claude Code, `system` is a placeholder.

          - `response: BetaMessage or null`

            The model's `Message`, without thinking blocks or unpublished fields. Null when no response was stored, for example because the client disconnected.

            - `type: "message"`

              Object type.

              For Messages, this is always `"message"`.

              default: message

            - `id: string`

              Unique object identifier.

              The format and length of IDs may change over time.

            - `container: BetaContainer or null`

              Information about the container used in this request.

              This will be non-null if a container tool (e.g. code execution) was used.

              - `id: string`

                Identifier for the container used in this request

              - `expires_at: string`

                The time at which the container will expire.

                format: date-time

              - `skills: array of BetaContainerSkill or null`

                Skills loaded in the container

                - `type: "anthropic" or "custom"`

                  Type of skill - either 'anthropic' (built-in) or 'custom' (user-defined)

                  - `"anthropic"`

                  - `"custom"`

                - `skill_id: string`

                  Skill ID

                  minLength: 1, maxLength: 64

                - `version: string`

                  The resolved version: a skill version ID for custom skills.

                  minLength: 1, maxLength: 64

            - `content: array of BetaContentBlock`

              Content generated by the model.

              This is an array of content blocks, each of which has a `type` that determines its shape.

              Example:

              ```json
              [{"type": "text", "text": "Hi, I'm Claude."}]
              ```

              If the request input `messages` ended with an `assistant` turn, then the response `content` will continue directly from that last turn. You can use this to constrain the model's output.

              For example, if the input `messages` were:

              ```json
              [
                {"role": "user", "content": "What's the Greek name for Sun? (A) Sol (B) Helios (C) Sun"},
                {"role": "assistant", "content": "The best answer is ("}
              ]
              ```

              Then the response `content` might be:

              ```json
              [{"type": "text", "text": "B)"}]
              ```

              - `BetaTextBlock object`

                - `type: "text"`

                  default: text

                - `citations: array of BetaTextCitation or null`

                  Citations supporting the text block.

                  The type of citation returned will depend on the type of document being cited. Citing a PDF results in `page_location`, plain text results in `char_location`, and content document results in `content_block_location`.

                  - `BetaCitationCharLocation object`

                    - `type: "char_location"`

                      default: char_location

                    - `cited_text: string`

                    - `document_index: number`

                      minimum: 0

                    - `document_title: string or null`

                    - `end_char_index: number`

                    - `file_id: string or null`

                    - `start_char_index: number`

                      minimum: 0

                  - `BetaCitationPageLocation object`

                    - `type: "page_location"`

                      default: page_location

                    - `cited_text: string`

                    - `document_index: number`

                      minimum: 0

                    - `document_title: string or null`

                    - `end_page_number: number`

                    - `file_id: string or null`

                    - `start_page_number: number`

                      minimum: 1

                  - `BetaCitationContentBlockLocation object`

                    - `type: "content_block_location"`

                      default: content_block_location

                    - `cited_text: string`

                      The full text of the cited block range, concatenated.

                      Always equals the contents of `content[start_block_index:end_block_index]` joined together. The text block is the minimal citable unit; this field is never a substring of a single block. Not counted toward output tokens, and not counted toward input tokens when sent back in subsequent turns.

                    - `document_index: number`

                      minimum: 0

                    - `document_title: string or null`

                    - `end_block_index: number`

                      Exclusive 0-based end index of the cited block range in the source's `content` array.

                      Always greater than `start_block_index`; a single-block citation has `end_block_index = start_block_index + 1`.

                    - `file_id: string or null`

                    - `start_block_index: number`

                      0-based index of the first cited block in the source's `content` array.

                      minimum: 0

                  - `BetaCitationsWebSearchResultLocation object`

                    - `type: "web_search_result_location"`

                      default: web_search_result_location

                    - `cited_text: string`

                    - `encrypted_index: string`

                    - `title: string or null`

                      maxLength: 512

                    - `url: string`

                  - `BetaCitationSearchResultLocation object`

                    - `type: "search_result_location"`

                      default: search_result_location

                    - `cited_text: string`

                      The full text of the cited block range, concatenated.

                      Always equals the contents of `content[start_block_index:end_block_index]` joined together. The text block is the minimal citable unit; this field is never a substring of a single block. Not counted toward output tokens, and not counted toward input tokens when sent back in subsequent turns.

                    - `end_block_index: number`

                      Exclusive 0-based end index of the cited block range in the source's `content` array.

                      Always greater than `start_block_index`; a single-block citation has `end_block_index = start_block_index + 1`.

                    - `search_result_index: number`

                      0-based index of the cited search result among all `search_result` content blocks in the request, in the order they appear across messages and tool results.

                      Counted separately from `document_index`; server-side web search results are not included in this count.

                      minimum: 0

                    - `source: string`

                    - `start_block_index: number`

                      0-based index of the first cited block in the source's `content` array.

                      minimum: 0

                    - `title: string or null`

                - `text: string`

              - `BetaThinkingBlock object`

                - `type: "thinking"`

                  default: thinking

                - `signature: string`

                  A value used to verify that this thinking block was generated by Claude when it is passed back to the API.

                  This is an opaque field and should not be interpreted or parsed. When passing thinking blocks back to the API (required when using tools with extended thinking), pass them back exactly as received, with this field intact.

                  See [extended thinking](https://platform.claude.com/docs/en/build-with-claude/extended-thinking?sdk=http) for details.

                - `thinking: string`

                  The text of Claude's thinking process for this block.

              - `BetaRedactedThinkingBlock object`

                - `type: "redacted_thinking"`

                  default: redacted_thinking

                - `data: string`

                  The contents of this redacted thinking block, returned when portions of the model's thinking were safety-redacted. This field is opaque and encrypted, with no readable content.

                  Pass `redacted_thinking` blocks back to the API unchanged when continuing a multi-turn conversation.

                  See [extended thinking](https://platform.claude.com/docs/en/build-with-claude/extended-thinking?sdk=http#redacted-thinking-blocks) for details.

              - `BetaToolUseBlock object`

                - `type: "tool_use"`

                  default: tool_use

                - `id: string`

                  pattern: ^[a-zA-Z0-9_-]+$

                - `input: map[unknown]`

                - `name: string`

                  minLength: 1

                - `caller: optional BetaDirectCaller or BetaServerToolCaller or BetaServerToolCaller20260120`

                  - `BetaDirectCaller object`

                    Tool invocation directly from the model.

                    - `type: "direct"`

                  - `BetaServerToolCaller object`

                    Tool invocation generated by a server-side tool.

                    - `type: "code_execution_20250825"`

                    - `tool_id: string`

                      pattern: ^srvtoolu_[a-zA-Z0-9_]+$

                  - `BetaServerToolCaller20260120 object`

                    - `type: "code_execution_20260120"`

                    - `tool_id: string`

                      pattern: ^srvtoolu_[a-zA-Z0-9_]+$

                - `toolset_name: optional string or null`

                  For a toolset member tool_use, the toolset family.

                  minLength: 1, maxLength: 64, pattern: ^[a-zA-Z0-9_-]+$

              - `BetaServerToolUseBlock object`

                - `type: "server_tool_use"`

                  default: server_tool_use

                - `id: string`

                  pattern: ^srvtoolu_[a-zA-Z0-9_]+$

                - `input: map[unknown]`

                - `name: "advisor" or "web_search" or "web_fetch" or 5 more`

                  - `"advisor"`

                  - `"web_search"`

                  - `"web_fetch"`

                  - `"code_execution"`

                  - `"bash_code_execution"`

                  - `"text_editor_code_execution"`

                  - `"tool_search_tool_regex"`

                  - `"tool_search_tool_bm25"`

                - `caller: optional BetaDirectCaller or BetaServerToolCaller or BetaServerToolCaller20260120`

                  - `BetaDirectCaller object`

                    Tool invocation directly from the model.

                  - `BetaServerToolCaller object`

                    Tool invocation generated by a server-side tool.

                  - `BetaServerToolCaller20260120 object`

              - `BetaWebSearchToolResultBlock object`

                - `type: "web_search_tool_result"`

                  default: web_search_tool_result

                - `content: BetaWebSearchToolResultBlockContent`

                  - `BetaWebSearchToolResultErrorObject object`

                    - `type: "web_search_tool_result_error"`

                      default: web_search_tool_result_error

                    - `error_code: BetaWebSearchToolResultErrorCode`

                      - `"invalid_tool_input"`

                      - `"unavailable"`

                      - `"max_uses_exceeded"`

                      - `"too_many_requests"`

                      - `"query_too_long"`

                      - `"request_too_large"`

                  - `array of BetaWebSearchResultBlock`

                    - `type: "web_search_result"`

                      default: web_search_result

                    - `encrypted_content: string`

                    - `page_age: string or null`

                    - `title: string`

                    - `url: string`

                - `tool_use_id: string`

                  pattern: ^srvtoolu_[a-zA-Z0-9_]+$

                - `caller: optional BetaDirectCaller or BetaServerToolCaller or BetaServerToolCaller20260120`

                  - `BetaDirectCaller object`

                    Tool invocation directly from the model.

                  - `BetaServerToolCaller object`

                    Tool invocation generated by a server-side tool.

                  - `BetaServerToolCaller20260120 object`

              - `BetaWebFetchToolResultBlock object`

                - `type: "web_fetch_tool_result"`

                  default: web_fetch_tool_result

                - `content: BetaWebFetchToolResultErrorBlock or BetaWebFetchBlock`

                  - `BetaWebFetchToolResultErrorBlock object`

                    - `type: "web_fetch_tool_result_error"`

                      default: web_fetch_tool_result_error

                    - `error_code: BetaWebFetchToolResultErrorCode`

                      - `"invalid_tool_input"`

                      - `"url_too_long"`

                      - `"url_not_allowed"`

                      - `"url_not_in_prior_context"`

                      - `"url_not_accessible"`

                      - `"unsupported_content_type"`

                      - `"too_many_requests"`

                      - `"max_uses_exceeded"`

                      - `"unavailable"`

                      - `"content_too_large"`

                  - `BetaWebFetchBlock object`

                    - `type: "web_fetch_result"`

                      default: web_fetch_result

                    - `content: BetaDocumentBlock`

                      - `type: "document"`

                        default: document

                      - `citations: BetaCitationConfig or null`

                        Citation configuration for the document

                        - `enabled: boolean`

                          default: false

                      - `source: BetaBase64PDFSource or BetaPlainTextSource`

                        - `BetaBase64PDFSource object`

                          - `type: "base64"`

                          - `data: string`

                            format: byte

                          - `media_type: "application/pdf"`

                        - `BetaPlainTextSource object`

                          - `type: "text"`

                          - `data: string`

                          - `media_type: "text/plain"`

                      - `title: string or null`

                        The title of the document

                    - `retrieved_at: string or null`

                      ISO 8601 timestamp when the content was retrieved

                    - `url: string`

                      Fetched content URL

                - `tool_use_id: string`

                  pattern: ^srvtoolu_[a-zA-Z0-9_]+$

                - `caller: optional BetaDirectCaller or BetaServerToolCaller or BetaServerToolCaller20260120`

                  - `BetaDirectCaller object`

                    Tool invocation directly from the model.

                  - `BetaServerToolCaller object`

                    Tool invocation generated by a server-side tool.

                  - `BetaServerToolCaller20260120 object`

              - `BetaAdvisorToolResultBlock object`

                - `type: "advisor_tool_result"`

                  default: advisor_tool_result

                - `content: BetaAdvisorToolResultErrorObject or BetaAdvisorResultBlock or BetaAdvisorRedactedResultBlock`

                  - `BetaAdvisorToolResultErrorObject object`

                    - `type: "advisor_tool_result_error"`

                      default: advisor_tool_result_error

                    - `error_code: "max_uses_exceeded" or "prompt_too_long" or "too_many_requests" or 4 more`

                      - `"max_uses_exceeded"`

                      - `"prompt_too_long"`

                      - `"too_many_requests"`

                      - `"overloaded"`

                      - `"unavailable"`

                      - `"execution_time_exceeded"`

                      - `"model_not_found"`

                  - `BetaAdvisorResultBlock object`

                    - `type: "advisor_result"`

                      default: advisor_result

                    - `stop_reason: string or null`

                      The advisor sub-inference's stop reason (same values as the top-level message `stop_reason`). `max_tokens` indicates the advisor's output was truncated at the tool's `max_tokens` value or the advisor model's policy cap.

                    - `text: string`

                  - `BetaAdvisorRedactedResultBlock object`

                    - `type: "advisor_redacted_result"`

                      default: advisor_redacted_result

                    - `encrypted_content: string`

                      Opaque blob containing the advisor's output. Round-trip verbatim; do not inspect or modify.

                    - `stop_reason: string or null`

                      The advisor sub-inference's stop reason (same values as the top-level message `stop_reason`).

                - `tool_use_id: string`

                  pattern: ^srvtoolu_[a-zA-Z0-9_]+$

              - `BetaCodeExecutionToolResultBlock object`

                - `type: "code_execution_tool_result"`

                  default: code_execution_tool_result

                - `content: BetaCodeExecutionToolResultBlockContent`

                  - `BetaCodeExecutionToolResultErrorObject object`

                    - `type: "code_execution_tool_result_error"`

                      default: code_execution_tool_result_error

                    - `error_code: BetaCodeExecutionToolResultErrorCode`

                      - `"invalid_tool_input"`

                      - `"unavailable"`

                      - `"too_many_requests"`

                      - `"execution_time_exceeded"`

                  - `BetaCodeExecutionResultBlock object`

                    - `type: "code_execution_result"`

                      default: code_execution_result

                    - `content: array of BetaCodeExecutionOutputBlock`

                      - `type: "code_execution_output"`

                        default: code_execution_output

                      - `file_id: string`

                    - `return_code: number`

                    - `stderr: string`

                    - `stdout: string`

                  - `BetaEncryptedCodeExecutionResultBlock object`

                    The output and exit code of Python code that Claude ran with the code execution tool, with standard output in encrypted form.

                    The API returns this block in place of `code_execution_result` when the code called the web search tool.

                    See the [programmatic tool calling guide](https://platform.claude.com/docs/en/agents-and-tools/tool-use/programmatic-tool-calling?sdk=http) to learn more about programmatic tool calling.

                    - `type: "encrypted_code_execution_result"`

                      default: encrypted_code_execution_result

                    - `content: array of BetaCodeExecutionOutputBlock`

                      - `type: "code_execution_output"`

                        default: code_execution_output

                      - `file_id: string`

                    - `encrypted_stdout: string`

                    - `return_code: number`

                    - `stderr: string`

                - `tool_use_id: string`

                  pattern: ^srvtoolu_[a-zA-Z0-9_]+$

              - `BetaBashCodeExecutionToolResultBlock object`

                - `type: "bash_code_execution_tool_result"`

                  default: bash_code_execution_tool_result

                - `content: BetaBashCodeExecutionToolResultErrorObject or BetaBashCodeExecutionResultBlock`

                  - `BetaBashCodeExecutionToolResultErrorObject object`

                    - `type: "bash_code_execution_tool_result_error"`

                      default: bash_code_execution_tool_result_error

                    - `error_code: "invalid_tool_input" or "unavailable" or "too_many_requests" or 2 more`

                      - `"invalid_tool_input"`

                      - `"unavailable"`

                      - `"too_many_requests"`

                      - `"execution_time_exceeded"`

                      - `"output_file_too_large"`

                  - `BetaBashCodeExecutionResultBlock object`

                    - `type: "bash_code_execution_result"`

                      default: bash_code_execution_result

                    - `content: array of BetaBashCodeExecutionOutputBlock`

                      - `type: "bash_code_execution_output"`

                        default: bash_code_execution_output

                      - `file_id: string`

                    - `return_code: number`

                    - `stderr: string`

                    - `stdout: string`

                - `tool_use_id: string`

                  pattern: ^srvtoolu_[a-zA-Z0-9_]+$

              - `BetaTextEditorCodeExecutionToolResultBlock object`

                - `type: "text_editor_code_execution_tool_result"`

                  default: text_editor_code_execution_tool_result

                - `content: BetaTextEditorCodeExecutionToolResultErrorObject or BetaTextEditorCodeExecutionViewResultBlock or BetaTextEditorCodeExecutionCreateResultBlock or BetaTextEditorCodeExecutionStrReplaceResultBlock`

                  - `BetaTextEditorCodeExecutionToolResultErrorObject object`

                    - `type: "text_editor_code_execution_tool_result_error"`

                      default: text_editor_code_execution_tool_result_error

                    - `error_code: "invalid_tool_input" or "unavailable" or "too_many_requests" or 2 more`

                      - `"invalid_tool_input"`

                      - `"unavailable"`

                      - `"too_many_requests"`

                      - `"execution_time_exceeded"`

                      - `"file_not_found"`

                    - `error_message: string or null`

                  - `BetaTextEditorCodeExecutionViewResultBlock object`

                    - `type: "text_editor_code_execution_view_result"`

                      default: text_editor_code_execution_view_result

                    - `content: string`

                    - `file_type: "text" or "image" or "pdf"`

                      - `"text"`

                      - `"image"`

                      - `"pdf"`

                    - `num_lines: number or null`

                    - `start_line: number or null`

                    - `total_lines: number or null`

                  - `BetaTextEditorCodeExecutionCreateResultBlock object`

                    - `type: "text_editor_code_execution_create_result"`

                      default: text_editor_code_execution_create_result

                    - `is_file_update: boolean`

                  - `BetaTextEditorCodeExecutionStrReplaceResultBlock object`

                    - `type: "text_editor_code_execution_str_replace_result"`

                      default: text_editor_code_execution_str_replace_result

                    - `lines: array of string or null`

                    - `new_lines: number or null`

                    - `new_start: number or null`

                    - `old_lines: number or null`

                    - `old_start: number or null`

                - `tool_use_id: string`

                  pattern: ^srvtoolu_[a-zA-Z0-9_]+$

              - `BetaToolSearchToolResultBlock object`

                - `type: "tool_search_tool_result"`

                  default: tool_search_tool_result

                - `content: BetaToolSearchToolResultErrorObject or BetaToolSearchToolSearchResultBlock`

                  - `BetaToolSearchToolResultErrorObject object`

                    - `type: "tool_search_tool_result_error"`

                      default: tool_search_tool_result_error

                    - `error_code: "invalid_tool_input" or "unavailable" or "too_many_requests" or "execution_time_exceeded"`

                      - `"invalid_tool_input"`

                      - `"unavailable"`

                      - `"too_many_requests"`

                      - `"execution_time_exceeded"`

                    - `error_message: string or null`

                  - `BetaToolSearchToolSearchResultBlock object`

                    - `type: "tool_search_tool_search_result"`

                      default: tool_search_tool_search_result

                    - `tool_references: array of BetaToolReferenceBlock`

                      - `type: "tool_reference"`

                        default: tool_reference

                      - `tool_name: string`

                        minLength: 1, maxLength: 256, pattern: ^[a-zA-Z0-9_-]{1,256}$

                - `tool_use_id: string`

                  pattern: ^srvtoolu_[a-zA-Z0-9_]+$

              - `BetaMCPToolUseBlock object`

                - `type: "mcp_tool_use"`

                  default: mcp_tool_use

                - `id: string`

                  pattern: ^[a-zA-Z0-9_-]+$

                - `input: map[unknown]`

                - `name: string`

                  The name of the MCP tool

                - `server_name: string`

                  The name of the MCP server

              - `BetaMCPToolResultBlock object`

                - `type: "mcp_tool_result"`

                  default: mcp_tool_result

                - `content: string or array of BetaMCPToolResultContent`

                  - `string`

                  - `BetaMCPToolResultBlockContent = array of BetaMCPToolResultContent`

                    - `BetaTextBlock object`

                    - `BetaMCPToolResultImageBlock object`

                      An image that an MCP tool returned. A `text` block takes the place of an image that is left out.

                      - `type: "image"`

                        default: image

                      - `source: BetaBase64ImageSource`

                        The image's media type and base64 data.

                        - `BetaBase64ImageSource object`

                          - `type: "base64"`

                          - `data: string`

                            format: byte

                          - `media_type: "image/jpeg" or "image/png" or "image/gif" or "image/webp"`

                            - `"image/jpeg"`

                            - `"image/png"`

                            - `"image/gif"`

                            - `"image/webp"`

                - `is_error: boolean`

                  default: false

                - `tool_use_id: string`

                  pattern: ^[a-zA-Z0-9_-]+$

              - `BetaContainerUploadBlock object`

                Response model for a file uploaded to the container.

                - `type: "container_upload"`

                  default: container_upload

                - `file_id: string`

              - `BetaCompactionBlock object`

                A summary that stands in for the messages it summarizes.

                A block that carries a `signature` (the compact-2026-09-04 beta) never has
                null content. A block without a `signature` has null content when no
                summary was produced. A block with null content can be sent back as
                returned, and the server ignores it.

                - `type: "compaction"`

                  default: compaction

                - `content: string or null`

                  The summary text, or null when no summary was produced. Never null on a block that carries a `signature`.

                - `encrypted_content: string or null`

                  Opaque metadata from prior compaction, to be round-tripped verbatim

                - `signature: optional string or null`

                  Signature over the summary, to be sent back with the block verbatim

                - `tool_changes: optional array of BetaResponseToolAdditionBlock or BetaResponseToolRemovalBlock or null`

                  Under compact-2026-09-04, the `tool_addition` and `tool_removal` blocks that take the request's `tools` to the tool set in effect when the summarized messages end. Absent, never `[]`, when those messages held no tool block or the server did not record the changes. The request's `tools` then apply after the summary, and a caller that still needs the changes sends them itself in a `role: "system"` message after the block. Send the block back unchanged. `null` and `[]` sent back mean absent.

                  - `BetaResponseToolAdditionBlock object`

                    An entry of a `compaction` block's `tool_changes`: a tool the
                    compacted range made available, as a reference to a `tools` entry or
                    MCP toolset, or as the tool definition in effect at the end of the
                    range, by value. Send it back unchanged.

                    - `type: "tool_addition"`

                      default: tool_addition

                    - `tool: BetaResponseToolChangeToolReference or BetaResponseToolChangeMCPToolReference or BetaResponseToolChangeMCPToolsetReference or BetaToolChangeToolDefinition`

                      The tool made available: a reference to a `tools` entry or MCP toolset, or a `tool_definition` carrying the definition by value.

                      - `BetaResponseToolChangeToolReference object`

                        Reference to a single tool, by the name the model uses to call it, as
                        a `compaction` block's `tool_changes` entry reports it: a tool
                        declared in `tools` or defined by an earlier `tool_addition` block.
                        Send it back unchanged with the block.

                        - `type: "tool_reference"`

                          default: tool_reference

                        - `name: string`

                      - `BetaResponseToolChangeMCPToolReference object`

                        Reference to a single MCP tool, by its server and its name on that
                        server, as a `compaction` block's `tool_changes` entry reports it.
                        Send it back unchanged with the block.

                        - `type: "mcp_tool_reference"`

                          default: mcp_tool_reference

                        - `name: string`

                        - `server_name: string`

                      - `BetaResponseToolChangeMCPToolsetReference object`

                        Reference to every tool in the named MCP server's toolset, as a
                        `compaction` block's `tool_changes` entry reports it. Send it back
                        unchanged with the block.

                        - `type: "mcp_toolset_reference"`

                          default: mcp_toolset_reference

                        - `server_name: string`

                      - `BetaToolChangeToolDefinition object`

                        A tool defined by value, as a `compaction` block's `tool_changes` entry
                        reports it: `definition` is the tool's definition as it was sent, in the
                        form of a `tools` entry, without `cache_control`. Send it back unchanged
                        with the block.

                        - `type: "tool_definition"`

                          default: tool_definition

                        - `definition: BetaResponseToolUnion`

                          - `BetaResponseTool object`

                            A custom tool definition, as sent.

                            - `type: optional "custom" or null`

                            - `input_schema: BetaResponseToolInputSchema`

                              [JSON schema](https://json-schema.org/draft/2020-12) for this tool's input.

                              This defines the shape of the `input` that your tool accepts and that the model will produce.

                              - `type: "object"`

                              - `properties: optional map[unknown] or null`

                              - `required: optional array of string or null`

                            - `name: string`

                              Name of the tool.

                              This is how the tool will be called by the model and in `tool_use` blocks.

                              minLength: 1, maxLength: 128, pattern: ^[a-zA-Z0-9_-]{1,128}$

                            - `allowed_callers: optional array of "direct" or "code_execution_20250825" or "code_execution_20260120" or "code_execution_20260521"`

                              - `"direct"`

                              - `"code_execution_20250825"`

                              - `"code_execution_20260120"`

                              - `"code_execution_20260521"`

                            - `defer_loading: optional boolean`

                              If true, tool will not be included in initial system prompt. Only loaded when returned via tool_reference from tool search.

                            - `description: optional string`

                              Description of what this tool does.

                              Tool descriptions should be as detailed as possible. The more information that the model has about what the tool is and how to use it, the better it will perform. You can use natural language descriptions to reinforce important aspects of the tool input JSON schema.

                            - `eager_input_streaming: optional boolean or null`

                              Enable eager input streaming for this tool. When true, tool input parameters will be streamed incrementally as they are generated, and types will be inferred on-the-fly rather than buffering the full JSON output. When false, streaming is disabled for this tool even if the fine-grained-tool-streaming beta is active. When null (default), uses the default behavior based on beta headers.

                            - `input_examples: optional array of map[unknown]`

                            - `strict: optional boolean`

                              When true, guarantees schema validation on tool names and inputs

                          - `BetaToolBash20241022 object`

                            - `type: "bash_20241022"`

                            - `name: "bash"`

                              Name of the tool.

                              This is how the tool will be called by the model and in `tool_use` blocks.

                            - `allowed_callers: optional array of "direct" or "code_execution_20250825" or "code_execution_20260120" or "code_execution_20260521"`

                              - `"direct"`

                              - `"code_execution_20250825"`

                              - `"code_execution_20260120"`

                              - `"code_execution_20260521"`

                            - `cache_control: optional BetaCacheControlEphemeral or null`

                              Create a cache control breakpoint at this content block.

                              - `type: "ephemeral"`

                              - `ttl: optional "5m" or "1h"`

                                The time-to-live for the cache control breakpoint.

                                This may be one the following values:

                                - `5m`: 5 minutes
                                - `1h`: 1 hour

                                Defaults to `5m`. See [prompt caching pricing](https://platform.claude.com/docs/en/build-with-claude/prompt-caching?sdk=http) for details.

                                - `"5m"`

                                - `"1h"`

                            - `defer_loading: optional boolean`

                              If true, tool will not be included in initial system prompt. Only loaded when returned via tool_reference from tool search.

                            - `input_examples: optional array of map[unknown]`

                            - `strict: optional boolean`

                              When true, guarantees schema validation on tool names and inputs

                          - `BetaToolBash20250124 object`

                            - `type: "bash_20250124"`

                            - `name: "bash"`

                              Name of the tool.

                              This is how the tool will be called by the model and in `tool_use` blocks.

                            - `allowed_callers: optional array of "direct" or "code_execution_20250825" or "code_execution_20260120" or "code_execution_20260521"`

                              - `"direct"`

                              - `"code_execution_20250825"`

                              - `"code_execution_20260120"`

                              - `"code_execution_20260521"`

                            - `cache_control: optional BetaCacheControlEphemeral or null`

                              Create a cache control breakpoint at this content block.

                            - `defer_loading: optional boolean`

                              If true, tool will not be included in initial system prompt. Only loaded when returned via tool_reference from tool search.

                            - `input_examples: optional array of map[unknown]`

                            - `strict: optional boolean`

                              When true, guarantees schema validation on tool names and inputs

                          - `BetaCodeExecutionTool20250522 object`

                            - `type: "code_execution_20250522"`

                            - `name: "code_execution"`

                              Name of the tool.

                              This is how the tool will be called by the model and in `tool_use` blocks.

                            - `allowed_callers: optional array of "direct" or "code_execution_20250825" or "code_execution_20260120" or "code_execution_20260521"`

                              - `"direct"`

                              - `"code_execution_20250825"`

                              - `"code_execution_20260120"`

                              - `"code_execution_20260521"`

                            - `cache_control: optional BetaCacheControlEphemeral or null`

                              Create a cache control breakpoint at this content block.

                            - `defer_loading: optional boolean`

                              If true, tool will not be included in initial system prompt. Only loaded when returned via tool_reference from tool search.

                            - `strict: optional boolean`

                              When true, guarantees schema validation on tool names and inputs

                          - `BetaCodeExecutionTool20250825 object`

                            - `type: "code_execution_20250825"`

                            - `name: "code_execution"`

                              Name of the tool.

                              This is how the tool will be called by the model and in `tool_use` blocks.

                            - `allowed_callers: optional array of "direct" or "code_execution_20250825" or "code_execution_20260120" or "code_execution_20260521"`

                              - `"direct"`

                              - `"code_execution_20250825"`

                              - `"code_execution_20260120"`

                              - `"code_execution_20260521"`

                            - `cache_control: optional BetaCacheControlEphemeral or null`

                              Create a cache control breakpoint at this content block.

                            - `defer_loading: optional boolean`

                              If true, tool will not be included in initial system prompt. Only loaded when returned via tool_reference from tool search.

                            - `strict: optional boolean`

                              When true, guarantees schema validation on tool names and inputs

                          - `BetaCodeExecutionTool20260120 object`

                            A `tools` entry for the code execution tool, version `code_execution_20260120`. It adds REPL state persistence to version `code_execution_20250825`.

                            REPL state persistence applies with programmatic tool calling. With it, the Python interpreter state, such as variable bindings, persists across requests that reuse the container.

                            See the [code execution tool guide](https://platform.claude.com/docs/en/agents-and-tools/tool-use/code-execution-tool?sdk=http#tool-versions) to learn what each tool version adds.

                            - `type: "code_execution_20260120"`

                            - `name: "code_execution"`

                              Name of the tool.

                              This is how the tool will be called by the model and in `tool_use` blocks.

                            - `allowed_callers: optional array of "direct" or "code_execution_20250825" or "code_execution_20260120" or "code_execution_20260521"`

                              - `"direct"`

                              - `"code_execution_20250825"`

                              - `"code_execution_20260120"`

                              - `"code_execution_20260521"`

                            - `cache_control: optional BetaCacheControlEphemeral or null`

                              Create a cache control breakpoint at this content block.

                            - `defer_loading: optional boolean`

                              If true, tool will not be included in initial system prompt. Only loaded when returned via tool_reference from tool search.

                            - `strict: optional boolean`

                              When true, guarantees schema validation on tool names and inputs

                          - `BetaCodeExecutionTool20260521 object`

                            Code execution tool with REPL state persistence.

                            - `type: "code_execution_20260521"`

                            - `name: "code_execution"`

                              Name of the tool.

                              This is how the tool will be called by the model and in `tool_use` blocks.

                            - `allowed_callers: optional array of "direct" or "code_execution_20250825" or "code_execution_20260120" or "code_execution_20260521"`

                              - `"direct"`

                              - `"code_execution_20250825"`

                              - `"code_execution_20260120"`

                              - `"code_execution_20260521"`

                            - `cache_control: optional BetaCacheControlEphemeral or null`

                              Create a cache control breakpoint at this content block.

                            - `defer_loading: optional boolean`

                              If true, tool will not be included in initial system prompt. Only loaded when returned via tool_reference from tool search.

                            - `strict: optional boolean`

                              When true, guarantees schema validation on tool names and inputs

                          - `BetaBrowserToolset20260801 object`

                            The browser toolset: a single `tools[]` entry (carrying no
                            `name`) that declares the browser tool family. The model is served
                            the family's tool with any members disabled via `configs` removed
                            from its schema.

                            - `type: "browser_toolset_20260801"`

                            - `cache_control: optional BetaCacheControlEphemeral or null`

                              Create a cache control breakpoint at this content block.

                            - `configs: optional BetaBrowserToolsetConfigs or null`

                              Sparse per-member overrides, keyed by member name. Absent, null, and {} are equivalent; a member's defaults apply wherever its key is absent.

                              - `type: optional BetaBrowserTypeConfig or null`

                                `type`'s config overrides.

                                - `defer_loading: optional boolean or null`

                                  Defer loading for this member. Must resolve to the same value on every enabled member of the toolset.

                                - `enabled: optional boolean or null`

                                  Whether this member is offered to the model. Default is per member, per the toolset's documentation. A member whose enabled resolves false is withheld from the served schema.

                              - `close_tab: optional BetaBrowserCloseTabConfig or null`

                                `close_tab`'s config overrides.

                                - `defer_loading: optional boolean or null`

                                  Defer loading for this member. Must resolve to the same value on every enabled member of the toolset.

                                - `enabled: optional boolean or null`

                                  Whether this member is offered to the model. Default is per member, per the toolset's documentation. A member whose enabled resolves false is withheld from the served schema.

                              - `double_click: optional BetaBrowserDoubleClickConfig or null`

                                `double_click`'s config overrides.

                                - `defer_loading: optional boolean or null`

                                  Defer loading for this member. Must resolve to the same value on every enabled member of the toolset.

                                - `enabled: optional boolean or null`

                                  Whether this member is offered to the model. Default is per member, per the toolset's documentation. A member whose enabled resolves false is withheld from the served schema.

                              - `file_upload: optional BetaBrowserFileUploadConfig or null`

                                `file_upload`'s config overrides.

                                - `defer_loading: optional boolean or null`

                                  Defer loading for this member. Must resolve to the same value on every enabled member of the toolset.

                                - `enabled: optional boolean or null`

                                  Whether this member is offered to the model. Default is per member, per the toolset's documentation. A member whose enabled resolves false is withheld from the served schema.

                              - `find: optional BetaBrowserFindConfig or null`

                                `find`'s config overrides.

                                - `defer_loading: optional boolean or null`

                                  Defer loading for this member. Must resolve to the same value on every enabled member of the toolset.

                                - `enabled: optional boolean or null`

                                  Whether this member is offered to the model. Default is per member, per the toolset's documentation. A member whose enabled resolves false is withheld from the served schema.

                              - `form_input: optional BetaBrowserFormInputConfig or null`

                                `form_input`'s config overrides.

                                - `defer_loading: optional boolean or null`

                                  Defer loading for this member. Must resolve to the same value on every enabled member of the toolset.

                                - `enabled: optional boolean or null`

                                  Whether this member is offered to the model. Default is per member, per the toolset's documentation. A member whose enabled resolves false is withheld from the served schema.

                              - `get_page_text: optional BetaBrowserGetPageTextConfig or null`

                                `get_page_text`'s config overrides.

                                - `defer_loading: optional boolean or null`

                                  Defer loading for this member. Must resolve to the same value on every enabled member of the toolset.

                                - `enabled: optional boolean or null`

                                  Whether this member is offered to the model. Default is per member, per the toolset's documentation. A member whose enabled resolves false is withheld from the served schema.

                              - `hold_key: optional BetaBrowserHoldKeyConfig or null`

                                `hold_key`'s config overrides.

                                - `defer_loading: optional boolean or null`

                                  Defer loading for this member. Must resolve to the same value on every enabled member of the toolset.

                                - `enabled: optional boolean or null`

                                  Whether this member is offered to the model. Default is per member, per the toolset's documentation. A member whose enabled resolves false is withheld from the served schema.

                              - `hover: optional BetaBrowserHoverConfig or null`

                                `hover`'s config overrides.

                                - `defer_loading: optional boolean or null`

                                  Defer loading for this member. Must resolve to the same value on every enabled member of the toolset.

                                - `enabled: optional boolean or null`

                                  Whether this member is offered to the model. Default is per member, per the toolset's documentation. A member whose enabled resolves false is withheld from the served schema.

                              - `javascript_exec: optional BetaBrowserJavaScriptExecConfig or null`

                                `javascript_exec`'s config overrides.

                                - `defer_loading: optional boolean or null`

                                  Defer loading for this member. Must resolve to the same value on every enabled member of the toolset.

                                - `enabled: optional boolean or null`

                                  Whether this member is offered to the model. Default is per member, per the toolset's documentation. A member whose enabled resolves false is withheld from the served schema.

                              - `key: optional BetaBrowserKeyConfig or null`

                                `key`'s config overrides.

                                - `defer_loading: optional boolean or null`

                                  Defer loading for this member. Must resolve to the same value on every enabled member of the toolset.

                                - `enabled: optional boolean or null`

                                  Whether this member is offered to the model. Default is per member, per the toolset's documentation. A member whose enabled resolves false is withheld from the served schema.

                              - `left_click: optional BetaBrowserLeftClickConfig or null`

                                `left_click`'s config overrides.

                                - `defer_loading: optional boolean or null`

                                  Defer loading for this member. Must resolve to the same value on every enabled member of the toolset.

                                - `enabled: optional boolean or null`

                                  Whether this member is offered to the model. Default is per member, per the toolset's documentation. A member whose enabled resolves false is withheld from the served schema.

                              - `left_click_drag: optional BetaBrowserLeftClickDragConfig or null`

                                `left_click_drag`'s config overrides.

                                - `defer_loading: optional boolean or null`

                                  Defer loading for this member. Must resolve to the same value on every enabled member of the toolset.

                                - `enabled: optional boolean or null`

                                  Whether this member is offered to the model. Default is per member, per the toolset's documentation. A member whose enabled resolves false is withheld from the served schema.

                              - `left_mouse_down: optional BetaBrowserLeftMouseDownConfig or null`

                                `left_mouse_down`'s config overrides.

                                - `defer_loading: optional boolean or null`

                                  Defer loading for this member. Must resolve to the same value on every enabled member of the toolset.

                                - `enabled: optional boolean or null`

                                  Whether this member is offered to the model. Default is per member, per the toolset's documentation. A member whose enabled resolves false is withheld from the served schema.

                              - `left_mouse_up: optional BetaBrowserLeftMouseUpConfig or null`

                                `left_mouse_up`'s config overrides.

                                - `defer_loading: optional boolean or null`

                                  Defer loading for this member. Must resolve to the same value on every enabled member of the toolset.

                                - `enabled: optional boolean or null`

                                  Whether this member is offered to the model. Default is per member, per the toolset's documentation. A member whose enabled resolves false is withheld from the served schema.

                              - `list_tabs: optional BetaBrowserListTabsConfig or null`

                                `list_tabs`'s config overrides.

                                - `defer_loading: optional boolean or null`

                                  Defer loading for this member. Must resolve to the same value on every enabled member of the toolset.

                                - `enabled: optional boolean or null`

                                  Whether this member is offered to the model. Default is per member, per the toolset's documentation. A member whose enabled resolves false is withheld from the served schema.

                              - `middle_click: optional BetaBrowserMiddleClickConfig or null`

                                `middle_click`'s config overrides.

                                - `defer_loading: optional boolean or null`

                                  Defer loading for this member. Must resolve to the same value on every enabled member of the toolset.

                                - `enabled: optional boolean or null`

                                  Whether this member is offered to the model. Default is per member, per the toolset's documentation. A member whose enabled resolves false is withheld from the served schema.

                              - `mouse_move: optional BetaBrowserMouseMoveConfig or null`

                                `mouse_move`'s config overrides.

                                - `defer_loading: optional boolean or null`

                                  Defer loading for this member. Must resolve to the same value on every enabled member of the toolset.

                                - `enabled: optional boolean or null`

                                  Whether this member is offered to the model. Default is per member, per the toolset's documentation. A member whose enabled resolves false is withheld from the served schema.

                              - `navigate: optional BetaBrowserNavigateConfig or null`

                                `navigate`'s config overrides.

                                - `defer_loading: optional boolean or null`

                                  Defer loading for this member. Must resolve to the same value on every enabled member of the toolset.

                                - `enabled: optional boolean or null`

                                  Whether this member is offered to the model. Default is per member, per the toolset's documentation. A member whose enabled resolves false is withheld from the served schema.

                              - `new_tab: optional BetaBrowserNewTabConfig or null`

                                `new_tab`'s config overrides.

                                - `defer_loading: optional boolean or null`

                                  Defer loading for this member. Must resolve to the same value on every enabled member of the toolset.

                                - `enabled: optional boolean or null`

                                  Whether this member is offered to the model. Default is per member, per the toolset's documentation. A member whose enabled resolves false is withheld from the served schema.

                              - `read_console: optional BetaBrowserReadConsoleConfig or null`

                                `read_console`'s config overrides.

                                - `defer_loading: optional boolean or null`

                                  Defer loading for this member. Must resolve to the same value on every enabled member of the toolset.

                                - `enabled: optional boolean or null`

                                  Whether this member is offered to the model. Default is per member, per the toolset's documentation. A member whose enabled resolves false is withheld from the served schema.

                              - `read_network: optional BetaBrowserReadNetworkConfig or null`

                                `read_network`'s config overrides.

                                - `defer_loading: optional boolean or null`

                                  Defer loading for this member. Must resolve to the same value on every enabled member of the toolset.

                                - `enabled: optional boolean or null`

                                  Whether this member is offered to the model. Default is per member, per the toolset's documentation. A member whose enabled resolves false is withheld from the served schema.

                              - `read_page: optional BetaBrowserReadPageConfig or null`

                                `read_page`'s config overrides.

                                - `defer_loading: optional boolean or null`

                                  Defer loading for this member. Must resolve to the same value on every enabled member of the toolset.

                                - `enabled: optional boolean or null`

                                  Whether this member is offered to the model. Default is per member, per the toolset's documentation. A member whose enabled resolves false is withheld from the served schema.

                              - `right_click: optional BetaBrowserRightClickConfig or null`

                                `right_click`'s config overrides.

                                - `defer_loading: optional boolean or null`

                                  Defer loading for this member. Must resolve to the same value on every enabled member of the toolset.

                                - `enabled: optional boolean or null`

                                  Whether this member is offered to the model. Default is per member, per the toolset's documentation. A member whose enabled resolves false is withheld from the served schema.

                              - `screenshot: optional BetaBrowserScreenshotConfig or null`

                                `screenshot`'s config overrides.

                                - `defer_loading: optional boolean or null`

                                  Defer loading for this member. Must resolve to the same value on every enabled member of the toolset.

                                - `enabled: optional boolean or null`

                                  Whether this member is offered to the model. Default is per member, per the toolset's documentation. A member whose enabled resolves false is withheld from the served schema.

                              - `scroll: optional BetaBrowserScrollConfig or null`

                                `scroll`'s config overrides.

                                - `defer_loading: optional boolean or null`

                                  Defer loading for this member. Must resolve to the same value on every enabled member of the toolset.

                                - `enabled: optional boolean or null`

                                  Whether this member is offered to the model. Default is per member, per the toolset's documentation. A member whose enabled resolves false is withheld from the served schema.

                              - `scroll_to: optional BetaBrowserScrollToConfig or null`

                                `scroll_to`'s config overrides.

                                - `defer_loading: optional boolean or null`

                                  Defer loading for this member. Must resolve to the same value on every enabled member of the toolset.

                                - `enabled: optional boolean or null`

                                  Whether this member is offered to the model. Default is per member, per the toolset's documentation. A member whose enabled resolves false is withheld from the served schema.

                              - `switch_tab: optional BetaBrowserSwitchTabConfig or null`

                                `switch_tab`'s config overrides.

                                - `defer_loading: optional boolean or null`

                                  Defer loading for this member. Must resolve to the same value on every enabled member of the toolset.

                                - `enabled: optional boolean or null`

                                  Whether this member is offered to the model. Default is per member, per the toolset's documentation. A member whose enabled resolves false is withheld from the served schema.

                              - `triple_click: optional BetaBrowserTripleClickConfig or null`

                                `triple_click`'s config overrides.

                                - `defer_loading: optional boolean or null`

                                  Defer loading for this member. Must resolve to the same value on every enabled member of the toolset.

                                - `enabled: optional boolean or null`

                                  Whether this member is offered to the model. Default is per member, per the toolset's documentation. A member whose enabled resolves false is withheld from the served schema.

                              - `wait: optional BetaBrowserWaitConfig or null`

                                `wait`'s config overrides.

                                - `defer_loading: optional boolean or null`

                                  Defer loading for this member. Must resolve to the same value on every enabled member of the toolset.

                                - `enabled: optional boolean or null`

                                  Whether this member is offered to the model. Default is per member, per the toolset's documentation. A member whose enabled resolves false is withheld from the served schema.

                              - `zoom: optional BetaBrowserZoomConfig or null`

                                `zoom`'s config overrides.

                                - `defer_loading: optional boolean or null`

                                  Defer loading for this member. Must resolve to the same value on every enabled member of the toolset.

                                - `enabled: optional boolean or null`

                                  Whether this member is offered to the model. Default is per member, per the toolset's documentation. A member whose enabled resolves false is withheld from the served schema.

                          - `BetaToolComputerUse20241022 object`

                            - `type: "computer_20241022"`

                            - `display_height_px: number`

                              The height of the display in pixels.

                              minimum: 1

                            - `display_width_px: number`

                              The width of the display in pixels.

                              minimum: 1

                            - `name: "computer"`

                              Name of the tool.

                              This is how the tool will be called by the model and in `tool_use` blocks.

                            - `allowed_callers: optional array of "direct" or "code_execution_20250825" or "code_execution_20260120" or "code_execution_20260521"`

                              - `"direct"`

                              - `"code_execution_20250825"`

                              - `"code_execution_20260120"`

                              - `"code_execution_20260521"`

                            - `cache_control: optional BetaCacheControlEphemeral or null`

                              Create a cache control breakpoint at this content block.

                            - `defer_loading: optional boolean`

                              If true, tool will not be included in initial system prompt. Only loaded when returned via tool_reference from tool search.

                            - `display_number: optional number or null`

                              The X11 display number (e.g. 0, 1) for the display.

                              minimum: 0

                            - `input_examples: optional array of map[unknown]`

                            - `strict: optional boolean`

                              When true, guarantees schema validation on tool names and inputs

                          - `BetaMemoryTool20250818 object`

                            - `type: "memory_20250818"`

                            - `name: "memory"`

                              Name of the tool.

                              This is how the tool will be called by the model and in `tool_use` blocks.

                            - `allowed_callers: optional array of "direct" or "code_execution_20250825" or "code_execution_20260120" or "code_execution_20260521"`

                              - `"direct"`

                              - `"code_execution_20250825"`

                              - `"code_execution_20260120"`

                              - `"code_execution_20260521"`

                            - `cache_control: optional BetaCacheControlEphemeral or null`

                              Create a cache control breakpoint at this content block.

                            - `defer_loading: optional boolean`

                              If true, tool will not be included in initial system prompt. Only loaded when returned via tool_reference from tool search.

                            - `input_examples: optional array of map[unknown]`

                            - `strict: optional boolean`

                              When true, guarantees schema validation on tool names and inputs

                          - `BetaToolComputerUse20250124 object`

                            - `type: "computer_20250124"`

                            - `display_height_px: number`

                              The height of the display in pixels.

                              minimum: 1

                            - `display_width_px: number`

                              The width of the display in pixels.

                              minimum: 1

                            - `name: "computer"`

                              Name of the tool.

                              This is how the tool will be called by the model and in `tool_use` blocks.

                            - `allowed_callers: optional array of "direct" or "code_execution_20250825" or "code_execution_20260120" or "code_execution_20260521"`

                              - `"direct"`

                              - `"code_execution_20250825"`

                              - `"code_execution_20260120"`

                              - `"code_execution_20260521"`

                            - `cache_control: optional BetaCacheControlEphemeral or null`

                              Create a cache control breakpoint at this content block.

                            - `defer_loading: optional boolean`

                              If true, tool will not be included in initial system prompt. Only loaded when returned via tool_reference from tool search.

                            - `display_number: optional number or null`

                              The X11 display number (e.g. 0, 1) for the display.

                              minimum: 0

                            - `input_examples: optional array of map[unknown]`

                            - `strict: optional boolean`

                              When true, guarantees schema validation on tool names and inputs

                          - `BetaToolTextEditor20241022 object`

                            - `type: "text_editor_20241022"`

                            - `name: "str_replace_editor"`

                              Name of the tool.

                              This is how the tool will be called by the model and in `tool_use` blocks.

                            - `allowed_callers: optional array of "direct" or "code_execution_20250825" or "code_execution_20260120" or "code_execution_20260521"`

                              - `"direct"`

                              - `"code_execution_20250825"`

                              - `"code_execution_20260120"`

                              - `"code_execution_20260521"`

                            - `cache_control: optional BetaCacheControlEphemeral or null`

                              Create a cache control breakpoint at this content block.

                            - `defer_loading: optional boolean`

                              If true, tool will not be included in initial system prompt. Only loaded when returned via tool_reference from tool search.

                            - `input_examples: optional array of map[unknown]`

                            - `strict: optional boolean`

                              When true, guarantees schema validation on tool names and inputs

                          - `BetaToolComputerUse20251124 object`

                            - `type: "computer_20251124"`

                            - `display_height_px: number`

                              The height of the display in pixels.

                              minimum: 1

                            - `display_width_px: number`

                              The width of the display in pixels.

                              minimum: 1

                            - `name: "computer"`

                              Name of the tool.

                              This is how the tool will be called by the model and in `tool_use` blocks.

                            - `allowed_callers: optional array of "direct" or "code_execution_20250825" or "code_execution_20260120" or "code_execution_20260521"`

                              - `"direct"`

                              - `"code_execution_20250825"`

                              - `"code_execution_20260120"`

                              - `"code_execution_20260521"`

                            - `cache_control: optional BetaCacheControlEphemeral or null`

                              Create a cache control breakpoint at this content block.

                            - `defer_loading: optional boolean`

                              If true, tool will not be included in initial system prompt. Only loaded when returned via tool_reference from tool search.

                            - `display_number: optional number or null`

                              The X11 display number (e.g. 0, 1) for the display.

                              minimum: 0

                            - `enable_zoom: optional boolean`

                              Whether to enable an action to take a zoomed-in screenshot of the screen.

                            - `input_examples: optional array of map[unknown]`

                            - `strict: optional boolean`

                              When true, guarantees schema validation on tool names and inputs

                          - `BetaComputerToolset20260801 object`

                            The computer toolset: a single `tools[]` entry (carrying no
                            `name`) that declares the computer tool family. The model is
                            served the family's tool with any members disabled via `configs`
                            removed from its schema. Every member is enabled by default, zoom
                            included. The single-tool options `display_number` and
                            `enable_zoom` are not fields of a toolset entry — it carries only
                            `type`, `configs`, and `cache_control`; zoom is controlled
                            via `configs.zoom.enabled`.

                            - `type: "computer_toolset_20260801"`

                            - `cache_control: optional BetaCacheControlEphemeral or null`

                              Create a cache control breakpoint at this content block.

                            - `configs: optional BetaComputerToolsetConfigs or null`

                              Sparse per-member overrides, keyed by member name. Absent, null, and {} are equivalent; a member's defaults apply wherever its key is absent.

                              - `type: optional BetaComputerTypeConfig or null`

                                `type`'s config overrides.

                                - `defer_loading: optional boolean or null`

                                  Defer loading for this member. Must resolve to the same value on every enabled member of the toolset.

                                - `enabled: optional boolean or null`

                                  Whether this member is offered to the model. Default is per member, per the toolset's documentation. A member whose enabled resolves false is withheld from the served schema.

                              - `cursor_position: optional BetaComputerCursorPositionConfig or null`

                                `cursor_position`'s config overrides.

                                - `defer_loading: optional boolean or null`

                                  Defer loading for this member. Must resolve to the same value on every enabled member of the toolset.

                                - `enabled: optional boolean or null`

                                  Whether this member is offered to the model. Default is per member, per the toolset's documentation. A member whose enabled resolves false is withheld from the served schema.

                              - `double_click: optional BetaComputerDoubleClickConfig or null`

                                `double_click`'s config overrides.

                                - `defer_loading: optional boolean or null`

                                  Defer loading for this member. Must resolve to the same value on every enabled member of the toolset.

                                - `enabled: optional boolean or null`

                                  Whether this member is offered to the model. Default is per member, per the toolset's documentation. A member whose enabled resolves false is withheld from the served schema.

                              - `hold_key: optional BetaComputerHoldKeyConfig or null`

                                `hold_key`'s config overrides.

                                - `defer_loading: optional boolean or null`

                                  Defer loading for this member. Must resolve to the same value on every enabled member of the toolset.

                                - `enabled: optional boolean or null`

                                  Whether this member is offered to the model. Default is per member, per the toolset's documentation. A member whose enabled resolves false is withheld from the served schema.

                              - `key: optional BetaComputerKeyConfig or null`

                                `key`'s config overrides.

                                - `defer_loading: optional boolean or null`

                                  Defer loading for this member. Must resolve to the same value on every enabled member of the toolset.

                                - `enabled: optional boolean or null`

                                  Whether this member is offered to the model. Default is per member, per the toolset's documentation. A member whose enabled resolves false is withheld from the served schema.

                              - `left_click: optional BetaComputerLeftClickConfig or null`

                                `left_click`'s config overrides.

                                - `defer_loading: optional boolean or null`

                                  Defer loading for this member. Must resolve to the same value on every enabled member of the toolset.

                                - `enabled: optional boolean or null`

                                  Whether this member is offered to the model. Default is per member, per the toolset's documentation. A member whose enabled resolves false is withheld from the served schema.

                              - `left_click_drag: optional BetaComputerLeftClickDragConfig or null`

                                `left_click_drag`'s config overrides.

                                - `defer_loading: optional boolean or null`

                                  Defer loading for this member. Must resolve to the same value on every enabled member of the toolset.

                                - `enabled: optional boolean or null`

                                  Whether this member is offered to the model. Default is per member, per the toolset's documentation. A member whose enabled resolves false is withheld from the served schema.

                              - `left_mouse_down: optional BetaComputerLeftMouseDownConfig or null`

                                `left_mouse_down`'s config overrides.

                                - `defer_loading: optional boolean or null`

                                  Defer loading for this member. Must resolve to the same value on every enabled member of the toolset.

                                - `enabled: optional boolean or null`

                                  Whether this member is offered to the model. Default is per member, per the toolset's documentation. A member whose enabled resolves false is withheld from the served schema.

                              - `left_mouse_up: optional BetaComputerLeftMouseUpConfig or null`

                                `left_mouse_up`'s config overrides.

                                - `defer_loading: optional boolean or null`

                                  Defer loading for this member. Must resolve to the same value on every enabled member of the toolset.

                                - `enabled: optional boolean or null`

                                  Whether this member is offered to the model. Default is per member, per the toolset's documentation. A member whose enabled resolves false is withheld from the served schema.

                              - `middle_click: optional BetaComputerMiddleClickConfig or null`

                                `middle_click`'s config overrides.

                                - `defer_loading: optional boolean or null`

                                  Defer loading for this member. Must resolve to the same value on every enabled member of the toolset.

                                - `enabled: optional boolean or null`

                                  Whether this member is offered to the model. Default is per member, per the toolset's documentation. A member whose enabled resolves false is withheld from the served schema.

                              - `mouse_move: optional BetaComputerMouseMoveConfig or null`

                                `mouse_move`'s config overrides.

                                - `defer_loading: optional boolean or null`

                                  Defer loading for this member. Must resolve to the same value on every enabled member of the toolset.

                                - `enabled: optional boolean or null`

                                  Whether this member is offered to the model. Default is per member, per the toolset's documentation. A member whose enabled resolves false is withheld from the served schema.

                              - `right_click: optional BetaComputerRightClickConfig or null`

                                `right_click`'s config overrides.

                                - `defer_loading: optional boolean or null`

                                  Defer loading for this member. Must resolve to the same value on every enabled member of the toolset.

                                - `enabled: optional boolean or null`

                                  Whether this member is offered to the model. Default is per member, per the toolset's documentation. A member whose enabled resolves false is withheld from the served schema.

                              - `screenshot: optional BetaComputerScreenshotConfig or null`

                                `screenshot`'s config overrides.

                                - `defer_loading: optional boolean or null`

                                  Defer loading for this member. Must resolve to the same value on every enabled member of the toolset.

                                - `enabled: optional boolean or null`

                                  Whether this member is offered to the model. Default is per member, per the toolset's documentation. A member whose enabled resolves false is withheld from the served schema.

                              - `scroll: optional BetaComputerScrollConfig or null`

                                `scroll`'s config overrides.

                                - `defer_loading: optional boolean or null`

                                  Defer loading for this member. Must resolve to the same value on every enabled member of the toolset.

                                - `enabled: optional boolean or null`

                                  Whether this member is offered to the model. Default is per member, per the toolset's documentation. A member whose enabled resolves false is withheld from the served schema.

                              - `triple_click: optional BetaComputerTripleClickConfig or null`

                                `triple_click`'s config overrides.

                                - `defer_loading: optional boolean or null`

                                  Defer loading for this member. Must resolve to the same value on every enabled member of the toolset.

                                - `enabled: optional boolean or null`

                                  Whether this member is offered to the model. Default is per member, per the toolset's documentation. A member whose enabled resolves false is withheld from the served schema.

                              - `wait: optional BetaComputerWaitConfig or null`

                                `wait`'s config overrides.

                                - `defer_loading: optional boolean or null`

                                  Defer loading for this member. Must resolve to the same value on every enabled member of the toolset.

                                - `enabled: optional boolean or null`

                                  Whether this member is offered to the model. Default is per member, per the toolset's documentation. A member whose enabled resolves false is withheld from the served schema.

                              - `zoom: optional BetaComputerZoomConfig or null`

                                `zoom`'s config overrides.

                                - `defer_loading: optional boolean or null`

                                  Defer loading for this member. Must resolve to the same value on every enabled member of the toolset.

                                - `enabled: optional boolean or null`

                                  Whether this member is offered to the model. Default is per member, per the toolset's documentation. A member whose enabled resolves false is withheld from the served schema.

                          - `BetaToolTextEditor20250124 object`

                            - `type: "text_editor_20250124"`

                            - `name: "str_replace_editor"`

                              Name of the tool.

                              This is how the tool will be called by the model and in `tool_use` blocks.

                            - `allowed_callers: optional array of "direct" or "code_execution_20250825" or "code_execution_20260120" or "code_execution_20260521"`

                              - `"direct"`

                              - `"code_execution_20250825"`

                              - `"code_execution_20260120"`

                              - `"code_execution_20260521"`

                            - `cache_control: optional BetaCacheControlEphemeral or null`

                              Create a cache control breakpoint at this content block.

                            - `defer_loading: optional boolean`

                              If true, tool will not be included in initial system prompt. Only loaded when returned via tool_reference from tool search.

                            - `input_examples: optional array of map[unknown]`

                            - `strict: optional boolean`

                              When true, guarantees schema validation on tool names and inputs

                          - `BetaToolTextEditor20250429 object`

                            - `type: "text_editor_20250429"`

                            - `name: "str_replace_based_edit_tool"`

                              Name of the tool.

                              This is how the tool will be called by the model and in `tool_use` blocks.

                            - `allowed_callers: optional array of "direct" or "code_execution_20250825" or "code_execution_20260120" or "code_execution_20260521"`

                              - `"direct"`

                              - `"code_execution_20250825"`

                              - `"code_execution_20260120"`

                              - `"code_execution_20260521"`

                            - `cache_control: optional BetaCacheControlEphemeral or null`

                              Create a cache control breakpoint at this content block.

                            - `defer_loading: optional boolean`

                              If true, tool will not be included in initial system prompt. Only loaded when returned via tool_reference from tool search.

                            - `input_examples: optional array of map[unknown]`

                            - `strict: optional boolean`

                              When true, guarantees schema validation on tool names and inputs

                          - `BetaToolTextEditor20250728 object`

                            - `type: "text_editor_20250728"`

                            - `name: "str_replace_based_edit_tool"`

                              Name of the tool.

                              This is how the tool will be called by the model and in `tool_use` blocks.

                            - `allowed_callers: optional array of "direct" or "code_execution_20250825" or "code_execution_20260120" or "code_execution_20260521"`

                              - `"direct"`

                              - `"code_execution_20250825"`

                              - `"code_execution_20260120"`

                              - `"code_execution_20260521"`

                            - `cache_control: optional BetaCacheControlEphemeral or null`

                              Create a cache control breakpoint at this content block.

                            - `defer_loading: optional boolean`

                              If true, tool will not be included in initial system prompt. Only loaded when returned via tool_reference from tool search.

                            - `input_examples: optional array of map[unknown]`

                            - `max_characters: optional number or null`

                              Maximum number of characters to display when viewing a file. If not specified, defaults to displaying the full file.

                              minimum: 1

                            - `strict: optional boolean`

                              When true, guarantees schema validation on tool names and inputs

                          - `BetaWebSearchTool20250305 object`

                            - `type: "web_search_20250305"`

                            - `name: "web_search"`

                              Name of the tool.

                              This is how the tool will be called by the model and in `tool_use` blocks.

                            - `allowed_callers: optional array of "direct" or "code_execution_20250825" or "code_execution_20260120" or "code_execution_20260521"`

                              - `"direct"`

                              - `"code_execution_20250825"`

                              - `"code_execution_20260120"`

                              - `"code_execution_20260521"`

                            - `allowed_domains: optional array of string or null`

                              If provided, only these domains will be included in results. Cannot be used alongside `blocked_domains`.

                            - `blocked_domains: optional array of string or null`

                              If provided, these domains will never appear in results. Cannot be used alongside `allowed_domains`.

                            - `cache_control: optional BetaCacheControlEphemeral or null`

                              Create a cache control breakpoint at this content block.

                            - `defer_loading: optional boolean`

                              If true, tool will not be included in initial system prompt. Only loaded when returned via tool_reference from tool search.

                            - `max_uses: optional number or null`

                              Maximum number of times the tool can be used in the API request.

                              minimum: 1

                            - `strict: optional boolean`

                              When true, guarantees schema validation on tool names and inputs

                            - `user_location: optional BetaUserLocation or null`

                              Parameters for the user's location. Used to provide more relevant search results.

                              - `type: "approximate"`

                              - `city: optional string or null`

                                The city of the user.

                                minLength: 1, maxLength: 255

                              - `country: optional string or null`

                                The two letter [ISO country code](https://en.wikipedia.org/wiki/ISO_3166-1_alpha-2) of the user.

                                minLength: 2, maxLength: 2

                              - `region: optional string or null`

                                The region of the user.

                                minLength: 1, maxLength: 255

                              - `timezone: optional string or null`

                                The [IANA timezone](https://nodatime.org/TimeZones) of the user.

                                minLength: 1, maxLength: 255

                          - `BetaWebFetchTool20250910 object`

                            - `type: "web_fetch_20250910"`

                            - `name: "web_fetch"`

                              Name of the tool.

                              This is how the tool will be called by the model and in `tool_use` blocks.

                            - `allowed_callers: optional array of "direct" or "code_execution_20250825" or "code_execution_20260120" or "code_execution_20260521"`

                              - `"direct"`

                              - `"code_execution_20250825"`

                              - `"code_execution_20260120"`

                              - `"code_execution_20260521"`

                            - `allowed_domains: optional array of string or null`

                              List of domains to allow fetching from

                            - `blocked_domains: optional array of string or null`

                              List of domains to block fetching from

                            - `cache_control: optional BetaCacheControlEphemeral or null`

                              Create a cache control breakpoint at this content block.

                            - `citations: optional BetaCitationsConfigParam or null`

                              Citations configuration for fetched documents. Citations are disabled by default.

                              - `enabled: optional boolean`

                            - `defer_loading: optional boolean`

                              If true, tool will not be included in initial system prompt. Only loaded when returned via tool_reference from tool search.

                            - `max_content_tokens: optional number or null`

                              Maximum number of tokens used by including web page text content in the context. The limit is approximate and does not apply to binary content such as PDFs.

                              minimum: 1

                            - `max_uses: optional number or null`

                              Maximum number of times the tool can be used in the API request.

                              minimum: 1

                            - `strict: optional boolean`

                              When true, guarantees schema validation on tool names and inputs

                            - `url_sources: optional BetaWebFetchURLSources or null`

                              Which sources contribute to the set of URLs the tool may fetch. Omitted means every source.

                              - `client_tool_results: optional BetaWebFetchURLSourceAll or BetaWebFetchURLSourceNone or BetaWebFetchURLSourceOnly or BetaWebFetchURLSourceExcept`

                                Which client tools' results contribute fetchable URLs: "all", "none", or an only or except list of client tool names from tools[].

                                - `BetaWebFetchURLSourceAll object`

                                  The `url_sources` variant under which a source contributes in
                                  full: every result of the tool filter's source, or all user input.

                                  - `type: "all"`

                                - `BetaWebFetchURLSourceNone object`

                                  The `url_sources` variant under which a source contributes nothing:
                                  no result of the tool filter's source, or no user input.

                                  - `type: "none"`

                                - `BetaWebFetchURLSourceOnly object`

                                  The tool filter variant under which only the named tools' results
                                  contribute.

                                  - `type: "only"`

                                  - `tools: array of BetaWebFetchURLSourceToolReference`

                                    - `type: "tool_reference"`

                                    - `name: string`

                                - `BetaWebFetchURLSourceExcept object`

                                  The tool filter variant under which every result but the named
                                  tools' contributes.

                                  - `type: "except"`

                                  - `tools: array of BetaWebFetchURLSourceToolReference`

                                    - `type: "tool_reference"`

                                    - `name: string`

                              - `server_tool_results: optional BetaWebFetchURLSourceAll or BetaWebFetchURLSourceNone or BetaWebFetchURLSourceOnly or BetaWebFetchURLSourceExcept`

                                Which server tools' results contribute fetchable URLs: "all", "none", or an only or except list of server tool names from tools[]; only web_search and web_fetch results ever contribute.

                                - `BetaWebFetchURLSourceAll object`

                                  The `url_sources` variant under which a source contributes in
                                  full: every result of the tool filter's source, or all user input.

                                - `BetaWebFetchURLSourceNone object`

                                  The `url_sources` variant under which a source contributes nothing:
                                  no result of the tool filter's source, or no user input.

                                - `BetaWebFetchURLSourceOnly object`

                                  The tool filter variant under which only the named tools' results
                                  contribute.

                                - `BetaWebFetchURLSourceExcept object`

                                  The tool filter variant under which every result but the named
                                  tools' contributes.

                              - `user_input: optional BetaWebFetchURLSourceAll or BetaWebFetchURLSourceNone`

                                Whether URLs in user messages are fetchable: "all" or "none".

                                - `BetaWebFetchURLSourceAll object`

                                  The `url_sources` variant under which a source contributes in
                                  full: every result of the tool filter's source, or all user input.

                                - `BetaWebFetchURLSourceNone object`

                                  The `url_sources` variant under which a source contributes nothing:
                                  no result of the tool filter's source, or no user input.

                          - `BetaWebSearchTool20260209 object`

                            - `type: "web_search_20260209"`

                            - `name: "web_search"`

                              Name of the tool.

                              This is how the tool will be called by the model and in `tool_use` blocks.

                            - `allowed_callers: optional array of "direct" or "code_execution_20250825" or "code_execution_20260120" or "code_execution_20260521"`

                              - `"direct"`

                              - `"code_execution_20250825"`

                              - `"code_execution_20260120"`

                              - `"code_execution_20260521"`

                            - `allowed_domains: optional array of string or null`

                              If provided, only these domains will be included in results. Cannot be used alongside `blocked_domains`.

                            - `blocked_domains: optional array of string or null`

                              If provided, these domains will never appear in results. Cannot be used alongside `allowed_domains`.

                            - `cache_control: optional BetaCacheControlEphemeral or null`

                              Create a cache control breakpoint at this content block.

                            - `defer_loading: optional boolean`

                              If true, tool will not be included in initial system prompt. Only loaded when returned via tool_reference from tool search.

                            - `max_uses: optional number or null`

                              Maximum number of times the tool can be used in the API request.

                              minimum: 1

                            - `strict: optional boolean`

                              When true, guarantees schema validation on tool names and inputs

                            - `user_location: optional BetaUserLocation or null`

                              Parameters for the user's location. Used to provide more relevant search results.

                          - `BetaWebFetchTool20260209 object`

                            - `type: "web_fetch_20260209"`

                            - `name: "web_fetch"`

                              Name of the tool.

                              This is how the tool will be called by the model and in `tool_use` blocks.

                            - `allowed_callers: optional array of "direct" or "code_execution_20250825" or "code_execution_20260120" or "code_execution_20260521"`

                              - `"direct"`

                              - `"code_execution_20250825"`

                              - `"code_execution_20260120"`

                              - `"code_execution_20260521"`

                            - `allowed_domains: optional array of string or null`

                              List of domains to allow fetching from

                            - `blocked_domains: optional array of string or null`

                              List of domains to block fetching from

                            - `cache_control: optional BetaCacheControlEphemeral or null`

                              Create a cache control breakpoint at this content block.

                            - `citations: optional BetaCitationsConfigParam or null`

                              Citations configuration for fetched documents. Citations are disabled by default.

                            - `defer_loading: optional boolean`

                              If true, tool will not be included in initial system prompt. Only loaded when returned via tool_reference from tool search.

                            - `max_content_tokens: optional number or null`

                              Maximum number of tokens used by including web page text content in the context. The limit is approximate and does not apply to binary content such as PDFs.

                              minimum: 1

                            - `max_uses: optional number or null`

                              Maximum number of times the tool can be used in the API request.

                              minimum: 1

                            - `strict: optional boolean`

                              When true, guarantees schema validation on tool names and inputs

                            - `url_sources: optional BetaWebFetchURLSources or null`

                              Which sources contribute to the set of URLs the tool may fetch. Omitted means every source.

                          - `BetaWebFetchTool20260309 object`

                            Web fetch tool with use_cache parameter for bypassing cached content.

                            - `type: "web_fetch_20260309"`

                            - `name: "web_fetch"`

                              Name of the tool.

                              This is how the tool will be called by the model and in `tool_use` blocks.

                            - `allowed_callers: optional array of "direct" or "code_execution_20250825" or "code_execution_20260120" or "code_execution_20260521"`

                              - `"direct"`

                              - `"code_execution_20250825"`

                              - `"code_execution_20260120"`

                              - `"code_execution_20260521"`

                            - `allowed_domains: optional array of string or null`

                              List of domains to allow fetching from

                            - `blocked_domains: optional array of string or null`

                              List of domains to block fetching from

                            - `cache_control: optional BetaCacheControlEphemeral or null`

                              Create a cache control breakpoint at this content block.

                            - `citations: optional BetaCitationsConfigParam or null`

                              Citations configuration for fetched documents. Citations are disabled by default.

                            - `defer_loading: optional boolean`

                              If true, tool will not be included in initial system prompt. Only loaded when returned via tool_reference from tool search.

                            - `max_content_tokens: optional number or null`

                              Maximum number of tokens used by including web page text content in the context. The limit is approximate and does not apply to binary content such as PDFs.

                              minimum: 1

                            - `max_uses: optional number or null`

                              Maximum number of times the tool can be used in the API request.

                              minimum: 1

                            - `strict: optional boolean`

                              When true, guarantees schema validation on tool names and inputs

                            - `url_sources: optional BetaWebFetchURLSources or null`

                              Which sources contribute to the set of URLs the tool may fetch. Omitted means every source.

                            - `use_cache: optional boolean`

                              Whether to use cached content. Set to false to bypass the cache and fetch fresh content. Only set to false when the user explicitly requests fresh content or when fetching rapidly-changing sources.

                          - `BetaWebSearchTool20260318 object`

                            - `type: "web_search_20260318"`

                            - `name: "web_search"`

                              Name of the tool.

                              This is how the tool will be called by the model and in `tool_use` blocks.

                            - `allowed_callers: optional array of "direct" or "code_execution_20250825" or "code_execution_20260120" or "code_execution_20260521"`

                              - `"direct"`

                              - `"code_execution_20250825"`

                              - `"code_execution_20260120"`

                              - `"code_execution_20260521"`

                            - `allowed_domains: optional array of string or null`

                              If provided, only these domains will be included in results. Cannot be used alongside `blocked_domains`.

                            - `blocked_domains: optional array of string or null`

                              If provided, these domains will never appear in results. Cannot be used alongside `allowed_domains`.

                            - `cache_control: optional BetaCacheControlEphemeral or null`

                              Create a cache control breakpoint at this content block.

                            - `defer_loading: optional boolean`

                              If true, tool will not be included in initial system prompt. Only loaded when returned via tool_reference from tool search.

                            - `max_uses: optional number or null`

                              Maximum number of times the tool can be used in the API request.

                              minimum: 1

                            - `response_inclusion: optional "full" or "excluded"`

                              How this tool's result blocks appear in the API response when the result was consumed by a completed code_execution call in the same turn. 'full' returns the complete content (default). 'excluded' drops the nested server_tool_use and result block pair entirely. Results from direct calls, or from code_execution calls that paused before completing, are always returned in full so they can be sent back on the next turn.

                              - `"full"`

                              - `"excluded"`

                            - `strict: optional boolean`

                              When true, guarantees schema validation on tool names and inputs

                            - `user_location: optional BetaUserLocation or null`

                              Parameters for the user's location. Used to provide more relevant search results.

                          - `BetaWebFetchTool20260318 object`

                            - `type: "web_fetch_20260318"`

                            - `name: "web_fetch"`

                              Name of the tool.

                              This is how the tool will be called by the model and in `tool_use` blocks.

                            - `allowed_callers: optional array of "direct" or "code_execution_20250825" or "code_execution_20260120" or "code_execution_20260521"`

                              - `"direct"`

                              - `"code_execution_20250825"`

                              - `"code_execution_20260120"`

                              - `"code_execution_20260521"`

                            - `allowed_domains: optional array of string or null`

                              List of domains to allow fetching from

                            - `blocked_domains: optional array of string or null`

                              List of domains to block fetching from

                            - `cache_control: optional BetaCacheControlEphemeral or null`

                              Create a cache control breakpoint at this content block.

                            - `citations: optional BetaCitationsConfigParam or null`

                              Citations configuration for fetched documents. Citations are disabled by default.

                            - `defer_loading: optional boolean`

                              If true, tool will not be included in initial system prompt. Only loaded when returned via tool_reference from tool search.

                            - `max_content_tokens: optional number or null`

                              Maximum number of tokens used by including web page text content in the context. The limit is approximate and does not apply to binary content such as PDFs.

                              minimum: 1

                            - `max_uses: optional number or null`

                              Maximum number of times the tool can be used in the API request.

                              minimum: 1

                            - `response_inclusion: optional "full" or "excluded"`

                              How this tool's result blocks appear in the API response when the result was consumed by a completed code_execution call in the same turn. 'full' returns the complete content (default). 'excluded' drops the nested server_tool_use and result block pair entirely. Results from direct calls, or from code_execution calls that paused before completing, are always returned in full so they can be sent back on the next turn.

                              - `"full"`

                              - `"excluded"`

                            - `strict: optional boolean`

                              When true, guarantees schema validation on tool names and inputs

                            - `url_sources: optional BetaWebFetchURLSources or null`

                              Which sources contribute to the set of URLs the tool may fetch. Omitted means every source.

                            - `use_cache: optional boolean`

                              Whether to use cached content. Set to false to bypass the cache and fetch fresh content. Only set to false when the user explicitly requests fresh content or when fetching rapidly-changing sources.

                          - `BetaAdvisorTool20260301 object`

                            - `type: "advisor_20260301"`

                            - `model: Model`

                              The model that will complete your prompt.

                              See [models](https://docs.anthropic.com/en/docs/models-overview) for additional details and options.

                              - `"claude-opus-5-6"`

                                Powerful intelligence for coding, knowledge work, and long-running agents

                              - `"claude-sonnet-5-6"`

                                Efficient model for coding and agents

                              - `"claude-fable-5-2"`

                                Built for the most ambitious work in coding, enterprise workflows, and the sciences

                              - `"claude-mythos-5-2"`

                                Built for the most demanding cybersecurity and life sciences research, available through verification programs

                              - `"claude-haiku-5-5"`

                                Fastest model for high-volume, real-time tasks

                              - `"claude-sonnet-5-5"`

                                Efficient model for coding and agents

                              - `"claude-fable-5-1"`

                                Frontier intelligence for ambitious tasks across coding, scientific discovery, and enterprise workflows

                              - `"claude-opus-5-5"`

                                Powerful intelligence for coding, knowledge work, and long-running agents

                              - `"claude-mythos-5-1"`

                                Our most capable model for cybersecurity and biology research, available through trusted access programs

                              - `"claude-sonnet-5"`

                                Efficient model for coding and agents

                              - `"claude-fable-5"`

                                Next generation of intelligence for the hardest knowledge work and coding problems

                              - `"claude-mythos-5"`

                                Most capable model for cybersecurity and biology research

                              - `"claude-opus-5"`

                                Powerful intelligence for long-running agents and coding

                              - `"claude-opus-4-8"`

                                Powerful intelligence for long-running agents and coding

                              - `"claude-opus-4-7"`

                                Powerful intelligence for long-running agents and coding

                              - `"claude-opus-4-6"`

                                Powerful intelligence for long-running agents and coding

                              - `"claude-sonnet-4-6"`

                                Best combination of speed and intelligence

                              - `"claude-haiku-4-5"`

                              - `"claude-haiku-4-5-20251001"`

                              - `"claude-opus-4-5"`

                                **Deprecated**: Will reach end-of-life on January 22, 2027. Please migrate to claude-opus-5-5. Visit https://docs.anthropic.com/en/docs/resources/model-deprecations for more information.

                                Powerful intelligence for long-running agents and coding

                              - `"claude-opus-4-5-20251101"`

                                **Deprecated**: Will reach end-of-life on January 22, 2027. Please migrate to claude-opus-5-5. Visit https://docs.anthropic.com/en/docs/resources/model-deprecations for more information.

                                Powerful intelligence for long-running agents and coding

                              - `string`

                            - `name: "advisor"`

                              Name of the tool.

                              This is how the tool will be called by the model and in `tool_use` blocks.

                            - `allowed_callers: optional array of "direct" or "code_execution_20250825" or "code_execution_20260120" or "code_execution_20260521"`

                              - `"direct"`

                              - `"code_execution_20250825"`

                              - `"code_execution_20260120"`

                              - `"code_execution_20260521"`

                            - `cache_control: optional BetaCacheControlEphemeral or null`

                              Create a cache control breakpoint at this content block.

                            - `caching: optional BetaCacheControlEphemeral or null`

                              Caching for the advisor's own prompt. When set, each advisor call writes a cache entry at the given TTL so subsequent calls in the same conversation read the stable prefix. When omitted, the advisor prompt is not cached.

                            - `defer_loading: optional boolean`

                              If true, tool will not be included in initial system prompt. Only loaded when returned via tool_reference from tool search.

                            - `max_tokens: optional number or null`

                              Bounds the advisor's total output (thinking + text) per call. When the advisor hits this cap, the returned advisor_result or advisor_redacted_result block carries stop_reason='max_tokens', and a truncation note is appended to the advice text the worker model sees (inside the encrypted blob in redacted mode). When set, the API also passes the advisor its remaining-token budget, so the advisor shapes its output toward the cap. When omitted, the advisor model's default output cap applies and the API doesn't pass a budget.

                              minimum: 1024

                            - `max_uses: optional number or null`

                              Maximum number of times the tool can be used in the API request.

                              minimum: 1

                            - `strict: optional boolean`

                              When true, guarantees schema validation on tool names and inputs

                          - `BetaToolSearchToolBM25_20251119 object`

                            - `type: "tool_search_tool_bm25_20251119" or "tool_search_tool_bm25"`

                              - `"tool_search_tool_bm25_20251119"`

                              - `"tool_search_tool_bm25"`

                            - `name: "tool_search_tool_bm25"`

                              Name of the tool.

                              This is how the tool will be called by the model and in `tool_use` blocks.

                            - `allowed_callers: optional array of "direct" or "code_execution_20250825" or "code_execution_20260120" or "code_execution_20260521"`

                              - `"direct"`

                              - `"code_execution_20250825"`

                              - `"code_execution_20260120"`

                              - `"code_execution_20260521"`

                            - `cache_control: optional BetaCacheControlEphemeral or null`

                              Create a cache control breakpoint at this content block.

                            - `defer_loading: optional boolean`

                              If true, tool will not be included in initial system prompt. Only loaded when returned via tool_reference from tool search.

                            - `strict: optional boolean`

                              When true, guarantees schema validation on tool names and inputs

                          - `BetaToolSearchToolRegex20251119 object`

                            - `type: "tool_search_tool_regex_20251119" or "tool_search_tool_regex"`

                              - `"tool_search_tool_regex_20251119"`

                              - `"tool_search_tool_regex"`

                            - `name: "tool_search_tool_regex"`

                              Name of the tool.

                              This is how the tool will be called by the model and in `tool_use` blocks.

                            - `allowed_callers: optional array of "direct" or "code_execution_20250825" or "code_execution_20260120" or "code_execution_20260521"`

                              - `"direct"`

                              - `"code_execution_20250825"`

                              - `"code_execution_20260120"`

                              - `"code_execution_20260521"`

                            - `cache_control: optional BetaCacheControlEphemeral or null`

                              Create a cache control breakpoint at this content block.

                            - `defer_loading: optional boolean`

                              If true, tool will not be included in initial system prompt. Only loaded when returned via tool_reference from tool search.

                            - `strict: optional boolean`

                              When true, guarantees schema validation on tool names and inputs

                          - `BetaMCPToolset object`

                            Configuration for a group of tools from an MCP server.

                            Allows configuring enabled status and defer_loading for all tools
                            from an MCP server, with optional per-tool overrides.

                            - `type: "mcp_toolset"`

                            - `mcp_server_name: string`

                              Name of the MCP server to configure tools for

                              minLength: 1, maxLength: 255

                            - `cache_control: optional BetaCacheControlEphemeral or null`

                              Create a cache control breakpoint at this content block.

                            - `configs: optional map[BetaMCPToolConfig] or null`

                              Configuration overrides for specific tools, keyed by tool name

                              - `defer_loading: optional boolean`

                              - `enabled: optional boolean`

                            - `default_config: optional BetaMCPToolDefaultConfig`

                              Default configuration applied to all tools from this server

                              - `defer_loading: optional boolean`

                              - `enabled: optional boolean`

                            - `tools: optional array of BetaMCPToolParam or null`

                              The server's tool listing, pinned: when present, the server is not asked for its tools before sampling and exactly these entries, with `default_config` and `configs` applied, are the toolset's tools. Copy it from the `mcp_tool_listing` block of an earlier response.

                              - `input_schema: map[unknown]`

                                The tool's input schema as the MCP server lists it, verbatim.

                              - `name: string`

                                The tool's name as the MCP server lists it (not prefixed with the server name).

                                minLength: 1

                              - `description: optional string or null`

                                The tool's description as the MCP server lists it.

                          - `BetaWaitTool20261101 object`

                            The tool that the model calls when it has nothing to do until a running
                            tool call has a result.

                            Declare it from the first request of a conversation, so that `tools` does not
                            change midway. A request must declare it once `messages` holds a `tool_result`
                            whose `status` is `running`, or a later result for the same call.

                            The API does not wait. After a `wait` call, send your next request when a
                            result is ready, or when any `timeout_seconds` in the `wait` call's input or
                            your `max_wait_seconds` has passed. In that request, answer the `wait` call
                            with a `tool_result` of its own, and send each ready result as a `tool_result`
                            with the `tool_use_id` of the call that it belongs to.

                            - `type: "wait_20261101"`

                            - `name: "wait"`

                              Name of the tool.

                              This is how the tool will be called by the model and in `tool_use` blocks.

                            - `cache_control: optional BetaCacheControlEphemeral or null`

                              Create a cache control breakpoint at this content block.

                            - `max_wait_seconds: optional number`

                              The longest that one wait may last, in seconds. The model is told this limit. The API does not enforce it, so your code must end the wait.

                              minimum: 1, maximum: 86400

                  - `BetaResponseToolRemovalBlock object`

                    An entry of a `compaction` block's `tool_changes`: a tool of the
                    request's `tools` (or an MCP tool or toolset) that the compacted range
                    withdrew. Send it back unchanged.

                    - `type: "tool_removal"`

                      default: tool_removal

                    - `tool: BetaResponseToolChangeToolReference or BetaResponseToolChangeMCPToolReference or BetaResponseToolChangeMCPToolsetReference`

                      A reference to the withdrawn `tools` entry, MCP tool or MCP toolset.

                      - `BetaResponseToolChangeToolReference object`

                        Reference to a single tool, by the name the model uses to call it, as
                        a `compaction` block's `tool_changes` entry reports it: a tool
                        declared in `tools` or defined by an earlier `tool_addition` block.
                        Send it back unchanged with the block.

                      - `BetaResponseToolChangeMCPToolReference object`

                        Reference to a single MCP tool, by its server and its name on that
                        server, as a `compaction` block's `tool_changes` entry reports it.
                        Send it back unchanged with the block.

                      - `BetaResponseToolChangeMCPToolsetReference object`

                        Reference to every tool in the named MCP server's toolset, as a
                        `compaction` block's `tool_changes` entry reports it. Send it back
                        unchanged with the block.

              - `BetaFallbackBlock object`

                Marks the point in `content` where one model's output gives way to the next.

                One block appears per hop where a preceding model actually ran this turn and
                declined. A turn where no preceding model ran and declined has no such
                boundary and carries no block — the signal for whether a fallback model
                served the response is the presence of a `fallback_message` entry in
                `usage.iterations`, not this block.

                The block is treated like a server-tool content block for streaming: it
                arrives via the standard `content_block_start` / `content_block_stop`
                pair and carries no deltas.

                - `type: "fallback"`

                  default: fallback

                - `from: BetaFallbackInfo`

                  The model whose output ends at this point — the model that declined at this hop. When the declining hop is the requested model, its `model` echoes the top-level `model` string the caller sent (alias or canonical); when the declining hop is a fallback model, its `model` is that model's canonical id.

                  - `model: Model`

                    The model that will complete your prompt.

                    See [models](https://docs.anthropic.com/en/docs/models-overview) for additional details and options.

                - `to: BetaFallbackInfo`

                  The fallback model producing the content that follows this block. Its `model` is always the canonical id.

                - `trigger: BetaFallbackRefusalTrigger`

                  What caused the `from` model to hand over at this hop.

                  - `type: "refusal"`

                    default: refusal

                  - `category: "cyber" or "bio" or "frontier_llm" or 3 more or null`

                    The policy category that triggered the `from` model's refusal at this hop. `null` when the refusal doesn't map to a named category. Same vocabulary as `stop_details.category`.

                    - `"cyber"`

                      The request could enable cyber harm, such as malware or exploit development. Benign cybersecurity work can also trigger this category.

                    - `"bio"`

                      The request could enable biological harm, such as dangerous lab methods. Beneficial life sciences work can also trigger this category.

                    - `"frontier_llm"`

                      The request may involve work that could speed up frontier AI development. Adjacent AI research work can also trigger this category.

                    - `"reasoning_extraction"`

                      The request asks the model to reproduce its internal reasoning in the response text. To get reasoning in a structured form instead, use [adaptive thinking](https://platform.claude.com/docs/en/build-with-claude/adaptive-thinking?sdk=http).

                    - `"general_harms"`

                      The request could be related to an area that was determined as harmful. Benign work might sometimes trigger this category.

                    - `"cryptanalysis"`

                      The request could help with research aimed at breaking widely used cryptography deployed in real-world systems, including legacy or deprecated schemes, or at solving the math problems that this cryptography relies on. Benign math and cybersecurity work can also trigger this category.

              - `BetaMCPToolListingBlock object`

                The tool listing the server fetched from an MCP server while producing
                this response. Send the assistant message back unchanged, this block
                included, so later requests use this listing instead of asking the MCP
                server again.

                - `type: "mcp_tool_listing"`

                  default: mcp_tool_listing

                - `mcp_server_name: string`

                - `tools: array of BetaMCPTool`

                  - `input_schema: map[unknown]`

                  - `name: string`

                  - `description: optional string`

            - `context_management: BetaContextManagementResponse or null`

              Context management response.

              Information about context management strategies applied during the request.

              - `applied_edits: array of BetaClearToolUses20250919EditResponse or BetaClearThinking20251015EditResponse`

                List of context management edits that were applied.

                - `BetaClearToolUses20250919EditResponse object`

                  - `type: "clear_tool_uses_20250919"`

                    The type of context management edit applied.

                    default: clear_tool_uses_20250919

                  - `cleared_input_tokens: number`

                    Number of input tokens cleared by this edit.

                    minimum: 0

                  - `cleared_tool_uses: number`

                    Number of tool uses that were cleared.

                    minimum: 0

                - `BetaClearThinking20251015EditResponse object`

                  - `type: "clear_thinking_20251015"`

                    The type of context management edit applied.

                    default: clear_thinking_20251015

                  - `cleared_input_tokens: number`

                    Number of input tokens cleared by this edit.

                    minimum: 0

                  - `cleared_thinking_turns: number`

                    Number of thinking turns that were cleared.

                    minimum: 0

            - `diagnostics: BetaDiagnostics or null`

              Request-level diagnostics. `null` when the request did not supply `diagnostics`, or when it did and no prompt-cache divergence was detected.

              - `cache_miss_reason: BetaCacheMissReason or null`

                Explains why the prompt cache could not fully reuse the prefix from the request identified by `diagnostics.previous_message_id`. `null` means diagnosis is still pending — the response was serialized before the background comparison completed.

                - `BetaCacheMissModelChanged object`

                  A `cache_miss_reason` for a request whose `model` or `speed` differs from the previous request's.

                  See the [cache diagnostics guide](https://platform.claude.com/docs/en/build-with-claude/cache-diagnostics?sdk=http#cache-miss-reason-types) to learn what to change for each reason.

                  - `type: "model_changed"`

                    default: model_changed

                  - `cache_missed_input_tokens: number`

                    Approximate number of input tokens that would have been read from cache had the prefix matched the previous request.

                - `BetaCacheMissSystemChanged object`

                  A `cache_miss_reason` for a request whose `system` differs from the previous request's.

                  See the [cache diagnostics guide](https://platform.claude.com/docs/en/build-with-claude/cache-diagnostics?sdk=http#cache-miss-reason-types) to learn what to change for each reason.

                  - `type: "system_changed"`

                    default: system_changed

                  - `cache_missed_input_tokens: number`

                    Approximate number of input tokens that would have been read from cache had the prefix matched the previous request.

                - `BetaCacheMissToolsChanged object`

                  A `cache_miss_reason` for a request whose `tools` differ from the previous request's, for example because tools were added, removed, or reordered.

                  See the [cache diagnostics guide](https://platform.claude.com/docs/en/build-with-claude/cache-diagnostics?sdk=http#cache-miss-reason-types) to learn what to change for each reason.

                  - `type: "tools_changed"`

                    default: tools_changed

                  - `cache_missed_input_tokens: number`

                    Approximate number of input tokens that would have been read from cache had the prefix matched the previous request.

                - `BetaCacheMissMessagesChanged object`

                  A `cache_miss_reason` for a request whose `messages` differ from the previous request's in an earlier entry, instead of only having entries appended. The `model`, `system`, and `tools` match.

                  See the [cache diagnostics guide](https://platform.claude.com/docs/en/build-with-claude/cache-diagnostics?sdk=http#cache-miss-reason-types) to learn what to change for each reason.

                  - `type: "messages_changed"`

                    default: messages_changed

                  - `cache_missed_input_tokens: number`

                    Approximate number of input tokens that would have been read from cache had the prefix matched the previous request.

                - `BetaCacheMissPreviousMessageNotFound object`

                  A `cache_miss_reason` for when the API doesn't have a stored record of the request that `diagnostics.previous_message_id` references.

                  This doesn't mean that this request changed.

                  See the [cache diagnostics guide](https://platform.claude.com/docs/en/build-with-claude/cache-diagnostics?sdk=http#cache-miss-reason-types) to learn what to change for each reason.

                  - `type: "previous_message_not_found"`

                    default: previous_message_not_found

                - `BetaCacheMissUnavailable object`

                  A `cache_miss_reason` for when the API can't give a diagnosis. The request itself was processed normally.

                  This includes a request whose `model`, `system`, and `tools` match the previous request's but whose other prompt-affecting parameters, such as `thinking` or `tool_choice`, differ.

                  See the [cache diagnostics guide](https://platform.claude.com/docs/en/build-with-claude/cache-diagnostics?sdk=http#cache-miss-reason-types) to learn what to change for each reason.

                  - `type: "unavailable"`

                    default: unavailable

            - `model: Model`

              The model that will complete your prompt.

              See [models](https://docs.anthropic.com/en/docs/models-overview) for additional details and options.

            - `role: "assistant"`

              Conversational role of the generated message.

              This will always be `"assistant"`.

              default: assistant

            - `stop_details: BetaStopDetails or null`

              Structured information about why model output stopped.

              This is `null` when the `stop_reason` has no additional detail to report.

              - `BetaRefusalStopDetails object`

                Structured information about a refusal.

                - `type: "refusal"`

                  default: refusal

                - `category: "cyber" or "bio" or "frontier_llm" or 3 more or null`

                  The policy category that triggered the refusal.

                  `null` when the refusal doesn't map to a named category.

                  - `"cyber"`

                    The request could enable cyber harm, such as malware or exploit development. Benign cybersecurity work can also trigger this category.

                  - `"bio"`

                    The request could enable biological harm, such as dangerous lab methods. Beneficial life sciences work can also trigger this category.

                  - `"frontier_llm"`

                    The request may involve work that could speed up frontier AI development. Adjacent AI research work can also trigger this category.

                  - `"reasoning_extraction"`

                    The request asks the model to reproduce its internal reasoning in the response text. To get reasoning in a structured form instead, use [adaptive thinking](https://platform.claude.com/docs/en/build-with-claude/adaptive-thinking?sdk=http).

                  - `"general_harms"`

                    The request could be related to an area that was determined as harmful. Benign work might sometimes trigger this category.

                  - `"cryptanalysis"`

                    The request could help with research aimed at breaking widely used cryptography deployed in real-world systems, including legacy or deprecated schemes, or at solving the math problems that this cryptography relies on. Benign math and cybersecurity work can also trigger this category.

                - `explanation: string or null`

                  Human-readable explanation of the refusal.

                  This text is not guaranteed to be stable. `null` when no explanation is available for the category.

                - `fallback_credit_token: string or null`

                  Opaque code that refunds the cache-miss cost when retrying this refused
                  request on the fallback model. Pass it as `fallback_credit_token` on the
                  retry request. Expires 5 minutes after the refusal.

                  The retry is sent either with the same request body (`system`, `messages`,
                  `tools`, and other render-shaping fields), or with the same body plus one
                  appended `assistant` message whose content is the partial text (with any
                  trailing whitespace stripped from the final text block) and paired
                  server-tool blocks from this refusal — which also authorizes that
                  appended turn as an assistant-prefill continuation on models that otherwise
                  disallow prefill. A token minted mid-server-tool-loop whose partial content
                  was continuable may only be redeemed the second way — if a same-body retry
                  is rejected with a 400 saying the token must be redeemed by continuing the
                  partial response, retry the second way instead. Either way: same workspace,
                  same platform; a mismatch is a 400. Resending a token for an already-warm
                  prefix is permitted but yields no additional credit.

                  `null` when the refused model isn't eligible for a fallback credit.

                - `fallback_has_prefill_claim: boolean or null`

                  Whether the accompanying `fallback_credit_token` may be redeemed with the
                  appended-assistant retry form. Only set when `fallback_credit_token` is
                  present.

                  `true`: retry by resending the same request body plus one appended
                  `assistant` message whose content is this response's `content` with any
                  trailing whitespace stripped from the final text block and unpaired
                  `tool_use` blocks omitted (the same appended-turn shape described on
                  `fallback_credit_token`), with the token attached. `false`: retry by
                  resending the original request body unchanged, with the token attached —
                  the appended-assistant form is not available for this refusal (no
                  continuable partial content, or the request uses `output_format` or a
                  `tool_choice` that forces tool use). One exception: when the request used
                  `output_format` or a forced `tool_choice` and the refusal arrived after
                  server tools (including MCP connector tools) had already executed, the
                  token may not be redeemable by either retry form; if the exact-body retry
                  is then rejected with a 400 saying the token must be redeemed by
                  continuing the partial response, discard the token and retry without it.

                  Advisory: if an appended-assistant retry is rejected with a 400 despite
                  `true`, fall back to resending the original request body with the token.

                - `recommended_model: string or null`

                  The server's suggested retry target for this refusal. Populated when a fallback attempt could not be made (the fallback model's rate limit was exhausted, or it was overloaded); names the fallback model the caller can retry directly. Null otherwise.

                - `resumption: BetaRefusalStopDetailsResumption or null`

                  Whether another model can take over the turn with a token. `null` when the request does not enable `resumption`. When it is set, `fallback_credit_token` and `fallback_has_prefill_claim` are `null`.

                  - `BetaResumptionAvailableOnOtherModel object`

                    This refusal has a token for another model.

                    - `type: "available_on_other_model"`

                      default: available_on_other_model

                    - `token: string`

                      Opaque token that lets another model take over the turn. Send the request again with `model` set to a permitted fallback target of the model that refused, without `fallbacks`, and with `resumption` set to `{"type": "enabled", "token": "..."}`, using this value as the token. To continue the turn, end `messages` in all of the complete blocks of the turn. To start again, send none of them. The token expires 5 minutes after the refusal.

                  - `BetaResumptionUnavailable object`

                    This stop has no token.

                    - `type: "unavailable"`

                      default: unavailable

              - `BetaPauseStopDetails object`

                The server paused the turn. The caller continues it by sending the request again with the response's content at the end of `messages` in an `assistant` message. That request also sends the token, or disables `resumption`.

                - `type: "pause_turn"`

                  default: pause_turn

                - `resumption: BetaStopDetailsResumption`

                  Whether this stop has a token.

                  - `BetaResumptionAvailable object`

                    This stop has a token.

                    - `type: "available"`

                      default: available

                    - `token: string`

                      Opaque token that continues the turn. Send the request again with the response's content at the end of `messages` in an `assistant` message, and `resumption` set to `{"type": "enabled", "token": "..."}`, using this value as the token.

                      Store the token and send it back unchanged, within 24 hours. It can be far larger than the rest of the response, and its size and encoding can change.

                  - `BetaResumptionUnavailable object`

                    This stop has no token.

              - `BetaMaxTokensStopDetails object`

                The response reached `max_tokens`.

                - `type: "max_tokens"`

                  default: max_tokens

                - `resumption: BetaStopDetailsResumption`

                  Whether this stop has a token.

              - `BetaServerTimeoutStopDetails object`

                The response reached the server timeout.

                - `type: "server_timeout"`

                  default: server_timeout

                - `resumption: BetaStopDetailsResumption`

                  Whether this stop has a token.

              - `BetaEndTurnStopDetails object`

                The model reached a natural stopping point.

                - `type: "end_turn"`

                  default: end_turn

              - `BetaToolUseStopDetails object`

                The model called one or more tools.

                - `type: "tool_use"`

                  default: tool_use

              - `BetaStopSequenceStopDetails object`

                The model wrote a stop sequence.

                - `type: "stop_sequence"`

                  default: stop_sequence

              - `BetaCompactionStopDetails object`

                The server compacted the conversation.

                - `type: "compaction"`

                  default: compaction

              - `BetaModelContextWindowExceededStopDetails object`

                The turn filled the model's context window.

                - `type: "model_context_window_exceeded"`

                  default: model_context_window_exceeded

              - `BetaSchemaEnforcementFailedStopDetails object`

                The model's output didn't match your schema.

                - `type: "schema_enforcement_failed"`

                  default: schema_enforcement_failed

            - `stop_reason: BetaStopReason or null`

              The reason the response stopped.

              Possible values:

              * `"end_turn"`: The model reached a natural stopping point.
              * `"max_tokens"`: The response reached your `max_tokens` limit or the model's maximum.
              * `"stop_sequence"`: The model generated one of your `stop_sequences`.
              * `"tool_use"`: The model called one or more tools.
              * `"pause_turn"`: The API paused a long-running turn. To continue, send the response back as-is in another request.
              * `"refusal"`: Streaming classifiers intervened to handle a possible policy violation.
              * `"model_context_window_exceeded"`: The model reached its context window limit.
              * `"schema_enforcement_failed"`: The model's output didn't match the schema of your output format or strict tool. Discard the response, and don't run its tool calls.

              This value is null only in the `message_start` event of a streaming response.

              - `"end_turn"`

              - `"max_tokens"`

              - `"stop_sequence"`

              - `"tool_use"`

              - `"pause_turn"`

              - `"server_timeout"`

              - `"compaction"`

              - `"refusal"`

              - `"model_context_window_exceeded"`

              - `"schema_enforcement_failed"`

            - `stop_sequence: string or null`

              Which custom stop sequence was generated, if any.

              This value will be a non-null string if one of your custom stop sequences was generated.

            - `usage: BetaUsage`

              Billing and rate-limit usage.

              Anthropic's API bills and rate-limits by token counts, as tokens represent the underlying cost to our systems.

              Under the hood, the API transforms requests into a format suitable for the model. The model's output then goes through a parsing stage before becoming an API response. As a result, the token counts in `usage` will not match one-to-one with the exact visible content of an API request or response.

              For example, `output_tokens` will be non-zero, even for an empty string response from Claude.

              Total input tokens in a request is the summation of `input_tokens`, `cache_creation_input_tokens`, and `cache_read_input_tokens`.

              - `cache_creation: BetaCacheCreation or null`

                Breakdown of cached tokens by TTL

                - `ephemeral_1h_input_tokens: number`

                  The number of input tokens used to create the 1 hour cache entry.

                  default: 0, minimum: 0

                - `ephemeral_5m_input_tokens: number`

                  The number of input tokens used to create the 5 minute cache entry.

                  default: 0, minimum: 0

              - `cache_creation_input_tokens: number or null`

                The number of input tokens used to create the cache entry.

                minimum: 0

              - `cache_read_input_tokens: number or null`

                The number of input tokens read from the cache.

                minimum: 0

              - `fallback_credit: BetaFallbackCreditUsage or null`

                Outcome of the `fallback_credit_token` presented on this request.

                Present on every response to a non-batch request that carried a
                `fallback_credit_token`, in either redemption mode; absent otherwise (batch
                items accept and ignore the token and carry no outcome object).

                - `status: BetaFallbackCreditRedeemed or BetaFallbackCreditNotApplied`

                  Whether the fallback-credit reprice was applied to this response's billing.

                  A union discriminated on `type`. `redeemed`: the retry is billed as if
                  the conversation had been on the retry model all along — including when the
                  resulting shift is zero because there was nothing to move. `not_applied`:
                  no reprice was applied; the arm's `reason` says why.

                  - `BetaFallbackCreditRedeemed object`

                    The reprice was applied: the retry is billed as if the conversation
                    had been on the retry model all along.

                    - `type: "redeemed"`

                      default: redeemed

                  - `BetaFallbackCreditNotApplied object`

                    No reprice was applied; `reason` says why.

                    - `type: "not_applied"`

                      default: not_applied

                    - `reason: "body_mismatch" or "continuation_excluded" or "continuation_only" or 9 more`

                      Why the reprice was not applied.

                      A closed enum; additions to the redemption-check vocabulary arrive as
                      deliberate schema updates.

                      - `"body_mismatch"`

                      - `"continuation_excluded"`

                      - `"continuation_only"`

                      - `"expired"`

                      - `"invalid_target_model"`

                      - `"not_enabled"`

                      - `"reprice_unavailable"`

                      - `"temporarily_unavailable"`

                      - `"variant_fields_present"`

                      - `"wrong_organization"`

                      - `"wrong_platform"`

                      - `"wrong_workspace"`

                    - `remove_to_redeem: optional array of string or null`

                      Request fields to remove before retrying, so the retry can redeem this
                      token.

                      Present exactly when `reason` is `variant_fields_present` — never null,
                      never an empty array; absent otherwise. Fields are named only from your own request, and only after
                      the sealed variant hash matched. A served best-effort retry has already
                      been billed at normal price; nothing redeems retroactively, but a corrected
                      re-send inside the token's five-minute window can still redeem.

              - `inference_geo: string or null`

                The geographic region where inference was performed for this request.

              - `input_tokens: number`

                The number of input tokens which were used.

                minimum: 0

              - `iterations: BetaIterationsUsage or null`

                Per-iteration token usage breakdown.

                Each entry represents one sampling iteration, with its own input/output token counts and cache statistics, discriminated by `type`. For `message` entries (model sampling iterations, such as the turns of a server-side tool use loop), this allows you to:

                - Calculate the context window size from the last `message` entry
                - Understand token accumulation across server-side tool use loops

                A `compaction` entry reports the token usage of the compaction operation itself — the server-side request that summarizes the context being closed — NOT the size of the context that was compacted away, and its token counts can be much smaller than that closed context (for example, a compaction that closes a ~200k-token context can report only a few thousand tokens). Do not derive the context window size from a `compaction` entry, even when it is the last entry. A `compaction` entry's tokens are not included in the top-level `usage` fields. When an input-token trigger is in effect (the default — 150,000 tokens unless configured otherwise), each `compaction` entry closes a context that had reached at least that threshold, though the context can exceed it by the final iteration's output and tool results.

                - `BetaMessageIterationUsage object`

                  Token usage for a sampling iteration.

                  - `type: "message"`

                    Usage for a sampling iteration

                    default: message

                  - `cache_creation: BetaCacheCreation or null`

                    Breakdown of cached tokens by TTL

                  - `cache_creation_input_tokens: number`

                    The number of input tokens used to create the cache entry.

                    default: 0, minimum: 0

                  - `cache_read_input_tokens: number`

                    The number of input tokens read from the cache.

                    default: 0, minimum: 0

                  - `input_tokens: number`

                    The number of input tokens which were used.

                    minimum: 0

                  - `model: Model or null`

                    The model that will complete your prompt.

                    See [models](https://docs.anthropic.com/en/docs/models-overview) for additional details and options.

                  - `output_tokens: number`

                    The number of output tokens which were used.

                    minimum: 0

                - `BetaCompactionIterationUsage object`

                  Token usage for a compaction iteration.

                  - `type: "compaction"`

                    Usage for a compaction iteration

                    default: compaction

                  - `cache_creation: BetaCacheCreation or null`

                    Breakdown of cached tokens by TTL

                  - `cache_creation_input_tokens: number`

                    The number of input tokens used to create the cache entry.

                    default: 0, minimum: 0

                  - `cache_read_input_tokens: number`

                    The number of input tokens read from the cache.

                    default: 0, minimum: 0

                  - `input_tokens: number`

                    The number of input tokens which were used.

                    minimum: 0

                  - `output_tokens: number`

                    The number of output tokens which were used.

                    minimum: 0

                - `BetaAdvisorMessageIterationUsage object`

                  Token usage for an advisor sub-inference iteration.

                  - `type: "advisor_message"`

                    Usage for an advisor sub-inference iteration

                    default: advisor_message

                  - `cache_creation: BetaCacheCreation or null`

                    Breakdown of cached tokens by TTL

                  - `cache_creation_input_tokens: number`

                    The number of input tokens used to create the cache entry.

                    default: 0, minimum: 0

                  - `cache_read_input_tokens: number`

                    The number of input tokens read from the cache.

                    default: 0, minimum: 0

                  - `input_tokens: number`

                    The number of input tokens which were used.

                    minimum: 0

                  - `model: Model`

                    The model that will complete your prompt.

                    See [models](https://docs.anthropic.com/en/docs/models-overview) for additional details and options.

                  - `output_tokens: number`

                    The number of output tokens which were used.

                    minimum: 0

                - `BetaFallbackMessageIterationUsage object`

                  Token usage for the fallback-model attempt of a server-side fallback request.

                  The terminal entry of a fallback-served turn: when a fallback hop's
                  output is the returned message, the entry for the iteration that
                  completed it carries this type in place of `message`. A declined hop
                  and the serving hop's earlier tool-loop iterations produce `message`
                  entries. Whether a fallback model served the response is signalled by
                  the presence of this entry in `usage.iterations`.

                  - `type: "fallback_message"`

                    Usage for the fallback-model attempt that served the response

                    default: fallback_message

                  - `cache_creation: BetaCacheCreation or null`

                    Breakdown of cached tokens by TTL

                  - `cache_creation_input_tokens: number`

                    The number of input tokens used to create the cache entry.

                    default: 0, minimum: 0

                  - `cache_read_input_tokens: number`

                    The number of input tokens read from the cache.

                    default: 0, minimum: 0

                  - `input_tokens: number`

                    The number of input tokens which were used.

                    minimum: 0

                  - `model: Model`

                    The model that will complete your prompt.

                    See [models](https://docs.anthropic.com/en/docs/models-overview) for additional details and options.

                  - `output_tokens: number`

                    The number of output tokens which were used.

                    minimum: 0

              - `output_tokens: number`

                The number of output tokens which were used.

                minimum: 0

              - `output_tokens_details: BetaOutputTokensDetails or null`

                Breakdown of output tokens by category.

                `output_tokens` remains the inclusive, authoritative total used for billing.
                This object provides a read-only decomposition for observability — for example,
                how many of the billed output tokens were spent on internal reasoning that may
                have been summarized before being returned to you.

                - `thinking_tokens: number`

                  Number of output tokens the model generated as internal reasoning, including
                  the thinking-block delimiter tokens.

                  Reflects the raw reasoning the model produced, not the (possibly shorter)
                  summarized thinking text returned in the response body. It may differ from the model's exact
                  generation count by a small number of tokens. Always ≤ `output_tokens`;
                  `output_tokens - thinking_tokens` approximates the non-reasoning output.

                  default: 0, minimum: 0

              - `server_tool_use: BetaServerToolUsage or null`

                The number of server tool requests.

                - `web_fetch_requests: number`

                  The number of web fetch tool requests.

                  default: 0, minimum: 0

                - `web_search_requests: number`

                  The number of web search tool requests.

                  default: 0, minimum: 0

              - `service_tier: "standard" or "priority" or "batch" or null`

                If the request used the priority, standard, or batch tier.

                - `"standard"`

                - `"priority"`

                - `"batch"`

              - `speed: "standard" or "fast" or null`

                The inference speed mode used for this request.

                - `"standard"`

                - `"fast"`

            - `incomplete_content: optional array of BetaIncompleteContentBlock`

              The block that was left out of `content` because the response stopped before the block finished. `[]` when no block was left out or the block is not shown, and in `message_start`: a streaming client builds the list from the block that closes with `incomplete: true`. Do not send an item back in a request.

              - `BetaIncompleteTextBlock object`

                - `type: "incomplete_text"`

                  default: incomplete_text

                - `citations: array of BetaTextCitation or null`

                  - `BetaCitationCharLocation object`

                  - `BetaCitationPageLocation object`

                  - `BetaCitationContentBlockLocation object`

                  - `BetaCitationsWebSearchResultLocation object`

                  - `BetaCitationSearchResultLocation object`

                - `text: string`

              - `BetaIncompleteThinkingBlock object`

                - `type: "incomplete_thinking"`

                  default: incomplete_thinking

                - `thinking: string`

              - `BetaIncompleteToolUseBlock object`

                - `type: "incomplete_tool_use"`

                  default: incomplete_tool_use

                - `name: string`

                - `partial_json: string`

                  The input so far. It can be empty, and it can be invalid JSON.

                - `tool_use_id: string`

                - `toolset_name: string or null`

                - `caller: optional BetaToolUseCaller`

                  Which party invoked the tool call: the model directly, or a server tool on its behalf.

                  - `BetaDirectCaller object`

                    Tool invocation directly from the model.

                  - `BetaServerToolCaller object`

                    Tool invocation generated by a server-side tool.

                  - `BetaServerToolCaller20260120 object`

              - `BetaIncompleteServerToolUseBlock object`

                - `type: "incomplete_server_tool_use"`

                  default: incomplete_server_tool_use

                - `name: string`

                - `partial_json: string`

                  The input so far. It can be empty, and it can be invalid JSON.

                - `tool_use_id: string`

                - `caller: optional BetaToolUseCaller`

                  Which party invoked the tool call: the model directly, or a server tool on its behalf.

              - `BetaIncompleteMCPToolUseBlock object`

                - `type: "incomplete_mcp_tool_use"`

                  default: incomplete_mcp_tool_use

                - `name: string`

                - `partial_json: string`

                  The input so far. It can be empty, and it can be invalid JSON.

                - `server_name: string`

                - `tool_use_id: string`

            - `input_transformations: optional array of BetaInputTransformation or null`

              Changes the API made to the request's input before showing it to the model,
              and blocks that failed a binding check but were left unchanged: one entry per
              block, in request order. Two entry types today. `thinking_dropped` — a
              `thinking`, `redacted_thinking` or `connector_text` block from the request's
              `messages` that was removed from the prompt instead of being shown to the
              model because it failed a binding check. `thinking_mismatch_allowed` — a
              `thinking` or `redacted_thinking` block that failed the conversation check
              (the conversation before it differs from the one it was created in, or it
              carries no record of one on a model that requires it) and was shown to the
              model all the same, because that check is not enforced for this request.
              More entry types may be added over time; ignore types you do not recognize.

              Requires `anthropic-beta: thinking-binding-controls-2026-08-01`. With this
              header, models that support extended thinking always return this array, even
              if it's empty (`[]`). Without the header, the API can still remove blocks but
              won't report them. Removed blocks don't count toward `usage.input_tokens`;
              blocks left in place do. When streaming, the array arrives in `message_start`.
              If a `message_delta` event sends the array again, use the last copy. After a
              mid-stream server-side model fallback, that copy lists the entries for the
              model that served the response.

              - `BetaThinkingDroppedInputTransformation object`

                - `type: "thinking_dropped"`

                  Always `thinking_dropped` for this entry type.

                  default: thinking_dropped

                - `path: string`

                  Where the removed block was in your request, as `messages.{i}.content.{j}`:
                  `i` indexes the `messages` array you sent and `j` that message's `content`
                  array — the same form error messages use.

                - `reason: "model_binding_mismatch" or "prefix_binding_mismatch" or "organization_binding_mismatch" or "end_user_binding_mismatch"`

                  Which binding check removed the block: `model_binding_mismatch` — it was
                  created by a model whose reasoning the requested model may not read;
                  `prefix_binding_mismatch` — the conversation before it differs from the
                  conversation it was created in (the rest of that turn's consecutive thinking
                  blocks are removed with it, each with this reason);
                  `organization_binding_mismatch` — it was created under a different
                  organization (an Anthropic organization, AWS account or Google Cloud project)
                  and this organization is not one of its additional organizations;
                  `end_user_binding_mismatch` — it was created for a different end user, or
                  was removed by the consumer-organization binding. A block that would fail
                  several checks reports one reason, in this order of precedence:
                  `organization_binding_mismatch`, `end_user_binding_mismatch`,
                  `model_binding_mismatch`, `prefix_binding_mismatch`.

                  - `"model_binding_mismatch"`

                  - `"prefix_binding_mismatch"`

                  - `"organization_binding_mismatch"`

                  - `"end_user_binding_mismatch"`

              - `BetaThinkingMismatchAllowedInputTransformation object`

                - `type: "thinking_mismatch_allowed"`

                  Always `thinking_mismatch_allowed` for this entry type.

                  default: thinking_mismatch_allowed

                - `path: string`

                  Where the block is in your request, as `messages.{i}.content.{j}`:
                  `i` indexes the `messages` array you sent and `j` that message's `content`
                  array — the same form error messages use.

                - `reason: "model_binding_mismatch" or "prefix_binding_mismatch" or "organization_binding_mismatch" or "end_user_binding_mismatch"`

                  Which binding check the block failed; the block was shown to the model all
                  the same. Always `prefix_binding_mismatch` today — the conversation before
                  the block differs from the conversation it was created in, or the block
                  carries no record of one on a model that requires it. Were the check
                  enforced for this request, the block would have been removed or the request
                  rejected (`thinking.block_binding.prefix_mismatch_behavior`). A removal also
                  takes the rest of that turn's consecutive thinking blocks, whereas here each
                  block is checked on its own, so `thinking_mismatch_allowed` entries are a
                  lower bound on what enforcement would remove.

                  - `"model_binding_mismatch"`

                  - `"prefix_binding_mismatch"`

                  - `"organization_binding_mismatch"`

                  - `"end_user_binding_mismatch"`

      - `content_unavailable_reason: BetaComplianceReviewContentUnavailableReason or null`

        Why `content` is null. Null when `content` is set. New types can appear, so accept a type that you don't know.

        - `BetaComplianceReviewContentNotCaptured object`

          No copy of the message was stored.

          - `type: "not_captured"`

        - `BetaComplianceReviewStoredCopyUnavailable object`

          A copy of the message was stored and can't be returned.

          - `type: "stored_copy_unavailable"`

      - `message_id: string`

        The ID of the message, such as `msg_...`.

      - `model: string or null`

        The model that the call named. Null when none was recorded.

  - `item_id: string`

    The ID of the item. For a message, its own ID, such as `msg_...`.

  - `organization_id: string`

    The UUID of the organization that the item belongs to. For a message, the organization that sent it.

  - `read_reason: BetaComplianceReviewReadReason`

    Why the item is readable. New types can appear, so accept a type that you don't know.

    - `BetaComplianceReviewSafeguardsReason object`

      Anthropic flagged the item for your organization to review.

      - `type: "safeguards_review"`

  - `user_profile_id: string or null`

    The ID of the user profile that the item was attributed to (`uprof_...`). Null when none was recorded.

  - `workspace_id: string or null`

    The ID of the workspace (`wrkspc_...`). Null when the item isn't attributed to a workspace.

#### Example

```bash
curl https://api.anthropic.com/v1/compliance/review/items/$ITEM_ID \
    -H 'anthropic-version: 2026-10-21' \
    -H "Authorization: Bearer $ANTHROPIC_API_KEY"
```

##### Response (200)

```json
{
  "actor": {
    "email_address": "email_address",
    "type": "user_actor",
    "user_id": "user_id"
  },
  "content_expires_at": "2019-12-27T18:11:19.117Z",
  "created_at": "2019-12-27T18:11:19.117Z",
  "details": {
    "content": {
      "request": {
        "foo": "bar"
      },
      "response": {
        "id": "msg_013Zva2CMHLNnXjNJJKqJ2EF",
        "container": {
          "id": "container_011CpZohnwH4vuy7gazohgSP",
          "expires_at": "2019-12-27T18:11:19.117Z",
          "skills": [
            {
              "skill_id": "pdf",
              "type": "anthropic",
              "version": "latest"
            }
          ]
        },
        "content": [
          {
            "citations": null,
            "text": "Hi! My name is Claude.",
            "type": "text"
          }
        ],
        "context_management": {
          "applied_edits": [
            {
              "cleared_input_tokens": 0,
              "cleared_tool_uses": 0,
              "type": "clear_tool_uses_20250919"
            }
          ]
        },
        "diagnostics": null,
        "model": "claude-opus-5-5",
        "role": "assistant",
        "stop_details": null,
        "stop_reason": "end_turn",
        "stop_sequence": null,
        "type": "message",
        "usage": {
          "cache_creation": {
            "ephemeral_1h_input_tokens": 0,
            "ephemeral_5m_input_tokens": 0
          },
          "cache_creation_input_tokens": 2051,
          "cache_read_input_tokens": 2051,
          "fallback_credit": {
            "status": {
              "type": "redeemed"
            }
          },
          "inference_geo": "global",
          "input_tokens": 2095,
          "iterations": [
            {
              "cache_creation": {
                "ephemeral_1h_input_tokens": 0,
                "ephemeral_5m_input_tokens": 0
              },
              "cache_creation_input_tokens": 0,
              "cache_read_input_tokens": 0,
              "input_tokens": 0,
              "model": "claude-opus-5-6",
              "output_tokens": 0,
              "type": "message"
            }
          ],
          "output_tokens": 503,
          "output_tokens_details": {
            "thinking_tokens": 0
          },
          "server_tool_use": {
            "web_fetch_requests": 2,
            "web_search_requests": 0
          },
          "service_tier": "standard",
          "speed": "standard"
        },
        "incomplete_content": [
          {
            "citations": [
              {
                "cited_text": "The grass is green. The sky is blue.",
                "document_index": 0,
                "document_title": "My Document",
                "end_char_index": 36,
                "file_id": "file_011CNha8iCJcU1wXNR6q4V8w",
                "start_char_index": 0,
                "type": "char_location"
              }
            ],
            "text": "text",
            "type": "incomplete_text"
          }
        ],
        "input_transformations": []
      },
      "type": "create_message"
    },
    "content_unavailable_reason": {
      "type": "not_captured"
    },
    "message_id": "message_id",
    "model": "model",
    "type": "message"
  },
  "item_id": "item_id",
  "organization_id": "organization_id",
  "read_reason": {
    "type": "safeguards_review"
  },
  "type": "compliance_review_item",
  "user_profile_id": "user_profile_id",
  "workspace_id": "workspace_id"
}
```

#### Example (Claude Platform on AWS)

```bash
curl https://aws-external-anthropic.$AWS_REGION.api.aws/v1/compliance/review/items/$ITEM_ID \
    -H 'anthropic-version: 2026-10-21' \
    --aws-sigv4 "aws:amz:$AWS_REGION:aws-external-anthropic" \
    --user "$AWS_ACCESS_KEY_ID:$AWS_SECRET_ACCESS_KEY" \
    -H "x-amz-security-token: $AWS_SESSION_TOKEN" \
    -H "anthropic-workspace-id: $ANTHROPIC_AWS_WORKSPACE_ID"
```

#### Example (Google Cloud, Anthropic managed)

```bash
curl https://claude.googleapis.com/v1/projects/$ANTHROPIC_GOOGLE_CLOUD_PROJECT/locations/global/claudeOrganization/invoke/v1/compliance/review/items/$ITEM_ID \
    -H 'anthropic-version: 2026-10-21' \
    -H "Authorization: Bearer $(gcloud auth application-default print-access-token)"
```

## Beta › Organization

### Get Current Organization

**GET** `/v1/organizations/me`

Retrieve information about the organization associated with the authenticated API key.

#### Headers

- `"anthropic-version": optional string`

  The version of the Claude API you want to use.

  Read more about versioning and our version history [here](https://platform.claude.com/docs/en/api/versioning?sdk=http).

#### Returns

- `BetaOrganization object`

  - `type: "organization"`

    Object type.

    For Organizations, this is always `"organization"`.

    default: organization

  - `id: string`

    ID of the Organization.

    format: uuid

  - `name: string`

    Name of the Organization.

#### Example

```bash
curl https://api.anthropic.com/v1/organizations/me \
    -H 'anthropic-version: 2026-10-21' \
    -H "Authorization: Bearer $ANTHROPIC_API_KEY"
```

##### Response (200)

```json
{
  "id": "12345678-1234-5678-1234-567812345678",
  "name": "Organization Name",
  "type": "organization"
}
```

## Beta › Organization › API Keys

### List API Keys

**GET** `/v1/organizations/api_keys`

List API Keys

#### Query parameters

- `after_id: optional string`

  ID of the object to use as a cursor for pagination. When provided, returns the page of results immediately after this object.

- `before_id: optional string`

  ID of the object to use as a cursor for pagination. When provided, returns the page of results immediately before this object.

- `created_by_user_id: optional string`

  Filter by the ID of the User who created the object.

- `"key_types[]": optional array of BetaAPIKeyType`

  Filter by type of API key. Admin API keys are listed only if you ask for them.

  - `"legacy_admin"`

  - `"legacy_workspace"`

  - `"service_account"`

  - `"user"`

- `limit: optional number`

  Number of items to return per page.

  Defaults to `20`. Ranges from `1` to `1000`.

  default: 20, minimum: 1, maximum: 1000

- `"principal_ids[]": optional array of string`

  Filter by the ID of the user or service account that the API key acts as.
  An empty value matches the API keys that act as neither.

- `status: optional "active" or "archived" or "expired" or "inactive"`

  Filter by API key status.

  - `"active"`

  - `"archived"`

  - `"expired"`

  - `"inactive"`

- `workspace_id: optional string`

  Filter by Workspace ID.

#### Headers

- `"anthropic-version": optional string`

  The version of the Claude API you want to use.

  Read more about versioning and our version history [here](https://platform.claude.com/docs/en/api/versioning?sdk=http).

#### Returns

- `data: array of BetaAPIKey`

  - `type: "api_key"`

    Object type.

    For API Keys, this is always `"api_key"`.

    default: api_key

  - `id: string`

    ID of the API key.

  - `created_at: string`

    RFC 3339 datetime string indicating when the API Key was created.

    format: date-time

  - `created_by: BetaAPIKeyCreatedBy or null`

    The ID and type of the actor that created the API key, or `null` when the
    creator is not recorded (legacy, workload-identity-federated, or
    system-created keys).

    - `type: "service_account" or "user"`

      Type of the actor that created the object.

      - `"service_account"`

      - `"user"`

    - `id: string`

      ID of the actor that created the object.

  - `expires_at: string or null`

    RFC 3339 datetime string indicating when the API Key expires, or `null` if it never expires.

    format: date-time

  - `key_type: BetaAPIKeyType`

    Type of the API key.

    - `"user"` or `"service_account"`: acts as the user or service account in `principal`.
    - `"legacy_workspace"`: has a Workspace and no `principal`.
    - `"legacy_admin"`: an Admin API key, which has no Workspace and no `principal`.

    No type will ever need more data, because `principal` and `scope` hold it.

    - `"legacy_admin"`

    - `"legacy_workspace"`

    - `"service_account"`

    - `"user"`

  - `name: string`

    Name of the API key.

  - `partial_key_hint: string or null`

    Partially redacted hint for the API key.

  - `principal: BetaAPIKeyUserActor or BetaAPIKeyServiceAccountActor or null`

    The principal the API key acts as (a User or a Service Account), or `null` if the API key is not bound to a principal.

    - `BetaAPIKeyUserActor object`

      - `type: "user_actor"`

        Principal type. Always `"user_actor"` for a User.

        default: user_actor

      - `user_id: string`

        ID of the User the API key acts as.

    - `BetaAPIKeyServiceAccountActor object`

      - `type: "service_account_actor"`

        Principal type. Always `"service_account_actor"` for a Service Account.

        default: service_account_actor

      - `service_account_id: string`

        ID of the Service Account the API key acts as.

  - `scope: BetaAPIKeyOrganizationScope or BetaAPIKeyWorkspaceScope`

    Where the API key belongs: its Workspace (`{"type": "workspace", "workspace_id": "wrkspc_..."}`, with the Workspace's real ID even when it is the organization's default Workspace), or the organization (`{"type": "organization"}`) for an Admin API key or a principal-bound API key that has no Workspace.

    - `BetaAPIKeyOrganizationScope object`

      - `type: "organization"`

        Scope type. Always `"organization"`: the API key has no Workspace. Only a principal-bound API key or an Admin API key can have this scope.

        default: organization

    - `BetaAPIKeyWorkspaceScope object`

      - `type: "workspace"`

        Scope type. Always `"workspace"`: the API key belongs to one Workspace.

        default: workspace

      - `workspace_id: string`

        ID of the Workspace the API key belongs to, including when it is the organization's default Workspace.

  - `status: "active" or "archived" or "expired" or "inactive"`

    Status of the API key.

    - `"active"`

    - `"archived"`

    - `"expired"`

    - `"inactive"`

- `first_id: string or null`

  First ID in the `data` list. Can be used as the `before_id` for the previous page.

- `has_more: boolean`

  Indicates if there are more results in the requested page direction.

- `last_id: string or null`

  Last ID in the `data` list. Can be used as the `after_id` for the next page.

#### Example

```bash
curl https://api.anthropic.com/v1/organizations/api_keys \
    -H 'anthropic-version: 2026-10-21' \
    -H "Authorization: Bearer $ANTHROPIC_API_KEY"
```

##### Response (200)

```json
{
  "data": [
    {
      "id": "apikey_01BcDeFgHjKmNpQrStUvWxYz",
      "created_at": "2024-10-30T23:58:27.427722Z",
      "created_by": {
        "id": "user_01WxYzAbCdEfGhJkMnPqRsTu",
        "type": "user"
      },
      "expires_at": "2024-10-30T23:58:27.427722Z",
      "key_type": "user",
      "name": "Developer Key",
      "partial_key_hint": "sk-ant-api03-R2D...igAA",
      "principal": {
        "type": "user_actor",
        "user_id": "user_01WxYzAbCdEfGhJkMnPqRsTu"
      },
      "scope": {
        "type": "workspace",
        "workspace_id": "wrkspc_01AbCdEfGhJkLmNpQrStUvWx"
      },
      "status": "active",
      "type": "api_key"
    }
  ],
  "first_id": "first_id",
  "has_more": true,
  "last_id": "last_id"
}
```

### Retrieve API Key (Admin API)

**GET** `/v1/organizations/api_keys/{api_key_id}`

Retrieve information about a single API key in your organization, looked up by its ID. This Admin API endpoint requires an Admin API key, is intended for programmatic key management, and never returns the key's secret value. To view or create your own API keys, go to [API keys](https://platform.claude.com/keys/api-keys) in the Claude Console.

#### Path parameters

- `api_key_id: string`

  ID of the API key.

#### Headers

- `"anthropic-version": optional string`

  The version of the Claude API you want to use.

  Read more about versioning and our version history [here](https://platform.claude.com/docs/en/api/versioning?sdk=http).

#### Returns

- `BetaAPIKey object`

  - `type: "api_key"`

    Object type.

    For API Keys, this is always `"api_key"`.

    default: api_key

  - `id: string`

    ID of the API key.

  - `created_at: string`

    RFC 3339 datetime string indicating when the API Key was created.

    format: date-time

  - `created_by: BetaAPIKeyCreatedBy or null`

    The ID and type of the actor that created the API key, or `null` when the
    creator is not recorded (legacy, workload-identity-federated, or
    system-created keys).

    - `type: "service_account" or "user"`

      Type of the actor that created the object.

      - `"service_account"`

      - `"user"`

    - `id: string`

      ID of the actor that created the object.

  - `expires_at: string or null`

    RFC 3339 datetime string indicating when the API Key expires, or `null` if it never expires.

    format: date-time

  - `key_type: BetaAPIKeyType`

    Type of the API key.

    - `"user"` or `"service_account"`: acts as the user or service account in `principal`.
    - `"legacy_workspace"`: has a Workspace and no `principal`.
    - `"legacy_admin"`: an Admin API key, which has no Workspace and no `principal`.

    No type will ever need more data, because `principal` and `scope` hold it.

    - `"legacy_admin"`

    - `"legacy_workspace"`

    - `"service_account"`

    - `"user"`

  - `name: string`

    Name of the API key.

  - `partial_key_hint: string or null`

    Partially redacted hint for the API key.

  - `principal: BetaAPIKeyUserActor or BetaAPIKeyServiceAccountActor or null`

    The principal the API key acts as (a User or a Service Account), or `null` if the API key is not bound to a principal.

    - `BetaAPIKeyUserActor object`

      - `type: "user_actor"`

        Principal type. Always `"user_actor"` for a User.

        default: user_actor

      - `user_id: string`

        ID of the User the API key acts as.

    - `BetaAPIKeyServiceAccountActor object`

      - `type: "service_account_actor"`

        Principal type. Always `"service_account_actor"` for a Service Account.

        default: service_account_actor

      - `service_account_id: string`

        ID of the Service Account the API key acts as.

  - `scope: BetaAPIKeyOrganizationScope or BetaAPIKeyWorkspaceScope`

    Where the API key belongs: its Workspace (`{"type": "workspace", "workspace_id": "wrkspc_..."}`, with the Workspace's real ID even when it is the organization's default Workspace), or the organization (`{"type": "organization"}`) for an Admin API key or a principal-bound API key that has no Workspace.

    - `BetaAPIKeyOrganizationScope object`

      - `type: "organization"`

        Scope type. Always `"organization"`: the API key has no Workspace. Only a principal-bound API key or an Admin API key can have this scope.

        default: organization

    - `BetaAPIKeyWorkspaceScope object`

      - `type: "workspace"`

        Scope type. Always `"workspace"`: the API key belongs to one Workspace.

        default: workspace

      - `workspace_id: string`

        ID of the Workspace the API key belongs to, including when it is the organization's default Workspace.

  - `status: "active" or "archived" or "expired" or "inactive"`

    Status of the API key.

    - `"active"`

    - `"archived"`

    - `"expired"`

    - `"inactive"`

#### Example

```bash
curl https://api.anthropic.com/v1/organizations/api_keys/$API_KEY_ID \
    -H 'anthropic-version: 2026-10-21' \
    -H "Authorization: Bearer $ANTHROPIC_API_KEY"
```

##### Response (200)

```json
{
  "id": "apikey_01BcDeFgHjKmNpQrStUvWxYz",
  "created_at": "2024-10-30T23:58:27.427722Z",
  "created_by": {
    "id": "user_01WxYzAbCdEfGhJkMnPqRsTu",
    "type": "user"
  },
  "expires_at": "2024-10-30T23:58:27.427722Z",
  "key_type": "user",
  "name": "Developer Key",
  "partial_key_hint": "sk-ant-api03-R2D...igAA",
  "principal": {
    "type": "user_actor",
    "user_id": "user_01WxYzAbCdEfGhJkMnPqRsTu"
  },
  "scope": {
    "type": "workspace",
    "workspace_id": "wrkspc_01AbCdEfGhJkLmNpQrStUvWx"
  },
  "status": "active",
  "type": "api_key"
}
```

### Update API Key

**POST** `/v1/organizations/api_keys/{api_key_id}`

Update API Key

#### Path parameters

- `api_key_id: string`

  ID of the API key.

#### Headers

- `"anthropic-version": optional string`

  The version of the Claude API you want to use.

  Read more about versioning and our version history [here](https://platform.claude.com/docs/en/api/versioning?sdk=http).

#### Body parameters

- `name: optional string or null`

  Name of the API key.

  minLength: 1, maxLength: 500

- `status: optional "active" or "archived" or "inactive" or null`

  Status of the API key.

  - `"active"`

  - `"archived"`

  - `"inactive"`

#### Returns

- `BetaAPIKey object`

  - `type: "api_key"`

    Object type.

    For API Keys, this is always `"api_key"`.

    default: api_key

  - `id: string`

    ID of the API key.

  - `created_at: string`

    RFC 3339 datetime string indicating when the API Key was created.

    format: date-time

  - `created_by: BetaAPIKeyCreatedBy or null`

    The ID and type of the actor that created the API key, or `null` when the
    creator is not recorded (legacy, workload-identity-federated, or
    system-created keys).

    - `type: "service_account" or "user"`

      Type of the actor that created the object.

      - `"service_account"`

      - `"user"`

    - `id: string`

      ID of the actor that created the object.

  - `expires_at: string or null`

    RFC 3339 datetime string indicating when the API Key expires, or `null` if it never expires.

    format: date-time

  - `key_type: BetaAPIKeyType`

    Type of the API key.

    - `"user"` or `"service_account"`: acts as the user or service account in `principal`.
    - `"legacy_workspace"`: has a Workspace and no `principal`.
    - `"legacy_admin"`: an Admin API key, which has no Workspace and no `principal`.

    No type will ever need more data, because `principal` and `scope` hold it.

    - `"legacy_admin"`

    - `"legacy_workspace"`

    - `"service_account"`

    - `"user"`

  - `name: string`

    Name of the API key.

  - `partial_key_hint: string or null`

    Partially redacted hint for the API key.

  - `principal: BetaAPIKeyUserActor or BetaAPIKeyServiceAccountActor or null`

    The principal the API key acts as (a User or a Service Account), or `null` if the API key is not bound to a principal.

    - `BetaAPIKeyUserActor object`

      - `type: "user_actor"`

        Principal type. Always `"user_actor"` for a User.

        default: user_actor

      - `user_id: string`

        ID of the User the API key acts as.

    - `BetaAPIKeyServiceAccountActor object`

      - `type: "service_account_actor"`

        Principal type. Always `"service_account_actor"` for a Service Account.

        default: service_account_actor

      - `service_account_id: string`

        ID of the Service Account the API key acts as.

  - `scope: BetaAPIKeyOrganizationScope or BetaAPIKeyWorkspaceScope`

    Where the API key belongs: its Workspace (`{"type": "workspace", "workspace_id": "wrkspc_..."}`, with the Workspace's real ID even when it is the organization's default Workspace), or the organization (`{"type": "organization"}`) for an Admin API key or a principal-bound API key that has no Workspace.

    - `BetaAPIKeyOrganizationScope object`

      - `type: "organization"`

        Scope type. Always `"organization"`: the API key has no Workspace. Only a principal-bound API key or an Admin API key can have this scope.

        default: organization

    - `BetaAPIKeyWorkspaceScope object`

      - `type: "workspace"`

        Scope type. Always `"workspace"`: the API key belongs to one Workspace.

        default: workspace

      - `workspace_id: string`

        ID of the Workspace the API key belongs to, including when it is the organization's default Workspace.

  - `status: "active" or "archived" or "expired" or "inactive"`

    Status of the API key.

    - `"active"`

    - `"archived"`

    - `"expired"`

    - `"inactive"`

#### Errors

Any method can also return the general [HTTP errors](https://platform.claude.com/docs/en/api/errors?sdk=http).

Each code below is the value of `error.details.error_code` in the response body.

- `org_api_key_limit_exceeded` (HTTP status 400)

  The organization has reached its limit of active API keys.

- `workspace_api_key_limit_exceeded` (HTTP status 400)

  The workspace has reached its limit of active API keys.

- `api_key_requester_unconfirmed` (HTTP status 403)

  The API could not confirm that this request came from your organization, so it refused a change to an API key. If you were updating an API key, the key did not change. If you were archiving a service account, it is archived, but some of its API keys are not. If you were removing a user, they are still a member, but they may be signed out and some of their API keys may be turned off. It is safe to send the same request again. If the error continues, contact Anthropic support and give them the `request_id` from this response.

- `sandbox_egress_restricted` (HTTP status 403)

  The request came from a Claude sandbox with restricted network access, which is not allowed to make this request. Send it from outside the sandbox, or from a sandbox with unrestricted network access.

#### Example

```bash
curl https://api.anthropic.com/v1/organizations/api_keys/$API_KEY_ID \
    -H 'Content-Type: application/json' \
    -H 'anthropic-version: 2026-10-21' \
    -H "Authorization: Bearer $ANTHROPIC_API_KEY" \
    -d '{}'
```

##### Response (200)

```json
{
  "id": "apikey_01BcDeFgHjKmNpQrStUvWxYz",
  "created_at": "2024-10-30T23:58:27.427722Z",
  "created_by": {
    "id": "user_01WxYzAbCdEfGhJkMnPqRsTu",
    "type": "user"
  },
  "expires_at": "2024-10-30T23:58:27.427722Z",
  "key_type": "user",
  "name": "Developer Key",
  "partial_key_hint": "sk-ant-api03-R2D...igAA",
  "principal": {
    "type": "user_actor",
    "user_id": "user_01WxYzAbCdEfGhJkMnPqRsTu"
  },
  "scope": {
    "type": "workspace",
    "workspace_id": "wrkspc_01AbCdEfGhJkLmNpQrStUvWx"
  },
  "status": "active",
  "type": "api_key"
}
```

### Enable API Key

**POST** `/v1/organizations/api_keys/{api_key_id}/enable`

Turn a disabled API key back on.

Its `status` becomes `active`. An archived or expired API key can't be turned back
on, and a disabled Admin API key can be turned back on only in the Console.

#### Path parameters

- `api_key_id: string`

  ID of the API key.

#### Headers

- `"anthropic-version": optional string`

  The version of the Claude API you want to use.

  Read more about versioning and our version history [here](https://platform.claude.com/docs/en/api/versioning?sdk=http).

#### Returns

- `BetaAPIKey object`

  - `type: "api_key"`

    Object type.

    For API Keys, this is always `"api_key"`.

    default: api_key

  - `id: string`

    ID of the API key.

  - `created_at: string`

    RFC 3339 datetime string indicating when the API Key was created.

    format: date-time

  - `created_by: BetaAPIKeyCreatedBy or null`

    The ID and type of the actor that created the API key, or `null` when the
    creator is not recorded (legacy, workload-identity-federated, or
    system-created keys).

    - `type: "service_account" or "user"`

      Type of the actor that created the object.

      - `"service_account"`

      - `"user"`

    - `id: string`

      ID of the actor that created the object.

  - `expires_at: string or null`

    RFC 3339 datetime string indicating when the API Key expires, or `null` if it never expires.

    format: date-time

  - `key_type: BetaAPIKeyType`

    Type of the API key.

    - `"user"` or `"service_account"`: acts as the user or service account in `principal`.
    - `"legacy_workspace"`: has a Workspace and no `principal`.
    - `"legacy_admin"`: an Admin API key, which has no Workspace and no `principal`.

    No type will ever need more data, because `principal` and `scope` hold it.

    - `"legacy_admin"`

    - `"legacy_workspace"`

    - `"service_account"`

    - `"user"`

  - `name: string`

    Name of the API key.

  - `partial_key_hint: string or null`

    Partially redacted hint for the API key.

  - `principal: BetaAPIKeyUserActor or BetaAPIKeyServiceAccountActor or null`

    The principal the API key acts as (a User or a Service Account), or `null` if the API key is not bound to a principal.

    - `BetaAPIKeyUserActor object`

      - `type: "user_actor"`

        Principal type. Always `"user_actor"` for a User.

        default: user_actor

      - `user_id: string`

        ID of the User the API key acts as.

    - `BetaAPIKeyServiceAccountActor object`

      - `type: "service_account_actor"`

        Principal type. Always `"service_account_actor"` for a Service Account.

        default: service_account_actor

      - `service_account_id: string`

        ID of the Service Account the API key acts as.

  - `scope: BetaAPIKeyOrganizationScope or BetaAPIKeyWorkspaceScope`

    Where the API key belongs: its Workspace (`{"type": "workspace", "workspace_id": "wrkspc_..."}`, with the Workspace's real ID even when it is the organization's default Workspace), or the organization (`{"type": "organization"}`) for an Admin API key or a principal-bound API key that has no Workspace.

    - `BetaAPIKeyOrganizationScope object`

      - `type: "organization"`

        Scope type. Always `"organization"`: the API key has no Workspace. Only a principal-bound API key or an Admin API key can have this scope.

        default: organization

    - `BetaAPIKeyWorkspaceScope object`

      - `type: "workspace"`

        Scope type. Always `"workspace"`: the API key belongs to one Workspace.

        default: workspace

      - `workspace_id: string`

        ID of the Workspace the API key belongs to, including when it is the organization's default Workspace.

  - `status: "active" or "archived" or "expired" or "inactive"`

    Status of the API key.

    - `"active"`

    - `"archived"`

    - `"expired"`

    - `"inactive"`

#### Errors

Any method can also return the general [HTTP errors](https://platform.claude.com/docs/en/api/errors?sdk=http).

Each code below is the value of `error.details.error_code` in the response body.

- `org_api_key_limit_exceeded` (HTTP status 400)

  The organization has reached its limit of active API keys.

- `workspace_api_key_limit_exceeded` (HTTP status 400)

  The workspace has reached its limit of active API keys.

- `api_key_requester_unconfirmed` (HTTP status 403)

  The API could not confirm that this request came from your organization, so it refused a change to an API key. If you were updating an API key, the key did not change. If you were archiving a service account, it is archived, but some of its API keys are not. If you were removing a user, they are still a member, but they may be signed out and some of their API keys may be turned off. It is safe to send the same request again. If the error continues, contact Anthropic support and give them the `request_id` from this response.

- `sandbox_egress_restricted` (HTTP status 403)

  The request came from a Claude sandbox with restricted network access, which is not allowed to make this request. Send it from outside the sandbox, or from a sandbox with unrestricted network access.

#### Example

```bash
curl https://api.anthropic.com/v1/organizations/api_keys/$API_KEY_ID/enable \
    -X POST \
    -H 'Content-Length: 0' \
    -H 'anthropic-version: 2026-10-21' \
    -H "Authorization: Bearer $ANTHROPIC_API_KEY"
```

##### Response (200)

```json
{
  "id": "apikey_01BcDeFgHjKmNpQrStUvWxYz",
  "created_at": "2024-10-30T23:58:27.427722Z",
  "created_by": {
    "id": "user_01WxYzAbCdEfGhJkMnPqRsTu",
    "type": "user"
  },
  "expires_at": "2024-10-30T23:58:27.427722Z",
  "key_type": "user",
  "name": "Developer Key",
  "partial_key_hint": "sk-ant-api03-R2D...igAA",
  "principal": {
    "type": "user_actor",
    "user_id": "user_01WxYzAbCdEfGhJkMnPqRsTu"
  },
  "scope": {
    "type": "workspace",
    "workspace_id": "wrkspc_01AbCdEfGhJkLmNpQrStUvWx"
  },
  "status": "active",
  "type": "api_key"
}
```

### Disable API Key

**POST** `/v1/organizations/api_keys/{api_key_id}/disable`

Turn an API key off until it's enabled again.

Its `status` becomes `inactive`, and requests that use it are refused.

#### Path parameters

- `api_key_id: string`

  ID of the API key.

#### Headers

- `"anthropic-version": optional string`

  The version of the Claude API you want to use.

  Read more about versioning and our version history [here](https://platform.claude.com/docs/en/api/versioning?sdk=http).

#### Returns

- `BetaAPIKey object`

  - `type: "api_key"`

    Object type.

    For API Keys, this is always `"api_key"`.

    default: api_key

  - `id: string`

    ID of the API key.

  - `created_at: string`

    RFC 3339 datetime string indicating when the API Key was created.

    format: date-time

  - `created_by: BetaAPIKeyCreatedBy or null`

    The ID and type of the actor that created the API key, or `null` when the
    creator is not recorded (legacy, workload-identity-federated, or
    system-created keys).

    - `type: "service_account" or "user"`

      Type of the actor that created the object.

      - `"service_account"`

      - `"user"`

    - `id: string`

      ID of the actor that created the object.

  - `expires_at: string or null`

    RFC 3339 datetime string indicating when the API Key expires, or `null` if it never expires.

    format: date-time

  - `key_type: BetaAPIKeyType`

    Type of the API key.

    - `"user"` or `"service_account"`: acts as the user or service account in `principal`.
    - `"legacy_workspace"`: has a Workspace and no `principal`.
    - `"legacy_admin"`: an Admin API key, which has no Workspace and no `principal`.

    No type will ever need more data, because `principal` and `scope` hold it.

    - `"legacy_admin"`

    - `"legacy_workspace"`

    - `"service_account"`

    - `"user"`

  - `name: string`

    Name of the API key.

  - `partial_key_hint: string or null`

    Partially redacted hint for the API key.

  - `principal: BetaAPIKeyUserActor or BetaAPIKeyServiceAccountActor or null`

    The principal the API key acts as (a User or a Service Account), or `null` if the API key is not bound to a principal.

    - `BetaAPIKeyUserActor object`

      - `type: "user_actor"`

        Principal type. Always `"user_actor"` for a User.

        default: user_actor

      - `user_id: string`

        ID of the User the API key acts as.

    - `BetaAPIKeyServiceAccountActor object`

      - `type: "service_account_actor"`

        Principal type. Always `"service_account_actor"` for a Service Account.

        default: service_account_actor

      - `service_account_id: string`

        ID of the Service Account the API key acts as.

  - `scope: BetaAPIKeyOrganizationScope or BetaAPIKeyWorkspaceScope`

    Where the API key belongs: its Workspace (`{"type": "workspace", "workspace_id": "wrkspc_..."}`, with the Workspace's real ID even when it is the organization's default Workspace), or the organization (`{"type": "organization"}`) for an Admin API key or a principal-bound API key that has no Workspace.

    - `BetaAPIKeyOrganizationScope object`

      - `type: "organization"`

        Scope type. Always `"organization"`: the API key has no Workspace. Only a principal-bound API key or an Admin API key can have this scope.

        default: organization

    - `BetaAPIKeyWorkspaceScope object`

      - `type: "workspace"`

        Scope type. Always `"workspace"`: the API key belongs to one Workspace.

        default: workspace

      - `workspace_id: string`

        ID of the Workspace the API key belongs to, including when it is the organization's default Workspace.

  - `status: "active" or "archived" or "expired" or "inactive"`

    Status of the API key.

    - `"active"`

    - `"archived"`

    - `"expired"`

    - `"inactive"`

#### Errors

Any method can also return the general [HTTP errors](https://platform.claude.com/docs/en/api/errors?sdk=http).

Each code below is the value of `error.details.error_code` in the response body.

- `api_key_requester_unconfirmed` (HTTP status 403)

  The API could not confirm that this request came from your organization, so it refused a change to an API key. If you were updating an API key, the key did not change. If you were archiving a service account, it is archived, but some of its API keys are not. If you were removing a user, they are still a member, but they may be signed out and some of their API keys may be turned off. It is safe to send the same request again. If the error continues, contact Anthropic support and give them the `request_id` from this response.

- `sandbox_egress_restricted` (HTTP status 403)

  The request came from a Claude sandbox with restricted network access, which is not allowed to make this request. Send it from outside the sandbox, or from a sandbox with unrestricted network access.

#### Example

```bash
curl https://api.anthropic.com/v1/organizations/api_keys/$API_KEY_ID/disable \
    -X POST \
    -H 'Content-Length: 0' \
    -H 'anthropic-version: 2026-10-21' \
    -H "Authorization: Bearer $ANTHROPIC_API_KEY"
```

##### Response (200)

```json
{
  "id": "apikey_01BcDeFgHjKmNpQrStUvWxYz",
  "created_at": "2024-10-30T23:58:27.427722Z",
  "created_by": {
    "id": "user_01WxYzAbCdEfGhJkMnPqRsTu",
    "type": "user"
  },
  "expires_at": "2024-10-30T23:58:27.427722Z",
  "key_type": "user",
  "name": "Developer Key",
  "partial_key_hint": "sk-ant-api03-R2D...igAA",
  "principal": {
    "type": "user_actor",
    "user_id": "user_01WxYzAbCdEfGhJkMnPqRsTu"
  },
  "scope": {
    "type": "workspace",
    "workspace_id": "wrkspc_01AbCdEfGhJkLmNpQrStUvWx"
  },
  "status": "active",
  "type": "api_key"
}
```

### Revoke API Key

**POST** `/v1/organizations/api_keys/{api_key_id}/revoke`

Turn an API key off for good. This can't be undone.

Its `status` becomes `archived`, and requests that use it are refused. If this
returns a 5xx error, the API key might still work, so send the request again.

#### Path parameters

- `api_key_id: string`

  ID of the API key.

#### Headers

- `"anthropic-version": optional string`

  The version of the Claude API you want to use.

  Read more about versioning and our version history [here](https://platform.claude.com/docs/en/api/versioning?sdk=http).

#### Returns

- `BetaAPIKey object`

  - `type: "api_key"`

    Object type.

    For API Keys, this is always `"api_key"`.

    default: api_key

  - `id: string`

    ID of the API key.

  - `created_at: string`

    RFC 3339 datetime string indicating when the API Key was created.

    format: date-time

  - `created_by: BetaAPIKeyCreatedBy or null`

    The ID and type of the actor that created the API key, or `null` when the
    creator is not recorded (legacy, workload-identity-federated, or
    system-created keys).

    - `type: "service_account" or "user"`

      Type of the actor that created the object.

      - `"service_account"`

      - `"user"`

    - `id: string`

      ID of the actor that created the object.

  - `expires_at: string or null`

    RFC 3339 datetime string indicating when the API Key expires, or `null` if it never expires.

    format: date-time

  - `key_type: BetaAPIKeyType`

    Type of the API key.

    - `"user"` or `"service_account"`: acts as the user or service account in `principal`.
    - `"legacy_workspace"`: has a Workspace and no `principal`.
    - `"legacy_admin"`: an Admin API key, which has no Workspace and no `principal`.

    No type will ever need more data, because `principal` and `scope` hold it.

    - `"legacy_admin"`

    - `"legacy_workspace"`

    - `"service_account"`

    - `"user"`

  - `name: string`

    Name of the API key.

  - `partial_key_hint: string or null`

    Partially redacted hint for the API key.

  - `principal: BetaAPIKeyUserActor or BetaAPIKeyServiceAccountActor or null`

    The principal the API key acts as (a User or a Service Account), or `null` if the API key is not bound to a principal.

    - `BetaAPIKeyUserActor object`

      - `type: "user_actor"`

        Principal type. Always `"user_actor"` for a User.

        default: user_actor

      - `user_id: string`

        ID of the User the API key acts as.

    - `BetaAPIKeyServiceAccountActor object`

      - `type: "service_account_actor"`

        Principal type. Always `"service_account_actor"` for a Service Account.

        default: service_account_actor

      - `service_account_id: string`

        ID of the Service Account the API key acts as.

  - `scope: BetaAPIKeyOrganizationScope or BetaAPIKeyWorkspaceScope`

    Where the API key belongs: its Workspace (`{"type": "workspace", "workspace_id": "wrkspc_..."}`, with the Workspace's real ID even when it is the organization's default Workspace), or the organization (`{"type": "organization"}`) for an Admin API key or a principal-bound API key that has no Workspace.

    - `BetaAPIKeyOrganizationScope object`

      - `type: "organization"`

        Scope type. Always `"organization"`: the API key has no Workspace. Only a principal-bound API key or an Admin API key can have this scope.

        default: organization

    - `BetaAPIKeyWorkspaceScope object`

      - `type: "workspace"`

        Scope type. Always `"workspace"`: the API key belongs to one Workspace.

        default: workspace

      - `workspace_id: string`

        ID of the Workspace the API key belongs to, including when it is the organization's default Workspace.

  - `status: "active" or "archived" or "expired" or "inactive"`

    Status of the API key.

    - `"active"`

    - `"archived"`

    - `"expired"`

    - `"inactive"`

#### Errors

Any method can also return the general [HTTP errors](https://platform.claude.com/docs/en/api/errors?sdk=http).

Each code below is the value of `error.details.error_code` in the response body.

- `api_key_requester_unconfirmed` (HTTP status 403)

  The API could not confirm that this request came from your organization, so it refused a change to an API key. If you were updating an API key, the key did not change. If you were archiving a service account, it is archived, but some of its API keys are not. If you were removing a user, they are still a member, but they may be signed out and some of their API keys may be turned off. It is safe to send the same request again. If the error continues, contact Anthropic support and give them the `request_id` from this response.

- `sandbox_egress_restricted` (HTTP status 403)

  The request came from a Claude sandbox with restricted network access, which is not allowed to make this request. Send it from outside the sandbox, or from a sandbox with unrestricted network access.

#### Example

```bash
curl https://api.anthropic.com/v1/organizations/api_keys/$API_KEY_ID/revoke \
    -X POST \
    -H 'Content-Length: 0' \
    -H 'anthropic-version: 2026-10-21' \
    -H "Authorization: Bearer $ANTHROPIC_API_KEY"
```

##### Response (200)

```json
{
  "id": "apikey_01BcDeFgHjKmNpQrStUvWxYz",
  "created_at": "2024-10-30T23:58:27.427722Z",
  "created_by": {
    "id": "user_01WxYzAbCdEfGhJkMnPqRsTu",
    "type": "user"
  },
  "expires_at": "2024-10-30T23:58:27.427722Z",
  "key_type": "user",
  "name": "Developer Key",
  "partial_key_hint": "sk-ant-api03-R2D...igAA",
  "principal": {
    "type": "user_actor",
    "user_id": "user_01WxYzAbCdEfGhJkMnPqRsTu"
  },
  "scope": {
    "type": "workspace",
    "workspace_id": "wrkspc_01AbCdEfGhJkLmNpQrStUvWx"
  },
  "status": "active",
  "type": "api_key"
}
```

## Beta › Organization › External Keys

### Create External Key

**POST** `/v1/organizations/external_keys`

Create an external key config owned by the caller's organization.

#### Headers

- `"anthropic-version": optional string`

  The version of the Claude API you want to use.

  Read more about versioning and our version history [here](https://platform.claude.com/docs/en/api/versioning?sdk=http).

#### Body parameters

- `provider_config: BetaAWSExternalKeyConfig or BetaGCPExternalKeyConfig or BetaAzureExternalKeyConfigParam`

  KMS provider identity and auth coordinates.

  - `BetaAWSExternalKeyConfig object`

    - `type: "aws"`

    - `kms_arn: string`

      Full ARN of the AWS KMS key. On Claude Platform on AWS, alias ARNs are rejected, and your organization's own key must be a single-Region key.

      maxLength: 2048

    - `region: optional string or null`

      AWS region. Derived from `kms_arn` if omitted.

    - `role_arn: optional string or null`

      **Deprecated**: Leave this field out.

      IAM role ARN. This field is ignored.

  - `BetaGCPExternalKeyConfig object`

    - `type: "gcp"`

    - `key_name: string`

      Full resource name of the Cloud KMS key.

  - `BetaAzureExternalKeyConfigParam object`

    Azure Key Vault provider configuration.

    - `type: "azure"`

    - `key_name: string`

      Name of the key within the vault.

    - `tenant_id: string`

      Azure AD tenant ID.

    - `vault_uri: string`

      Key Vault data-plane URI — `https://{vault-name}.vault.azure.net` or `https://{hsm-name}.managedhsm.azure.net`.

    - `client_id: optional string or null`

      Azure AD application (client) ID. Omit to use Anthropic's multitenant app. Provide only if using a single-tenant app registration in the customer's directory.

- `display_name: optional string or null`

  Human-friendly display name.

  minLength: 1, maxLength: 255

- `geo: optional "us"`

  Data residency geo. Only `us` is supported.

- `user_profile_id: optional string or null`

  ID of a user profile to bind the key to. A user profile represents one of your customers: bind a customer's key to that customer's user profile. A key bound to a user profile can only be attached to a Workspace that has the same user profile, and the binding cannot be changed later. Omit this field only for your organization's own key, never a customer's. A key created without a user profile ID can't be attached to a Workspace that has a user profile, and you can't add one to the key later.

#### Returns

- `BetaExternalKey object`

  CMEK external key config belonging to the caller's organization.

  Configs are organization-scoped. Workspaces attach to a config; once any
  workspace references it, the provider fields become effectively immutable
  (existing encrypted data needs the config for decrypt).

  - `type: "external_key"`

    default: external_key

  - `id: string`

    Identifier of the external key config: a tagged ID prefixed `ekey_`, or, on Claude Platform on AWS, an AWS KMS key's ARN.

  - `attachment: BetaExternalKeyAttachedAttachment or BetaExternalKeyUnattachedAttachment`

    Whether any workspace uses this config to encrypt its data — counting live and archived workspaces (an archived workspace's data remains encrypted under the config), excluding deleted ones. Only an attached config is used by the encryption path; an `unattached` config is inert and can be deleted.

    - `BetaExternalKeyAttachedAttachment object`

      - `type: "attached"`

        default: attached

    - `BetaExternalKeyUnattachedAttachment object`

      - `type: "unattached"`

        default: unattached

  - `created_at: string`

    format: date-time

  - `display_name: string or null`

    Human-friendly display name. Null if none was set.

  - `geo: string`

    Data residency geo. Selects the region this key is used in.

  - `provider_config: BetaAWSExternalKeyConfig or BetaGCPExternalKeyConfig or BetaAzureExternalKeyConfig`

    KMS provider identity and auth coordinates.

    - `BetaAWSExternalKeyConfig object`

      - `type: "aws"`

      - `kms_arn: string`

        Full ARN of the AWS KMS key. On Claude Platform on AWS, alias ARNs are rejected, and your organization's own key must be a single-Region key.

        maxLength: 2048

      - `region: optional string or null`

        AWS region. Derived from `kms_arn` if omitted.

      - `role_arn: optional string or null`

        **Deprecated**: Leave this field out.

        IAM role ARN. This field is ignored.

    - `BetaGCPExternalKeyConfig object`

      - `type: "gcp"`

      - `key_name: string`

        Full resource name of the Cloud KMS key.

    - `BetaAzureExternalKeyConfig object`

      - `type: "azure"`

      - `key_name: string`

        Name of the key within the vault.

      - `tenant_id: string`

        Azure AD tenant ID.

      - `vault_uri: string`

        Key Vault data-plane URI — `https://{vault-name}.vault.azure.net` or `https://{hsm-name}.managedhsm.azure.net`.

      - `client_id: optional string or null`

        Azure AD application (client) ID. Omit to use Anthropic's multitenant app. Provide only if using a single-tenant app registration in the customer's directory.

  - `updated_at: string`

    format: date-time

  - `user_profile_id: string or null`

    ID of the user profile the key is bound to, or null if the key is not bound to one. A key bound to a user profile can only be attached to a Workspace that has the same user profile. A key that isn't bound can only be attached to a Workspace that has no user profile.

#### Errors

Any method can also return the general [HTTP errors](https://platform.claude.com/docs/en/api/errors?sdk=http).

Each code below is the value of `error.details.error_code` in the response body.

- `user_profile_not_found` (HTTP status 400)

  The request depends on a user profile that does not exist in the organization or is no longer active. The request either names this user profile by ID, or names a resource, such as an External Key, that is bound to it.

- `sandbox_egress_restricted` (HTTP status 403)

  The request came from a Claude sandbox with restricted network access, which is not allowed to make this request. Send it from outside the sandbox, or from a sandbox with unrestricted network access.

#### Example

```bash
curl https://api.anthropic.com/v1/organizations/external_keys \
    -H 'Content-Type: application/json' \
    -H 'anthropic-version: 2026-10-21' \
    -H "Authorization: Bearer $ANTHROPIC_API_KEY" \
    -d '{
          "provider_config": {
            "kms_arn": "arn:aws:kms:us-east-1:111122223333:key/abcd1234-5678-90ab-cdef-000011112222",
            "type": "aws"
          },
          "user_profile_id": "uprof_01SDCCSbTxrXDpWc1phhtcfK"
        }'
```

##### Response (200)

```json
{
  "id": "ekey_01SDCCSbTxrXDpWc1phhtcfK",
  "attachment": {
    "type": "attached"
  },
  "created_at": "2024-10-30T23:58:27.427722Z",
  "display_name": "prod-us-key",
  "geo": "us",
  "provider_config": {
    "kms_arn": "arn:aws:kms:us-east-1:111122223333:key/abcd1234-5678-90ab-cdef-000011112222",
    "type": "aws",
    "region": "us-east-1",
    "role_arn": "arn:aws:iam::111122223333:role/anthropic-cmek"
  },
  "type": "external_key",
  "updated_at": "2024-10-30T23:58:27.427722Z",
  "user_profile_id": "uprof_01SDCCSbTxrXDpWc1phhtcfK"
}
```

#### Example (Claude Platform on AWS)

```bash
curl https://aws-external-anthropic.$AWS_REGION.api.aws/v1/organizations/external_keys \
    -H 'Content-Type: application/json' \
    -H 'anthropic-version: 2026-10-21' \
    --aws-sigv4 "aws:amz:$AWS_REGION:aws-external-anthropic" \
    --user "$AWS_ACCESS_KEY_ID:$AWS_SECRET_ACCESS_KEY" \
    -H "x-amz-security-token: $AWS_SESSION_TOKEN" \
    -H "anthropic-workspace-id: $ANTHROPIC_AWS_WORKSPACE_ID" \
    -d '{
          "provider_config": {
            "kms_arn": "arn:aws:kms:us-east-1:111122223333:key/abcd1234-5678-90ab-cdef-000011112222",
            "type": "aws"
          },
          "user_profile_id": "uprof_01SDCCSbTxrXDpWc1phhtcfK"
        }'
```

#### Example (Google Cloud, Anthropic managed)

```bash
curl https://claude.googleapis.com/v1/projects/$ANTHROPIC_GOOGLE_CLOUD_PROJECT/locations/global/claudeOrganization/invoke/v1/organizations/external_keys \
    -H 'Content-Type: application/json' \
    -H 'anthropic-version: 2026-10-21' \
    -H "Authorization: Bearer $(gcloud auth application-default print-access-token)" \
    -d '{
          "provider_config": {
            "kms_arn": "arn:aws:kms:us-east-1:111122223333:key/abcd1234-5678-90ab-cdef-000011112222",
            "type": "aws"
          },
          "user_profile_id": "uprof_01SDCCSbTxrXDpWc1phhtcfK"
        }'
```

### List External Keys

**GET** `/v1/organizations/external_keys`

List external key configs in the caller's organization.

Results are ordered by creation time (newest first). Use the
`next_page` cursor from the response to fetch subsequent pages.

#### Query parameters

- `limit: optional number`

  Number of results per page.

  default: 20, minimum: 1, maximum: 100

- `page: optional string`

  Opaque cursor from a previous response's `next_page`.

#### Headers

- `"anthropic-version": optional string`

  The version of the Claude API you want to use.

  Read more about versioning and our version history [here](https://platform.claude.com/docs/en/api/versioning?sdk=http).

#### Returns

- `data: array of BetaExternalKey`

  - `type: "external_key"`

    default: external_key

  - `id: string`

    Identifier of the external key config: a tagged ID prefixed `ekey_`, or, on Claude Platform on AWS, an AWS KMS key's ARN.

  - `attachment: BetaExternalKeyAttachedAttachment or BetaExternalKeyUnattachedAttachment`

    Whether any workspace uses this config to encrypt its data — counting live and archived workspaces (an archived workspace's data remains encrypted under the config), excluding deleted ones. Only an attached config is used by the encryption path; an `unattached` config is inert and can be deleted.

    - `BetaExternalKeyAttachedAttachment object`

      - `type: "attached"`

        default: attached

    - `BetaExternalKeyUnattachedAttachment object`

      - `type: "unattached"`

        default: unattached

  - `created_at: string`

    format: date-time

  - `display_name: string or null`

    Human-friendly display name. Null if none was set.

  - `geo: string`

    Data residency geo. Selects the region this key is used in.

  - `provider_config: BetaAWSExternalKeyConfig or BetaGCPExternalKeyConfig or BetaAzureExternalKeyConfig`

    KMS provider identity and auth coordinates.

    - `BetaAWSExternalKeyConfig object`

      - `type: "aws"`

      - `kms_arn: string`

        Full ARN of the AWS KMS key. On Claude Platform on AWS, alias ARNs are rejected, and your organization's own key must be a single-Region key.

        maxLength: 2048

      - `region: optional string or null`

        AWS region. Derived from `kms_arn` if omitted.

      - `role_arn: optional string or null`

        **Deprecated**: Leave this field out.

        IAM role ARN. This field is ignored.

    - `BetaGCPExternalKeyConfig object`

      - `type: "gcp"`

      - `key_name: string`

        Full resource name of the Cloud KMS key.

    - `BetaAzureExternalKeyConfig object`

      - `type: "azure"`

      - `key_name: string`

        Name of the key within the vault.

      - `tenant_id: string`

        Azure AD tenant ID.

      - `vault_uri: string`

        Key Vault data-plane URI — `https://{vault-name}.vault.azure.net` or `https://{hsm-name}.managedhsm.azure.net`.

      - `client_id: optional string or null`

        Azure AD application (client) ID. Omit to use Anthropic's multitenant app. Provide only if using a single-tenant app registration in the customer's directory.

  - `updated_at: string`

    format: date-time

  - `user_profile_id: string or null`

    ID of the user profile the key is bound to, or null if the key is not bound to one. A key bound to a user profile can only be attached to a Workspace that has the same user profile. A key that isn't bound can only be attached to a Workspace that has no user profile.

- `next_page: string or null`

  Opaque cursor for the next page, or null if no more results. Pass as `?page=` to fetch the next page.

#### Example

```bash
curl https://api.anthropic.com/v1/organizations/external_keys \
    -H 'anthropic-version: 2026-10-21' \
    -H "Authorization: Bearer $ANTHROPIC_API_KEY"
```

##### Response (200)

```json
{
  "data": [
    {
      "id": "ekey_01SDCCSbTxrXDpWc1phhtcfK",
      "attachment": {
        "type": "attached"
      },
      "created_at": "2024-10-30T23:58:27.427722Z",
      "display_name": "prod-us-key",
      "geo": "us",
      "provider_config": {
        "kms_arn": "arn:aws:kms:us-east-1:111122223333:key/abcd1234-5678-90ab-cdef-000011112222",
        "type": "aws",
        "region": "us-east-1",
        "role_arn": "arn:aws:iam::111122223333:role/anthropic-cmek"
      },
      "type": "external_key",
      "updated_at": "2024-10-30T23:58:27.427722Z",
      "user_profile_id": "uprof_01SDCCSbTxrXDpWc1phhtcfK"
    }
  ],
  "next_page": "next_page"
}
```

#### Example (Claude Platform on AWS)

```bash
curl https://aws-external-anthropic.$AWS_REGION.api.aws/v1/organizations/external_keys \
    -H 'anthropic-version: 2026-10-21' \
    --aws-sigv4 "aws:amz:$AWS_REGION:aws-external-anthropic" \
    --user "$AWS_ACCESS_KEY_ID:$AWS_SECRET_ACCESS_KEY" \
    -H "x-amz-security-token: $AWS_SESSION_TOKEN" \
    -H "anthropic-workspace-id: $ANTHROPIC_AWS_WORKSPACE_ID"
```

#### Example (Google Cloud, Anthropic managed)

```bash
curl https://claude.googleapis.com/v1/projects/$ANTHROPIC_GOOGLE_CLOUD_PROJECT/locations/global/claudeOrganization/invoke/v1/organizations/external_keys \
    -H 'anthropic-version: 2026-10-21' \
    -H "Authorization: Bearer $(gcloud auth application-default print-access-token)"
```

### Get External Key

**GET** `/v1/organizations/external_keys/{external_key_id}`

Retrieve a single external key config in the caller's organization by ID.

#### Path parameters

- `external_key_id: string`

  ID of the External Key.

  maxLength: 2048

#### Headers

- `"anthropic-version": optional string`

  The version of the Claude API you want to use.

  Read more about versioning and our version history [here](https://platform.claude.com/docs/en/api/versioning?sdk=http).

#### Returns

- `BetaExternalKey object`

  CMEK external key config belonging to the caller's organization.

  Configs are organization-scoped. Workspaces attach to a config; once any
  workspace references it, the provider fields become effectively immutable
  (existing encrypted data needs the config for decrypt).

  - `type: "external_key"`

    default: external_key

  - `id: string`

    Identifier of the external key config: a tagged ID prefixed `ekey_`, or, on Claude Platform on AWS, an AWS KMS key's ARN.

  - `attachment: BetaExternalKeyAttachedAttachment or BetaExternalKeyUnattachedAttachment`

    Whether any workspace uses this config to encrypt its data — counting live and archived workspaces (an archived workspace's data remains encrypted under the config), excluding deleted ones. Only an attached config is used by the encryption path; an `unattached` config is inert and can be deleted.

    - `BetaExternalKeyAttachedAttachment object`

      - `type: "attached"`

        default: attached

    - `BetaExternalKeyUnattachedAttachment object`

      - `type: "unattached"`

        default: unattached

  - `created_at: string`

    format: date-time

  - `display_name: string or null`

    Human-friendly display name. Null if none was set.

  - `geo: string`

    Data residency geo. Selects the region this key is used in.

  - `provider_config: BetaAWSExternalKeyConfig or BetaGCPExternalKeyConfig or BetaAzureExternalKeyConfig`

    KMS provider identity and auth coordinates.

    - `BetaAWSExternalKeyConfig object`

      - `type: "aws"`

      - `kms_arn: string`

        Full ARN of the AWS KMS key. On Claude Platform on AWS, alias ARNs are rejected, and your organization's own key must be a single-Region key.

        maxLength: 2048

      - `region: optional string or null`

        AWS region. Derived from `kms_arn` if omitted.

      - `role_arn: optional string or null`

        **Deprecated**: Leave this field out.

        IAM role ARN. This field is ignored.

    - `BetaGCPExternalKeyConfig object`

      - `type: "gcp"`

      - `key_name: string`

        Full resource name of the Cloud KMS key.

    - `BetaAzureExternalKeyConfig object`

      - `type: "azure"`

      - `key_name: string`

        Name of the key within the vault.

      - `tenant_id: string`

        Azure AD tenant ID.

      - `vault_uri: string`

        Key Vault data-plane URI — `https://{vault-name}.vault.azure.net` or `https://{hsm-name}.managedhsm.azure.net`.

      - `client_id: optional string or null`

        Azure AD application (client) ID. Omit to use Anthropic's multitenant app. Provide only if using a single-tenant app registration in the customer's directory.

  - `updated_at: string`

    format: date-time

  - `user_profile_id: string or null`

    ID of the user profile the key is bound to, or null if the key is not bound to one. A key bound to a user profile can only be attached to a Workspace that has the same user profile. A key that isn't bound can only be attached to a Workspace that has no user profile.

#### Example

```bash
curl https://api.anthropic.com/v1/organizations/external_keys/$EXTERNAL_KEY_ID \
    -H 'anthropic-version: 2026-10-21' \
    -H "Authorization: Bearer $ANTHROPIC_API_KEY"
```

##### Response (200)

```json
{
  "id": "ekey_01SDCCSbTxrXDpWc1phhtcfK",
  "attachment": {
    "type": "attached"
  },
  "created_at": "2024-10-30T23:58:27.427722Z",
  "display_name": "prod-us-key",
  "geo": "us",
  "provider_config": {
    "kms_arn": "arn:aws:kms:us-east-1:111122223333:key/abcd1234-5678-90ab-cdef-000011112222",
    "type": "aws",
    "region": "us-east-1",
    "role_arn": "arn:aws:iam::111122223333:role/anthropic-cmek"
  },
  "type": "external_key",
  "updated_at": "2024-10-30T23:58:27.427722Z",
  "user_profile_id": "uprof_01SDCCSbTxrXDpWc1phhtcfK"
}
```

#### Example (Claude Platform on AWS)

```bash
curl https://aws-external-anthropic.$AWS_REGION.api.aws/v1/organizations/external_keys/$EXTERNAL_KEY_ID \
    -H 'anthropic-version: 2026-10-21' \
    --aws-sigv4 "aws:amz:$AWS_REGION:aws-external-anthropic" \
    --user "$AWS_ACCESS_KEY_ID:$AWS_SECRET_ACCESS_KEY" \
    -H "x-amz-security-token: $AWS_SESSION_TOKEN" \
    -H "anthropic-workspace-id: $ANTHROPIC_AWS_WORKSPACE_ID"
```

#### Example (Google Cloud, Anthropic managed)

```bash
curl https://claude.googleapis.com/v1/projects/$ANTHROPIC_GOOGLE_CLOUD_PROJECT/locations/global/claudeOrganization/invoke/v1/organizations/external_keys/$EXTERNAL_KEY_ID \
    -H 'anthropic-version: 2026-10-21' \
    -H "Authorization: Bearer $(gcloud auth application-default print-access-token)"
```

### Update External Key

**POST** `/v1/organizations/external_keys/{external_key_id}`

Partially update an external key config. Omitted fields are left unchanged.

`display_name` is always editable. `geo` and `provider_config` cannot
be changed once any workspace references this config, and a Google Cloud
key's provider and `key_name` cannot be changed at all.

#### Path parameters

- `external_key_id: string`

  ID of the External Key.

  maxLength: 2048

#### Headers

- `"anthropic-version": optional string`

  The version of the Claude API you want to use.

  Read more about versioning and our version history [here](https://platform.claude.com/docs/en/api/versioning?sdk=http).

#### Body parameters

- `display_name: optional string or null`

  Human-friendly display name.

  minLength: 1, maxLength: 255

- `geo: optional "us" or null`

  Data residency geo. Only `us` is supported.

- `provider_config: optional BetaAWSExternalKeyConfig or BetaGCPExternalKeyConfig or BetaAzureExternalKeyConfigParam or null`

  KMS provider identity and auth coordinates.

  - `BetaAWSExternalKeyConfig object`

    - `type: "aws"`

    - `kms_arn: string`

      Full ARN of the AWS KMS key. On Claude Platform on AWS, alias ARNs are rejected, and your organization's own key must be a single-Region key.

      maxLength: 2048

    - `region: optional string or null`

      AWS region. Derived from `kms_arn` if omitted.

    - `role_arn: optional string or null`

      **Deprecated**: Leave this field out.

      IAM role ARN. This field is ignored.

  - `BetaGCPExternalKeyConfig object`

    - `type: "gcp"`

    - `key_name: string`

      Full resource name of the Cloud KMS key.

  - `BetaAzureExternalKeyConfigParam object`

    Azure Key Vault provider configuration.

    - `type: "azure"`

    - `key_name: string`

      Name of the key within the vault.

    - `tenant_id: string`

      Azure AD tenant ID.

    - `vault_uri: string`

      Key Vault data-plane URI — `https://{vault-name}.vault.azure.net` or `https://{hsm-name}.managedhsm.azure.net`.

    - `client_id: optional string or null`

      Azure AD application (client) ID. Omit to use Anthropic's multitenant app. Provide only if using a single-tenant app registration in the customer's directory.

#### Returns

- `BetaExternalKey object`

  CMEK external key config belonging to the caller's organization.

  Configs are organization-scoped. Workspaces attach to a config; once any
  workspace references it, the provider fields become effectively immutable
  (existing encrypted data needs the config for decrypt).

  - `type: "external_key"`

    default: external_key

  - `id: string`

    Identifier of the external key config: a tagged ID prefixed `ekey_`, or, on Claude Platform on AWS, an AWS KMS key's ARN.

  - `attachment: BetaExternalKeyAttachedAttachment or BetaExternalKeyUnattachedAttachment`

    Whether any workspace uses this config to encrypt its data — counting live and archived workspaces (an archived workspace's data remains encrypted under the config), excluding deleted ones. Only an attached config is used by the encryption path; an `unattached` config is inert and can be deleted.

    - `BetaExternalKeyAttachedAttachment object`

      - `type: "attached"`

        default: attached

    - `BetaExternalKeyUnattachedAttachment object`

      - `type: "unattached"`

        default: unattached

  - `created_at: string`

    format: date-time

  - `display_name: string or null`

    Human-friendly display name. Null if none was set.

  - `geo: string`

    Data residency geo. Selects the region this key is used in.

  - `provider_config: BetaAWSExternalKeyConfig or BetaGCPExternalKeyConfig or BetaAzureExternalKeyConfig`

    KMS provider identity and auth coordinates.

    - `BetaAWSExternalKeyConfig object`

      - `type: "aws"`

      - `kms_arn: string`

        Full ARN of the AWS KMS key. On Claude Platform on AWS, alias ARNs are rejected, and your organization's own key must be a single-Region key.

        maxLength: 2048

      - `region: optional string or null`

        AWS region. Derived from `kms_arn` if omitted.

      - `role_arn: optional string or null`

        **Deprecated**: Leave this field out.

        IAM role ARN. This field is ignored.

    - `BetaGCPExternalKeyConfig object`

      - `type: "gcp"`

      - `key_name: string`

        Full resource name of the Cloud KMS key.

    - `BetaAzureExternalKeyConfig object`

      - `type: "azure"`

      - `key_name: string`

        Name of the key within the vault.

      - `tenant_id: string`

        Azure AD tenant ID.

      - `vault_uri: string`

        Key Vault data-plane URI — `https://{vault-name}.vault.azure.net` or `https://{hsm-name}.managedhsm.azure.net`.

      - `client_id: optional string or null`

        Azure AD application (client) ID. Omit to use Anthropic's multitenant app. Provide only if using a single-tenant app registration in the customer's directory.

  - `updated_at: string`

    format: date-time

  - `user_profile_id: string or null`

    ID of the user profile the key is bound to, or null if the key is not bound to one. A key bound to a user profile can only be attached to a Workspace that has the same user profile. A key that isn't bound can only be attached to a Workspace that has no user profile.

#### Errors

Any method can also return the general [HTTP errors](https://platform.claude.com/docs/en/api/errors?sdk=http).

Each code below is the value of `error.details.error_code` in the response body.

- `external_key_in_workspace_policy` (HTTP status 400)

  The External Key can't be deleted or reconfigured while the organization's Workspace Policy lists it as an allowed key.

- `sandbox_egress_restricted` (HTTP status 403)

  The request came from a Claude sandbox with restricted network access, which is not allowed to make this request. Send it from outside the sandbox, or from a sandbox with unrestricted network access.

#### Example

```bash
curl https://api.anthropic.com/v1/organizations/external_keys/$EXTERNAL_KEY_ID \
    -H 'Content-Type: application/json' \
    -H 'anthropic-version: 2026-10-21' \
    -H "Authorization: Bearer $ANTHROPIC_API_KEY" \
    -d '{}'
```

##### Response (200)

```json
{
  "id": "ekey_01SDCCSbTxrXDpWc1phhtcfK",
  "attachment": {
    "type": "attached"
  },
  "created_at": "2024-10-30T23:58:27.427722Z",
  "display_name": "prod-us-key",
  "geo": "us",
  "provider_config": {
    "kms_arn": "arn:aws:kms:us-east-1:111122223333:key/abcd1234-5678-90ab-cdef-000011112222",
    "type": "aws",
    "region": "us-east-1",
    "role_arn": "arn:aws:iam::111122223333:role/anthropic-cmek"
  },
  "type": "external_key",
  "updated_at": "2024-10-30T23:58:27.427722Z",
  "user_profile_id": "uprof_01SDCCSbTxrXDpWc1phhtcfK"
}
```

#### Example (Claude Platform on AWS)

```bash
curl https://aws-external-anthropic.$AWS_REGION.api.aws/v1/organizations/external_keys/$EXTERNAL_KEY_ID \
    -H 'Content-Type: application/json' \
    -H 'anthropic-version: 2026-10-21' \
    --aws-sigv4 "aws:amz:$AWS_REGION:aws-external-anthropic" \
    --user "$AWS_ACCESS_KEY_ID:$AWS_SECRET_ACCESS_KEY" \
    -H "x-amz-security-token: $AWS_SESSION_TOKEN" \
    -H "anthropic-workspace-id: $ANTHROPIC_AWS_WORKSPACE_ID" \
    -d '{}'
```

#### Example (Google Cloud, Anthropic managed)

```bash
curl https://claude.googleapis.com/v1/projects/$ANTHROPIC_GOOGLE_CLOUD_PROJECT/locations/global/claudeOrganization/invoke/v1/organizations/external_keys/$EXTERNAL_KEY_ID \
    -H 'Content-Type: application/json' \
    -H 'anthropic-version: 2026-10-21' \
    -H "Authorization: Bearer $(gcloud auth application-default print-access-token)" \
    -d '{}'
```

### Delete External Key

**DELETE** `/v1/organizations/external_keys/{external_key_id}`

Delete an external key config.

The request is rejected if any workspace still references this config.

#### Path parameters

- `external_key_id: string`

  ID of the External Key.

  maxLength: 2048

#### Headers

- `"anthropic-version": optional string`

  The version of the Claude API you want to use.

  Read more about versioning and our version history [here](https://platform.claude.com/docs/en/api/versioning?sdk=http).

#### Returns

- `type: "external_key_deleted"`

  default: external_key_deleted

- `external_key_id: string`

  ID of the deleted External Key.

- `id: string`

  **Deprecated**: Use `external_key_id` instead; `id` always has the same value.

  ID of the deleted External Key.

#### Errors

Any method can also return the general [HTTP errors](https://platform.claude.com/docs/en/api/errors?sdk=http).

Each code below is the value of `error.details.error_code` in the response body.

- `external_key_in_workspace_policy` (HTTP status 400)

  The External Key can't be deleted or reconfigured while the organization's Workspace Policy lists it as an allowed key.

- `sandbox_egress_restricted` (HTTP status 403)

  The request came from a Claude sandbox with restricted network access, which is not allowed to make this request. Send it from outside the sandbox, or from a sandbox with unrestricted network access.

#### Example

```bash
curl https://api.anthropic.com/v1/organizations/external_keys/$EXTERNAL_KEY_ID \
    -X DELETE \
    -H 'anthropic-version: 2026-10-21' \
    -H "Authorization: Bearer $ANTHROPIC_API_KEY"
```

##### Response (200)

```json
{
  "id": "ekey_01AbCdEfGhIjKlMnOpQrStUv",
  "external_key_id": "ekey_01AbCdEfGhIjKlMnOpQrStUv",
  "type": "external_key_deleted"
}
```

#### Example (Claude Platform on AWS)

```bash
curl https://aws-external-anthropic.$AWS_REGION.api.aws/v1/organizations/external_keys/$EXTERNAL_KEY_ID \
    -X DELETE \
    -H 'anthropic-version: 2026-10-21' \
    --aws-sigv4 "aws:amz:$AWS_REGION:aws-external-anthropic" \
    --user "$AWS_ACCESS_KEY_ID:$AWS_SECRET_ACCESS_KEY" \
    -H "x-amz-security-token: $AWS_SESSION_TOKEN" \
    -H "anthropic-workspace-id: $ANTHROPIC_AWS_WORKSPACE_ID"
```

#### Example (Google Cloud, Anthropic managed)

```bash
curl https://claude.googleapis.com/v1/projects/$ANTHROPIC_GOOGLE_CLOUD_PROJECT/locations/global/claudeOrganization/invoke/v1/organizations/external_keys/$EXTERNAL_KEY_ID \
    -X DELETE \
    -H 'anthropic-version: 2026-10-21' \
    -H "Authorization: Bearer $(gcloud auth application-default print-access-token)"
```

### Validate External Key

**POST** `/v1/organizations/external_keys/{external_key_id}/validate`

Validate an external key config against the customer's KMS.

Anthropic performs an encrypt/decrypt roundtrip against the configured
KMS key and waits up to 30 seconds for the result. The response status is
`success` if the roundtrip succeeded, or `failure` with an error
message if it failed or timed out.

#### Path parameters

- `external_key_id: string`

  ID of the External Key.

  maxLength: 2048

#### Headers

- `"anthropic-version": optional string`

  The version of the Claude API you want to use.

  Read more about versioning and our version history [here](https://platform.claude.com/docs/en/api/versioning?sdk=http).

#### Returns

- `type: "external_key_validation"`

  default: external_key_validation

- `error: string or null`

  Error message when status is `failure`. Null otherwise.

- `status: "failure" or "success"`

  `success` — encrypt/decrypt roundtrip succeeded. `failure` — the roundtrip failed or timed out; see `error`.

  - `"failure"`

  - `"success"`

#### Errors

Any method can also return the general [HTTP errors](https://platform.claude.com/docs/en/api/errors?sdk=http).

Each code below is the value of `error.details.error_code` in the response body.

- `sandbox_egress_restricted` (HTTP status 403)

  The request came from a Claude sandbox with restricted network access, which is not allowed to make this request. Send it from outside the sandbox, or from a sandbox with unrestricted network access.

#### Example

```bash
curl https://api.anthropic.com/v1/organizations/external_keys/$EXTERNAL_KEY_ID/validate \
    -X POST \
    -H 'Content-Length: 0' \
    -H 'anthropic-version: 2026-10-21' \
    -H "Authorization: Bearer $ANTHROPIC_API_KEY"
```

##### Response (200)

```json
{
  "error": "error",
  "status": "failure",
  "type": "external_key_validation"
}
```

#### Example (Google Cloud, Anthropic managed)

```bash
curl https://claude.googleapis.com/v1/projects/$ANTHROPIC_GOOGLE_CLOUD_PROJECT/locations/global/claudeOrganization/invoke/v1/organizations/external_keys/$EXTERNAL_KEY_ID/validate \
    -X POST \
    -H 'Content-Length: 0' \
    -H 'anthropic-version: 2026-10-21' \
    -H "Authorization: Bearer $(gcloud auth application-default print-access-token)"
```

## Beta › Organization › Federation › Issuers

### Create Federation Issuer

**POST** `/v1/organizations/federation_issuers`

**Requires an OAuth access token with the `org:admin` scope**, from `ant auth login --scope org:admin` or a workload identity federation rule; Admin API keys are not accepted. See [Manage WIF with the Admin API](https://platform.claude.com/docs/en/manage-claude/wif-admin-api?sdk=http).

Register an OIDC issuer that Anthropic will trust for workload identity
federation in your organization.

The `jwks` field controls how the issuer's signing keys are obtained and
takes one of three shapes selected by `type`: `discovery` (resolve keys
through OIDC discovery), `explicit_url` (fetch keys from a fixed JWKS
URL), or `inline` (provide a static key set). When `jwks.type` is
`discovery` and no `discovery_base` is set, the issuer URL must be
publicly reachable over HTTPS so Anthropic can fetch the discovery
document; for `explicit_url` and `inline` modes the issuer URL is only
matched as the JWT's `iss` claim and is not fetched.

#### Headers

- `"anthropic-version": optional string`

  The version of the Claude API you want to use.

  Read more about versioning and our version history [here](https://platform.claude.com/docs/en/api/versioning?sdk=http).

- `"anthropic-beta": optional array of AnthropicBeta`

  Optional header to specify the beta version(s) you want to use.

  - `string`

  - `"computer-use-2024-10-22"`

  - `"computer-use-2025-01-24"`

  - `"output-128k-2025-02-19"`

  - `"mcp-client-2025-04-04"`

  - `"mcp-client-2025-11-20"`

  - `"dev-full-thinking-2025-05-14"`

  - `"interleaved-thinking-2025-05-14"`

  - `"code-execution-2025-05-22"`

  - `"context-1m-2025-08-07"`

  - `"context-management-2025-06-27"`

  - `"model-context-window-exceeded-2025-08-26"`

  - `"fast-mode-2026-02-01"`

  - `"output-300k-2026-03-24"`

  - `"user-profiles-2026-03-24"`

  - `"user-profiles-2026-08-18"`

  - `"user-profiles-2026-09-04"`

  - `"advisor-tool-2026-03-01"`

  - `"managed-agents-2026-04-01"`

  - `"dreaming-2026-04-21"`

  - `"thinking-token-count-2026-05-13"`

  - `"server-side-fallback-2026-06-01"`

  - `"server-side-fallback-2026-07-01"`

  - `"fallback-credit-2026-06-01"`

  - `"fallback-credit-2026-07-01"`

  - `"agent-memory-2026-07-22"`

  - `"mid-conversation-tool-changes-2026-07-01"`

  - `"compact-2026-01-12"`

  - `"computer-use-2025-11-24"`

  - `"mcp-tunnels-2026-06-22"`

  - `"structured-outputs-2025-11-13"`

  - `"task-budgets-2026-03-13"`

  - `"thinking-display-updates-2026-08-18"`

  - `"mid-conversation-output-config-2026-07-01"`

  - `"thinking-binding-controls-2026-08-01"`

  - `"mid-conversation-system-clear-at-2026-08-21"`

  - `"compact-2026-09-04"`

  - `"inline-tools-2026-09-15"`

  - `"mcp-client-2026-09-15"`

  - `"ce-plugins-2026-09-01"`

  - `"spend-limit-reads-2026-09-26"`

  - `"telemetry-destinations-2026-08-11"`

  - `"webhooks-2026-10-07"`

  - `"admin-user-sign-out-2026-10-08"`

  - `"message-threads-2026-08-12"`

  - `"analytics-usage-cost-2026-08-24"`

  - `"experimental-claude-tag-2026-10-21"`

  - `"admin-ip-allowlist-2026-10-22"`

  - `"ce-claude-code-managed-settings-2026-10-06"`

  - `"ce-connectors-2026-09-16"`

  - `"ce-project-tags-2026-10-09"`

  - `"efs-2026-10-01"`

  - `"google-managed-data-controls-2026-09-01"`

  - `"mcp-client-2026-11-21"`

  - `"platform-efs-attestation-2026-11-05"`

  - `"resumption-2026-10-08"`

  - `"thinking-display-titles-2026-12-01"`

  - `"user-profiles-billing-2026-10-01"`

#### Body parameters

- `issuer_url: string`

  The `iss` claim value to match against.

  minLength: 1

- `name: string`

  Slug identifier (lowercase, digits, hyphens). Unique within the organization; a duplicate name returns 409.

  minLength: 1, maxLength: 255

- `check_jti: optional boolean or null`

  Whether the jwt-bearer exchange enforces JTI single-use (replay protection) for tokens from this issuer. Defaults to true. Applies only to assertions carrying a `jti` claim; tokens without one are accepted without single-use enforcement.

- `jwks: optional BetaJWKSDiscovery or BetaJWKSExplicitURL or BetaJWKSInline`

  How signing keys are obtained. Defaults to OIDC discovery.

  - `BetaJWKSDiscovery object`

    JWKS via the issuer's OIDC discovery document.

    - `type: "discovery"`

    - `ca_cert_pem: optional string or null`

      Optional custom CA (PEM) for TLS verification of the JWKS fetch.

      maxLength: 8192

    - `discovery_base: optional string or null`

      Set when the discovery URL differs from `issuer_url`.

  - `BetaJWKSExplicitURL object`

    JWKS fetched from a fixed endpoint.

    - `type: "explicit_url"`

    - `url: string`

      JWKS endpoint.

      minLength: 1

    - `ca_cert_pem: optional string or null`

      Optional custom CA (PEM) for TLS verification of the JWKS fetch.

      maxLength: 8192

  - `BetaJWKSInline object`

    JWKS supplied directly; no network fetch.

    - `type: "inline"`

    - `keys: array of map[unknown]`

      Inline JWK objects.

      minItems: 1

- `max_jwt_lifetime_seconds: optional number or null`

  Maximum allowed iat→exp spread for assertions from this issuer (1-176400 seconds, i.e. up to 49h). Defaults to 3600 (1h). Assertions must carry both `iat` and `exp`; a missing `iat` is rejected.

  minimum: 1, maximum: 176400

#### Returns

- `BetaFederationIssuer object`

  Registered external OIDC identity provider.

  Records an external IdP the organization trusts for the RFC 7523
  jwt-bearer grant. The `issuer_url` must match the JWT `iss` claim exactly.

  - `type: "federation_issuer"`

    default: federation_issuer

  - `id: string`

    Tagged ID of the federation issuer.

  - `archived_at: string or null`

    If set, all rules referencing this issuer reject token exchange.

    format: date-time

  - `archived_by_actor_id: string or null`

    Tagged ID (`user_`/`svac_`) of the actor that archived this issuer.

  - `check_jti: boolean`

    Whether the jwt-bearer exchange enforces JTI single-use (replay protection) for tokens from this issuer. Applies only to assertions carrying a `jti` claim; tokens without one are accepted without single-use enforcement.

  - `created_at: string`

    When this issuer was created.

    format: date-time

  - `created_by_actor_id: string or null`

    Tagged ID (`user_`/`svac_`) of the actor that created this issuer.

  - `issuer_url: string`

    The `iss` claim value. Incoming JWTs must match exactly.

  - `jwks: BetaJWKSDiscovery or BetaJWKSExplicitURL or BetaJWKSInline`

    How signing keys are obtained for signature verification.

    - `BetaJWKSDiscovery object`

      JWKS via the issuer's OIDC discovery document.

      - `type: "discovery"`

      - `ca_cert_pem: optional string or null`

        Optional custom CA (PEM) for TLS verification of the JWKS fetch.

        maxLength: 8192

      - `discovery_base: optional string or null`

        Set when the discovery URL differs from `issuer_url`.

    - `BetaJWKSExplicitURL object`

      JWKS fetched from a fixed endpoint.

      - `type: "explicit_url"`

      - `url: string`

        JWKS endpoint.

        minLength: 1

      - `ca_cert_pem: optional string or null`

        Optional custom CA (PEM) for TLS verification of the JWKS fetch.

        maxLength: 8192

    - `BetaJWKSInline object`

      JWKS supplied directly; no network fetch.

      - `type: "inline"`

      - `keys: array of map[unknown]`

        Inline JWK objects.

        minItems: 1

  - `jwks_polling_disabled_at: string or null`

    If set, Anthropic's JWKS poller has paused polling for this issuer after repeated fetch failures. Re-enable by sending `jwks_polling_disabled: false` via the issuer update endpoint (POST) once the upstream JWKS endpoint is fixed. You may need a Console session for this if the issuer backs a rule with any scope other than `workspace:developer` or `workspace:inference`. See [Permissions and constraints](https://platform.claude.com/docs/en/manage-claude/wif-admin-api?sdk=http#permissions-and-constraints).

    format: date-time

  - `max_jwt_lifetime_seconds: number`

    Maximum allowed iat→exp spread for assertions from this issuer (1-176400 seconds, i.e. up to 49h). Assertions must carry both `iat` and `exp`; a missing `iat` is rejected.

  - `name: string`

    Admin-chosen slug identifier.

  - `poll_status: BetaFederationIssuerPollStatus or null`

    Live state of Anthropic's JWKS polling for this issuer. Populated on both single-issuer retrieval and list responses, including archived issuers. Typically null for inline-key issuers (no polling), or when poll status is temporarily unavailable or polling has not started yet.

    - `consecutive_failures: number`

      Consecutive fetch failures since the last success.

    - `last_fetched_at: string or null`

      When the last successful fetch completed.

      format: date-time

    - `next_poll_at: string or null`

      When the next fetch is scheduled. Null if paused.

      format: date-time

  - `updated_at: string`

    When this issuer was last updated.

    format: date-time

  - `updated_by_actor_id: string or null`

    Tagged ID (`user_`/`svac_`) of the actor that last updated this issuer.

#### Errors

Any method can also return the general [HTTP errors](https://platform.claude.com/docs/en/api/errors?sdk=http).

Each code below is the value of `error.details.error_code` in the response body.

- `sandbox_egress_restricted` (HTTP status 403)

  The request came from a Claude sandbox with restricted network access, which is not allowed to make this request. Send it from outside the sandbox, or from a sandbox with unrestricted network access.

#### Example

```bash
curl https://api.anthropic.com/v1/organizations/federation_issuers \
    -H 'Content-Type: application/json' \
    -H 'anthropic-version: 2026-10-21' \
    -H "Authorization: Bearer $ANTHROPIC_API_KEY" \
    -d '{
          "issuer_url": "https://token.actions.githubusercontent.com",
          "name": "github-actions"
        }'
```

##### Response (200)

```json
{
  "id": "fdis_01SDCCSbTxrXDpWc1phhtcfK",
  "archived_at": "2019-12-27T18:11:19.117Z",
  "archived_by_actor_id": "archived_by_actor_id",
  "check_jti": true,
  "created_at": "2024-10-30T23:58:27.427722Z",
  "created_by_actor_id": "created_by_actor_id",
  "issuer_url": "https://token.actions.githubusercontent.com",
  "jwks": {
    "type": "discovery",
    "ca_cert_pem": "ca_cert_pem",
    "discovery_base": "discovery_base"
  },
  "jwks_polling_disabled_at": "2019-12-27T18:11:19.117Z",
  "max_jwt_lifetime_seconds": 0,
  "name": "github-actions",
  "poll_status": {
    "consecutive_failures": 0,
    "last_fetched_at": "2019-12-27T18:11:19.117Z",
    "next_poll_at": "2019-12-27T18:11:19.117Z"
  },
  "type": "federation_issuer",
  "updated_at": "2024-10-30T23:58:27.427722Z",
  "updated_by_actor_id": "updated_by_actor_id"
}
```

### List Federation Issuers

**GET** `/v1/organizations/federation_issuers`

**Requires an OAuth access token with the `org:admin` scope**, from `ant auth login --scope org:admin` or a workload identity federation rule; Admin API keys are not accepted. See [Manage WIF with the Admin API](https://platform.claude.com/docs/en/manage-claude/wif-admin-api?sdk=http).

List federation issuers in your organization.

Archived issuers are excluded unless `include_archived=true`.

#### Query parameters

- `include_archived: optional boolean`

  Include archived resources. Defaults to false.

  default: false

- `limit: optional number`

  Number of results per page.

  default: 20, minimum: 1, maximum: 100

- `page: optional string`

  Opaque cursor from a previous response's `next_page`.

#### Headers

- `"anthropic-version": optional string`

  The version of the Claude API you want to use.

  Read more about versioning and our version history [here](https://platform.claude.com/docs/en/api/versioning?sdk=http).

- `"anthropic-beta": optional array of AnthropicBeta`

  Optional header to specify the beta version(s) you want to use.

  - `string`

  - `"computer-use-2024-10-22"`

  - `"computer-use-2025-01-24"`

  - `"output-128k-2025-02-19"`

  - `"mcp-client-2025-04-04"`

  - `"mcp-client-2025-11-20"`

  - `"dev-full-thinking-2025-05-14"`

  - `"interleaved-thinking-2025-05-14"`

  - `"code-execution-2025-05-22"`

  - `"context-1m-2025-08-07"`

  - `"context-management-2025-06-27"`

  - `"model-context-window-exceeded-2025-08-26"`

  - `"fast-mode-2026-02-01"`

  - `"output-300k-2026-03-24"`

  - `"user-profiles-2026-03-24"`

  - `"user-profiles-2026-08-18"`

  - `"user-profiles-2026-09-04"`

  - `"advisor-tool-2026-03-01"`

  - `"managed-agents-2026-04-01"`

  - `"dreaming-2026-04-21"`

  - `"thinking-token-count-2026-05-13"`

  - `"server-side-fallback-2026-06-01"`

  - `"server-side-fallback-2026-07-01"`

  - `"fallback-credit-2026-06-01"`

  - `"fallback-credit-2026-07-01"`

  - `"agent-memory-2026-07-22"`

  - `"mid-conversation-tool-changes-2026-07-01"`

  - `"compact-2026-01-12"`

  - `"computer-use-2025-11-24"`

  - `"mcp-tunnels-2026-06-22"`

  - `"structured-outputs-2025-11-13"`

  - `"task-budgets-2026-03-13"`

  - `"thinking-display-updates-2026-08-18"`

  - `"mid-conversation-output-config-2026-07-01"`

  - `"thinking-binding-controls-2026-08-01"`

  - `"mid-conversation-system-clear-at-2026-08-21"`

  - `"compact-2026-09-04"`

  - `"inline-tools-2026-09-15"`

  - `"mcp-client-2026-09-15"`

  - `"ce-plugins-2026-09-01"`

  - `"spend-limit-reads-2026-09-26"`

  - `"telemetry-destinations-2026-08-11"`

  - `"webhooks-2026-10-07"`

  - `"admin-user-sign-out-2026-10-08"`

  - `"message-threads-2026-08-12"`

  - `"analytics-usage-cost-2026-08-24"`

  - `"experimental-claude-tag-2026-10-21"`

  - `"admin-ip-allowlist-2026-10-22"`

  - `"ce-claude-code-managed-settings-2026-10-06"`

  - `"ce-connectors-2026-09-16"`

  - `"ce-project-tags-2026-10-09"`

  - `"efs-2026-10-01"`

  - `"google-managed-data-controls-2026-09-01"`

  - `"mcp-client-2026-11-21"`

  - `"platform-efs-attestation-2026-11-05"`

  - `"resumption-2026-10-08"`

  - `"thinking-display-titles-2026-12-01"`

  - `"user-profiles-billing-2026-10-01"`

#### Returns

- `data: array of BetaFederationIssuer`

  - `type: "federation_issuer"`

    default: federation_issuer

  - `id: string`

    Tagged ID of the federation issuer.

  - `archived_at: string or null`

    If set, all rules referencing this issuer reject token exchange.

    format: date-time

  - `archived_by_actor_id: string or null`

    Tagged ID (`user_`/`svac_`) of the actor that archived this issuer.

  - `check_jti: boolean`

    Whether the jwt-bearer exchange enforces JTI single-use (replay protection) for tokens from this issuer. Applies only to assertions carrying a `jti` claim; tokens without one are accepted without single-use enforcement.

  - `created_at: string`

    When this issuer was created.

    format: date-time

  - `created_by_actor_id: string or null`

    Tagged ID (`user_`/`svac_`) of the actor that created this issuer.

  - `issuer_url: string`

    The `iss` claim value. Incoming JWTs must match exactly.

  - `jwks: BetaJWKSDiscovery or BetaJWKSExplicitURL or BetaJWKSInline`

    How signing keys are obtained for signature verification.

    - `BetaJWKSDiscovery object`

      JWKS via the issuer's OIDC discovery document.

      - `type: "discovery"`

      - `ca_cert_pem: optional string or null`

        Optional custom CA (PEM) for TLS verification of the JWKS fetch.

        maxLength: 8192

      - `discovery_base: optional string or null`

        Set when the discovery URL differs from `issuer_url`.

    - `BetaJWKSExplicitURL object`

      JWKS fetched from a fixed endpoint.

      - `type: "explicit_url"`

      - `url: string`

        JWKS endpoint.

        minLength: 1

      - `ca_cert_pem: optional string or null`

        Optional custom CA (PEM) for TLS verification of the JWKS fetch.

        maxLength: 8192

    - `BetaJWKSInline object`

      JWKS supplied directly; no network fetch.

      - `type: "inline"`

      - `keys: array of map[unknown]`

        Inline JWK objects.

        minItems: 1

  - `jwks_polling_disabled_at: string or null`

    If set, Anthropic's JWKS poller has paused polling for this issuer after repeated fetch failures. Re-enable by sending `jwks_polling_disabled: false` via the issuer update endpoint (POST) once the upstream JWKS endpoint is fixed. You may need a Console session for this if the issuer backs a rule with any scope other than `workspace:developer` or `workspace:inference`. See [Permissions and constraints](https://platform.claude.com/docs/en/manage-claude/wif-admin-api?sdk=http#permissions-and-constraints).

    format: date-time

  - `max_jwt_lifetime_seconds: number`

    Maximum allowed iat→exp spread for assertions from this issuer (1-176400 seconds, i.e. up to 49h). Assertions must carry both `iat` and `exp`; a missing `iat` is rejected.

  - `name: string`

    Admin-chosen slug identifier.

  - `poll_status: BetaFederationIssuerPollStatus or null`

    Live state of Anthropic's JWKS polling for this issuer. Populated on both single-issuer retrieval and list responses, including archived issuers. Typically null for inline-key issuers (no polling), or when poll status is temporarily unavailable or polling has not started yet.

    - `consecutive_failures: number`

      Consecutive fetch failures since the last success.

    - `last_fetched_at: string or null`

      When the last successful fetch completed.

      format: date-time

    - `next_poll_at: string or null`

      When the next fetch is scheduled. Null if paused.

      format: date-time

  - `updated_at: string`

    When this issuer was last updated.

    format: date-time

  - `updated_by_actor_id: string or null`

    Tagged ID (`user_`/`svac_`) of the actor that last updated this issuer.

- `next_page: string or null`

  Opaque cursor for the next page, or null if no more results.

#### Example

```bash
curl https://api.anthropic.com/v1/organizations/federation_issuers \
    -H 'anthropic-version: 2026-10-21' \
    -H "Authorization: Bearer $ANTHROPIC_API_KEY"
```

##### Response (200)

```json
{
  "data": [
    {
      "id": "fdis_01SDCCSbTxrXDpWc1phhtcfK",
      "archived_at": "2019-12-27T18:11:19.117Z",
      "archived_by_actor_id": "archived_by_actor_id",
      "check_jti": true,
      "created_at": "2024-10-30T23:58:27.427722Z",
      "created_by_actor_id": "created_by_actor_id",
      "issuer_url": "https://token.actions.githubusercontent.com",
      "jwks": {
        "type": "discovery",
        "ca_cert_pem": "ca_cert_pem",
        "discovery_base": "discovery_base"
      },
      "jwks_polling_disabled_at": "2019-12-27T18:11:19.117Z",
      "max_jwt_lifetime_seconds": 0,
      "name": "github-actions",
      "poll_status": {
        "consecutive_failures": 0,
        "last_fetched_at": "2019-12-27T18:11:19.117Z",
        "next_poll_at": "2019-12-27T18:11:19.117Z"
      },
      "type": "federation_issuer",
      "updated_at": "2024-10-30T23:58:27.427722Z",
      "updated_by_actor_id": "updated_by_actor_id"
    }
  ],
  "next_page": "next_page"
}
```

### Get Federation Issuer

**GET** `/v1/organizations/federation_issuers/{federation_issuer_id}`

**Requires an OAuth access token with the `org:admin` scope**, from `ant auth login --scope org:admin` or a workload identity federation rule; Admin API keys are not accepted. See [Manage WIF with the Admin API](https://platform.claude.com/docs/en/manage-claude/wif-admin-api?sdk=http).

Retrieve a federation issuer by its ID (`fdis_...`).

#### Path parameters

- `federation_issuer_id: string`

  ID of the federation issuer.

#### Headers

- `"anthropic-version": optional string`

  The version of the Claude API you want to use.

  Read more about versioning and our version history [here](https://platform.claude.com/docs/en/api/versioning?sdk=http).

- `"anthropic-beta": optional array of AnthropicBeta`

  Optional header to specify the beta version(s) you want to use.

  - `string`

  - `"computer-use-2024-10-22"`

  - `"computer-use-2025-01-24"`

  - `"output-128k-2025-02-19"`

  - `"mcp-client-2025-04-04"`

  - `"mcp-client-2025-11-20"`

  - `"dev-full-thinking-2025-05-14"`

  - `"interleaved-thinking-2025-05-14"`

  - `"code-execution-2025-05-22"`

  - `"context-1m-2025-08-07"`

  - `"context-management-2025-06-27"`

  - `"model-context-window-exceeded-2025-08-26"`

  - `"fast-mode-2026-02-01"`

  - `"output-300k-2026-03-24"`

  - `"user-profiles-2026-03-24"`

  - `"user-profiles-2026-08-18"`

  - `"user-profiles-2026-09-04"`

  - `"advisor-tool-2026-03-01"`

  - `"managed-agents-2026-04-01"`

  - `"dreaming-2026-04-21"`

  - `"thinking-token-count-2026-05-13"`

  - `"server-side-fallback-2026-06-01"`

  - `"server-side-fallback-2026-07-01"`

  - `"fallback-credit-2026-06-01"`

  - `"fallback-credit-2026-07-01"`

  - `"agent-memory-2026-07-22"`

  - `"mid-conversation-tool-changes-2026-07-01"`

  - `"compact-2026-01-12"`

  - `"computer-use-2025-11-24"`

  - `"mcp-tunnels-2026-06-22"`

  - `"structured-outputs-2025-11-13"`

  - `"task-budgets-2026-03-13"`

  - `"thinking-display-updates-2026-08-18"`

  - `"mid-conversation-output-config-2026-07-01"`

  - `"thinking-binding-controls-2026-08-01"`

  - `"mid-conversation-system-clear-at-2026-08-21"`

  - `"compact-2026-09-04"`

  - `"inline-tools-2026-09-15"`

  - `"mcp-client-2026-09-15"`

  - `"ce-plugins-2026-09-01"`

  - `"spend-limit-reads-2026-09-26"`

  - `"telemetry-destinations-2026-08-11"`

  - `"webhooks-2026-10-07"`

  - `"admin-user-sign-out-2026-10-08"`

  - `"message-threads-2026-08-12"`

  - `"analytics-usage-cost-2026-08-24"`

  - `"experimental-claude-tag-2026-10-21"`

  - `"admin-ip-allowlist-2026-10-22"`

  - `"ce-claude-code-managed-settings-2026-10-06"`

  - `"ce-connectors-2026-09-16"`

  - `"ce-project-tags-2026-10-09"`

  - `"efs-2026-10-01"`

  - `"google-managed-data-controls-2026-09-01"`

  - `"mcp-client-2026-11-21"`

  - `"platform-efs-attestation-2026-11-05"`

  - `"resumption-2026-10-08"`

  - `"thinking-display-titles-2026-12-01"`

  - `"user-profiles-billing-2026-10-01"`

#### Returns

- `BetaFederationIssuer object`

  Registered external OIDC identity provider.

  Records an external IdP the organization trusts for the RFC 7523
  jwt-bearer grant. The `issuer_url` must match the JWT `iss` claim exactly.

  - `type: "federation_issuer"`

    default: federation_issuer

  - `id: string`

    Tagged ID of the federation issuer.

  - `archived_at: string or null`

    If set, all rules referencing this issuer reject token exchange.

    format: date-time

  - `archived_by_actor_id: string or null`

    Tagged ID (`user_`/`svac_`) of the actor that archived this issuer.

  - `check_jti: boolean`

    Whether the jwt-bearer exchange enforces JTI single-use (replay protection) for tokens from this issuer. Applies only to assertions carrying a `jti` claim; tokens without one are accepted without single-use enforcement.

  - `created_at: string`

    When this issuer was created.

    format: date-time

  - `created_by_actor_id: string or null`

    Tagged ID (`user_`/`svac_`) of the actor that created this issuer.

  - `issuer_url: string`

    The `iss` claim value. Incoming JWTs must match exactly.

  - `jwks: BetaJWKSDiscovery or BetaJWKSExplicitURL or BetaJWKSInline`

    How signing keys are obtained for signature verification.

    - `BetaJWKSDiscovery object`

      JWKS via the issuer's OIDC discovery document.

      - `type: "discovery"`

      - `ca_cert_pem: optional string or null`

        Optional custom CA (PEM) for TLS verification of the JWKS fetch.

        maxLength: 8192

      - `discovery_base: optional string or null`

        Set when the discovery URL differs from `issuer_url`.

    - `BetaJWKSExplicitURL object`

      JWKS fetched from a fixed endpoint.

      - `type: "explicit_url"`

      - `url: string`

        JWKS endpoint.

        minLength: 1

      - `ca_cert_pem: optional string or null`

        Optional custom CA (PEM) for TLS verification of the JWKS fetch.

        maxLength: 8192

    - `BetaJWKSInline object`

      JWKS supplied directly; no network fetch.

      - `type: "inline"`

      - `keys: array of map[unknown]`

        Inline JWK objects.

        minItems: 1

  - `jwks_polling_disabled_at: string or null`

    If set, Anthropic's JWKS poller has paused polling for this issuer after repeated fetch failures. Re-enable by sending `jwks_polling_disabled: false` via the issuer update endpoint (POST) once the upstream JWKS endpoint is fixed. You may need a Console session for this if the issuer backs a rule with any scope other than `workspace:developer` or `workspace:inference`. See [Permissions and constraints](https://platform.claude.com/docs/en/manage-claude/wif-admin-api?sdk=http#permissions-and-constraints).

    format: date-time

  - `max_jwt_lifetime_seconds: number`

    Maximum allowed iat→exp spread for assertions from this issuer (1-176400 seconds, i.e. up to 49h). Assertions must carry both `iat` and `exp`; a missing `iat` is rejected.

  - `name: string`

    Admin-chosen slug identifier.

  - `poll_status: BetaFederationIssuerPollStatus or null`

    Live state of Anthropic's JWKS polling for this issuer. Populated on both single-issuer retrieval and list responses, including archived issuers. Typically null for inline-key issuers (no polling), or when poll status is temporarily unavailable or polling has not started yet.

    - `consecutive_failures: number`

      Consecutive fetch failures since the last success.

    - `last_fetched_at: string or null`

      When the last successful fetch completed.

      format: date-time

    - `next_poll_at: string or null`

      When the next fetch is scheduled. Null if paused.

      format: date-time

  - `updated_at: string`

    When this issuer was last updated.

    format: date-time

  - `updated_by_actor_id: string or null`

    Tagged ID (`user_`/`svac_`) of the actor that last updated this issuer.

#### Example

```bash
curl https://api.anthropic.com/v1/organizations/federation_issuers/$FEDERATION_ISSUER_ID \
    -H 'anthropic-version: 2026-10-21' \
    -H "Authorization: Bearer $ANTHROPIC_API_KEY"
```

##### Response (200)

```json
{
  "id": "fdis_01SDCCSbTxrXDpWc1phhtcfK",
  "archived_at": "2019-12-27T18:11:19.117Z",
  "archived_by_actor_id": "archived_by_actor_id",
  "check_jti": true,
  "created_at": "2024-10-30T23:58:27.427722Z",
  "created_by_actor_id": "created_by_actor_id",
  "issuer_url": "https://token.actions.githubusercontent.com",
  "jwks": {
    "type": "discovery",
    "ca_cert_pem": "ca_cert_pem",
    "discovery_base": "discovery_base"
  },
  "jwks_polling_disabled_at": "2019-12-27T18:11:19.117Z",
  "max_jwt_lifetime_seconds": 0,
  "name": "github-actions",
  "poll_status": {
    "consecutive_failures": 0,
    "last_fetched_at": "2019-12-27T18:11:19.117Z",
    "next_poll_at": "2019-12-27T18:11:19.117Z"
  },
  "type": "federation_issuer",
  "updated_at": "2024-10-30T23:58:27.427722Z",
  "updated_by_actor_id": "updated_by_actor_id"
}
```

### Update Federation Issuer

**POST** `/v1/organizations/federation_issuers/{federation_issuer_id}`

**Requires an OAuth access token with the `org:admin` scope**, from `ant auth login --scope org:admin` or a workload identity federation rule; Admin API keys are not accepted. See [Manage WIF with the Admin API](https://platform.claude.com/docs/en/manage-claude/wif-admin-api?sdk=http).

Partially update a federation issuer.

Setting `jwks` replaces the full JWKS shape at once. Archived issuers
cannot be updated; this returns 400. Create a new issuer instead.

To update an issuer that backs a rule with a scope other than
`workspace:developer` or `workspace:inference`, you may need a Console
session. See [Permissions and
constraints](https://platform.claude.com/docs/en/manage-claude/wif-admin-api?sdk=http#permissions-and-constraints).

#### Path parameters

- `federation_issuer_id: string`

  ID of the federation issuer to update.

#### Headers

- `"anthropic-version": optional string`

  The version of the Claude API you want to use.

  Read more about versioning and our version history [here](https://platform.claude.com/docs/en/api/versioning?sdk=http).

- `"anthropic-beta": optional array of AnthropicBeta`

  Optional header to specify the beta version(s) you want to use.

  - `string`

  - `"computer-use-2024-10-22"`

  - `"computer-use-2025-01-24"`

  - `"output-128k-2025-02-19"`

  - `"mcp-client-2025-04-04"`

  - `"mcp-client-2025-11-20"`

  - `"dev-full-thinking-2025-05-14"`

  - `"interleaved-thinking-2025-05-14"`

  - `"code-execution-2025-05-22"`

  - `"context-1m-2025-08-07"`

  - `"context-management-2025-06-27"`

  - `"model-context-window-exceeded-2025-08-26"`

  - `"fast-mode-2026-02-01"`

  - `"output-300k-2026-03-24"`

  - `"user-profiles-2026-03-24"`

  - `"user-profiles-2026-08-18"`

  - `"user-profiles-2026-09-04"`

  - `"advisor-tool-2026-03-01"`

  - `"managed-agents-2026-04-01"`

  - `"dreaming-2026-04-21"`

  - `"thinking-token-count-2026-05-13"`

  - `"server-side-fallback-2026-06-01"`

  - `"server-side-fallback-2026-07-01"`

  - `"fallback-credit-2026-06-01"`

  - `"fallback-credit-2026-07-01"`

  - `"agent-memory-2026-07-22"`

  - `"mid-conversation-tool-changes-2026-07-01"`

  - `"compact-2026-01-12"`

  - `"computer-use-2025-11-24"`

  - `"mcp-tunnels-2026-06-22"`

  - `"structured-outputs-2025-11-13"`

  - `"task-budgets-2026-03-13"`

  - `"thinking-display-updates-2026-08-18"`

  - `"mid-conversation-output-config-2026-07-01"`

  - `"thinking-binding-controls-2026-08-01"`

  - `"mid-conversation-system-clear-at-2026-08-21"`

  - `"compact-2026-09-04"`

  - `"inline-tools-2026-09-15"`

  - `"mcp-client-2026-09-15"`

  - `"ce-plugins-2026-09-01"`

  - `"spend-limit-reads-2026-09-26"`

  - `"telemetry-destinations-2026-08-11"`

  - `"webhooks-2026-10-07"`

  - `"admin-user-sign-out-2026-10-08"`

  - `"message-threads-2026-08-12"`

  - `"analytics-usage-cost-2026-08-24"`

  - `"experimental-claude-tag-2026-10-21"`

  - `"admin-ip-allowlist-2026-10-22"`

  - `"ce-claude-code-managed-settings-2026-10-06"`

  - `"ce-connectors-2026-09-16"`

  - `"ce-project-tags-2026-10-09"`

  - `"efs-2026-10-01"`

  - `"google-managed-data-controls-2026-09-01"`

  - `"mcp-client-2026-11-21"`

  - `"platform-efs-attestation-2026-11-05"`

  - `"resumption-2026-10-08"`

  - `"thinking-display-titles-2026-12-01"`

  - `"user-profiles-billing-2026-10-01"`

#### Body parameters

- `check_jti: optional boolean or null`

  Whether the jwt-bearer exchange enforces JTI single-use (replay protection) for tokens from this issuer. Applies only to assertions carrying a `jti` claim; tokens without one are accepted without single-use enforcement.

- `issuer_url: optional string or null`

  Replaces the `iss` claim value to match against. For discovery-mode issuers without a `discovery_base`, this is also the URL Anthropic fetches the OIDC discovery document and signing keys from, so changing it repoints the JWKS source. Changing the issuer URL to a well-known shared platform is rejected while any live rule under this issuer would not constrain tenant identity.

  minLength: 1

- `jwks: optional BetaJWKSDiscovery or BetaJWKSExplicitURL or BetaJWKSInline or null`

  Replaces the entire JWKS configuration.

  - `BetaJWKSDiscovery object`

    JWKS via the issuer's OIDC discovery document.

    - `type: "discovery"`

    - `ca_cert_pem: optional string or null`

      Optional custom CA (PEM) for TLS verification of the JWKS fetch.

      maxLength: 8192

    - `discovery_base: optional string or null`

      Set when the discovery URL differs from `issuer_url`.

  - `BetaJWKSExplicitURL object`

    JWKS fetched from a fixed endpoint.

    - `type: "explicit_url"`

    - `url: string`

      JWKS endpoint.

      minLength: 1

    - `ca_cert_pem: optional string or null`

      Optional custom CA (PEM) for TLS verification of the JWKS fetch.

      maxLength: 8192

  - `BetaJWKSInline object`

    JWKS supplied directly; no network fetch.

    - `type: "inline"`

    - `keys: array of map[unknown]`

      Inline JWK objects.

      minItems: 1

- `jwks_polling_disabled: optional boolean or null`

  Only `false` is accepted, to re-enable polling after the system pauses it. Polling is paused automatically; sending `true` is rejected.

- `max_jwt_lifetime_seconds: optional number or null`

  Maximum allowed iat→exp spread for assertions from this issuer (1-176400 seconds, i.e. up to 49h). Assertions must carry both `iat` and `exp`; a missing `iat` is rejected.

  minimum: 1, maximum: 176400

- `name: optional string or null`

  Replaces the slug identifier (lowercase, digits, hyphens). Unique within the organization; a duplicate name returns 409.

  minLength: 1, maxLength: 255

#### Returns

- `BetaFederationIssuer object`

  Registered external OIDC identity provider.

  Records an external IdP the organization trusts for the RFC 7523
  jwt-bearer grant. The `issuer_url` must match the JWT `iss` claim exactly.

  - `type: "federation_issuer"`

    default: federation_issuer

  - `id: string`

    Tagged ID of the federation issuer.

  - `archived_at: string or null`

    If set, all rules referencing this issuer reject token exchange.

    format: date-time

  - `archived_by_actor_id: string or null`

    Tagged ID (`user_`/`svac_`) of the actor that archived this issuer.

  - `check_jti: boolean`

    Whether the jwt-bearer exchange enforces JTI single-use (replay protection) for tokens from this issuer. Applies only to assertions carrying a `jti` claim; tokens without one are accepted without single-use enforcement.

  - `created_at: string`

    When this issuer was created.

    format: date-time

  - `created_by_actor_id: string or null`

    Tagged ID (`user_`/`svac_`) of the actor that created this issuer.

  - `issuer_url: string`

    The `iss` claim value. Incoming JWTs must match exactly.

  - `jwks: BetaJWKSDiscovery or BetaJWKSExplicitURL or BetaJWKSInline`

    How signing keys are obtained for signature verification.

    - `BetaJWKSDiscovery object`

      JWKS via the issuer's OIDC discovery document.

      - `type: "discovery"`

      - `ca_cert_pem: optional string or null`

        Optional custom CA (PEM) for TLS verification of the JWKS fetch.

        maxLength: 8192

      - `discovery_base: optional string or null`

        Set when the discovery URL differs from `issuer_url`.

    - `BetaJWKSExplicitURL object`

      JWKS fetched from a fixed endpoint.

      - `type: "explicit_url"`

      - `url: string`

        JWKS endpoint.

        minLength: 1

      - `ca_cert_pem: optional string or null`

        Optional custom CA (PEM) for TLS verification of the JWKS fetch.

        maxLength: 8192

    - `BetaJWKSInline object`

      JWKS supplied directly; no network fetch.

      - `type: "inline"`

      - `keys: array of map[unknown]`

        Inline JWK objects.

        minItems: 1

  - `jwks_polling_disabled_at: string or null`

    If set, Anthropic's JWKS poller has paused polling for this issuer after repeated fetch failures. Re-enable by sending `jwks_polling_disabled: false` via the issuer update endpoint (POST) once the upstream JWKS endpoint is fixed. You may need a Console session for this if the issuer backs a rule with any scope other than `workspace:developer` or `workspace:inference`. See [Permissions and constraints](https://platform.claude.com/docs/en/manage-claude/wif-admin-api?sdk=http#permissions-and-constraints).

    format: date-time

  - `max_jwt_lifetime_seconds: number`

    Maximum allowed iat→exp spread for assertions from this issuer (1-176400 seconds, i.e. up to 49h). Assertions must carry both `iat` and `exp`; a missing `iat` is rejected.

  - `name: string`

    Admin-chosen slug identifier.

  - `poll_status: BetaFederationIssuerPollStatus or null`

    Live state of Anthropic's JWKS polling for this issuer. Populated on both single-issuer retrieval and list responses, including archived issuers. Typically null for inline-key issuers (no polling), or when poll status is temporarily unavailable or polling has not started yet.

    - `consecutive_failures: number`

      Consecutive fetch failures since the last success.

    - `last_fetched_at: string or null`

      When the last successful fetch completed.

      format: date-time

    - `next_poll_at: string or null`

      When the next fetch is scheduled. Null if paused.

      format: date-time

  - `updated_at: string`

    When this issuer was last updated.

    format: date-time

  - `updated_by_actor_id: string or null`

    Tagged ID (`user_`/`svac_`) of the actor that last updated this issuer.

#### Errors

Any method can also return the general [HTTP errors](https://platform.claude.com/docs/en/api/errors?sdk=http).

Each code below is the value of `error.details.error_code` in the response body.

- `sandbox_egress_restricted` (HTTP status 403)

  The request came from a Claude sandbox with restricted network access, which is not allowed to make this request. Send it from outside the sandbox, or from a sandbox with unrestricted network access.

#### Example

```bash
curl https://api.anthropic.com/v1/organizations/federation_issuers/$FEDERATION_ISSUER_ID \
    -H 'Content-Type: application/json' \
    -H 'anthropic-version: 2026-10-21' \
    -H "Authorization: Bearer $ANTHROPIC_API_KEY" \
    -d '{}'
```

##### Response (200)

```json
{
  "id": "fdis_01SDCCSbTxrXDpWc1phhtcfK",
  "archived_at": "2019-12-27T18:11:19.117Z",
  "archived_by_actor_id": "archived_by_actor_id",
  "check_jti": true,
  "created_at": "2024-10-30T23:58:27.427722Z",
  "created_by_actor_id": "created_by_actor_id",
  "issuer_url": "https://token.actions.githubusercontent.com",
  "jwks": {
    "type": "discovery",
    "ca_cert_pem": "ca_cert_pem",
    "discovery_base": "discovery_base"
  },
  "jwks_polling_disabled_at": "2019-12-27T18:11:19.117Z",
  "max_jwt_lifetime_seconds": 0,
  "name": "github-actions",
  "poll_status": {
    "consecutive_failures": 0,
    "last_fetched_at": "2019-12-27T18:11:19.117Z",
    "next_poll_at": "2019-12-27T18:11:19.117Z"
  },
  "type": "federation_issuer",
  "updated_at": "2024-10-30T23:58:27.427722Z",
  "updated_by_actor_id": "updated_by_actor_id"
}
```

### Archive Federation Issuer

**POST** `/v1/organizations/federation_issuers/{federation_issuer_id}/archive`

**Requires an OAuth access token with the `org:admin` scope**, from `ant auth login --scope org:admin` or a workload identity federation rule; Admin API keys are not accepted. See [Manage WIF with the Admin API](https://platform.claude.com/docs/en/manage-claude/wif-admin-api?sdk=http).

Archive a federation issuer.

Idempotent; re-archiving returns the issuer with its original
`archived_at`. Rejected with 400 if any live (non-archived) federation
rule still references the issuer; archive those rules first (a rule's
issuer cannot be changed), or recreate them against another issuer.

#### Path parameters

- `federation_issuer_id: string`

  ID of the federation issuer to archive.

#### Headers

- `"anthropic-version": optional string`

  The version of the Claude API you want to use.

  Read more about versioning and our version history [here](https://platform.claude.com/docs/en/api/versioning?sdk=http).

- `"anthropic-beta": optional array of AnthropicBeta`

  Optional header to specify the beta version(s) you want to use.

  - `string`

  - `"computer-use-2024-10-22"`

  - `"computer-use-2025-01-24"`

  - `"output-128k-2025-02-19"`

  - `"mcp-client-2025-04-04"`

  - `"mcp-client-2025-11-20"`

  - `"dev-full-thinking-2025-05-14"`

  - `"interleaved-thinking-2025-05-14"`

  - `"code-execution-2025-05-22"`

  - `"context-1m-2025-08-07"`

  - `"context-management-2025-06-27"`

  - `"model-context-window-exceeded-2025-08-26"`

  - `"fast-mode-2026-02-01"`

  - `"output-300k-2026-03-24"`

  - `"user-profiles-2026-03-24"`

  - `"user-profiles-2026-08-18"`

  - `"user-profiles-2026-09-04"`

  - `"advisor-tool-2026-03-01"`

  - `"managed-agents-2026-04-01"`

  - `"dreaming-2026-04-21"`

  - `"thinking-token-count-2026-05-13"`

  - `"server-side-fallback-2026-06-01"`

  - `"server-side-fallback-2026-07-01"`

  - `"fallback-credit-2026-06-01"`

  - `"fallback-credit-2026-07-01"`

  - `"agent-memory-2026-07-22"`

  - `"mid-conversation-tool-changes-2026-07-01"`

  - `"compact-2026-01-12"`

  - `"computer-use-2025-11-24"`

  - `"mcp-tunnels-2026-06-22"`

  - `"structured-outputs-2025-11-13"`

  - `"task-budgets-2026-03-13"`

  - `"thinking-display-updates-2026-08-18"`

  - `"mid-conversation-output-config-2026-07-01"`

  - `"thinking-binding-controls-2026-08-01"`

  - `"mid-conversation-system-clear-at-2026-08-21"`

  - `"compact-2026-09-04"`

  - `"inline-tools-2026-09-15"`

  - `"mcp-client-2026-09-15"`

  - `"ce-plugins-2026-09-01"`

  - `"spend-limit-reads-2026-09-26"`

  - `"telemetry-destinations-2026-08-11"`

  - `"webhooks-2026-10-07"`

  - `"admin-user-sign-out-2026-10-08"`

  - `"message-threads-2026-08-12"`

  - `"analytics-usage-cost-2026-08-24"`

  - `"experimental-claude-tag-2026-10-21"`

  - `"admin-ip-allowlist-2026-10-22"`

  - `"ce-claude-code-managed-settings-2026-10-06"`

  - `"ce-connectors-2026-09-16"`

  - `"ce-project-tags-2026-10-09"`

  - `"efs-2026-10-01"`

  - `"google-managed-data-controls-2026-09-01"`

  - `"mcp-client-2026-11-21"`

  - `"platform-efs-attestation-2026-11-05"`

  - `"resumption-2026-10-08"`

  - `"thinking-display-titles-2026-12-01"`

  - `"user-profiles-billing-2026-10-01"`

#### Returns

- `BetaFederationIssuer object`

  Registered external OIDC identity provider.

  Records an external IdP the organization trusts for the RFC 7523
  jwt-bearer grant. The `issuer_url` must match the JWT `iss` claim exactly.

  - `type: "federation_issuer"`

    default: federation_issuer

  - `id: string`

    Tagged ID of the federation issuer.

  - `archived_at: string or null`

    If set, all rules referencing this issuer reject token exchange.

    format: date-time

  - `archived_by_actor_id: string or null`

    Tagged ID (`user_`/`svac_`) of the actor that archived this issuer.

  - `check_jti: boolean`

    Whether the jwt-bearer exchange enforces JTI single-use (replay protection) for tokens from this issuer. Applies only to assertions carrying a `jti` claim; tokens without one are accepted without single-use enforcement.

  - `created_at: string`

    When this issuer was created.

    format: date-time

  - `created_by_actor_id: string or null`

    Tagged ID (`user_`/`svac_`) of the actor that created this issuer.

  - `issuer_url: string`

    The `iss` claim value. Incoming JWTs must match exactly.

  - `jwks: BetaJWKSDiscovery or BetaJWKSExplicitURL or BetaJWKSInline`

    How signing keys are obtained for signature verification.

    - `BetaJWKSDiscovery object`

      JWKS via the issuer's OIDC discovery document.

      - `type: "discovery"`

      - `ca_cert_pem: optional string or null`

        Optional custom CA (PEM) for TLS verification of the JWKS fetch.

        maxLength: 8192

      - `discovery_base: optional string or null`

        Set when the discovery URL differs from `issuer_url`.

    - `BetaJWKSExplicitURL object`

      JWKS fetched from a fixed endpoint.

      - `type: "explicit_url"`

      - `url: string`

        JWKS endpoint.

        minLength: 1

      - `ca_cert_pem: optional string or null`

        Optional custom CA (PEM) for TLS verification of the JWKS fetch.

        maxLength: 8192

    - `BetaJWKSInline object`

      JWKS supplied directly; no network fetch.

      - `type: "inline"`

      - `keys: array of map[unknown]`

        Inline JWK objects.

        minItems: 1

  - `jwks_polling_disabled_at: string or null`

    If set, Anthropic's JWKS poller has paused polling for this issuer after repeated fetch failures. Re-enable by sending `jwks_polling_disabled: false` via the issuer update endpoint (POST) once the upstream JWKS endpoint is fixed. You may need a Console session for this if the issuer backs a rule with any scope other than `workspace:developer` or `workspace:inference`. See [Permissions and constraints](https://platform.claude.com/docs/en/manage-claude/wif-admin-api?sdk=http#permissions-and-constraints).

    format: date-time

  - `max_jwt_lifetime_seconds: number`

    Maximum allowed iat→exp spread for assertions from this issuer (1-176400 seconds, i.e. up to 49h). Assertions must carry both `iat` and `exp`; a missing `iat` is rejected.

  - `name: string`

    Admin-chosen slug identifier.

  - `poll_status: BetaFederationIssuerPollStatus or null`

    Live state of Anthropic's JWKS polling for this issuer. Populated on both single-issuer retrieval and list responses, including archived issuers. Typically null for inline-key issuers (no polling), or when poll status is temporarily unavailable or polling has not started yet.

    - `consecutive_failures: number`

      Consecutive fetch failures since the last success.

    - `last_fetched_at: string or null`

      When the last successful fetch completed.

      format: date-time

    - `next_poll_at: string or null`

      When the next fetch is scheduled. Null if paused.

      format: date-time

  - `updated_at: string`

    When this issuer was last updated.

    format: date-time

  - `updated_by_actor_id: string or null`

    Tagged ID (`user_`/`svac_`) of the actor that last updated this issuer.

#### Errors

Any method can also return the general [HTTP errors](https://platform.claude.com/docs/en/api/errors?sdk=http).

Each code below is the value of `error.details.error_code` in the response body.

- `sandbox_egress_restricted` (HTTP status 403)

  The request came from a Claude sandbox with restricted network access, which is not allowed to make this request. Send it from outside the sandbox, or from a sandbox with unrestricted network access.

#### Example

```bash
curl https://api.anthropic.com/v1/organizations/federation_issuers/$FEDERATION_ISSUER_ID/archive \
    -X POST \
    -H 'Content-Length: 0' \
    -H 'anthropic-version: 2026-10-21' \
    -H "Authorization: Bearer $ANTHROPIC_API_KEY"
```

##### Response (200)

```json
{
  "id": "fdis_01SDCCSbTxrXDpWc1phhtcfK",
  "archived_at": "2019-12-27T18:11:19.117Z",
  "archived_by_actor_id": "archived_by_actor_id",
  "check_jti": true,
  "created_at": "2024-10-30T23:58:27.427722Z",
  "created_by_actor_id": "created_by_actor_id",
  "issuer_url": "https://token.actions.githubusercontent.com",
  "jwks": {
    "type": "discovery",
    "ca_cert_pem": "ca_cert_pem",
    "discovery_base": "discovery_base"
  },
  "jwks_polling_disabled_at": "2019-12-27T18:11:19.117Z",
  "max_jwt_lifetime_seconds": 0,
  "name": "github-actions",
  "poll_status": {
    "consecutive_failures": 0,
    "last_fetched_at": "2019-12-27T18:11:19.117Z",
    "next_poll_at": "2019-12-27T18:11:19.117Z"
  },
  "type": "federation_issuer",
  "updated_at": "2024-10-30T23:58:27.427722Z",
  "updated_by_actor_id": "updated_by_actor_id"
}
```

## Beta › Organization › Federation › Rules

### Create Federation Rule

**POST** `/v1/organizations/federation_rules`

**Requires an OAuth access token with the `org:admin` scope**, from `ant auth login --scope org:admin` or a workload identity federation rule; Admin API keys are not accepted. See [Manage WIF with the Admin API](https://platform.claude.com/docs/en/manage-claude/wif-admin-api?sdk=http).

Create a federation rule owned by your organization.

The referenced issuer and the target service account must already exist
in the same organization; invalid references are rejected with a 400
error. The workspace reference is validated. Membership is not checked
at rule creation: token exchange resolves a single enabled workspace per
call and is rejected unless the target service account is a member of
that workspace (it is implicitly a member of the default workspace).
Rules on well-known shared issuers (GitHub Actions, GitLab, Buildkite,
Terraform Cloud, Google) must constrain tenant identity via an
identity-bearing claim, a tenant-pinning subject prefix (such as
`repo:YOUR_ORG/...`), or a CEL condition referencing one of those
identity claims (e.g. `claims.repository_owner`). With an OAuth token, you can
manage rules whose `oauth_scope` is `workspace:developer` or
`workspace:inference`. For other scopes, you may need a Console session. See
[Permissions and
constraints](https://platform.claude.com/docs/en/manage-claude/wif-admin-api?sdk=http#permissions-and-constraints).

#### Headers

- `"anthropic-version": optional string`

  The version of the Claude API you want to use.

  Read more about versioning and our version history [here](https://platform.claude.com/docs/en/api/versioning?sdk=http).

- `"anthropic-beta": optional array of AnthropicBeta`

  Optional header to specify the beta version(s) you want to use.

  - `string`

  - `"computer-use-2024-10-22"`

  - `"computer-use-2025-01-24"`

  - `"output-128k-2025-02-19"`

  - `"mcp-client-2025-04-04"`

  - `"mcp-client-2025-11-20"`

  - `"dev-full-thinking-2025-05-14"`

  - `"interleaved-thinking-2025-05-14"`

  - `"code-execution-2025-05-22"`

  - `"context-1m-2025-08-07"`

  - `"context-management-2025-06-27"`

  - `"model-context-window-exceeded-2025-08-26"`

  - `"fast-mode-2026-02-01"`

  - `"output-300k-2026-03-24"`

  - `"user-profiles-2026-03-24"`

  - `"user-profiles-2026-08-18"`

  - `"user-profiles-2026-09-04"`

  - `"advisor-tool-2026-03-01"`

  - `"managed-agents-2026-04-01"`

  - `"dreaming-2026-04-21"`

  - `"thinking-token-count-2026-05-13"`

  - `"server-side-fallback-2026-06-01"`

  - `"server-side-fallback-2026-07-01"`

  - `"fallback-credit-2026-06-01"`

  - `"fallback-credit-2026-07-01"`

  - `"agent-memory-2026-07-22"`

  - `"mid-conversation-tool-changes-2026-07-01"`

  - `"compact-2026-01-12"`

  - `"computer-use-2025-11-24"`

  - `"mcp-tunnels-2026-06-22"`

  - `"structured-outputs-2025-11-13"`

  - `"task-budgets-2026-03-13"`

  - `"thinking-display-updates-2026-08-18"`

  - `"mid-conversation-output-config-2026-07-01"`

  - `"thinking-binding-controls-2026-08-01"`

  - `"mid-conversation-system-clear-at-2026-08-21"`

  - `"compact-2026-09-04"`

  - `"inline-tools-2026-09-15"`

  - `"mcp-client-2026-09-15"`

  - `"ce-plugins-2026-09-01"`

  - `"spend-limit-reads-2026-09-26"`

  - `"telemetry-destinations-2026-08-11"`

  - `"webhooks-2026-10-07"`

  - `"admin-user-sign-out-2026-10-08"`

  - `"message-threads-2026-08-12"`

  - `"analytics-usage-cost-2026-08-24"`

  - `"experimental-claude-tag-2026-10-21"`

  - `"admin-ip-allowlist-2026-10-22"`

  - `"ce-claude-code-managed-settings-2026-10-06"`

  - `"ce-connectors-2026-09-16"`

  - `"ce-project-tags-2026-10-09"`

  - `"efs-2026-10-01"`

  - `"google-managed-data-controls-2026-09-01"`

  - `"mcp-client-2026-11-21"`

  - `"platform-efs-attestation-2026-11-05"`

  - `"resumption-2026-10-08"`

  - `"thinking-display-titles-2026-12-01"`

  - `"user-profiles-billing-2026-10-01"`

#### Body parameters

- `issuer_id: string`

  Tagged ID of the federation issuer.

- `match: BetaFederationRuleMatch`

  Conditions the verified JWT must satisfy for this rule to apply. At least one of `subject_prefix` (other than a wildcard-only value like `*`), `claims`, or `condition` is required; `audience` alone is not sufficient, and neither is an `iss` entry in `claims` that equals the issuer's own `issuer_url`.

  - `audience: optional string or null`

    Exact match against the `aud` claim (any element if array). When omitted, the JWT's `aud` must still equal Anthropic's expected audience for the issuer; setting this field overrides that default.

    maxLength: 1024

  - `claims: optional map[string] or null`

    Exact-match `{claim: value}` pairs against top-level claims. Only string-valued claims can be matched; use `condition` for non-string claims.

  - `condition: optional string or null`

    CEL expression over claims for logic the structural fields can't express. Must evaluate to a boolean and may reference only the `claims` variable; a constant-true expression (such as `true`) is rejected with 400.

    maxLength: 4096

  - `subject_prefix: optional string or null`

    Match the verified JWT `sub` claim. Exact match unless the value ends with `*`, in which case it is a prefix match. Example: `repo:my-org/my-repo:ref:refs/heads/main`.

    maxLength: 1024

- `name: string`

  Slug identifier (lowercase, digits, hyphens). Unique within the organization; a duplicate name returns 409.

  minLength: 1, maxLength: 255

- `oauth_scope: string`

  Space-separated OAuth scopes. With an OAuth token, you can set `workspace:developer` or `workspace:inference`. To set other scopes, such as `org:admin`, you may need a Console session. See [Permissions and constraints](https://platform.claude.com/docs/en/manage-claude/wif-admin-api?sdk=http#permissions-and-constraints).

  minLength: 1

- `target: BetaServiceAccountTarget`

  Identity that tokens minted via this rule act as. Currently always a `service_account` target.

  - `type: "service_account"`

  - `service_account_id: string`

    Tagged ID of the service account to mint tokens for.

  - `service_account_name: optional string or null`

    Service account's display name at read time. Ignored on writes.

- `applies_to_all_workspaces: optional boolean`

  When true, enable this rule for every workspace in the org (including workspaces created later).

- `attributes: optional map[string] or null`

  CEL expressions `{name: expr}` extracting named values from claims. Not yet supported; any non-empty value is rejected with 400.

- `description: optional string or null`

  Optional free-text description.

  maxLength: 2000

- `token_lifetime_seconds: optional number`

  Lifetime in seconds for access tokens minted via this rule (60-86400). Defaults to 3600 (1h). Minted tokens are capped at `max(60, min(this value, 2 × remaining assertion validity))` seconds.

  minimum: 60, maximum: 86400

- `workspace_id: optional string or null`

  Tagged ID of the workspace to enable this rule for. Required unless `applies_to_all_workspaces` is true. Additional workspaces can be added via the `/federation_rules/{federation_rule_id}/workspaces` sub-resource.

#### Returns

- `BetaFederationRule object`

  Authorization rule binding an external OIDC identity to Anthropic.

  Evaluates the match conditions and mints an OAuth access token for the
  resolved target, scoped to a single workspace where the rule is enabled
  (chosen by the caller at exchange time when the rule is enabled for more
  than one). For rules enabled via `workspace_ids` or
  `applies_to_all_workspaces`, the target service account must be a member
  of that workspace (it is implicitly a member of the default workspace);
  rules carrying only the legacy `workspace_id` binding do not enforce
  this.

  - `type: "federation_rule"`

    default: federation_rule

  - `id: string`

    Tagged ID of the federation rule.

  - `applies_to_all_workspaces: boolean`

    When true, this rule is enabled for every workspace in the org (including ones created after the rule). `workspace_ids` is ignored at exchange time.

  - `archived_at: string or null`

    If set, this rule is archived and rejects token exchange.

    format: date-time

  - `archived_by_actor_id: string or null`

    Tagged ID (`user_`/`svac_`) of the actor that archived this rule.

  - `attributes: map[string] or null`

    CEL expressions extracting named values from claims. Not yet supported; always null.

  - `created_at: string`

    When this rule was created.

    format: date-time

  - `created_by_actor_id: string or null`

    Tagged ID (`user_`/`svac_`) of the actor that created this rule.

  - `description: string or null`

    Optional free-text description.

  - `issuer_id: string`

    Tagged ID of the issuer whose tokens this rule accepts.

  - `issuer_name: string or null`

    Issuer's display name at read time.

  - `match: BetaFederationRuleMatch`

    Conditions the verified JWT must satisfy for this rule to apply. All populated matcher fields must pass.

    - `audience: optional string or null`

      Exact match against the `aud` claim (any element if array). When omitted, the JWT's `aud` must still equal Anthropic's expected audience for the issuer; setting this field overrides that default.

      maxLength: 1024

    - `claims: optional map[string] or null`

      Exact-match `{claim: value}` pairs against top-level claims. Only string-valued claims can be matched; use `condition` for non-string claims.

    - `condition: optional string or null`

      CEL expression over claims for logic the structural fields can't express. Must evaluate to a boolean and may reference only the `claims` variable; a constant-true expression (such as `true`) is rejected with 400.

      maxLength: 4096

    - `subject_prefix: optional string or null`

      Match the verified JWT `sub` claim. Exact match unless the value ends with `*`, in which case it is a prefix match. Example: `repo:my-org/my-repo:ref:refs/heads/main`.

      maxLength: 1024

  - `name: string`

    Admin-chosen slug identifier.

  - `oauth_scope: string`

    Space-separated OAuth scopes granted on the minted token.

  - `target: BetaServiceAccountTarget`

    What this rule targets. Check `type` before reading the other fields. Tokens minted via a rule whose target `type` is `service_account` act as that service account.

    - `type: "service_account"`

    - `service_account_id: string`

      Tagged ID of the service account to mint tokens for.

    - `service_account_name: optional string or null`

      Service account's display name at read time. Ignored on writes.

  - `token_lifetime_seconds: number`

    Lifetime in seconds of access tokens minted via this rule. Minted tokens are capped at `max(60, min(this value, 2 × remaining assertion validity))` seconds.

  - `updated_at: string`

    When this rule was last updated.

    format: date-time

  - `updated_by_actor_id: string or null`

    Tagged ID (`user_`/`svac_`) of the actor that last updated this rule.

  - `workspace_id: string or null`

    Legacy single-workspace binding. Prefer `workspace_ids` and the `/federation_rules/{federation_rule_id}/workspaces` sub-resource for managing workspace enablement.

  - `workspace_ids: array of string`

    Tagged IDs of the workspaces this rule is enabled for. May be empty for older rules that only carry the legacy `workspace_id` binding. Ignored at exchange time when `applies_to_all_workspaces` is true (the list may still be non-empty).

#### Errors

Any method can also return the general [HTTP errors](https://platform.claude.com/docs/en/api/errors?sdk=http).

Each code below is the value of `error.details.error_code` in the response body.

- `sandbox_egress_restricted` (HTTP status 403)

  The request came from a Claude sandbox with restricted network access, which is not allowed to make this request. Send it from outside the sandbox, or from a sandbox with unrestricted network access.

#### Example

```bash
curl https://api.anthropic.com/v1/organizations/federation_rules \
    -H 'Content-Type: application/json' \
    -H 'anthropic-version: 2026-10-21' \
    -H "Authorization: Bearer $ANTHROPIC_API_KEY" \
    -d '{
          "issuer_id": "fdis_01SDCCSbTxrXDpWc1phhtcfK",
          "match": {
            "claims": {
              "event_name": "push",
              "ref": "refs/heads/main",
              "repository_id": "123456789",
              "repository_owner_id": "987654321"
            }
          },
          "name": "prod-deploy-pipeline",
          "oauth_scope": "workspace:developer",
          "target": {
            "service_account_id": "svac_01SDCCSbTxrXDpWc1phhtcfK",
            "type": "service_account"
          },
          "workspace_id": "wrkspc_01AbCdEfGhJkLmNpQrStUvWx"
        }'
```

##### Response (200)

```json
{
  "id": "fdrl_01SDCCSbTxrXDpWc1phhtcfK",
  "applies_to_all_workspaces": true,
  "archived_at": "2019-12-27T18:11:19.117Z",
  "archived_by_actor_id": "archived_by_actor_id",
  "attributes": {
    "foo": "string"
  },
  "created_at": "2024-10-30T23:58:27.427722Z",
  "created_by_actor_id": "created_by_actor_id",
  "description": "description",
  "issuer_id": "issuer_id",
  "issuer_name": "issuer_name",
  "match": {
    "audience": "audience",
    "claims": {
      "foo": "string"
    },
    "condition": "condition",
    "subject_prefix": "subject_prefix"
  },
  "name": "prod-deploy-pipeline",
  "oauth_scope": "oauth_scope",
  "target": {
    "service_account_id": "svac_01SDCCSbTxrXDpWc1phhtcfK",
    "type": "service_account",
    "service_account_name": "service_account_name"
  },
  "token_lifetime_seconds": 0,
  "type": "federation_rule",
  "updated_at": "2024-10-30T23:58:27.427722Z",
  "updated_by_actor_id": "updated_by_actor_id",
  "workspace_id": "workspace_id",
  "workspace_ids": [
    "string"
  ]
}
```

### List Federation Rules

**GET** `/v1/organizations/federation_rules`

**Requires an OAuth access token with the `org:admin` scope**, from `ant auth login --scope org:admin` or a workload identity federation rule; Admin API keys are not accepted. See [Manage WIF with the Admin API](https://platform.claude.com/docs/en/manage-claude/wif-admin-api?sdk=http).

List federation rules in your organization.

Optionally filter by issuer with `issuer_id`. Archived rules are excluded
unless `include_archived=true`.

#### Query parameters

- `include_archived: optional boolean`

  Include archived resources. Defaults to false.

  default: false

- `issuer_id: optional string`

  Filter to rules referencing this federation issuer.

- `limit: optional number`

  Number of results per page.

  default: 20, minimum: 1, maximum: 100

- `page: optional string`

  Opaque cursor from a previous response's `next_page`.

#### Headers

- `"anthropic-version": optional string`

  The version of the Claude API you want to use.

  Read more about versioning and our version history [here](https://platform.claude.com/docs/en/api/versioning?sdk=http).

- `"anthropic-beta": optional array of AnthropicBeta`

  Optional header to specify the beta version(s) you want to use.

  - `string`

  - `"computer-use-2024-10-22"`

  - `"computer-use-2025-01-24"`

  - `"output-128k-2025-02-19"`

  - `"mcp-client-2025-04-04"`

  - `"mcp-client-2025-11-20"`

  - `"dev-full-thinking-2025-05-14"`

  - `"interleaved-thinking-2025-05-14"`

  - `"code-execution-2025-05-22"`

  - `"context-1m-2025-08-07"`

  - `"context-management-2025-06-27"`

  - `"model-context-window-exceeded-2025-08-26"`

  - `"fast-mode-2026-02-01"`

  - `"output-300k-2026-03-24"`

  - `"user-profiles-2026-03-24"`

  - `"user-profiles-2026-08-18"`

  - `"user-profiles-2026-09-04"`

  - `"advisor-tool-2026-03-01"`

  - `"managed-agents-2026-04-01"`

  - `"dreaming-2026-04-21"`

  - `"thinking-token-count-2026-05-13"`

  - `"server-side-fallback-2026-06-01"`

  - `"server-side-fallback-2026-07-01"`

  - `"fallback-credit-2026-06-01"`

  - `"fallback-credit-2026-07-01"`

  - `"agent-memory-2026-07-22"`

  - `"mid-conversation-tool-changes-2026-07-01"`

  - `"compact-2026-01-12"`

  - `"computer-use-2025-11-24"`

  - `"mcp-tunnels-2026-06-22"`

  - `"structured-outputs-2025-11-13"`

  - `"task-budgets-2026-03-13"`

  - `"thinking-display-updates-2026-08-18"`

  - `"mid-conversation-output-config-2026-07-01"`

  - `"thinking-binding-controls-2026-08-01"`

  - `"mid-conversation-system-clear-at-2026-08-21"`

  - `"compact-2026-09-04"`

  - `"inline-tools-2026-09-15"`

  - `"mcp-client-2026-09-15"`

  - `"ce-plugins-2026-09-01"`

  - `"spend-limit-reads-2026-09-26"`

  - `"telemetry-destinations-2026-08-11"`

  - `"webhooks-2026-10-07"`

  - `"admin-user-sign-out-2026-10-08"`

  - `"message-threads-2026-08-12"`

  - `"analytics-usage-cost-2026-08-24"`

  - `"experimental-claude-tag-2026-10-21"`

  - `"admin-ip-allowlist-2026-10-22"`

  - `"ce-claude-code-managed-settings-2026-10-06"`

  - `"ce-connectors-2026-09-16"`

  - `"ce-project-tags-2026-10-09"`

  - `"efs-2026-10-01"`

  - `"google-managed-data-controls-2026-09-01"`

  - `"mcp-client-2026-11-21"`

  - `"platform-efs-attestation-2026-11-05"`

  - `"resumption-2026-10-08"`

  - `"thinking-display-titles-2026-12-01"`

  - `"user-profiles-billing-2026-10-01"`

#### Returns

- `data: array of BetaFederationRule`

  - `type: "federation_rule"`

    default: federation_rule

  - `id: string`

    Tagged ID of the federation rule.

  - `applies_to_all_workspaces: boolean`

    When true, this rule is enabled for every workspace in the org (including ones created after the rule). `workspace_ids` is ignored at exchange time.

  - `archived_at: string or null`

    If set, this rule is archived and rejects token exchange.

    format: date-time

  - `archived_by_actor_id: string or null`

    Tagged ID (`user_`/`svac_`) of the actor that archived this rule.

  - `attributes: map[string] or null`

    CEL expressions extracting named values from claims. Not yet supported; always null.

  - `created_at: string`

    When this rule was created.

    format: date-time

  - `created_by_actor_id: string or null`

    Tagged ID (`user_`/`svac_`) of the actor that created this rule.

  - `description: string or null`

    Optional free-text description.

  - `issuer_id: string`

    Tagged ID of the issuer whose tokens this rule accepts.

  - `issuer_name: string or null`

    Issuer's display name at read time.

  - `match: BetaFederationRuleMatch`

    Conditions the verified JWT must satisfy for this rule to apply. All populated matcher fields must pass.

    - `audience: optional string or null`

      Exact match against the `aud` claim (any element if array). When omitted, the JWT's `aud` must still equal Anthropic's expected audience for the issuer; setting this field overrides that default.

      maxLength: 1024

    - `claims: optional map[string] or null`

      Exact-match `{claim: value}` pairs against top-level claims. Only string-valued claims can be matched; use `condition` for non-string claims.

    - `condition: optional string or null`

      CEL expression over claims for logic the structural fields can't express. Must evaluate to a boolean and may reference only the `claims` variable; a constant-true expression (such as `true`) is rejected with 400.

      maxLength: 4096

    - `subject_prefix: optional string or null`

      Match the verified JWT `sub` claim. Exact match unless the value ends with `*`, in which case it is a prefix match. Example: `repo:my-org/my-repo:ref:refs/heads/main`.

      maxLength: 1024

  - `name: string`

    Admin-chosen slug identifier.

  - `oauth_scope: string`

    Space-separated OAuth scopes granted on the minted token.

  - `target: BetaServiceAccountTarget`

    What this rule targets. Check `type` before reading the other fields. Tokens minted via a rule whose target `type` is `service_account` act as that service account.

    - `type: "service_account"`

    - `service_account_id: string`

      Tagged ID of the service account to mint tokens for.

    - `service_account_name: optional string or null`

      Service account's display name at read time. Ignored on writes.

  - `token_lifetime_seconds: number`

    Lifetime in seconds of access tokens minted via this rule. Minted tokens are capped at `max(60, min(this value, 2 × remaining assertion validity))` seconds.

  - `updated_at: string`

    When this rule was last updated.

    format: date-time

  - `updated_by_actor_id: string or null`

    Tagged ID (`user_`/`svac_`) of the actor that last updated this rule.

  - `workspace_id: string or null`

    Legacy single-workspace binding. Prefer `workspace_ids` and the `/federation_rules/{federation_rule_id}/workspaces` sub-resource for managing workspace enablement.

  - `workspace_ids: array of string`

    Tagged IDs of the workspaces this rule is enabled for. May be empty for older rules that only carry the legacy `workspace_id` binding. Ignored at exchange time when `applies_to_all_workspaces` is true (the list may still be non-empty).

- `next_page: string or null`

  Opaque cursor for the next page, or null if no more results.

#### Example

```bash
curl https://api.anthropic.com/v1/organizations/federation_rules \
    -H 'anthropic-version: 2026-10-21' \
    -H "Authorization: Bearer $ANTHROPIC_API_KEY"
```

##### Response (200)

```json
{
  "data": [
    {
      "id": "fdrl_01SDCCSbTxrXDpWc1phhtcfK",
      "applies_to_all_workspaces": true,
      "archived_at": "2019-12-27T18:11:19.117Z",
      "archived_by_actor_id": "archived_by_actor_id",
      "attributes": {
        "foo": "string"
      },
      "created_at": "2024-10-30T23:58:27.427722Z",
      "created_by_actor_id": "created_by_actor_id",
      "description": "description",
      "issuer_id": "issuer_id",
      "issuer_name": "issuer_name",
      "match": {
        "audience": "audience",
        "claims": {
          "foo": "string"
        },
        "condition": "condition",
        "subject_prefix": "subject_prefix"
      },
      "name": "prod-deploy-pipeline",
      "oauth_scope": "oauth_scope",
      "target": {
        "service_account_id": "svac_01SDCCSbTxrXDpWc1phhtcfK",
        "type": "service_account",
        "service_account_name": "service_account_name"
      },
      "token_lifetime_seconds": 0,
      "type": "federation_rule",
      "updated_at": "2024-10-30T23:58:27.427722Z",
      "updated_by_actor_id": "updated_by_actor_id",
      "workspace_id": "workspace_id",
      "workspace_ids": [
        "string"
      ]
    }
  ],
  "next_page": "next_page"
}
```

### Get Federation Rule

**GET** `/v1/organizations/federation_rules/{federation_rule_id}`

**Requires an OAuth access token with the `org:admin` scope**, from `ant auth login --scope org:admin` or a workload identity federation rule; Admin API keys are not accepted. See [Manage WIF with the Admin API](https://platform.claude.com/docs/en/manage-claude/wif-admin-api?sdk=http).

Retrieve a federation rule by its ID (`fdrl_...`).

#### Path parameters

- `federation_rule_id: string`

  ID of the federation rule.

#### Headers

- `"anthropic-version": optional string`

  The version of the Claude API you want to use.

  Read more about versioning and our version history [here](https://platform.claude.com/docs/en/api/versioning?sdk=http).

- `"anthropic-beta": optional array of AnthropicBeta`

  Optional header to specify the beta version(s) you want to use.

  - `string`

  - `"computer-use-2024-10-22"`

  - `"computer-use-2025-01-24"`

  - `"output-128k-2025-02-19"`

  - `"mcp-client-2025-04-04"`

  - `"mcp-client-2025-11-20"`

  - `"dev-full-thinking-2025-05-14"`

  - `"interleaved-thinking-2025-05-14"`

  - `"code-execution-2025-05-22"`

  - `"context-1m-2025-08-07"`

  - `"context-management-2025-06-27"`

  - `"model-context-window-exceeded-2025-08-26"`

  - `"fast-mode-2026-02-01"`

  - `"output-300k-2026-03-24"`

  - `"user-profiles-2026-03-24"`

  - `"user-profiles-2026-08-18"`

  - `"user-profiles-2026-09-04"`

  - `"advisor-tool-2026-03-01"`

  - `"managed-agents-2026-04-01"`

  - `"dreaming-2026-04-21"`

  - `"thinking-token-count-2026-05-13"`

  - `"server-side-fallback-2026-06-01"`

  - `"server-side-fallback-2026-07-01"`

  - `"fallback-credit-2026-06-01"`

  - `"fallback-credit-2026-07-01"`

  - `"agent-memory-2026-07-22"`

  - `"mid-conversation-tool-changes-2026-07-01"`

  - `"compact-2026-01-12"`

  - `"computer-use-2025-11-24"`

  - `"mcp-tunnels-2026-06-22"`

  - `"structured-outputs-2025-11-13"`

  - `"task-budgets-2026-03-13"`

  - `"thinking-display-updates-2026-08-18"`

  - `"mid-conversation-output-config-2026-07-01"`

  - `"thinking-binding-controls-2026-08-01"`

  - `"mid-conversation-system-clear-at-2026-08-21"`

  - `"compact-2026-09-04"`

  - `"inline-tools-2026-09-15"`

  - `"mcp-client-2026-09-15"`

  - `"ce-plugins-2026-09-01"`

  - `"spend-limit-reads-2026-09-26"`

  - `"telemetry-destinations-2026-08-11"`

  - `"webhooks-2026-10-07"`

  - `"admin-user-sign-out-2026-10-08"`

  - `"message-threads-2026-08-12"`

  - `"analytics-usage-cost-2026-08-24"`

  - `"experimental-claude-tag-2026-10-21"`

  - `"admin-ip-allowlist-2026-10-22"`

  - `"ce-claude-code-managed-settings-2026-10-06"`

  - `"ce-connectors-2026-09-16"`

  - `"ce-project-tags-2026-10-09"`

  - `"efs-2026-10-01"`

  - `"google-managed-data-controls-2026-09-01"`

  - `"mcp-client-2026-11-21"`

  - `"platform-efs-attestation-2026-11-05"`

  - `"resumption-2026-10-08"`

  - `"thinking-display-titles-2026-12-01"`

  - `"user-profiles-billing-2026-10-01"`

#### Returns

- `BetaFederationRule object`

  Authorization rule binding an external OIDC identity to Anthropic.

  Evaluates the match conditions and mints an OAuth access token for the
  resolved target, scoped to a single workspace where the rule is enabled
  (chosen by the caller at exchange time when the rule is enabled for more
  than one). For rules enabled via `workspace_ids` or
  `applies_to_all_workspaces`, the target service account must be a member
  of that workspace (it is implicitly a member of the default workspace);
  rules carrying only the legacy `workspace_id` binding do not enforce
  this.

  - `type: "federation_rule"`

    default: federation_rule

  - `id: string`

    Tagged ID of the federation rule.

  - `applies_to_all_workspaces: boolean`

    When true, this rule is enabled for every workspace in the org (including ones created after the rule). `workspace_ids` is ignored at exchange time.

  - `archived_at: string or null`

    If set, this rule is archived and rejects token exchange.

    format: date-time

  - `archived_by_actor_id: string or null`

    Tagged ID (`user_`/`svac_`) of the actor that archived this rule.

  - `attributes: map[string] or null`

    CEL expressions extracting named values from claims. Not yet supported; always null.

  - `created_at: string`

    When this rule was created.

    format: date-time

  - `created_by_actor_id: string or null`

    Tagged ID (`user_`/`svac_`) of the actor that created this rule.

  - `description: string or null`

    Optional free-text description.

  - `issuer_id: string`

    Tagged ID of the issuer whose tokens this rule accepts.

  - `issuer_name: string or null`

    Issuer's display name at read time.

  - `match: BetaFederationRuleMatch`

    Conditions the verified JWT must satisfy for this rule to apply. All populated matcher fields must pass.

    - `audience: optional string or null`

      Exact match against the `aud` claim (any element if array). When omitted, the JWT's `aud` must still equal Anthropic's expected audience for the issuer; setting this field overrides that default.

      maxLength: 1024

    - `claims: optional map[string] or null`

      Exact-match `{claim: value}` pairs against top-level claims. Only string-valued claims can be matched; use `condition` for non-string claims.

    - `condition: optional string or null`

      CEL expression over claims for logic the structural fields can't express. Must evaluate to a boolean and may reference only the `claims` variable; a constant-true expression (such as `true`) is rejected with 400.

      maxLength: 4096

    - `subject_prefix: optional string or null`

      Match the verified JWT `sub` claim. Exact match unless the value ends with `*`, in which case it is a prefix match. Example: `repo:my-org/my-repo:ref:refs/heads/main`.

      maxLength: 1024

  - `name: string`

    Admin-chosen slug identifier.

  - `oauth_scope: string`

    Space-separated OAuth scopes granted on the minted token.

  - `target: BetaServiceAccountTarget`

    What this rule targets. Check `type` before reading the other fields. Tokens minted via a rule whose target `type` is `service_account` act as that service account.

    - `type: "service_account"`

    - `service_account_id: string`

      Tagged ID of the service account to mint tokens for.

    - `service_account_name: optional string or null`

      Service account's display name at read time. Ignored on writes.

  - `token_lifetime_seconds: number`

    Lifetime in seconds of access tokens minted via this rule. Minted tokens are capped at `max(60, min(this value, 2 × remaining assertion validity))` seconds.

  - `updated_at: string`

    When this rule was last updated.

    format: date-time

  - `updated_by_actor_id: string or null`

    Tagged ID (`user_`/`svac_`) of the actor that last updated this rule.

  - `workspace_id: string or null`

    Legacy single-workspace binding. Prefer `workspace_ids` and the `/federation_rules/{federation_rule_id}/workspaces` sub-resource for managing workspace enablement.

  - `workspace_ids: array of string`

    Tagged IDs of the workspaces this rule is enabled for. May be empty for older rules that only carry the legacy `workspace_id` binding. Ignored at exchange time when `applies_to_all_workspaces` is true (the list may still be non-empty).

#### Example

```bash
curl https://api.anthropic.com/v1/organizations/federation_rules/$FEDERATION_RULE_ID \
    -H 'anthropic-version: 2026-10-21' \
    -H "Authorization: Bearer $ANTHROPIC_API_KEY"
```

##### Response (200)

```json
{
  "id": "fdrl_01SDCCSbTxrXDpWc1phhtcfK",
  "applies_to_all_workspaces": true,
  "archived_at": "2019-12-27T18:11:19.117Z",
  "archived_by_actor_id": "archived_by_actor_id",
  "attributes": {
    "foo": "string"
  },
  "created_at": "2024-10-30T23:58:27.427722Z",
  "created_by_actor_id": "created_by_actor_id",
  "description": "description",
  "issuer_id": "issuer_id",
  "issuer_name": "issuer_name",
  "match": {
    "audience": "audience",
    "claims": {
      "foo": "string"
    },
    "condition": "condition",
    "subject_prefix": "subject_prefix"
  },
  "name": "prod-deploy-pipeline",
  "oauth_scope": "oauth_scope",
  "target": {
    "service_account_id": "svac_01SDCCSbTxrXDpWc1phhtcfK",
    "type": "service_account",
    "service_account_name": "service_account_name"
  },
  "token_lifetime_seconds": 0,
  "type": "federation_rule",
  "updated_at": "2024-10-30T23:58:27.427722Z",
  "updated_by_actor_id": "updated_by_actor_id",
  "workspace_id": "workspace_id",
  "workspace_ids": [
    "string"
  ]
}
```

### Update Federation Rule

**POST** `/v1/organizations/federation_rules/{federation_rule_id}`

**Requires an OAuth access token with the `org:admin` scope**, from `ant auth login --scope org:admin` or a workload identity federation rule; Admin API keys are not accepted. See [Manage WIF with the Admin API](https://platform.claude.com/docs/en/manage-claude/wif-admin-api?sdk=http).

Partially update a federation rule.

`issuer_id` is immutable. `match` and `target` are replaced as whole
objects when set. Referenced service accounts and workspaces must exist
in your organization; invalid references are rejected with a 400 error.
Archived rules cannot be updated; this returns 400. Create a new rule
instead. Rules on well-known shared issuers (GitHub Actions, GitLab,
Buildkite, Terraform Cloud, Google) must constrain tenant identity via
an identity-bearing claim, a tenant-pinning subject prefix (such as
`repo:YOUR_ORG/...`), or a CEL condition referencing one of those
identity claims (e.g. `claims.repository_owner`). On these issuers the
requirement is re-checked on every update; if an existing rule's stored
match does not yet constrain tenant identity, any update (even a rename
or description change) must also supply a conforming `match` in the same
request. With an OAuth token, you can
manage rules whose `oauth_scope` is `workspace:developer` or
`workspace:inference`. For other scopes, you may need a Console session. See
[Permissions and
constraints](https://platform.claude.com/docs/en/manage-claude/wif-admin-api?sdk=http#permissions-and-constraints).

#### Path parameters

- `federation_rule_id: string`

  ID of the federation rule to update.

#### Headers

- `"anthropic-version": optional string`

  The version of the Claude API you want to use.

  Read more about versioning and our version history [here](https://platform.claude.com/docs/en/api/versioning?sdk=http).

- `"anthropic-beta": optional array of AnthropicBeta`

  Optional header to specify the beta version(s) you want to use.

  - `string`

  - `"computer-use-2024-10-22"`

  - `"computer-use-2025-01-24"`

  - `"output-128k-2025-02-19"`

  - `"mcp-client-2025-04-04"`

  - `"mcp-client-2025-11-20"`

  - `"dev-full-thinking-2025-05-14"`

  - `"interleaved-thinking-2025-05-14"`

  - `"code-execution-2025-05-22"`

  - `"context-1m-2025-08-07"`

  - `"context-management-2025-06-27"`

  - `"model-context-window-exceeded-2025-08-26"`

  - `"fast-mode-2026-02-01"`

  - `"output-300k-2026-03-24"`

  - `"user-profiles-2026-03-24"`

  - `"user-profiles-2026-08-18"`

  - `"user-profiles-2026-09-04"`

  - `"advisor-tool-2026-03-01"`

  - `"managed-agents-2026-04-01"`

  - `"dreaming-2026-04-21"`

  - `"thinking-token-count-2026-05-13"`

  - `"server-side-fallback-2026-06-01"`

  - `"server-side-fallback-2026-07-01"`

  - `"fallback-credit-2026-06-01"`

  - `"fallback-credit-2026-07-01"`

  - `"agent-memory-2026-07-22"`

  - `"mid-conversation-tool-changes-2026-07-01"`

  - `"compact-2026-01-12"`

  - `"computer-use-2025-11-24"`

  - `"mcp-tunnels-2026-06-22"`

  - `"structured-outputs-2025-11-13"`

  - `"task-budgets-2026-03-13"`

  - `"thinking-display-updates-2026-08-18"`

  - `"mid-conversation-output-config-2026-07-01"`

  - `"thinking-binding-controls-2026-08-01"`

  - `"mid-conversation-system-clear-at-2026-08-21"`

  - `"compact-2026-09-04"`

  - `"inline-tools-2026-09-15"`

  - `"mcp-client-2026-09-15"`

  - `"ce-plugins-2026-09-01"`

  - `"spend-limit-reads-2026-09-26"`

  - `"telemetry-destinations-2026-08-11"`

  - `"webhooks-2026-10-07"`

  - `"admin-user-sign-out-2026-10-08"`

  - `"message-threads-2026-08-12"`

  - `"analytics-usage-cost-2026-08-24"`

  - `"experimental-claude-tag-2026-10-21"`

  - `"admin-ip-allowlist-2026-10-22"`

  - `"ce-claude-code-managed-settings-2026-10-06"`

  - `"ce-connectors-2026-09-16"`

  - `"ce-project-tags-2026-10-09"`

  - `"efs-2026-10-01"`

  - `"google-managed-data-controls-2026-09-01"`

  - `"mcp-client-2026-11-21"`

  - `"platform-efs-attestation-2026-11-05"`

  - `"resumption-2026-10-08"`

  - `"thinking-display-titles-2026-12-01"`

  - `"user-profiles-billing-2026-10-01"`

#### Body parameters

- `applies_to_all_workspaces: optional boolean or null`

  When true, enables this rule for every workspace in the org (including workspaces created later). Setting `false` is rejected with 400 if no workspace would remain enabled; a rule with only a legacy `workspace_id` binding continues to mint.

- `attributes: optional map[string] or null`

  Replaces the CEL expressions `{name: expr}` extracting named values from claims. Send null to clear them. Not yet supported; any non-empty value is rejected with 400.

- `description: optional string or null`

  Replaces the description. Omit to leave unchanged; send `null` to clear (the field is stored as an empty string).

  maxLength: 2000

- `match: optional BetaFederationRuleMatch or null`

  Replaces the entire match object. All populated matcher fields must pass.

  - `audience: optional string or null`

    Exact match against the `aud` claim (any element if array). When omitted, the JWT's `aud` must still equal Anthropic's expected audience for the issuer; setting this field overrides that default.

    maxLength: 1024

  - `claims: optional map[string] or null`

    Exact-match `{claim: value}` pairs against top-level claims. Only string-valued claims can be matched; use `condition` for non-string claims.

  - `condition: optional string or null`

    CEL expression over claims for logic the structural fields can't express. Must evaluate to a boolean and may reference only the `claims` variable; a constant-true expression (such as `true`) is rejected with 400.

    maxLength: 4096

  - `subject_prefix: optional string or null`

    Match the verified JWT `sub` claim. Exact match unless the value ends with `*`, in which case it is a prefix match. Example: `repo:my-org/my-repo:ref:refs/heads/main`.

    maxLength: 1024

- `name: optional string or null`

  Replaces the slug identifier (lowercase, digits, hyphens). Unique within the organization; a duplicate name returns 409.

  minLength: 1, maxLength: 255

- `oauth_scope: optional string or null`

  Replaces the space-separated OAuth scopes granted on minted tokens. With an OAuth token, you can set `workspace:developer` or `workspace:inference`. To set other scopes, such as `org:admin`, you may need a Console session. See [Permissions and constraints](https://platform.claude.com/docs/en/manage-claude/wif-admin-api?sdk=http#permissions-and-constraints).

  minLength: 1

- `target: optional BetaServiceAccountTarget or null`

  Replaces the entire target object. Currently always a `service_account` target.

  - `type: "service_account"`

  - `service_account_id: string`

    Tagged ID of the service account to mint tokens for.

  - `service_account_name: optional string or null`

    Service account's display name at read time. Ignored on writes.

- `token_lifetime_seconds: optional number or null`

  Replaces the lifetime in seconds for access tokens minted via this rule (60-86400). Minted tokens are capped at `max(60, min(this value, 2 × remaining assertion validity))` seconds.

  minimum: 60, maximum: 86400

- `workspace_id: optional string or null`

  Replaces the existing single workspace enablement (the previous one is removed). Rejected with 400 if the rule is enabled for more than one workspace; use the `/federation_rules/{federation_rule_id}/workspaces` sub-resource instead.

#### Returns

- `BetaFederationRule object`

  Authorization rule binding an external OIDC identity to Anthropic.

  Evaluates the match conditions and mints an OAuth access token for the
  resolved target, scoped to a single workspace where the rule is enabled
  (chosen by the caller at exchange time when the rule is enabled for more
  than one). For rules enabled via `workspace_ids` or
  `applies_to_all_workspaces`, the target service account must be a member
  of that workspace (it is implicitly a member of the default workspace);
  rules carrying only the legacy `workspace_id` binding do not enforce
  this.

  - `type: "federation_rule"`

    default: federation_rule

  - `id: string`

    Tagged ID of the federation rule.

  - `applies_to_all_workspaces: boolean`

    When true, this rule is enabled for every workspace in the org (including ones created after the rule). `workspace_ids` is ignored at exchange time.

  - `archived_at: string or null`

    If set, this rule is archived and rejects token exchange.

    format: date-time

  - `archived_by_actor_id: string or null`

    Tagged ID (`user_`/`svac_`) of the actor that archived this rule.

  - `attributes: map[string] or null`

    CEL expressions extracting named values from claims. Not yet supported; always null.

  - `created_at: string`

    When this rule was created.

    format: date-time

  - `created_by_actor_id: string or null`

    Tagged ID (`user_`/`svac_`) of the actor that created this rule.

  - `description: string or null`

    Optional free-text description.

  - `issuer_id: string`

    Tagged ID of the issuer whose tokens this rule accepts.

  - `issuer_name: string or null`

    Issuer's display name at read time.

  - `match: BetaFederationRuleMatch`

    Conditions the verified JWT must satisfy for this rule to apply. All populated matcher fields must pass.

    - `audience: optional string or null`

      Exact match against the `aud` claim (any element if array). When omitted, the JWT's `aud` must still equal Anthropic's expected audience for the issuer; setting this field overrides that default.

      maxLength: 1024

    - `claims: optional map[string] or null`

      Exact-match `{claim: value}` pairs against top-level claims. Only string-valued claims can be matched; use `condition` for non-string claims.

    - `condition: optional string or null`

      CEL expression over claims for logic the structural fields can't express. Must evaluate to a boolean and may reference only the `claims` variable; a constant-true expression (such as `true`) is rejected with 400.

      maxLength: 4096

    - `subject_prefix: optional string or null`

      Match the verified JWT `sub` claim. Exact match unless the value ends with `*`, in which case it is a prefix match. Example: `repo:my-org/my-repo:ref:refs/heads/main`.

      maxLength: 1024

  - `name: string`

    Admin-chosen slug identifier.

  - `oauth_scope: string`

    Space-separated OAuth scopes granted on the minted token.

  - `target: BetaServiceAccountTarget`

    What this rule targets. Check `type` before reading the other fields. Tokens minted via a rule whose target `type` is `service_account` act as that service account.

    - `type: "service_account"`

    - `service_account_id: string`

      Tagged ID of the service account to mint tokens for.

    - `service_account_name: optional string or null`

      Service account's display name at read time. Ignored on writes.

  - `token_lifetime_seconds: number`

    Lifetime in seconds of access tokens minted via this rule. Minted tokens are capped at `max(60, min(this value, 2 × remaining assertion validity))` seconds.

  - `updated_at: string`

    When this rule was last updated.

    format: date-time

  - `updated_by_actor_id: string or null`

    Tagged ID (`user_`/`svac_`) of the actor that last updated this rule.

  - `workspace_id: string or null`

    Legacy single-workspace binding. Prefer `workspace_ids` and the `/federation_rules/{federation_rule_id}/workspaces` sub-resource for managing workspace enablement.

  - `workspace_ids: array of string`

    Tagged IDs of the workspaces this rule is enabled for. May be empty for older rules that only carry the legacy `workspace_id` binding. Ignored at exchange time when `applies_to_all_workspaces` is true (the list may still be non-empty).

#### Errors

Any method can also return the general [HTTP errors](https://platform.claude.com/docs/en/api/errors?sdk=http).

Each code below is the value of `error.details.error_code` in the response body.

- `sandbox_egress_restricted` (HTTP status 403)

  The request came from a Claude sandbox with restricted network access, which is not allowed to make this request. Send it from outside the sandbox, or from a sandbox with unrestricted network access.

#### Example

```bash
curl https://api.anthropic.com/v1/organizations/federation_rules/$FEDERATION_RULE_ID \
    -H 'Content-Type: application/json' \
    -H 'anthropic-version: 2026-10-21' \
    -H "Authorization: Bearer $ANTHROPIC_API_KEY" \
    -d '{}'
```

##### Response (200)

```json
{
  "id": "fdrl_01SDCCSbTxrXDpWc1phhtcfK",
  "applies_to_all_workspaces": true,
  "archived_at": "2019-12-27T18:11:19.117Z",
  "archived_by_actor_id": "archived_by_actor_id",
  "attributes": {
    "foo": "string"
  },
  "created_at": "2024-10-30T23:58:27.427722Z",
  "created_by_actor_id": "created_by_actor_id",
  "description": "description",
  "issuer_id": "issuer_id",
  "issuer_name": "issuer_name",
  "match": {
    "audience": "audience",
    "claims": {
      "foo": "string"
    },
    "condition": "condition",
    "subject_prefix": "subject_prefix"
  },
  "name": "prod-deploy-pipeline",
  "oauth_scope": "oauth_scope",
  "target": {
    "service_account_id": "svac_01SDCCSbTxrXDpWc1phhtcfK",
    "type": "service_account",
    "service_account_name": "service_account_name"
  },
  "token_lifetime_seconds": 0,
  "type": "federation_rule",
  "updated_at": "2024-10-30T23:58:27.427722Z",
  "updated_by_actor_id": "updated_by_actor_id",
  "workspace_id": "workspace_id",
  "workspace_ids": [
    "string"
  ]
}
```

### Archive Federation Rule

**POST** `/v1/organizations/federation_rules/{federation_rule_id}/archive`

**Requires an OAuth access token with the `org:admin` scope**, from `ant auth login --scope org:admin` or a workload identity federation rule; Admin API keys are not accepted. See [Manage WIF with the Admin API](https://platform.claude.com/docs/en/manage-claude/wif-admin-api?sdk=http).

Archive a federation rule.

Token exchange through this rule stops immediately. Idempotent;
re-archiving returns the rule with its original `archived_at`. Archiving
clears the rule's workspace targeting (`workspace_id` and
`workspace_ids` are emptied). Tokens already minted before archive
remain valid until they expire. With an OAuth token, you can
manage rules whose `oauth_scope` is `workspace:developer` or
`workspace:inference`. For other scopes, you may need a Console session. See
[Permissions and
constraints](https://platform.claude.com/docs/en/manage-claude/wif-admin-api?sdk=http#permissions-and-constraints).

#### Path parameters

- `federation_rule_id: string`

  ID of the federation rule to archive.

#### Headers

- `"anthropic-version": optional string`

  The version of the Claude API you want to use.

  Read more about versioning and our version history [here](https://platform.claude.com/docs/en/api/versioning?sdk=http).

- `"anthropic-beta": optional array of AnthropicBeta`

  Optional header to specify the beta version(s) you want to use.

  - `string`

  - `"computer-use-2024-10-22"`

  - `"computer-use-2025-01-24"`

  - `"output-128k-2025-02-19"`

  - `"mcp-client-2025-04-04"`

  - `"mcp-client-2025-11-20"`

  - `"dev-full-thinking-2025-05-14"`

  - `"interleaved-thinking-2025-05-14"`

  - `"code-execution-2025-05-22"`

  - `"context-1m-2025-08-07"`

  - `"context-management-2025-06-27"`

  - `"model-context-window-exceeded-2025-08-26"`

  - `"fast-mode-2026-02-01"`

  - `"output-300k-2026-03-24"`

  - `"user-profiles-2026-03-24"`

  - `"user-profiles-2026-08-18"`

  - `"user-profiles-2026-09-04"`

  - `"advisor-tool-2026-03-01"`

  - `"managed-agents-2026-04-01"`

  - `"dreaming-2026-04-21"`

  - `"thinking-token-count-2026-05-13"`

  - `"server-side-fallback-2026-06-01"`

  - `"server-side-fallback-2026-07-01"`

  - `"fallback-credit-2026-06-01"`

  - `"fallback-credit-2026-07-01"`

  - `"agent-memory-2026-07-22"`

  - `"mid-conversation-tool-changes-2026-07-01"`

  - `"compact-2026-01-12"`

  - `"computer-use-2025-11-24"`

  - `"mcp-tunnels-2026-06-22"`

  - `"structured-outputs-2025-11-13"`

  - `"task-budgets-2026-03-13"`

  - `"thinking-display-updates-2026-08-18"`

  - `"mid-conversation-output-config-2026-07-01"`

  - `"thinking-binding-controls-2026-08-01"`

  - `"mid-conversation-system-clear-at-2026-08-21"`

  - `"compact-2026-09-04"`

  - `"inline-tools-2026-09-15"`

  - `"mcp-client-2026-09-15"`

  - `"ce-plugins-2026-09-01"`

  - `"spend-limit-reads-2026-09-26"`

  - `"telemetry-destinations-2026-08-11"`

  - `"webhooks-2026-10-07"`

  - `"admin-user-sign-out-2026-10-08"`

  - `"message-threads-2026-08-12"`

  - `"analytics-usage-cost-2026-08-24"`

  - `"experimental-claude-tag-2026-10-21"`

  - `"admin-ip-allowlist-2026-10-22"`

  - `"ce-claude-code-managed-settings-2026-10-06"`

  - `"ce-connectors-2026-09-16"`

  - `"ce-project-tags-2026-10-09"`

  - `"efs-2026-10-01"`

  - `"google-managed-data-controls-2026-09-01"`

  - `"mcp-client-2026-11-21"`

  - `"platform-efs-attestation-2026-11-05"`

  - `"resumption-2026-10-08"`

  - `"thinking-display-titles-2026-12-01"`

  - `"user-profiles-billing-2026-10-01"`

#### Returns

- `BetaFederationRule object`

  Authorization rule binding an external OIDC identity to Anthropic.

  Evaluates the match conditions and mints an OAuth access token for the
  resolved target, scoped to a single workspace where the rule is enabled
  (chosen by the caller at exchange time when the rule is enabled for more
  than one). For rules enabled via `workspace_ids` or
  `applies_to_all_workspaces`, the target service account must be a member
  of that workspace (it is implicitly a member of the default workspace);
  rules carrying only the legacy `workspace_id` binding do not enforce
  this.

  - `type: "federation_rule"`

    default: federation_rule

  - `id: string`

    Tagged ID of the federation rule.

  - `applies_to_all_workspaces: boolean`

    When true, this rule is enabled for every workspace in the org (including ones created after the rule). `workspace_ids` is ignored at exchange time.

  - `archived_at: string or null`

    If set, this rule is archived and rejects token exchange.

    format: date-time

  - `archived_by_actor_id: string or null`

    Tagged ID (`user_`/`svac_`) of the actor that archived this rule.

  - `attributes: map[string] or null`

    CEL expressions extracting named values from claims. Not yet supported; always null.

  - `created_at: string`

    When this rule was created.

    format: date-time

  - `created_by_actor_id: string or null`

    Tagged ID (`user_`/`svac_`) of the actor that created this rule.

  - `description: string or null`

    Optional free-text description.

  - `issuer_id: string`

    Tagged ID of the issuer whose tokens this rule accepts.

  - `issuer_name: string or null`

    Issuer's display name at read time.

  - `match: BetaFederationRuleMatch`

    Conditions the verified JWT must satisfy for this rule to apply. All populated matcher fields must pass.

    - `audience: optional string or null`

      Exact match against the `aud` claim (any element if array). When omitted, the JWT's `aud` must still equal Anthropic's expected audience for the issuer; setting this field overrides that default.

      maxLength: 1024

    - `claims: optional map[string] or null`

      Exact-match `{claim: value}` pairs against top-level claims. Only string-valued claims can be matched; use `condition` for non-string claims.

    - `condition: optional string or null`

      CEL expression over claims for logic the structural fields can't express. Must evaluate to a boolean and may reference only the `claims` variable; a constant-true expression (such as `true`) is rejected with 400.

      maxLength: 4096

    - `subject_prefix: optional string or null`

      Match the verified JWT `sub` claim. Exact match unless the value ends with `*`, in which case it is a prefix match. Example: `repo:my-org/my-repo:ref:refs/heads/main`.

      maxLength: 1024

  - `name: string`

    Admin-chosen slug identifier.

  - `oauth_scope: string`

    Space-separated OAuth scopes granted on the minted token.

  - `target: BetaServiceAccountTarget`

    What this rule targets. Check `type` before reading the other fields. Tokens minted via a rule whose target `type` is `service_account` act as that service account.

    - `type: "service_account"`

    - `service_account_id: string`

      Tagged ID of the service account to mint tokens for.

    - `service_account_name: optional string or null`

      Service account's display name at read time. Ignored on writes.

  - `token_lifetime_seconds: number`

    Lifetime in seconds of access tokens minted via this rule. Minted tokens are capped at `max(60, min(this value, 2 × remaining assertion validity))` seconds.

  - `updated_at: string`

    When this rule was last updated.

    format: date-time

  - `updated_by_actor_id: string or null`

    Tagged ID (`user_`/`svac_`) of the actor that last updated this rule.

  - `workspace_id: string or null`

    Legacy single-workspace binding. Prefer `workspace_ids` and the `/federation_rules/{federation_rule_id}/workspaces` sub-resource for managing workspace enablement.

  - `workspace_ids: array of string`

    Tagged IDs of the workspaces this rule is enabled for. May be empty for older rules that only carry the legacy `workspace_id` binding. Ignored at exchange time when `applies_to_all_workspaces` is true (the list may still be non-empty).

#### Errors

Any method can also return the general [HTTP errors](https://platform.claude.com/docs/en/api/errors?sdk=http).

Each code below is the value of `error.details.error_code` in the response body.

- `sandbox_egress_restricted` (HTTP status 403)

  The request came from a Claude sandbox with restricted network access, which is not allowed to make this request. Send it from outside the sandbox, or from a sandbox with unrestricted network access.

#### Example

```bash
curl https://api.anthropic.com/v1/organizations/federation_rules/$FEDERATION_RULE_ID/archive \
    -X POST \
    -H 'Content-Length: 0' \
    -H 'anthropic-version: 2026-10-21' \
    -H "Authorization: Bearer $ANTHROPIC_API_KEY"
```

##### Response (200)

```json
{
  "id": "fdrl_01SDCCSbTxrXDpWc1phhtcfK",
  "applies_to_all_workspaces": true,
  "archived_at": "2019-12-27T18:11:19.117Z",
  "archived_by_actor_id": "archived_by_actor_id",
  "attributes": {
    "foo": "string"
  },
  "created_at": "2024-10-30T23:58:27.427722Z",
  "created_by_actor_id": "created_by_actor_id",
  "description": "description",
  "issuer_id": "issuer_id",
  "issuer_name": "issuer_name",
  "match": {
    "audience": "audience",
    "claims": {
      "foo": "string"
    },
    "condition": "condition",
    "subject_prefix": "subject_prefix"
  },
  "name": "prod-deploy-pipeline",
  "oauth_scope": "oauth_scope",
  "target": {
    "service_account_id": "svac_01SDCCSbTxrXDpWc1phhtcfK",
    "type": "service_account",
    "service_account_name": "service_account_name"
  },
  "token_lifetime_seconds": 0,
  "type": "federation_rule",
  "updated_at": "2024-10-30T23:58:27.427722Z",
  "updated_by_actor_id": "updated_by_actor_id",
  "workspace_id": "workspace_id",
  "workspace_ids": [
    "string"
  ]
}
```

## Beta › Organization › Federation › Rules › Workspaces

### Add Federation Rule Workspace

**POST** `/v1/organizations/federation_rules/{federation_rule_id}/workspaces`

**Requires an OAuth access token with the `org:admin` scope**, from `ant auth login --scope org:admin` or a workload identity federation rule; Admin API keys are not accepted. See [Manage WIF with the Admin API](https://platform.claude.com/docs/en/manage-claude/wif-admin-api?sdk=http).

Enable a federation rule for a workspace.

Idempotent; re-enabling returns the existing enablement. The rule and
workspace must both belong to your organization. Membership of the
rule's target service account in this workspace is not checked at
enablement: token exchange into this workspace is rejected unless the
target is a member (it is implicitly a member of the default workspace).
Archived rules are rejected with 400. With an OAuth token, you can
manage rules whose `oauth_scope` is `workspace:developer` or
`workspace:inference`. For other scopes, you may need a Console session. See
[Permissions and
constraints](https://platform.claude.com/docs/en/manage-claude/wif-admin-api?sdk=http#permissions-and-constraints).

#### Path parameters

- `federation_rule_id: string`

  ID of the federation rule.

#### Headers

- `"anthropic-version": optional string`

  The version of the Claude API you want to use.

  Read more about versioning and our version history [here](https://platform.claude.com/docs/en/api/versioning?sdk=http).

- `"anthropic-beta": optional array of AnthropicBeta`

  Optional header to specify the beta version(s) you want to use.

  - `string`

  - `"computer-use-2024-10-22"`

  - `"computer-use-2025-01-24"`

  - `"output-128k-2025-02-19"`

  - `"mcp-client-2025-04-04"`

  - `"mcp-client-2025-11-20"`

  - `"dev-full-thinking-2025-05-14"`

  - `"interleaved-thinking-2025-05-14"`

  - `"code-execution-2025-05-22"`

  - `"context-1m-2025-08-07"`

  - `"context-management-2025-06-27"`

  - `"model-context-window-exceeded-2025-08-26"`

  - `"fast-mode-2026-02-01"`

  - `"output-300k-2026-03-24"`

  - `"user-profiles-2026-03-24"`

  - `"user-profiles-2026-08-18"`

  - `"user-profiles-2026-09-04"`

  - `"advisor-tool-2026-03-01"`

  - `"managed-agents-2026-04-01"`

  - `"dreaming-2026-04-21"`

  - `"thinking-token-count-2026-05-13"`

  - `"server-side-fallback-2026-06-01"`

  - `"server-side-fallback-2026-07-01"`

  - `"fallback-credit-2026-06-01"`

  - `"fallback-credit-2026-07-01"`

  - `"agent-memory-2026-07-22"`

  - `"mid-conversation-tool-changes-2026-07-01"`

  - `"compact-2026-01-12"`

  - `"computer-use-2025-11-24"`

  - `"mcp-tunnels-2026-06-22"`

  - `"structured-outputs-2025-11-13"`

  - `"task-budgets-2026-03-13"`

  - `"thinking-display-updates-2026-08-18"`

  - `"mid-conversation-output-config-2026-07-01"`

  - `"thinking-binding-controls-2026-08-01"`

  - `"mid-conversation-system-clear-at-2026-08-21"`

  - `"compact-2026-09-04"`

  - `"inline-tools-2026-09-15"`

  - `"mcp-client-2026-09-15"`

  - `"ce-plugins-2026-09-01"`

  - `"spend-limit-reads-2026-09-26"`

  - `"telemetry-destinations-2026-08-11"`

  - `"webhooks-2026-10-07"`

  - `"admin-user-sign-out-2026-10-08"`

  - `"message-threads-2026-08-12"`

  - `"analytics-usage-cost-2026-08-24"`

  - `"experimental-claude-tag-2026-10-21"`

  - `"admin-ip-allowlist-2026-10-22"`

  - `"ce-claude-code-managed-settings-2026-10-06"`

  - `"ce-connectors-2026-09-16"`

  - `"ce-project-tags-2026-10-09"`

  - `"efs-2026-10-01"`

  - `"google-managed-data-controls-2026-09-01"`

  - `"mcp-client-2026-11-21"`

  - `"platform-efs-attestation-2026-11-05"`

  - `"resumption-2026-10-08"`

  - `"thinking-display-titles-2026-12-01"`

  - `"user-profiles-billing-2026-10-01"`

#### Body parameters

- `workspace_id: string`

  Tagged ID of the workspace to enable this rule for.

#### Returns

- `BetaFederationRuleWorkspace object`

  - `type: "federation_rule_workspace"`

    default: federation_rule_workspace

  - `created_at: string`

    When this workspace was enabled for the rule.

    format: date-time

  - `created_by_actor_id: string or null`

    Tagged ID (`user_...` or `svac_...`) of the actor that enabled this workspace for the rule, if known.

  - `federation_rule_id: string`

    Tagged ID of the federation rule.

  - `workspace_id: string`

    Tagged ID of the workspace this rule is enabled for.

  - `workspace_name: string or null`

    Workspace display name. Populated when listing; null in the enable response.

#### Errors

Any method can also return the general [HTTP errors](https://platform.claude.com/docs/en/api/errors?sdk=http).

Each code below is the value of `error.details.error_code` in the response body.

- `sandbox_egress_restricted` (HTTP status 403)

  The request came from a Claude sandbox with restricted network access, which is not allowed to make this request. Send it from outside the sandbox, or from a sandbox with unrestricted network access.

#### Example

```bash
curl https://api.anthropic.com/v1/organizations/federation_rules/$FEDERATION_RULE_ID/workspaces \
    -H 'Content-Type: application/json' \
    -H 'anthropic-version: 2026-10-21' \
    -H "Authorization: Bearer $ANTHROPIC_API_KEY" \
    -d '{
          "workspace_id": "wrkspc_01AbCdEfGhJkLmNpQrStUvWx"
        }'
```

##### Response (200)

```json
{
  "created_at": "2024-10-30T23:58:27.427722Z",
  "created_by_actor_id": "created_by_actor_id",
  "federation_rule_id": "federation_rule_id",
  "type": "federation_rule_workspace",
  "workspace_id": "workspace_id",
  "workspace_name": "workspace_name"
}
```

### List Federation Rule Workspaces

**GET** `/v1/organizations/federation_rules/{federation_rule_id}/workspaces`

**Requires an OAuth access token with the `org:admin` scope**, from `ant auth login --scope org:admin` or a workload identity federation rule; Admin API keys are not accepted. See [Manage WIF with the Admin API](https://platform.claude.com/docs/en/manage-claude/wif-admin-api?sdk=http).

List workspaces where this federation rule is enabled.

Returns all workspace enablements in a single response; the `limit` and
`page` parameters are accepted but have no effect, and `next_page` is
always `null`. Returns explicit per-workspace enablements only; for
rules with `applies_to_all_workspaces` or a legacy single
`workspace_id`, check those fields on the rule itself.

#### Path parameters

- `federation_rule_id: string`

  ID of the federation rule.

#### Query parameters

- `limit: optional number`

  Number of results per page.

  default: 20, minimum: 1, maximum: 100

- `page: optional string`

  Opaque cursor from a previous response's `next_page`.

#### Headers

- `"anthropic-version": optional string`

  The version of the Claude API you want to use.

  Read more about versioning and our version history [here](https://platform.claude.com/docs/en/api/versioning?sdk=http).

- `"anthropic-beta": optional array of AnthropicBeta`

  Optional header to specify the beta version(s) you want to use.

  - `string`

  - `"computer-use-2024-10-22"`

  - `"computer-use-2025-01-24"`

  - `"output-128k-2025-02-19"`

  - `"mcp-client-2025-04-04"`

  - `"mcp-client-2025-11-20"`

  - `"dev-full-thinking-2025-05-14"`

  - `"interleaved-thinking-2025-05-14"`

  - `"code-execution-2025-05-22"`

  - `"context-1m-2025-08-07"`

  - `"context-management-2025-06-27"`

  - `"model-context-window-exceeded-2025-08-26"`

  - `"fast-mode-2026-02-01"`

  - `"output-300k-2026-03-24"`

  - `"user-profiles-2026-03-24"`

  - `"user-profiles-2026-08-18"`

  - `"user-profiles-2026-09-04"`

  - `"advisor-tool-2026-03-01"`

  - `"managed-agents-2026-04-01"`

  - `"dreaming-2026-04-21"`

  - `"thinking-token-count-2026-05-13"`

  - `"server-side-fallback-2026-06-01"`

  - `"server-side-fallback-2026-07-01"`

  - `"fallback-credit-2026-06-01"`

  - `"fallback-credit-2026-07-01"`

  - `"agent-memory-2026-07-22"`

  - `"mid-conversation-tool-changes-2026-07-01"`

  - `"compact-2026-01-12"`

  - `"computer-use-2025-11-24"`

  - `"mcp-tunnels-2026-06-22"`

  - `"structured-outputs-2025-11-13"`

  - `"task-budgets-2026-03-13"`

  - `"thinking-display-updates-2026-08-18"`

  - `"mid-conversation-output-config-2026-07-01"`

  - `"thinking-binding-controls-2026-08-01"`

  - `"mid-conversation-system-clear-at-2026-08-21"`

  - `"compact-2026-09-04"`

  - `"inline-tools-2026-09-15"`

  - `"mcp-client-2026-09-15"`

  - `"ce-plugins-2026-09-01"`

  - `"spend-limit-reads-2026-09-26"`

  - `"telemetry-destinations-2026-08-11"`

  - `"webhooks-2026-10-07"`

  - `"admin-user-sign-out-2026-10-08"`

  - `"message-threads-2026-08-12"`

  - `"analytics-usage-cost-2026-08-24"`

  - `"experimental-claude-tag-2026-10-21"`

  - `"admin-ip-allowlist-2026-10-22"`

  - `"ce-claude-code-managed-settings-2026-10-06"`

  - `"ce-connectors-2026-09-16"`

  - `"ce-project-tags-2026-10-09"`

  - `"efs-2026-10-01"`

  - `"google-managed-data-controls-2026-09-01"`

  - `"mcp-client-2026-11-21"`

  - `"platform-efs-attestation-2026-11-05"`

  - `"resumption-2026-10-08"`

  - `"thinking-display-titles-2026-12-01"`

  - `"user-profiles-billing-2026-10-01"`

#### Returns

- `data: array of BetaFederationRuleWorkspace`

  - `type: "federation_rule_workspace"`

    default: federation_rule_workspace

  - `created_at: string`

    When this workspace was enabled for the rule.

    format: date-time

  - `created_by_actor_id: string or null`

    Tagged ID (`user_...` or `svac_...`) of the actor that enabled this workspace for the rule, if known.

  - `federation_rule_id: string`

    Tagged ID of the federation rule.

  - `workspace_id: string`

    Tagged ID of the workspace this rule is enabled for.

  - `workspace_name: string or null`

    Workspace display name. Populated when listing; null in the enable response.

- `next_page: string or null`

  Opaque cursor for the next page; null when there are no more results.

#### Example

```bash
curl https://api.anthropic.com/v1/organizations/federation_rules/$FEDERATION_RULE_ID/workspaces \
    -H 'anthropic-version: 2026-10-21' \
    -H "Authorization: Bearer $ANTHROPIC_API_KEY"
```

##### Response (200)

```json
{
  "data": [
    {
      "created_at": "2024-10-30T23:58:27.427722Z",
      "created_by_actor_id": "created_by_actor_id",
      "federation_rule_id": "federation_rule_id",
      "type": "federation_rule_workspace",
      "workspace_id": "workspace_id",
      "workspace_name": "workspace_name"
    }
  ],
  "next_page": "next_page"
}
```

### Remove Federation Rule Workspace

**DELETE** `/v1/organizations/federation_rules/{federation_rule_id}/workspaces/{workspace_id}`

**Requires an OAuth access token with the `org:admin` scope**, from `ant auth login --scope org:admin` or a workload identity federation rule; Admin API keys are not accepted. See [Manage WIF with the Admin API](https://platform.claude.com/docs/en/manage-claude/wif-admin-api?sdk=http).

Disable a federation rule for a workspace.

Idempotent; succeeds even if the enablement was already removed. With an
OAuth token, you can manage rules whose `oauth_scope` is
`workspace:developer` or `workspace:inference`. For other scopes, you may
need a Console session. See [Permissions and
constraints](https://platform.claude.com/docs/en/manage-claude/wif-admin-api?sdk=http#permissions-and-constraints).

#### Path parameters

- `federation_rule_id: string`

  ID of the federation rule.

- `workspace_id: string`

  ID of the workspace to disable for.

#### Headers

- `"anthropic-version": optional string`

  The version of the Claude API you want to use.

  Read more about versioning and our version history [here](https://platform.claude.com/docs/en/api/versioning?sdk=http).

- `"anthropic-beta": optional array of AnthropicBeta`

  Optional header to specify the beta version(s) you want to use.

  - `string`

  - `"computer-use-2024-10-22"`

  - `"computer-use-2025-01-24"`

  - `"output-128k-2025-02-19"`

  - `"mcp-client-2025-04-04"`

  - `"mcp-client-2025-11-20"`

  - `"dev-full-thinking-2025-05-14"`

  - `"interleaved-thinking-2025-05-14"`

  - `"code-execution-2025-05-22"`

  - `"context-1m-2025-08-07"`

  - `"context-management-2025-06-27"`

  - `"model-context-window-exceeded-2025-08-26"`

  - `"fast-mode-2026-02-01"`

  - `"output-300k-2026-03-24"`

  - `"user-profiles-2026-03-24"`

  - `"user-profiles-2026-08-18"`

  - `"user-profiles-2026-09-04"`

  - `"advisor-tool-2026-03-01"`

  - `"managed-agents-2026-04-01"`

  - `"dreaming-2026-04-21"`

  - `"thinking-token-count-2026-05-13"`

  - `"server-side-fallback-2026-06-01"`

  - `"server-side-fallback-2026-07-01"`

  - `"fallback-credit-2026-06-01"`

  - `"fallback-credit-2026-07-01"`

  - `"agent-memory-2026-07-22"`

  - `"mid-conversation-tool-changes-2026-07-01"`

  - `"compact-2026-01-12"`

  - `"computer-use-2025-11-24"`

  - `"mcp-tunnels-2026-06-22"`

  - `"structured-outputs-2025-11-13"`

  - `"task-budgets-2026-03-13"`

  - `"thinking-display-updates-2026-08-18"`

  - `"mid-conversation-output-config-2026-07-01"`

  - `"thinking-binding-controls-2026-08-01"`

  - `"mid-conversation-system-clear-at-2026-08-21"`

  - `"compact-2026-09-04"`

  - `"inline-tools-2026-09-15"`

  - `"mcp-client-2026-09-15"`

  - `"ce-plugins-2026-09-01"`

  - `"spend-limit-reads-2026-09-26"`

  - `"telemetry-destinations-2026-08-11"`

  - `"webhooks-2026-10-07"`

  - `"admin-user-sign-out-2026-10-08"`

  - `"message-threads-2026-08-12"`

  - `"analytics-usage-cost-2026-08-24"`

  - `"experimental-claude-tag-2026-10-21"`

  - `"admin-ip-allowlist-2026-10-22"`

  - `"ce-claude-code-managed-settings-2026-10-06"`

  - `"ce-connectors-2026-09-16"`

  - `"ce-project-tags-2026-10-09"`

  - `"efs-2026-10-01"`

  - `"google-managed-data-controls-2026-09-01"`

  - `"mcp-client-2026-11-21"`

  - `"platform-efs-attestation-2026-11-05"`

  - `"resumption-2026-10-08"`

  - `"thinking-display-titles-2026-12-01"`

  - `"user-profiles-billing-2026-10-01"`

#### Returns

- `type: "federation_rule_workspace_deleted"`

  default: federation_rule_workspace_deleted

- `federation_rule_id: string`

  Tagged ID of the federation rule.

- `workspace_id: string`

  Tagged ID of the workspace named in the delete request. Removal is idempotent.

#### Errors

Any method can also return the general [HTTP errors](https://platform.claude.com/docs/en/api/errors?sdk=http).

Each code below is the value of `error.details.error_code` in the response body.

- `sandbox_egress_restricted` (HTTP status 403)

  The request came from a Claude sandbox with restricted network access, which is not allowed to make this request. Send it from outside the sandbox, or from a sandbox with unrestricted network access.

#### Example

```bash
curl https://api.anthropic.com/v1/organizations/federation_rules/$FEDERATION_RULE_ID/workspaces/$WORKSPACE_ID \
    -X DELETE \
    -H 'anthropic-version: 2026-10-21' \
    -H "Authorization: Bearer $ANTHROPIC_API_KEY"
```

##### Response (200)

```json
{
  "federation_rule_id": "federation_rule_id",
  "type": "federation_rule_workspace_deleted",
  "workspace_id": "workspace_id"
}
```

## Beta › Organization › Invites

### Create Invite

**POST** `/v1/organizations/invites`

Invite a user to join the organization by email.

On plans that draw members from a finite pool of purchased seats, the invite automatically consumes a seat from the lowest tier with availability; there is no seat-tier parameter. When no seat is free the request fails with a 400 error rather than purchasing a seat.

#### Headers

- `"anthropic-version": optional string`

  The version of the Claude API you want to use.

  Read more about versioning and our version history [here](https://platform.claude.com/docs/en/api/versioning?sdk=http).

#### Body parameters

- `email: string`

  Email of the User.

  format: email

- `role: "billing" or "claude_code_user" or "developer" or 2 more`

  Role for the invited User.

  The accepted values depend on the organization type. Console and API organizations accept `user`, `developer`, `billing`, and `claude_code_user`; `admin` cannot be assigned through the API. Claude Enterprise organizations accept `user` and `managed`; inviting with the `managed` role requires the `write:rbac_groups` scope in addition to `write:members`.

  - `"billing"`

  - `"claude_code_user"`

  - `"developer"`

  - `"managed"`

  - `"user"`

- `rbac_group_ids: optional array of string`

  RBAC group IDs to assign to the User when the Invite is accepted. A non-empty array is accepted only for a Claude Enterprise organization with RBAC groups, and requires the key to carry the `write:rbac_groups` scope.

  maxItems: 100

#### Returns

- `BetaOrganizationInvite object`

  - `type: "invite"`

    Object type.

    For Invites, this is always `"invite"`.

    default: invite

  - `id: string`

    ID of the Invite.

  - `accepted_at: string or null`

    RFC 3339 datetime string indicating when the Invite was accepted, or null.

    format: date-time

  - `created_by: BetaOrganizationInviteActor or null`

    Who sent the Invite: a User, a service account, an API key or Anthropic. Null if the sender isn't recorded.

    - `BetaOrganizationInviteUserActor object`

      - `type: "user_actor"`

        Actor type. Always `"user_actor"` for a User.

        default: user_actor

      - `user_id: string`

        ID of the User who sent the Invite.

    - `BetaOrganizationInviteServiceAccountActor object`

      - `type: "service_account_actor"`

        Actor type. Always `"service_account_actor"` for a service account.

        default: service_account_actor

      - `service_account_id: string`

        ID of the service account that sent the Invite.

    - `BetaOrganizationInviteAdminAPIKeyActor object`

      - `type: "admin_api_key_actor"`

        Actor type. Always `"admin_api_key_actor"` for an Admin API key.

        default: admin_api_key_actor

      - `admin_api_key_id: string`

        ID of the Admin API key that sent the Invite.

    - `BetaOrganizationInviteAPIActor object`

      - `type: "api_actor"`

        Actor type. Always `"api_actor"` for an API key.

        default: api_actor

      - `api_key_id: string`

        ID of the API key that sent the Invite.

    - `BetaOrganizationInviteAnthropicActor object`

      - `type: "anthropic_actor"`

        Actor type. Always `"anthropic_actor"` for Anthropic staff.

        default: anthropic_actor

      - `email_address: unknown or null`

        Always null. Anthropic staff aren't named.

  - `email: string`

    Email of the User being invited.

  - `expires_at: string`

    RFC 3339 datetime string indicating when the Invite expires.

    format: date-time

  - `invited_at: string`

    RFC 3339 datetime string indicating when the Invite was created.

    format: date-time

  - `rbac_group_ids: array of string`

    RBAC group IDs recorded on the Invite (Claude Enterprise organizations), to be assigned to the User when the Invite is accepted. `[]` when none.

  - `role: BetaOrganizationRole`

    Organization role of the User.

    - `"admin"`

    - `"billing"`

    - `"claude_code_user"`

    - `"developer"`

    - `"managed"`

    - `"membership_admin"`

    - `"owner"`

    - `"primary_owner"`

    - `"user"`

  - `status: "accepted" or "deleted" or "expired" or "pending"`

    Status of the Invite.

    - `"accepted"`

    - `"deleted"`

    - `"expired"`

    - `"pending"`

#### Errors

Any method can also return the general [HTTP errors](https://platform.claude.com/docs/en/api/errors?sdk=http).

Each code below is the value of `error.details.error_code` in the response body.

- `already_member` (HTTP status 400)

  The email address already belongs to a user in the organization. The message names the user.

- `cannot_invite_emails_with_unverified_domains` (HTTP status 400)

  The email address's domain is not one of the verified domains of the organization's parent organization.

- `email_domain_not_allowed` (HTTP status 400)

  The organization restricts invites to an allowed list of email domains, and the list is empty or does not include the email address's domain.

- `invite_already_exists` (HTTP status 400)

  A pending invite already exists for the email address. The message names the invite.

- `org_member_limit_exceeded` (HTTP status 400)

  The organization has reached the member limit that Anthropic set for it. Pending invites count toward the limit.

- `rbac_group_grants_owner_access` (HTTP status 400)

  A role attached to an RBAC Group in the request grants owner access, so this API does not add members to that group (directly or through an invite), remove its members, or delete it. Make the change in the organization's admin settings in Claude.

- `rbac_group_owner_access_unconfirmed` (HTTP status 400)

  The API could not finish checking whether an RBAC Group in the request grants owner access, so it made no change. Retrying the same request will not help. Make the change in the organization's admin settings in Claude.

- `sandbox_egress_restricted` (HTTP status 403)

  The request came from a Claude sandbox with restricted network access, which is not allowed to make this request. Send it from outside the sandbox, or from a sandbox with unrestricted network access.

#### Example

```bash
curl https://api.anthropic.com/v1/organizations/invites \
    -H 'Content-Type: application/json' \
    -H 'anthropic-version: 2026-10-21' \
    -H "Authorization: Bearer $ANTHROPIC_API_KEY" \
    -d '{
          "email": "user@example.com",
          "role": "user"
        }'
```

##### Response (200)

```json
{
  "id": "invite_015gWxCN9Hfg2QhZwTK7Mdeu",
  "accepted_at": "2019-12-27T18:11:19.117Z",
  "created_by": {
    "type": "user_actor",
    "user_id": "user_01WxYzAbCdEfGhJkMnPqRsTu"
  },
  "email": "user@example.com",
  "expires_at": "2024-11-20T23:58:27.427722Z",
  "invited_at": "2024-10-30T23:58:27.427722Z",
  "rbac_group_ids": [
    "string"
  ],
  "role": "admin",
  "status": "pending",
  "type": "invite"
}
```

### List Invites

**GET** `/v1/organizations/invites`

List the organization's invites.

#### Query parameters

- `after_id: optional string`

  ID of the object to use as a cursor for pagination. When provided, returns the page of results immediately after this object.

- `before_id: optional string`

  ID of the object to use as a cursor for pagination. When provided, returns the page of results immediately before this object.

- `email: optional string`

  Filter by the email address the Invite was sent to. Matches the same way as the Users list's `email` filter (normalized, case-insensitive).

  format: email

- `limit: optional number`

  Number of items to return per page.

  Defaults to `20`. Ranges from `1` to `1000`.

  default: 20, minimum: 1, maximum: 1000

- `"roles[]": optional array of string`

  Filter to items whose `role` equals one of the supplied values. Repeatable; values are OR'ed together.

  Accepted values depend on the organization type: Console and API organizations accept `user`, `developer`, `billing`, `admin`, and `claude_code_user`; Claude Enterprise organizations accept `user`, `owner`, `primary_owner`, `membership_admin`, and `managed`.

- `"statuses[]": optional array of "accepted" or "expired" or "pending"`

  Filter by Invite status. Repeatable; values are OR'ed together. Omit to return `pending`, `accepted`, and `expired` Invites alike.

  - `"accepted"`

  - `"expired"`

  - `"pending"`

#### Headers

- `"anthropic-version": optional string`

  The version of the Claude API you want to use.

  Read more about versioning and our version history [here](https://platform.claude.com/docs/en/api/versioning?sdk=http).

#### Returns

- `data: array of BetaOrganizationInvite`

  - `type: "invite"`

    Object type.

    For Invites, this is always `"invite"`.

    default: invite

  - `id: string`

    ID of the Invite.

  - `accepted_at: string or null`

    RFC 3339 datetime string indicating when the Invite was accepted, or null.

    format: date-time

  - `created_by: BetaOrganizationInviteActor or null`

    Who sent the Invite: a User, a service account, an API key or Anthropic. Null if the sender isn't recorded.

    - `BetaOrganizationInviteUserActor object`

      - `type: "user_actor"`

        Actor type. Always `"user_actor"` for a User.

        default: user_actor

      - `user_id: string`

        ID of the User who sent the Invite.

    - `BetaOrganizationInviteServiceAccountActor object`

      - `type: "service_account_actor"`

        Actor type. Always `"service_account_actor"` for a service account.

        default: service_account_actor

      - `service_account_id: string`

        ID of the service account that sent the Invite.

    - `BetaOrganizationInviteAdminAPIKeyActor object`

      - `type: "admin_api_key_actor"`

        Actor type. Always `"admin_api_key_actor"` for an Admin API key.

        default: admin_api_key_actor

      - `admin_api_key_id: string`

        ID of the Admin API key that sent the Invite.

    - `BetaOrganizationInviteAPIActor object`

      - `type: "api_actor"`

        Actor type. Always `"api_actor"` for an API key.

        default: api_actor

      - `api_key_id: string`

        ID of the API key that sent the Invite.

    - `BetaOrganizationInviteAnthropicActor object`

      - `type: "anthropic_actor"`

        Actor type. Always `"anthropic_actor"` for Anthropic staff.

        default: anthropic_actor

      - `email_address: unknown or null`

        Always null. Anthropic staff aren't named.

  - `email: string`

    Email of the User being invited.

  - `expires_at: string`

    RFC 3339 datetime string indicating when the Invite expires.

    format: date-time

  - `invited_at: string`

    RFC 3339 datetime string indicating when the Invite was created.

    format: date-time

  - `rbac_group_ids: array of string`

    RBAC group IDs recorded on the Invite (Claude Enterprise organizations), to be assigned to the User when the Invite is accepted. `[]` when none.

  - `role: BetaOrganizationRole`

    Organization role of the User.

    - `"admin"`

    - `"billing"`

    - `"claude_code_user"`

    - `"developer"`

    - `"managed"`

    - `"membership_admin"`

    - `"owner"`

    - `"primary_owner"`

    - `"user"`

  - `status: "accepted" or "deleted" or "expired" or "pending"`

    Status of the Invite.

    - `"accepted"`

    - `"deleted"`

    - `"expired"`

    - `"pending"`

- `first_id: string or null`

  First ID in the `data` list. Can be used as the `before_id` for the previous page.

- `has_more: boolean`

  Indicates if there are more results in the requested page direction.

- `last_id: string or null`

  Last ID in the `data` list. Can be used as the `after_id` for the next page.

#### Example

```bash
curl https://api.anthropic.com/v1/organizations/invites \
    -H 'anthropic-version: 2026-10-21' \
    -H "Authorization: Bearer $ANTHROPIC_API_KEY"
```

##### Response (200)

```json
{
  "data": [
    {
      "id": "invite_015gWxCN9Hfg2QhZwTK7Mdeu",
      "accepted_at": "2019-12-27T18:11:19.117Z",
      "created_by": {
        "type": "user_actor",
        "user_id": "user_01WxYzAbCdEfGhJkMnPqRsTu"
      },
      "email": "user@example.com",
      "expires_at": "2024-11-20T23:58:27.427722Z",
      "invited_at": "2024-10-30T23:58:27.427722Z",
      "rbac_group_ids": [
        "string"
      ],
      "role": "admin",
      "status": "pending",
      "type": "invite"
    }
  ],
  "first_id": "first_id",
  "has_more": true,
  "last_id": "last_id"
}
```

### Get Invite

**GET** `/v1/organizations/invites/{invite_id}`

Retrieve an invite by ID.

#### Path parameters

- `invite_id: string`

  ID of the Invite.

#### Headers

- `"anthropic-version": optional string`

  The version of the Claude API you want to use.

  Read more about versioning and our version history [here](https://platform.claude.com/docs/en/api/versioning?sdk=http).

#### Returns

- `BetaOrganizationInvite object`

  - `type: "invite"`

    Object type.

    For Invites, this is always `"invite"`.

    default: invite

  - `id: string`

    ID of the Invite.

  - `accepted_at: string or null`

    RFC 3339 datetime string indicating when the Invite was accepted, or null.

    format: date-time

  - `created_by: BetaOrganizationInviteActor or null`

    Who sent the Invite: a User, a service account, an API key or Anthropic. Null if the sender isn't recorded.

    - `BetaOrganizationInviteUserActor object`

      - `type: "user_actor"`

        Actor type. Always `"user_actor"` for a User.

        default: user_actor

      - `user_id: string`

        ID of the User who sent the Invite.

    - `BetaOrganizationInviteServiceAccountActor object`

      - `type: "service_account_actor"`

        Actor type. Always `"service_account_actor"` for a service account.

        default: service_account_actor

      - `service_account_id: string`

        ID of the service account that sent the Invite.

    - `BetaOrganizationInviteAdminAPIKeyActor object`

      - `type: "admin_api_key_actor"`

        Actor type. Always `"admin_api_key_actor"` for an Admin API key.

        default: admin_api_key_actor

      - `admin_api_key_id: string`

        ID of the Admin API key that sent the Invite.

    - `BetaOrganizationInviteAPIActor object`

      - `type: "api_actor"`

        Actor type. Always `"api_actor"` for an API key.

        default: api_actor

      - `api_key_id: string`

        ID of the API key that sent the Invite.

    - `BetaOrganizationInviteAnthropicActor object`

      - `type: "anthropic_actor"`

        Actor type. Always `"anthropic_actor"` for Anthropic staff.

        default: anthropic_actor

      - `email_address: unknown or null`

        Always null. Anthropic staff aren't named.

  - `email: string`

    Email of the User being invited.

  - `expires_at: string`

    RFC 3339 datetime string indicating when the Invite expires.

    format: date-time

  - `invited_at: string`

    RFC 3339 datetime string indicating when the Invite was created.

    format: date-time

  - `rbac_group_ids: array of string`

    RBAC group IDs recorded on the Invite (Claude Enterprise organizations), to be assigned to the User when the Invite is accepted. `[]` when none.

  - `role: BetaOrganizationRole`

    Organization role of the User.

    - `"admin"`

    - `"billing"`

    - `"claude_code_user"`

    - `"developer"`

    - `"managed"`

    - `"membership_admin"`

    - `"owner"`

    - `"primary_owner"`

    - `"user"`

  - `status: "accepted" or "deleted" or "expired" or "pending"`

    Status of the Invite.

    - `"accepted"`

    - `"deleted"`

    - `"expired"`

    - `"pending"`

#### Example

```bash
curl https://api.anthropic.com/v1/organizations/invites/$INVITE_ID \
    -H 'anthropic-version: 2026-10-21' \
    -H "Authorization: Bearer $ANTHROPIC_API_KEY"
```

##### Response (200)

```json
{
  "id": "invite_015gWxCN9Hfg2QhZwTK7Mdeu",
  "accepted_at": "2019-12-27T18:11:19.117Z",
  "created_by": {
    "type": "user_actor",
    "user_id": "user_01WxYzAbCdEfGhJkMnPqRsTu"
  },
  "email": "user@example.com",
  "expires_at": "2024-11-20T23:58:27.427722Z",
  "invited_at": "2024-10-30T23:58:27.427722Z",
  "rbac_group_ids": [
    "string"
  ],
  "role": "admin",
  "status": "pending",
  "type": "invite"
}
```

### Delete Invite

**DELETE** `/v1/organizations/invites/{invite_id}`

Delete a pending invite.

#### Path parameters

- `invite_id: string`

  ID of the Invite.

#### Headers

- `"anthropic-version": optional string`

  The version of the Claude API you want to use.

  Read more about versioning and our version history [here](https://platform.claude.com/docs/en/api/versioning?sdk=http).

#### Returns

- `type: "invite_deleted"`

  Deleted object type.

  For Invites, this is always `"invite_deleted"`.

  default: invite_deleted

- `invite_id: string`

  ID of the Invite.

- `id: string`

  **Deprecated**: Use `invite_id` instead; `id` always has the same value.

  ID of the Invite.

#### Errors

Any method can also return the general [HTTP errors](https://platform.claude.com/docs/en/api/errors?sdk=http).

Each code below is the value of `error.details.error_code` in the response body.

- `sandbox_egress_restricted` (HTTP status 403)

  The request came from a Claude sandbox with restricted network access, which is not allowed to make this request. Send it from outside the sandbox, or from a sandbox with unrestricted network access.

#### Example

```bash
curl https://api.anthropic.com/v1/organizations/invites/$INVITE_ID \
    -X DELETE \
    -H 'anthropic-version: 2026-10-21' \
    -H "Authorization: Bearer $ANTHROPIC_API_KEY"
```

##### Response (200)

```json
{
  "id": "invite_015gWxCN9Hfg2QhZwTK7Mdeu",
  "invite_id": "invite_015gWxCN9Hfg2QhZwTK7Mdeu",
  "type": "invite_deleted"
}
```

## Beta › Organization › Service Accounts

### Create Service Account

**POST** `/v1/organizations/service_accounts`

**Requires an OAuth access token with the `org:admin` scope**, from `ant auth login --scope org:admin` or a workload identity federation rule; Admin API keys are not accepted. See [Manage WIF with the Admin API](https://platform.claude.com/docs/en/manage-claude/wif-admin-api?sdk=http).

Create a service account.

A service account is a named workload identity that federation rules
target. `organization_role` is `developer` (default) or `admin`. A token
with `org:admin` scope can do only what the service account's roles allow.
To create an `admin`-role service account, you may need an interactive
credential (a user OAuth token or a Console session). See [Permissions and
constraints](https://platform.claude.com/docs/en/manage-claude/wif-admin-api?sdk=http#permissions-and-constraints).

#### Headers

- `"anthropic-version": optional string`

  The version of the Claude API you want to use.

  Read more about versioning and our version history [here](https://platform.claude.com/docs/en/api/versioning?sdk=http).

- `"anthropic-beta": optional array of AnthropicBeta`

  Optional header to specify the beta version(s) you want to use.

  - `string`

  - `"computer-use-2024-10-22"`

  - `"computer-use-2025-01-24"`

  - `"output-128k-2025-02-19"`

  - `"mcp-client-2025-04-04"`

  - `"mcp-client-2025-11-20"`

  - `"dev-full-thinking-2025-05-14"`

  - `"interleaved-thinking-2025-05-14"`

  - `"code-execution-2025-05-22"`

  - `"context-1m-2025-08-07"`

  - `"context-management-2025-06-27"`

  - `"model-context-window-exceeded-2025-08-26"`

  - `"fast-mode-2026-02-01"`

  - `"output-300k-2026-03-24"`

  - `"user-profiles-2026-03-24"`

  - `"user-profiles-2026-08-18"`

  - `"user-profiles-2026-09-04"`

  - `"advisor-tool-2026-03-01"`

  - `"managed-agents-2026-04-01"`

  - `"dreaming-2026-04-21"`

  - `"thinking-token-count-2026-05-13"`

  - `"server-side-fallback-2026-06-01"`

  - `"server-side-fallback-2026-07-01"`

  - `"fallback-credit-2026-06-01"`

  - `"fallback-credit-2026-07-01"`

  - `"agent-memory-2026-07-22"`

  - `"mid-conversation-tool-changes-2026-07-01"`

  - `"compact-2026-01-12"`

  - `"computer-use-2025-11-24"`

  - `"mcp-tunnels-2026-06-22"`

  - `"structured-outputs-2025-11-13"`

  - `"task-budgets-2026-03-13"`

  - `"thinking-display-updates-2026-08-18"`

  - `"mid-conversation-output-config-2026-07-01"`

  - `"thinking-binding-controls-2026-08-01"`

  - `"mid-conversation-system-clear-at-2026-08-21"`

  - `"compact-2026-09-04"`

  - `"inline-tools-2026-09-15"`

  - `"mcp-client-2026-09-15"`

  - `"ce-plugins-2026-09-01"`

  - `"spend-limit-reads-2026-09-26"`

  - `"telemetry-destinations-2026-08-11"`

  - `"webhooks-2026-10-07"`

  - `"admin-user-sign-out-2026-10-08"`

  - `"message-threads-2026-08-12"`

  - `"analytics-usage-cost-2026-08-24"`

  - `"experimental-claude-tag-2026-10-21"`

  - `"admin-ip-allowlist-2026-10-22"`

  - `"ce-claude-code-managed-settings-2026-10-06"`

  - `"ce-connectors-2026-09-16"`

  - `"ce-project-tags-2026-10-09"`

  - `"efs-2026-10-01"`

  - `"google-managed-data-controls-2026-09-01"`

  - `"mcp-client-2026-11-21"`

  - `"platform-efs-attestation-2026-11-05"`

  - `"resumption-2026-10-08"`

  - `"thinking-display-titles-2026-12-01"`

  - `"user-profiles-billing-2026-10-01"`

#### Body parameters

- `name: string`

  Slug identifier (lowercase, digits, hyphens). Unique within the organization; a duplicate name returns 409.

  minLength: 1, maxLength: 255

- `description: optional string or null`

  Optional free-text description.

  maxLength: 2000

- `organization_role: optional "admin" or "developer"`

  Org-level role. Defaults to `developer`.

  - `"admin"`

  - `"developer"`

#### Returns

- `BetaServiceAccount object`

  Named non-human identity within the caller's organization.

  A service account is a pure identity: name + org. Authorization lives on
  whatever references it (federation rules).

  - `type: "service_account"`

    default: service_account

  - `id: string`

    Tagged ID of the service account.

  - `archived_at: string or null`

    If set, this service account is archived.

    format: date-time

  - `archived_by_actor_id: string or null`

    Tagged ID (`user_`/`svac_`) of the actor that archived this service account.

  - `created_at: string`

    When this service account was created.

    format: date-time

  - `created_by_actor_id: string or null`

    Tagged ID (`user_`/`svac_`) of the actor that created this service account.

  - `description: string or null`

    Optional free-text description.

  - `name: string`

    Admin-chosen slug identifier.

  - `organization_role: "admin" or "developer"`

    Org-level role. A token with `org:admin` scope can do only what the service account's roles allow. Rules granting `org:admin` are managed in the Console.

    - `"admin"`

    - `"developer"`

  - `updated_at: string`

    When this service account was last updated.

    format: date-time

  - `updated_by_actor_id: string or null`

    Tagged ID (`user_`/`svac_`) of the actor that last updated this service account.

#### Errors

Any method can also return the general [HTTP errors](https://platform.claude.com/docs/en/api/errors?sdk=http).

Each code below is the value of `error.details.error_code` in the response body.

- `sandbox_egress_restricted` (HTTP status 403)

  The request came from a Claude sandbox with restricted network access, which is not allowed to make this request. Send it from outside the sandbox, or from a sandbox with unrestricted network access.

#### Example

```bash
curl https://api.anthropic.com/v1/organizations/service_accounts \
    -H 'Content-Type: application/json' \
    -H 'anthropic-version: 2026-10-21' \
    -H "Authorization: Bearer $ANTHROPIC_API_KEY" \
    -d '{
          "name": "ci-deploy-bot"
        }'
```

##### Response (200)

```json
{
  "id": "svac_01SDCCSbTxrXDpWc1phhtcfK",
  "archived_at": "2019-12-27T18:11:19.117Z",
  "archived_by_actor_id": "archived_by_actor_id",
  "created_at": "2024-10-30T23:58:27.427722Z",
  "created_by_actor_id": "created_by_actor_id",
  "description": "description",
  "name": "ci-deploy-bot",
  "organization_role": "admin",
  "type": "service_account",
  "updated_at": "2024-10-30T23:58:27.427722Z",
  "updated_by_actor_id": "updated_by_actor_id"
}
```

### List Service Accounts

**GET** `/v1/organizations/service_accounts`

**Requires an OAuth access token with the `org:admin` scope**, from `ant auth login --scope org:admin` or a workload identity federation rule; Admin API keys are not accepted. See [Manage WIF with the Admin API](https://platform.claude.com/docs/en/manage-claude/wif-admin-api?sdk=http).

List service accounts in the caller's organization.

Results are ordered by creation time, newest first. Use `limit` and the
`next_page` cursor to paginate; set `include_archived=true` to include
archived service accounts.

#### Query parameters

- `include_archived: optional boolean`

  Include archived resources. Defaults to false.

  default: false

- `limit: optional number`

  Number of results per page.

  default: 20, minimum: 1, maximum: 100

- `page: optional string`

  Opaque cursor from a previous response's `next_page`.

#### Headers

- `"anthropic-version": optional string`

  The version of the Claude API you want to use.

  Read more about versioning and our version history [here](https://platform.claude.com/docs/en/api/versioning?sdk=http).

- `"anthropic-beta": optional array of AnthropicBeta`

  Optional header to specify the beta version(s) you want to use.

  - `string`

  - `"computer-use-2024-10-22"`

  - `"computer-use-2025-01-24"`

  - `"output-128k-2025-02-19"`

  - `"mcp-client-2025-04-04"`

  - `"mcp-client-2025-11-20"`

  - `"dev-full-thinking-2025-05-14"`

  - `"interleaved-thinking-2025-05-14"`

  - `"code-execution-2025-05-22"`

  - `"context-1m-2025-08-07"`

  - `"context-management-2025-06-27"`

  - `"model-context-window-exceeded-2025-08-26"`

  - `"fast-mode-2026-02-01"`

  - `"output-300k-2026-03-24"`

  - `"user-profiles-2026-03-24"`

  - `"user-profiles-2026-08-18"`

  - `"user-profiles-2026-09-04"`

  - `"advisor-tool-2026-03-01"`

  - `"managed-agents-2026-04-01"`

  - `"dreaming-2026-04-21"`

  - `"thinking-token-count-2026-05-13"`

  - `"server-side-fallback-2026-06-01"`

  - `"server-side-fallback-2026-07-01"`

  - `"fallback-credit-2026-06-01"`

  - `"fallback-credit-2026-07-01"`

  - `"agent-memory-2026-07-22"`

  - `"mid-conversation-tool-changes-2026-07-01"`

  - `"compact-2026-01-12"`

  - `"computer-use-2025-11-24"`

  - `"mcp-tunnels-2026-06-22"`

  - `"structured-outputs-2025-11-13"`

  - `"task-budgets-2026-03-13"`

  - `"thinking-display-updates-2026-08-18"`

  - `"mid-conversation-output-config-2026-07-01"`

  - `"thinking-binding-controls-2026-08-01"`

  - `"mid-conversation-system-clear-at-2026-08-21"`

  - `"compact-2026-09-04"`

  - `"inline-tools-2026-09-15"`

  - `"mcp-client-2026-09-15"`

  - `"ce-plugins-2026-09-01"`

  - `"spend-limit-reads-2026-09-26"`

  - `"telemetry-destinations-2026-08-11"`

  - `"webhooks-2026-10-07"`

  - `"admin-user-sign-out-2026-10-08"`

  - `"message-threads-2026-08-12"`

  - `"analytics-usage-cost-2026-08-24"`

  - `"experimental-claude-tag-2026-10-21"`

  - `"admin-ip-allowlist-2026-10-22"`

  - `"ce-claude-code-managed-settings-2026-10-06"`

  - `"ce-connectors-2026-09-16"`

  - `"ce-project-tags-2026-10-09"`

  - `"efs-2026-10-01"`

  - `"google-managed-data-controls-2026-09-01"`

  - `"mcp-client-2026-11-21"`

  - `"platform-efs-attestation-2026-11-05"`

  - `"resumption-2026-10-08"`

  - `"thinking-display-titles-2026-12-01"`

  - `"user-profiles-billing-2026-10-01"`

#### Returns

- `data: array of BetaServiceAccount`

  - `type: "service_account"`

    default: service_account

  - `id: string`

    Tagged ID of the service account.

  - `archived_at: string or null`

    If set, this service account is archived.

    format: date-time

  - `archived_by_actor_id: string or null`

    Tagged ID (`user_`/`svac_`) of the actor that archived this service account.

  - `created_at: string`

    When this service account was created.

    format: date-time

  - `created_by_actor_id: string or null`

    Tagged ID (`user_`/`svac_`) of the actor that created this service account.

  - `description: string or null`

    Optional free-text description.

  - `name: string`

    Admin-chosen slug identifier.

  - `organization_role: "admin" or "developer"`

    Org-level role. A token with `org:admin` scope can do only what the service account's roles allow. Rules granting `org:admin` are managed in the Console.

    - `"admin"`

    - `"developer"`

  - `updated_at: string`

    When this service account was last updated.

    format: date-time

  - `updated_by_actor_id: string or null`

    Tagged ID (`user_`/`svac_`) of the actor that last updated this service account.

- `next_page: string or null`

  Opaque cursor for the next page, or null if no more results.

#### Example

```bash
curl https://api.anthropic.com/v1/organizations/service_accounts \
    -H 'anthropic-version: 2026-10-21' \
    -H "Authorization: Bearer $ANTHROPIC_API_KEY"
```

##### Response (200)

```json
{
  "data": [
    {
      "id": "svac_01SDCCSbTxrXDpWc1phhtcfK",
      "archived_at": "2019-12-27T18:11:19.117Z",
      "archived_by_actor_id": "archived_by_actor_id",
      "created_at": "2024-10-30T23:58:27.427722Z",
      "created_by_actor_id": "created_by_actor_id",
      "description": "description",
      "name": "ci-deploy-bot",
      "organization_role": "admin",
      "type": "service_account",
      "updated_at": "2024-10-30T23:58:27.427722Z",
      "updated_by_actor_id": "updated_by_actor_id"
    }
  ],
  "next_page": "next_page"
}
```

### Get Service Account

**GET** `/v1/organizations/service_accounts/{service_account_id}`

**Requires an OAuth access token with the `org:admin` scope**, from `ant auth login --scope org:admin` or a workload identity federation rule; Admin API keys are not accepted. See [Manage WIF with the Admin API](https://platform.claude.com/docs/en/manage-claude/wif-admin-api?sdk=http).

Retrieve a service account by its ID (`svac_...`).

#### Path parameters

- `service_account_id: string`

  ID of the service account.

#### Headers

- `"anthropic-version": optional string`

  The version of the Claude API you want to use.

  Read more about versioning and our version history [here](https://platform.claude.com/docs/en/api/versioning?sdk=http).

- `"anthropic-beta": optional array of AnthropicBeta`

  Optional header to specify the beta version(s) you want to use.

  - `string`

  - `"computer-use-2024-10-22"`

  - `"computer-use-2025-01-24"`

  - `"output-128k-2025-02-19"`

  - `"mcp-client-2025-04-04"`

  - `"mcp-client-2025-11-20"`

  - `"dev-full-thinking-2025-05-14"`

  - `"interleaved-thinking-2025-05-14"`

  - `"code-execution-2025-05-22"`

  - `"context-1m-2025-08-07"`

  - `"context-management-2025-06-27"`

  - `"model-context-window-exceeded-2025-08-26"`

  - `"fast-mode-2026-02-01"`

  - `"output-300k-2026-03-24"`

  - `"user-profiles-2026-03-24"`

  - `"user-profiles-2026-08-18"`

  - `"user-profiles-2026-09-04"`

  - `"advisor-tool-2026-03-01"`

  - `"managed-agents-2026-04-01"`

  - `"dreaming-2026-04-21"`

  - `"thinking-token-count-2026-05-13"`

  - `"server-side-fallback-2026-06-01"`

  - `"server-side-fallback-2026-07-01"`

  - `"fallback-credit-2026-06-01"`

  - `"fallback-credit-2026-07-01"`

  - `"agent-memory-2026-07-22"`

  - `"mid-conversation-tool-changes-2026-07-01"`

  - `"compact-2026-01-12"`

  - `"computer-use-2025-11-24"`

  - `"mcp-tunnels-2026-06-22"`

  - `"structured-outputs-2025-11-13"`

  - `"task-budgets-2026-03-13"`

  - `"thinking-display-updates-2026-08-18"`

  - `"mid-conversation-output-config-2026-07-01"`

  - `"thinking-binding-controls-2026-08-01"`

  - `"mid-conversation-system-clear-at-2026-08-21"`

  - `"compact-2026-09-04"`

  - `"inline-tools-2026-09-15"`

  - `"mcp-client-2026-09-15"`

  - `"ce-plugins-2026-09-01"`

  - `"spend-limit-reads-2026-09-26"`

  - `"telemetry-destinations-2026-08-11"`

  - `"webhooks-2026-10-07"`

  - `"admin-user-sign-out-2026-10-08"`

  - `"message-threads-2026-08-12"`

  - `"analytics-usage-cost-2026-08-24"`

  - `"experimental-claude-tag-2026-10-21"`

  - `"admin-ip-allowlist-2026-10-22"`

  - `"ce-claude-code-managed-settings-2026-10-06"`

  - `"ce-connectors-2026-09-16"`

  - `"ce-project-tags-2026-10-09"`

  - `"efs-2026-10-01"`

  - `"google-managed-data-controls-2026-09-01"`

  - `"mcp-client-2026-11-21"`

  - `"platform-efs-attestation-2026-11-05"`

  - `"resumption-2026-10-08"`

  - `"thinking-display-titles-2026-12-01"`

  - `"user-profiles-billing-2026-10-01"`

#### Returns

- `BetaServiceAccount object`

  Named non-human identity within the caller's organization.

  A service account is a pure identity: name + org. Authorization lives on
  whatever references it (federation rules).

  - `type: "service_account"`

    default: service_account

  - `id: string`

    Tagged ID of the service account.

  - `archived_at: string or null`

    If set, this service account is archived.

    format: date-time

  - `archived_by_actor_id: string or null`

    Tagged ID (`user_`/`svac_`) of the actor that archived this service account.

  - `created_at: string`

    When this service account was created.

    format: date-time

  - `created_by_actor_id: string or null`

    Tagged ID (`user_`/`svac_`) of the actor that created this service account.

  - `description: string or null`

    Optional free-text description.

  - `name: string`

    Admin-chosen slug identifier.

  - `organization_role: "admin" or "developer"`

    Org-level role. A token with `org:admin` scope can do only what the service account's roles allow. Rules granting `org:admin` are managed in the Console.

    - `"admin"`

    - `"developer"`

  - `updated_at: string`

    When this service account was last updated.

    format: date-time

  - `updated_by_actor_id: string or null`

    Tagged ID (`user_`/`svac_`) of the actor that last updated this service account.

#### Example

```bash
curl https://api.anthropic.com/v1/organizations/service_accounts/$SERVICE_ACCOUNT_ID \
    -H 'anthropic-version: 2026-10-21' \
    -H "Authorization: Bearer $ANTHROPIC_API_KEY"
```

##### Response (200)

```json
{
  "id": "svac_01SDCCSbTxrXDpWc1phhtcfK",
  "archived_at": "2019-12-27T18:11:19.117Z",
  "archived_by_actor_id": "archived_by_actor_id",
  "created_at": "2024-10-30T23:58:27.427722Z",
  "created_by_actor_id": "created_by_actor_id",
  "description": "description",
  "name": "ci-deploy-bot",
  "organization_role": "admin",
  "type": "service_account",
  "updated_at": "2024-10-30T23:58:27.427722Z",
  "updated_by_actor_id": "updated_by_actor_id"
}
```

### Update Service Account

**POST** `/v1/organizations/service_accounts/{service_account_id}`

**Requires an OAuth access token with the `org:admin` scope**, from `ant auth login --scope org:admin` or a workload identity federation rule; Admin API keys are not accepted. See [Manage WIF with the Admin API](https://platform.claude.com/docs/en/manage-claude/wif-admin-api?sdk=http).

Update a service account.

Only `description` and `organization_role` are mutable; `name` cannot be
changed. Archived service accounts cannot be updated; this returns 400.
To set `organization_role` to `admin` (even when unchanged), you may need an
interactive credential (a user OAuth token or a Console session). See
[Permissions and
constraints](https://platform.claude.com/docs/en/manage-claude/wif-admin-api?sdk=http#permissions-and-constraints).

#### Path parameters

- `service_account_id: string`

  ID of the service account to update.

#### Headers

- `"anthropic-version": optional string`

  The version of the Claude API you want to use.

  Read more about versioning and our version history [here](https://platform.claude.com/docs/en/api/versioning?sdk=http).

- `"anthropic-beta": optional array of AnthropicBeta`

  Optional header to specify the beta version(s) you want to use.

  - `string`

  - `"computer-use-2024-10-22"`

  - `"computer-use-2025-01-24"`

  - `"output-128k-2025-02-19"`

  - `"mcp-client-2025-04-04"`

  - `"mcp-client-2025-11-20"`

  - `"dev-full-thinking-2025-05-14"`

  - `"interleaved-thinking-2025-05-14"`

  - `"code-execution-2025-05-22"`

  - `"context-1m-2025-08-07"`

  - `"context-management-2025-06-27"`

  - `"model-context-window-exceeded-2025-08-26"`

  - `"fast-mode-2026-02-01"`

  - `"output-300k-2026-03-24"`

  - `"user-profiles-2026-03-24"`

  - `"user-profiles-2026-08-18"`

  - `"user-profiles-2026-09-04"`

  - `"advisor-tool-2026-03-01"`

  - `"managed-agents-2026-04-01"`

  - `"dreaming-2026-04-21"`

  - `"thinking-token-count-2026-05-13"`

  - `"server-side-fallback-2026-06-01"`

  - `"server-side-fallback-2026-07-01"`

  - `"fallback-credit-2026-06-01"`

  - `"fallback-credit-2026-07-01"`

  - `"agent-memory-2026-07-22"`

  - `"mid-conversation-tool-changes-2026-07-01"`

  - `"compact-2026-01-12"`

  - `"computer-use-2025-11-24"`

  - `"mcp-tunnels-2026-06-22"`

  - `"structured-outputs-2025-11-13"`

  - `"task-budgets-2026-03-13"`

  - `"thinking-display-updates-2026-08-18"`

  - `"mid-conversation-output-config-2026-07-01"`

  - `"thinking-binding-controls-2026-08-01"`

  - `"mid-conversation-system-clear-at-2026-08-21"`

  - `"compact-2026-09-04"`

  - `"inline-tools-2026-09-15"`

  - `"mcp-client-2026-09-15"`

  - `"ce-plugins-2026-09-01"`

  - `"spend-limit-reads-2026-09-26"`

  - `"telemetry-destinations-2026-08-11"`

  - `"webhooks-2026-10-07"`

  - `"admin-user-sign-out-2026-10-08"`

  - `"message-threads-2026-08-12"`

  - `"analytics-usage-cost-2026-08-24"`

  - `"experimental-claude-tag-2026-10-21"`

  - `"admin-ip-allowlist-2026-10-22"`

  - `"ce-claude-code-managed-settings-2026-10-06"`

  - `"ce-connectors-2026-09-16"`

  - `"ce-project-tags-2026-10-09"`

  - `"efs-2026-10-01"`

  - `"google-managed-data-controls-2026-09-01"`

  - `"mcp-client-2026-11-21"`

  - `"platform-efs-attestation-2026-11-05"`

  - `"resumption-2026-10-08"`

  - `"thinking-display-titles-2026-12-01"`

  - `"user-profiles-billing-2026-10-01"`

#### Body parameters

- `description: optional string or null`

  Replaces the description. Omit to leave unchanged; send `null` to clear (the field is stored as an empty string).

  maxLength: 2000

- `organization_role: optional "admin" or "developer" or null`

  Replaces the org-level role. Omit or send `null` to leave unchanged.

  - `"admin"`

  - `"developer"`

#### Returns

- `BetaServiceAccount object`

  Named non-human identity within the caller's organization.

  A service account is a pure identity: name + org. Authorization lives on
  whatever references it (federation rules).

  - `type: "service_account"`

    default: service_account

  - `id: string`

    Tagged ID of the service account.

  - `archived_at: string or null`

    If set, this service account is archived.

    format: date-time

  - `archived_by_actor_id: string or null`

    Tagged ID (`user_`/`svac_`) of the actor that archived this service account.

  - `created_at: string`

    When this service account was created.

    format: date-time

  - `created_by_actor_id: string or null`

    Tagged ID (`user_`/`svac_`) of the actor that created this service account.

  - `description: string or null`

    Optional free-text description.

  - `name: string`

    Admin-chosen slug identifier.

  - `organization_role: "admin" or "developer"`

    Org-level role. A token with `org:admin` scope can do only what the service account's roles allow. Rules granting `org:admin` are managed in the Console.

    - `"admin"`

    - `"developer"`

  - `updated_at: string`

    When this service account was last updated.

    format: date-time

  - `updated_by_actor_id: string or null`

    Tagged ID (`user_`/`svac_`) of the actor that last updated this service account.

#### Errors

Any method can also return the general [HTTP errors](https://platform.claude.com/docs/en/api/errors?sdk=http).

Each code below is the value of `error.details.error_code` in the response body.

- `sandbox_egress_restricted` (HTTP status 403)

  The request came from a Claude sandbox with restricted network access, which is not allowed to make this request. Send it from outside the sandbox, or from a sandbox with unrestricted network access.

#### Example

```bash
curl https://api.anthropic.com/v1/organizations/service_accounts/$SERVICE_ACCOUNT_ID \
    -H 'Content-Type: application/json' \
    -H 'anthropic-version: 2026-10-21' \
    -H "Authorization: Bearer $ANTHROPIC_API_KEY" \
    -d '{}'
```

##### Response (200)

```json
{
  "id": "svac_01SDCCSbTxrXDpWc1phhtcfK",
  "archived_at": "2019-12-27T18:11:19.117Z",
  "archived_by_actor_id": "archived_by_actor_id",
  "created_at": "2024-10-30T23:58:27.427722Z",
  "created_by_actor_id": "created_by_actor_id",
  "description": "description",
  "name": "ci-deploy-bot",
  "organization_role": "admin",
  "type": "service_account",
  "updated_at": "2024-10-30T23:58:27.427722Z",
  "updated_by_actor_id": "updated_by_actor_id"
}
```

### Archive Service Account

**POST** `/v1/organizations/service_accounts/{service_account_id}/archive`

**Requires an OAuth access token with the `org:admin` scope**, from `ant auth login --scope org:admin` or a workload identity federation rule; Admin API keys are not accepted. See [Manage WIF with the Admin API](https://platform.claude.com/docs/en/manage-claude/wif-admin-api?sdk=http).

Archive a service account.

Idempotent; re-archiving returns the service account with its original
`archived_at`. Rejected with 400 if any live (non-archived) federation
rule still targets this service account, same as issuer archival; archive
those rules first or change their target to another service account.

#### Path parameters

- `service_account_id: string`

  ID of the service account to archive.

#### Headers

- `"anthropic-version": optional string`

  The version of the Claude API you want to use.

  Read more about versioning and our version history [here](https://platform.claude.com/docs/en/api/versioning?sdk=http).

- `"anthropic-beta": optional array of AnthropicBeta`

  Optional header to specify the beta version(s) you want to use.

  - `string`

  - `"computer-use-2024-10-22"`

  - `"computer-use-2025-01-24"`

  - `"output-128k-2025-02-19"`

  - `"mcp-client-2025-04-04"`

  - `"mcp-client-2025-11-20"`

  - `"dev-full-thinking-2025-05-14"`

  - `"interleaved-thinking-2025-05-14"`

  - `"code-execution-2025-05-22"`

  - `"context-1m-2025-08-07"`

  - `"context-management-2025-06-27"`

  - `"model-context-window-exceeded-2025-08-26"`

  - `"fast-mode-2026-02-01"`

  - `"output-300k-2026-03-24"`

  - `"user-profiles-2026-03-24"`

  - `"user-profiles-2026-08-18"`

  - `"user-profiles-2026-09-04"`

  - `"advisor-tool-2026-03-01"`

  - `"managed-agents-2026-04-01"`

  - `"dreaming-2026-04-21"`

  - `"thinking-token-count-2026-05-13"`

  - `"server-side-fallback-2026-06-01"`

  - `"server-side-fallback-2026-07-01"`

  - `"fallback-credit-2026-06-01"`

  - `"fallback-credit-2026-07-01"`

  - `"agent-memory-2026-07-22"`

  - `"mid-conversation-tool-changes-2026-07-01"`

  - `"compact-2026-01-12"`

  - `"computer-use-2025-11-24"`

  - `"mcp-tunnels-2026-06-22"`

  - `"structured-outputs-2025-11-13"`

  - `"task-budgets-2026-03-13"`

  - `"thinking-display-updates-2026-08-18"`

  - `"mid-conversation-output-config-2026-07-01"`

  - `"thinking-binding-controls-2026-08-01"`

  - `"mid-conversation-system-clear-at-2026-08-21"`

  - `"compact-2026-09-04"`

  - `"inline-tools-2026-09-15"`

  - `"mcp-client-2026-09-15"`

  - `"ce-plugins-2026-09-01"`

  - `"spend-limit-reads-2026-09-26"`

  - `"telemetry-destinations-2026-08-11"`

  - `"webhooks-2026-10-07"`

  - `"admin-user-sign-out-2026-10-08"`

  - `"message-threads-2026-08-12"`

  - `"analytics-usage-cost-2026-08-24"`

  - `"experimental-claude-tag-2026-10-21"`

  - `"admin-ip-allowlist-2026-10-22"`

  - `"ce-claude-code-managed-settings-2026-10-06"`

  - `"ce-connectors-2026-09-16"`

  - `"ce-project-tags-2026-10-09"`

  - `"efs-2026-10-01"`

  - `"google-managed-data-controls-2026-09-01"`

  - `"mcp-client-2026-11-21"`

  - `"platform-efs-attestation-2026-11-05"`

  - `"resumption-2026-10-08"`

  - `"thinking-display-titles-2026-12-01"`

  - `"user-profiles-billing-2026-10-01"`

#### Returns

- `BetaServiceAccount object`

  Named non-human identity within the caller's organization.

  A service account is a pure identity: name + org. Authorization lives on
  whatever references it (federation rules).

  - `type: "service_account"`

    default: service_account

  - `id: string`

    Tagged ID of the service account.

  - `archived_at: string or null`

    If set, this service account is archived.

    format: date-time

  - `archived_by_actor_id: string or null`

    Tagged ID (`user_`/`svac_`) of the actor that archived this service account.

  - `created_at: string`

    When this service account was created.

    format: date-time

  - `created_by_actor_id: string or null`

    Tagged ID (`user_`/`svac_`) of the actor that created this service account.

  - `description: string or null`

    Optional free-text description.

  - `name: string`

    Admin-chosen slug identifier.

  - `organization_role: "admin" or "developer"`

    Org-level role. A token with `org:admin` scope can do only what the service account's roles allow. Rules granting `org:admin` are managed in the Console.

    - `"admin"`

    - `"developer"`

  - `updated_at: string`

    When this service account was last updated.

    format: date-time

  - `updated_by_actor_id: string or null`

    Tagged ID (`user_`/`svac_`) of the actor that last updated this service account.

#### Errors

Any method can also return the general [HTTP errors](https://platform.claude.com/docs/en/api/errors?sdk=http).

Each code below is the value of `error.details.error_code` in the response body.

- `api_key_requester_unconfirmed` (HTTP status 403)

  The API could not confirm that this request came from your organization, so it refused a change to an API key. If you were updating an API key, the key did not change. If you were archiving a service account, it is archived, but some of its API keys are not. If you were removing a user, they are still a member, but they may be signed out and some of their API keys may be turned off. It is safe to send the same request again. If the error continues, contact Anthropic support and give them the `request_id` from this response.

- `sandbox_egress_restricted` (HTTP status 403)

  The request came from a Claude sandbox with restricted network access, which is not allowed to make this request. Send it from outside the sandbox, or from a sandbox with unrestricted network access.

#### Example

```bash
curl https://api.anthropic.com/v1/organizations/service_accounts/$SERVICE_ACCOUNT_ID/archive \
    -X POST \
    -H 'Content-Length: 0' \
    -H 'anthropic-version: 2026-10-21' \
    -H "Authorization: Bearer $ANTHROPIC_API_KEY"
```

##### Response (200)

```json
{
  "id": "svac_01SDCCSbTxrXDpWc1phhtcfK",
  "archived_at": "2019-12-27T18:11:19.117Z",
  "archived_by_actor_id": "archived_by_actor_id",
  "created_at": "2024-10-30T23:58:27.427722Z",
  "created_by_actor_id": "created_by_actor_id",
  "description": "description",
  "name": "ci-deploy-bot",
  "organization_role": "admin",
  "type": "service_account",
  "updated_at": "2024-10-30T23:58:27.427722Z",
  "updated_by_actor_id": "updated_by_actor_id"
}
```

## Beta › Organization › Service Accounts › Workspaces

### Add Workspace To Service Account

**POST** `/v1/organizations/service_accounts/{service_account_id}/workspaces`

**Requires an OAuth access token with the `org:admin` scope**, from `ant auth login --scope org:admin` or a workload identity federation rule; Admin API keys are not accepted. See [Manage WIF with the Admin API](https://platform.claude.com/docs/en/manage-claude/wif-admin-api?sdk=http).

Add a service account to a workspace with the given `workspace_role`.

Mirror of `POST /workspaces/{workspace_id}/service_accounts`, addressed
from the service-account side; both create the same membership. If the
service account is already an explicit member of the workspace, its
`workspace_role` is replaced with the value supplied here. Archived
workspaces return 400. Archived service accounts cannot be added and are
rejected.

#### Path parameters

- `service_account_id: string`

  ID of the service account.

#### Headers

- `"anthropic-version": optional string`

  The version of the Claude API you want to use.

  Read more about versioning and our version history [here](https://platform.claude.com/docs/en/api/versioning?sdk=http).

- `"anthropic-beta": optional array of AnthropicBeta`

  Optional header to specify the beta version(s) you want to use.

  - `string`

  - `"computer-use-2024-10-22"`

  - `"computer-use-2025-01-24"`

  - `"output-128k-2025-02-19"`

  - `"mcp-client-2025-04-04"`

  - `"mcp-client-2025-11-20"`

  - `"dev-full-thinking-2025-05-14"`

  - `"interleaved-thinking-2025-05-14"`

  - `"code-execution-2025-05-22"`

  - `"context-1m-2025-08-07"`

  - `"context-management-2025-06-27"`

  - `"model-context-window-exceeded-2025-08-26"`

  - `"fast-mode-2026-02-01"`

  - `"output-300k-2026-03-24"`

  - `"user-profiles-2026-03-24"`

  - `"user-profiles-2026-08-18"`

  - `"user-profiles-2026-09-04"`

  - `"advisor-tool-2026-03-01"`

  - `"managed-agents-2026-04-01"`

  - `"dreaming-2026-04-21"`

  - `"thinking-token-count-2026-05-13"`

  - `"server-side-fallback-2026-06-01"`

  - `"server-side-fallback-2026-07-01"`

  - `"fallback-credit-2026-06-01"`

  - `"fallback-credit-2026-07-01"`

  - `"agent-memory-2026-07-22"`

  - `"mid-conversation-tool-changes-2026-07-01"`

  - `"compact-2026-01-12"`

  - `"computer-use-2025-11-24"`

  - `"mcp-tunnels-2026-06-22"`

  - `"structured-outputs-2025-11-13"`

  - `"task-budgets-2026-03-13"`

  - `"thinking-display-updates-2026-08-18"`

  - `"mid-conversation-output-config-2026-07-01"`

  - `"thinking-binding-controls-2026-08-01"`

  - `"mid-conversation-system-clear-at-2026-08-21"`

  - `"compact-2026-09-04"`

  - `"inline-tools-2026-09-15"`

  - `"mcp-client-2026-09-15"`

  - `"ce-plugins-2026-09-01"`

  - `"spend-limit-reads-2026-09-26"`

  - `"telemetry-destinations-2026-08-11"`

  - `"webhooks-2026-10-07"`

  - `"admin-user-sign-out-2026-10-08"`

  - `"message-threads-2026-08-12"`

  - `"analytics-usage-cost-2026-08-24"`

  - `"experimental-claude-tag-2026-10-21"`

  - `"admin-ip-allowlist-2026-10-22"`

  - `"ce-claude-code-managed-settings-2026-10-06"`

  - `"ce-connectors-2026-09-16"`

  - `"ce-project-tags-2026-10-09"`

  - `"efs-2026-10-01"`

  - `"google-managed-data-controls-2026-09-01"`

  - `"mcp-client-2026-11-21"`

  - `"platform-efs-attestation-2026-11-05"`

  - `"resumption-2026-10-08"`

  - `"thinking-display-titles-2026-12-01"`

  - `"user-profiles-billing-2026-10-01"`

#### Body parameters

- `workspace_id: string`

  Tagged workspace ID to add the service account to.

- `workspace_role: BetaNoBillingWorkspaceRole`

  Role to assign to the service account in this workspace.

  - `"workspace_admin"`

  - `"workspace_developer"`

  - `"workspace_restricted_developer"`

  - `"workspace_user"`

#### Returns

- `BetaServiceAccountWorkspaceMember object`

  - `type: "service_account_workspace_member"`

    default: service_account_workspace_member

  - `created_by_actor_id: string or null`

    Tagged ID (`user_...`/`svac_...`) of the actor who created this membership.

  - `implicit: boolean or null`

    True when this is the implicit default-workspace membership every service account has when no explicit membership exists. Implicit memberships have role `workspace_user` and cannot be removed.

  - `service_account_id: string`

    Tagged service account ID (`svac_...`).

  - `workspace_id: string`

    Tagged workspace ID (`wrkspc_...`).

  - `workspace_role: BetaWorkspaceRole`

    Role of the service account in this workspace. Service accounts cannot hold the `workspace_billing` role.

    - `"workspace_admin"`

    - `"workspace_billing"`

    - `"workspace_developer"`

    - `"workspace_restricted_developer"`

    - `"workspace_user"`

#### Errors

Any method can also return the general [HTTP errors](https://platform.claude.com/docs/en/api/errors?sdk=http).

Each code below is the value of `error.details.error_code` in the response body.

- `sandbox_egress_restricted` (HTTP status 403)

  The request came from a Claude sandbox with restricted network access, which is not allowed to make this request. Send it from outside the sandbox, or from a sandbox with unrestricted network access.

#### Example

```bash
curl https://api.anthropic.com/v1/organizations/service_accounts/$SERVICE_ACCOUNT_ID/workspaces \
    -H 'Content-Type: application/json' \
    -H 'anthropic-version: 2026-10-21' \
    -H "Authorization: Bearer $ANTHROPIC_API_KEY" \
    -d '{
          "workspace_id": "workspace_id",
          "workspace_role": "workspace_admin"
        }'
```

##### Response (200)

```json
{
  "created_by_actor_id": "created_by_actor_id",
  "implicit": true,
  "service_account_id": "service_account_id",
  "type": "service_account_workspace_member",
  "workspace_id": "workspace_id",
  "workspace_role": "workspace_admin"
}
```

### List Workspaces For Service Account

**GET** `/v1/organizations/service_accounts/{service_account_id}/workspaces`

**Requires an OAuth access token with the `org:admin` scope**, from `ant auth login --scope org:admin` or a workload identity federation rule; Admin API keys are not accepted. See [Manage WIF with the Admin API](https://platform.claude.com/docs/en/manage-claude/wif-admin-api?sdk=http).

List the workspaces a service account is a member of.

Each entry includes the service account's `workspace_role` in that
workspace. Use `limit` and the `next_page` cursor to paginate. When the
service account has no explicit default-workspace membership, the
implicit (`implicit: true`) membership is returned as the first entry on
the first page; with `limit=1` the first page may return up to 2 entries
(the implicit entry plus one explicit membership) so a pagination cursor
can be derived. Memberships are returned only while
the service account is active. Without a `page` cursor, an archived
service account returns an empty list. A `page` cursor that does not
match an active membership returns a 400 invalid-request error. A cursor
stops matching when the membership is removed, the workspace is deleted,
or the service account is archived. Restart pagination from the first
page to recover.

#### Path parameters

- `service_account_id: string`

  ID of the service account.

#### Query parameters

- `limit: optional number`

  Number of results per page.

  default: 20, minimum: 1, maximum: 100

- `page: optional string`

  Opaque cursor from a previous response's `next_page`.

#### Headers

- `"anthropic-version": optional string`

  The version of the Claude API you want to use.

  Read more about versioning and our version history [here](https://platform.claude.com/docs/en/api/versioning?sdk=http).

- `"anthropic-beta": optional array of AnthropicBeta`

  Optional header to specify the beta version(s) you want to use.

  - `string`

  - `"computer-use-2024-10-22"`

  - `"computer-use-2025-01-24"`

  - `"output-128k-2025-02-19"`

  - `"mcp-client-2025-04-04"`

  - `"mcp-client-2025-11-20"`

  - `"dev-full-thinking-2025-05-14"`

  - `"interleaved-thinking-2025-05-14"`

  - `"code-execution-2025-05-22"`

  - `"context-1m-2025-08-07"`

  - `"context-management-2025-06-27"`

  - `"model-context-window-exceeded-2025-08-26"`

  - `"fast-mode-2026-02-01"`

  - `"output-300k-2026-03-24"`

  - `"user-profiles-2026-03-24"`

  - `"user-profiles-2026-08-18"`

  - `"user-profiles-2026-09-04"`

  - `"advisor-tool-2026-03-01"`

  - `"managed-agents-2026-04-01"`

  - `"dreaming-2026-04-21"`

  - `"thinking-token-count-2026-05-13"`

  - `"server-side-fallback-2026-06-01"`

  - `"server-side-fallback-2026-07-01"`

  - `"fallback-credit-2026-06-01"`

  - `"fallback-credit-2026-07-01"`

  - `"agent-memory-2026-07-22"`

  - `"mid-conversation-tool-changes-2026-07-01"`

  - `"compact-2026-01-12"`

  - `"computer-use-2025-11-24"`

  - `"mcp-tunnels-2026-06-22"`

  - `"structured-outputs-2025-11-13"`

  - `"task-budgets-2026-03-13"`

  - `"thinking-display-updates-2026-08-18"`

  - `"mid-conversation-output-config-2026-07-01"`

  - `"thinking-binding-controls-2026-08-01"`

  - `"mid-conversation-system-clear-at-2026-08-21"`

  - `"compact-2026-09-04"`

  - `"inline-tools-2026-09-15"`

  - `"mcp-client-2026-09-15"`

  - `"ce-plugins-2026-09-01"`

  - `"spend-limit-reads-2026-09-26"`

  - `"telemetry-destinations-2026-08-11"`

  - `"webhooks-2026-10-07"`

  - `"admin-user-sign-out-2026-10-08"`

  - `"message-threads-2026-08-12"`

  - `"analytics-usage-cost-2026-08-24"`

  - `"experimental-claude-tag-2026-10-21"`

  - `"admin-ip-allowlist-2026-10-22"`

  - `"ce-claude-code-managed-settings-2026-10-06"`

  - `"ce-connectors-2026-09-16"`

  - `"ce-project-tags-2026-10-09"`

  - `"efs-2026-10-01"`

  - `"google-managed-data-controls-2026-09-01"`

  - `"mcp-client-2026-11-21"`

  - `"platform-efs-attestation-2026-11-05"`

  - `"resumption-2026-10-08"`

  - `"thinking-display-titles-2026-12-01"`

  - `"user-profiles-billing-2026-10-01"`

#### Returns

- `data: array of BetaServiceAccountWorkspaceMember`

  - `type: "service_account_workspace_member"`

    default: service_account_workspace_member

  - `created_by_actor_id: string or null`

    Tagged ID (`user_...`/`svac_...`) of the actor who created this membership.

  - `implicit: boolean or null`

    True when this is the implicit default-workspace membership every service account has when no explicit membership exists. Implicit memberships have role `workspace_user` and cannot be removed.

  - `service_account_id: string`

    Tagged service account ID (`svac_...`).

  - `workspace_id: string`

    Tagged workspace ID (`wrkspc_...`).

  - `workspace_role: BetaWorkspaceRole`

    Role of the service account in this workspace. Service accounts cannot hold the `workspace_billing` role.

    - `"workspace_admin"`

    - `"workspace_billing"`

    - `"workspace_developer"`

    - `"workspace_restricted_developer"`

    - `"workspace_user"`

- `next_page: string or null`

  Opaque cursor for the next page, or null if no more results.

#### Example

```bash
curl https://api.anthropic.com/v1/organizations/service_accounts/$SERVICE_ACCOUNT_ID/workspaces \
    -H 'anthropic-version: 2026-10-21' \
    -H "Authorization: Bearer $ANTHROPIC_API_KEY"
```

##### Response (200)

```json
{
  "data": [
    {
      "created_by_actor_id": "created_by_actor_id",
      "implicit": true,
      "service_account_id": "service_account_id",
      "type": "service_account_workspace_member",
      "workspace_id": "workspace_id",
      "workspace_role": "workspace_admin"
    }
  ],
  "next_page": "next_page"
}
```

### Remove Workspace From Service Account

**DELETE** `/v1/organizations/service_accounts/{service_account_id}/workspaces/{workspace_id}`

**Requires an OAuth access token with the `org:admin` scope**, from `ant auth login --scope org:admin` or a workload identity federation rule; Admin API keys are not accepted. See [Manage WIF with the Admin API](https://platform.claude.com/docs/en/manage-claude/wif-admin-api?sdk=http).

Remove a service account from a workspace.

Mirror of `DELETE /workspaces/{workspace_id}/service_accounts/{service_account_id}`,
addressed from the service-account side. Removal is idempotent (returns
200 even if the membership was already removed). A DELETE against the
implicit default-workspace membership returns 200 but is a no-op and the
membership persists; deleting an explicit default-workspace row reverts
to the implicit `workspace_user` membership. Archived workspaces return
400.

#### Path parameters

- `service_account_id: string`

  ID of the service account.

- `workspace_id: string`

  ID of the workspace.

#### Headers

- `"anthropic-version": optional string`

  The version of the Claude API you want to use.

  Read more about versioning and our version history [here](https://platform.claude.com/docs/en/api/versioning?sdk=http).

- `"anthropic-beta": optional array of AnthropicBeta`

  Optional header to specify the beta version(s) you want to use.

  - `string`

  - `"computer-use-2024-10-22"`

  - `"computer-use-2025-01-24"`

  - `"output-128k-2025-02-19"`

  - `"mcp-client-2025-04-04"`

  - `"mcp-client-2025-11-20"`

  - `"dev-full-thinking-2025-05-14"`

  - `"interleaved-thinking-2025-05-14"`

  - `"code-execution-2025-05-22"`

  - `"context-1m-2025-08-07"`

  - `"context-management-2025-06-27"`

  - `"model-context-window-exceeded-2025-08-26"`

  - `"fast-mode-2026-02-01"`

  - `"output-300k-2026-03-24"`

  - `"user-profiles-2026-03-24"`

  - `"user-profiles-2026-08-18"`

  - `"user-profiles-2026-09-04"`

  - `"advisor-tool-2026-03-01"`

  - `"managed-agents-2026-04-01"`

  - `"dreaming-2026-04-21"`

  - `"thinking-token-count-2026-05-13"`

  - `"server-side-fallback-2026-06-01"`

  - `"server-side-fallback-2026-07-01"`

  - `"fallback-credit-2026-06-01"`

  - `"fallback-credit-2026-07-01"`

  - `"agent-memory-2026-07-22"`

  - `"mid-conversation-tool-changes-2026-07-01"`

  - `"compact-2026-01-12"`

  - `"computer-use-2025-11-24"`

  - `"mcp-tunnels-2026-06-22"`

  - `"structured-outputs-2025-11-13"`

  - `"task-budgets-2026-03-13"`

  - `"thinking-display-updates-2026-08-18"`

  - `"mid-conversation-output-config-2026-07-01"`

  - `"thinking-binding-controls-2026-08-01"`

  - `"mid-conversation-system-clear-at-2026-08-21"`

  - `"compact-2026-09-04"`

  - `"inline-tools-2026-09-15"`

  - `"mcp-client-2026-09-15"`

  - `"ce-plugins-2026-09-01"`

  - `"spend-limit-reads-2026-09-26"`

  - `"telemetry-destinations-2026-08-11"`

  - `"webhooks-2026-10-07"`

  - `"admin-user-sign-out-2026-10-08"`

  - `"message-threads-2026-08-12"`

  - `"analytics-usage-cost-2026-08-24"`

  - `"experimental-claude-tag-2026-10-21"`

  - `"admin-ip-allowlist-2026-10-22"`

  - `"ce-claude-code-managed-settings-2026-10-06"`

  - `"ce-connectors-2026-09-16"`

  - `"ce-project-tags-2026-10-09"`

  - `"efs-2026-10-01"`

  - `"google-managed-data-controls-2026-09-01"`

  - `"mcp-client-2026-11-21"`

  - `"platform-efs-attestation-2026-11-05"`

  - `"resumption-2026-10-08"`

  - `"thinking-display-titles-2026-12-01"`

  - `"user-profiles-billing-2026-10-01"`

#### Returns

- `type: "service_account_workspace_member_deleted"`

  default: service_account_workspace_member_deleted

- `service_account_id: string`

  Tagged service account ID (`svac_...`) named in the delete request. Removal is idempotent; see the endpoint description for the implicit-membership no-op.

- `workspace_id: string`

  Tagged workspace ID (`wrkspc_...`) named in the delete request.

#### Errors

Any method can also return the general [HTTP errors](https://platform.claude.com/docs/en/api/errors?sdk=http).

Each code below is the value of `error.details.error_code` in the response body.

- `sandbox_egress_restricted` (HTTP status 403)

  The request came from a Claude sandbox with restricted network access, which is not allowed to make this request. Send it from outside the sandbox, or from a sandbox with unrestricted network access.

#### Example

```bash
curl https://api.anthropic.com/v1/organizations/service_accounts/$SERVICE_ACCOUNT_ID/workspaces/$WORKSPACE_ID \
    -X DELETE \
    -H 'anthropic-version: 2026-10-21' \
    -H "Authorization: Bearer $ANTHROPIC_API_KEY"
```

##### Response (200)

```json
{
  "service_account_id": "service_account_id",
  "type": "service_account_workspace_member_deleted",
  "workspace_id": "workspace_id"
}
```

## Beta › Organization › External Storage

### Create External Storage

**POST** `/v1/organizations/external_storage`

Register a bucket in the organization's own cloud account. It is saved
as `pending_configuration` and verified when activated.

#### Headers

- `"anthropic-version": optional string`

  The version of the Claude API you want to use.

  Read more about versioning and our version history [here](https://platform.claude.com/docs/en/api/versioning?sdk=http).

- `"anthropic-beta": array of AnthropicBeta`

  This endpoint is in beta: requests must send `efs-2026-10-01` in this header.

  - `string`

  - `"computer-use-2024-10-22"`

  - `"computer-use-2025-01-24"`

  - `"output-128k-2025-02-19"`

  - `"mcp-client-2025-04-04"`

  - `"mcp-client-2025-11-20"`

  - `"dev-full-thinking-2025-05-14"`

  - `"interleaved-thinking-2025-05-14"`

  - `"code-execution-2025-05-22"`

  - `"context-1m-2025-08-07"`

  - `"context-management-2025-06-27"`

  - `"model-context-window-exceeded-2025-08-26"`

  - `"fast-mode-2026-02-01"`

  - `"output-300k-2026-03-24"`

  - `"user-profiles-2026-03-24"`

  - `"user-profiles-2026-08-18"`

  - `"user-profiles-2026-09-04"`

  - `"advisor-tool-2026-03-01"`

  - `"managed-agents-2026-04-01"`

  - `"dreaming-2026-04-21"`

  - `"thinking-token-count-2026-05-13"`

  - `"server-side-fallback-2026-06-01"`

  - `"server-side-fallback-2026-07-01"`

  - `"fallback-credit-2026-06-01"`

  - `"fallback-credit-2026-07-01"`

  - `"agent-memory-2026-07-22"`

  - `"mid-conversation-tool-changes-2026-07-01"`

  - `"compact-2026-01-12"`

  - `"computer-use-2025-11-24"`

  - `"mcp-tunnels-2026-06-22"`

  - `"structured-outputs-2025-11-13"`

  - `"task-budgets-2026-03-13"`

  - `"thinking-display-updates-2026-08-18"`

  - `"mid-conversation-output-config-2026-07-01"`

  - `"thinking-binding-controls-2026-08-01"`

  - `"mid-conversation-system-clear-at-2026-08-21"`

  - `"compact-2026-09-04"`

  - `"inline-tools-2026-09-15"`

  - `"mcp-client-2026-09-15"`

  - `"ce-plugins-2026-09-01"`

  - `"spend-limit-reads-2026-09-26"`

  - `"telemetry-destinations-2026-08-11"`

  - `"webhooks-2026-10-07"`

  - `"admin-user-sign-out-2026-10-08"`

  - `"message-threads-2026-08-12"`

  - `"analytics-usage-cost-2026-08-24"`

  - `"experimental-claude-tag-2026-10-21"`

  - `"admin-ip-allowlist-2026-10-22"`

  - `"ce-claude-code-managed-settings-2026-10-06"`

  - `"ce-connectors-2026-09-16"`

  - `"ce-project-tags-2026-10-09"`

  - `"efs-2026-10-01"`

  - `"google-managed-data-controls-2026-09-01"`

  - `"mcp-client-2026-11-21"`

  - `"platform-efs-attestation-2026-11-05"`

  - `"resumption-2026-10-08"`

  - `"thinking-display-titles-2026-12-01"`

  - `"user-profiles-billing-2026-10-01"`

#### Body parameters

- `provider_config: BetaAWSExternalStorageConfigParam or BetaGCPExternalStorageConfigParam`

  - `BetaAWSExternalStorageConfigParam object`

    An Amazon S3 bucket.

    - `type: "aws"`

    - `account_id: string`

      12-digit ID of the AWS account that owns the bucket.

    - `bucket_name: string`

      The bucket's name, without `s3://`: 3 to 63 lower-case letters, digits and hyphens, starting and ending with a letter or digit.

    - `region: string`

      The bucket's AWS region. Activating the storage fails if Anthropic can't use buckets in that region.

  - `BetaGCPExternalStorageConfigParam object`

    A Google Cloud Storage bucket.

    - `type: "gcp"`

    - `bucket_name: string`

      The bucket's name, without `gs://`: 3 to 63 lower-case letters, digits and hyphens, starting and ending with a letter or digit. It can't start with `goog` or contain `google`.

    - `project_number: string`

      Project number, not project ID, of the Google Cloud project that holds the bucket.

    - `region: string`

      The bucket's Google Cloud region, such as `us-east5`: one of the single regions that the setup guide lists. Dual-regions and multi-regions aren't supported.

- `display_name: optional string or null`

  Human-friendly display name.

  minLength: 1, maxLength: 255

- `user_profile_id: optional string or null`

  The user profile to bind the storage to. It can't be changed later. The storage can be attached only to Workspaces with this profile, and the bucket's setup must name the same ID.

#### Returns

- `BetaExternalStorage object`

  A storage bucket in the organization's own cloud account. Anthropic writes
  inference data to it from each Workspace it is attached to.

  - `type: "external_storage"`

    default: external_storage

  - `id: string`

    The External Storage ID, which starts with `estrg_`. Through Claude Platform on AWS, storage whose `provider_config.type` is `aws` has its bucket ARN as its ID instead: `arn:<partition>:s3:::<bucket_name>`, where `<partition>` is the partition of the bucket's region.

  - `created_at: string`

    format: date-time

  - `display_name: string or null`

    Human-friendly display name. Null if none was set.

  - `provider_config: BetaAWSExternalStorageConfig or BetaGCPExternalStorageConfig`

    - `BetaAWSExternalStorageConfig object`

      An Amazon S3 bucket.

      - `type: "aws"`

        default: aws

      - `account_id: string`

        12-digit ID of the AWS account that owns the bucket.

      - `bucket_name: string`

        The bucket's name, without `s3://`.

      - `region: string`

        The bucket's AWS region.

    - `BetaGCPExternalStorageConfig object`

      A Google Cloud Storage bucket.

      - `type: "gcp"`

        default: gcp

      - `bucket_name: string`

        The bucket's name, without `gs://`.

      - `project_number: string`

        Number of the Google Cloud project that holds the bucket.

      - `region: string`

        The bucket's Google Cloud region.

  - `setup_template_version: string or null`

    The version of Anthropic's setup template whose IAM role names this storage was found to use at activation. Null if no version was recorded, as for storage not yet activated or not on S3.

  - `status: BetaPendingConfigurationExternalStorageStatus or BetaAvailableExternalStorageStatus or BetaActiveExternalStorageStatus or BetaDrainingExternalStorageStatus`

    - `BetaPendingConfigurationExternalStorageStatus object`

      The storage isn't verified yet.

      - `type: "pending_configuration"`

        default: pending_configuration

    - `BetaAvailableExternalStorageStatus object`

      The storage is verified, no Workspace has it attached, and Anthropic doesn't use
      the bucket.

      - `type: "available"`

        default: available

      - `healthy: boolean`

        Whether the bucket passed its latest recorded check. It can stay `true` after the bucket stops working, so don't use it for monitoring.

      - `last_checked_at: string`

        When the bucket's latest recorded check ran, in RFC 3339.

        format: date-time

    - `BetaActiveExternalStorageStatus object`

      At least one Workspace has the storage attached.

      - `type: "active"`

        default: active

      - `healthy: boolean`

        Whether the bucket passed its latest recorded check. It can stay `true` after the bucket stops working, so don't use it for monitoring.

      - `last_checked_at: string`

        When the bucket's latest recorded check ran, in RFC 3339.

        format: date-time

    - `BetaDrainingExternalStorageStatus object`

      No Workspace has the storage attached. A Workspace can attach it again, unless
      `removal_started` is true.

      - `type: "draining"`

        default: draining

      - `healthy: boolean`

        Whether the bucket passed its latest recorded check. It can stay `true` after the bucket stops working, so don't use it for monitoring.

      - `last_checked_at: string`

        When the bucket's latest recorded check ran, in RFC 3339.

        format: date-time

      - `removal_started: boolean`

        True once a delete has started removing this storage, which can't be undone. It then can't be attached, and another delete finishes the removal.

        default: false

  - `updated_at: string`

    format: date-time

  - `user_profile_id: string or null`

    The user profile the storage is bound to, or null.

#### Errors

Any method can also return the general [HTTP errors](https://platform.claude.com/docs/en/api/errors?sdk=http).

Each code below is the value of `error.details.error_code` in the response body.

- `access_transparency_required` (HTTP status 400)

  The request needs Access Transparency, which is off, and can't turn it on. The error's `message` says what to do next.

- `grant_required` (HTTP status 400)

  Anthropic has not approved External Storage for the organization, for the Workspace or, for storage bound to a user profile, for that user profile. Contact your Anthropic account team.

- `organization_not_eligible` (HTTP status 400)

  The feature isn't offered to this organization. The error's `message` names the kind of organization or, when it names none, says to contact your Anthropic account team.

- `provider_not_allowed` (HTTP status 400)

  The request can't use External Storage on this cloud provider. The error's message says why.

- `unsupported_region` (HTTP status 400)

  `provider_config.region` is not a region where External Storage is available.

- `user_profile_not_found` (HTTP status 400)

  The request depends on a user profile that does not exist in the organization or is no longer active. The request either names this user profile by ID, or names a resource, such as an External Key, that is bound to it.

- `sandbox_egress_restricted` (HTTP status 403)

  The request came from a Claude sandbox with restricted network access, which is not allowed to make this request. Send it from outside the sandbox, or from a sandbox with unrestricted network access.

- `storage_already_registered` (HTTP status 409)

  The organization already has External Storage for this bucket that it has not deleted. List the organization's External Storage to find it.

- `authorization_check_unavailable` (HTTP status 503)

  One of the organization's approvals from Anthropic could not be read right now, so nothing was done. Retry, after the `Retry-After` delay if the response gives one.

#### Example

```bash
curl https://api.anthropic.com/v1/organizations/external_storage \
    -H 'Content-Type: application/json' \
    -H 'anthropic-version: 2026-10-21' \
    -H 'anthropic-beta: efs-2026-10-01' \
    -H "Authorization: Bearer $ANTHROPIC_API_KEY" \
    -d '{
          "provider_config": {
            "account_id": "111122223333",
            "bucket_name": "acme-safety-retention",
            "region": "us-east-1",
            "type": "aws"
          },
          "user_profile_id": "uprof_01SDCCSbTxrXDpWc1phhtcfK"
        }'
```

##### Response (200)

```json
{
  "id": "estrg_01SDCCSbTxrXDpWc1phhtcfK",
  "created_at": "2024-10-30T23:58:27.427722Z",
  "display_name": "display_name",
  "provider_config": {
    "account_id": "111122223333",
    "bucket_name": "acme-safety-retention",
    "region": "us-east-1",
    "type": "aws"
  },
  "setup_template_version": "2",
  "status": {
    "type": "pending_configuration"
  },
  "type": "external_storage",
  "updated_at": "2024-10-30T23:58:27.427722Z",
  "user_profile_id": "uprof_01SDCCSbTxrXDpWc1phhtcfK"
}
```

#### Example (Claude Platform on AWS)

```bash
curl https://aws-external-anthropic.$AWS_REGION.api.aws/v1/organizations/external_storage \
    -H 'Content-Type: application/json' \
    -H 'anthropic-version: 2026-10-21' \
    -H 'anthropic-beta: efs-2026-10-01' \
    --aws-sigv4 "aws:amz:$AWS_REGION:aws-external-anthropic" \
    --user "$AWS_ACCESS_KEY_ID:$AWS_SECRET_ACCESS_KEY" \
    -H "x-amz-security-token: $AWS_SESSION_TOKEN" \
    -H "anthropic-workspace-id: $ANTHROPIC_AWS_WORKSPACE_ID" \
    -d '{
          "provider_config": {
            "account_id": "111122223333",
            "bucket_name": "acme-safety-retention",
            "region": "us-east-1",
            "type": "aws"
          },
          "user_profile_id": "uprof_01SDCCSbTxrXDpWc1phhtcfK"
        }'
```

### List External Storage

**GET** `/v1/organizations/external_storage`

List the organization's External Storage, newest first.

#### Query parameters

- `limit: optional number`

  Number of results per page.

  default: 20, minimum: 1, maximum: 1000

- `page: optional string`

  Opaque cursor from a previous response's `next_page`.

- `"user_profile_ids[]": optional array of string`

  Returns only External Storage bound to one of these user profile IDs (`uprof_...`). An empty entry matches storage bound to no user profile. At most 10 entries, counting repeats.

  maxItems: 10

#### Headers

- `"anthropic-version": optional string`

  The version of the Claude API you want to use.

  Read more about versioning and our version history [here](https://platform.claude.com/docs/en/api/versioning?sdk=http).

- `"anthropic-beta": array of AnthropicBeta`

  This endpoint is in beta: requests must send `efs-2026-10-01` in this header.

  - `string`

  - `"computer-use-2024-10-22"`

  - `"computer-use-2025-01-24"`

  - `"output-128k-2025-02-19"`

  - `"mcp-client-2025-04-04"`

  - `"mcp-client-2025-11-20"`

  - `"dev-full-thinking-2025-05-14"`

  - `"interleaved-thinking-2025-05-14"`

  - `"code-execution-2025-05-22"`

  - `"context-1m-2025-08-07"`

  - `"context-management-2025-06-27"`

  - `"model-context-window-exceeded-2025-08-26"`

  - `"fast-mode-2026-02-01"`

  - `"output-300k-2026-03-24"`

  - `"user-profiles-2026-03-24"`

  - `"user-profiles-2026-08-18"`

  - `"user-profiles-2026-09-04"`

  - `"advisor-tool-2026-03-01"`

  - `"managed-agents-2026-04-01"`

  - `"dreaming-2026-04-21"`

  - `"thinking-token-count-2026-05-13"`

  - `"server-side-fallback-2026-06-01"`

  - `"server-side-fallback-2026-07-01"`

  - `"fallback-credit-2026-06-01"`

  - `"fallback-credit-2026-07-01"`

  - `"agent-memory-2026-07-22"`

  - `"mid-conversation-tool-changes-2026-07-01"`

  - `"compact-2026-01-12"`

  - `"computer-use-2025-11-24"`

  - `"mcp-tunnels-2026-06-22"`

  - `"structured-outputs-2025-11-13"`

  - `"task-budgets-2026-03-13"`

  - `"thinking-display-updates-2026-08-18"`

  - `"mid-conversation-output-config-2026-07-01"`

  - `"thinking-binding-controls-2026-08-01"`

  - `"mid-conversation-system-clear-at-2026-08-21"`

  - `"compact-2026-09-04"`

  - `"inline-tools-2026-09-15"`

  - `"mcp-client-2026-09-15"`

  - `"ce-plugins-2026-09-01"`

  - `"spend-limit-reads-2026-09-26"`

  - `"telemetry-destinations-2026-08-11"`

  - `"webhooks-2026-10-07"`

  - `"admin-user-sign-out-2026-10-08"`

  - `"message-threads-2026-08-12"`

  - `"analytics-usage-cost-2026-08-24"`

  - `"experimental-claude-tag-2026-10-21"`

  - `"admin-ip-allowlist-2026-10-22"`

  - `"ce-claude-code-managed-settings-2026-10-06"`

  - `"ce-connectors-2026-09-16"`

  - `"ce-project-tags-2026-10-09"`

  - `"efs-2026-10-01"`

  - `"google-managed-data-controls-2026-09-01"`

  - `"mcp-client-2026-11-21"`

  - `"platform-efs-attestation-2026-11-05"`

  - `"resumption-2026-10-08"`

  - `"thinking-display-titles-2026-12-01"`

  - `"user-profiles-billing-2026-10-01"`

#### Returns

- `data: array of BetaExternalStorage`

  - `type: "external_storage"`

    default: external_storage

  - `id: string`

    The External Storage ID, which starts with `estrg_`. Through Claude Platform on AWS, storage whose `provider_config.type` is `aws` has its bucket ARN as its ID instead: `arn:<partition>:s3:::<bucket_name>`, where `<partition>` is the partition of the bucket's region.

  - `created_at: string`

    format: date-time

  - `display_name: string or null`

    Human-friendly display name. Null if none was set.

  - `provider_config: BetaAWSExternalStorageConfig or BetaGCPExternalStorageConfig`

    - `BetaAWSExternalStorageConfig object`

      An Amazon S3 bucket.

      - `type: "aws"`

        default: aws

      - `account_id: string`

        12-digit ID of the AWS account that owns the bucket.

      - `bucket_name: string`

        The bucket's name, without `s3://`.

      - `region: string`

        The bucket's AWS region.

    - `BetaGCPExternalStorageConfig object`

      A Google Cloud Storage bucket.

      - `type: "gcp"`

        default: gcp

      - `bucket_name: string`

        The bucket's name, without `gs://`.

      - `project_number: string`

        Number of the Google Cloud project that holds the bucket.

      - `region: string`

        The bucket's Google Cloud region.

  - `setup_template_version: string or null`

    The version of Anthropic's setup template whose IAM role names this storage was found to use at activation. Null if no version was recorded, as for storage not yet activated or not on S3.

  - `status: BetaPendingConfigurationExternalStorageStatus or BetaAvailableExternalStorageStatus or BetaActiveExternalStorageStatus or BetaDrainingExternalStorageStatus`

    - `BetaPendingConfigurationExternalStorageStatus object`

      The storage isn't verified yet.

      - `type: "pending_configuration"`

        default: pending_configuration

    - `BetaAvailableExternalStorageStatus object`

      The storage is verified, no Workspace has it attached, and Anthropic doesn't use
      the bucket.

      - `type: "available"`

        default: available

      - `healthy: boolean`

        Whether the bucket passed its latest recorded check. It can stay `true` after the bucket stops working, so don't use it for monitoring.

      - `last_checked_at: string`

        When the bucket's latest recorded check ran, in RFC 3339.

        format: date-time

    - `BetaActiveExternalStorageStatus object`

      At least one Workspace has the storage attached.

      - `type: "active"`

        default: active

      - `healthy: boolean`

        Whether the bucket passed its latest recorded check. It can stay `true` after the bucket stops working, so don't use it for monitoring.

      - `last_checked_at: string`

        When the bucket's latest recorded check ran, in RFC 3339.

        format: date-time

    - `BetaDrainingExternalStorageStatus object`

      No Workspace has the storage attached. A Workspace can attach it again, unless
      `removal_started` is true.

      - `type: "draining"`

        default: draining

      - `healthy: boolean`

        Whether the bucket passed its latest recorded check. It can stay `true` after the bucket stops working, so don't use it for monitoring.

      - `last_checked_at: string`

        When the bucket's latest recorded check ran, in RFC 3339.

        format: date-time

      - `removal_started: boolean`

        True once a delete has started removing this storage, which can't be undone. It then can't be attached, and another delete finishes the removal.

        default: false

  - `updated_at: string`

    format: date-time

  - `user_profile_id: string or null`

    The user profile the storage is bound to, or null.

- `next_page: string or null`

  Opaque cursor for the next page, or null if no more results. Pass as `?page=` to fetch the next page.

#### Example

```bash
curl https://api.anthropic.com/v1/organizations/external_storage \
    -H 'anthropic-version: 2026-10-21' \
    -H 'anthropic-beta: efs-2026-10-01' \
    -H "Authorization: Bearer $ANTHROPIC_API_KEY"
```

##### Response (200)

```json
{
  "data": [
    {
      "id": "estrg_01SDCCSbTxrXDpWc1phhtcfK",
      "created_at": "2024-10-30T23:58:27.427722Z",
      "display_name": "display_name",
      "provider_config": {
        "account_id": "111122223333",
        "bucket_name": "acme-safety-retention",
        "region": "us-east-1",
        "type": "aws"
      },
      "setup_template_version": "2",
      "status": {
        "type": "pending_configuration"
      },
      "type": "external_storage",
      "updated_at": "2024-10-30T23:58:27.427722Z",
      "user_profile_id": "uprof_01SDCCSbTxrXDpWc1phhtcfK"
    }
  ],
  "next_page": "next_page"
}
```

#### Example (Claude Platform on AWS)

```bash
curl https://aws-external-anthropic.$AWS_REGION.api.aws/v1/organizations/external_storage \
    -H 'anthropic-version: 2026-10-21' \
    -H 'anthropic-beta: efs-2026-10-01' \
    --aws-sigv4 "aws:amz:$AWS_REGION:aws-external-anthropic" \
    --user "$AWS_ACCESS_KEY_ID:$AWS_SECRET_ACCESS_KEY" \
    -H "x-amz-security-token: $AWS_SESSION_TOKEN" \
    -H "anthropic-workspace-id: $ANTHROPIC_AWS_WORKSPACE_ID"
```

### Get External Storage

**GET** `/v1/organizations/external_storage/{external_storage_id}`

Get one External Storage in the organization.

#### Path parameters

- `external_storage_id: string`

  The External Storage ID, which starts with `estrg_`. Through Claude Platform on AWS, storage whose `provider_config.type` is `aws` has its bucket ARN as its ID instead: `arn:<partition>:s3:::<bucket_name>`, where `<partition>` is the partition of the bucket's region.

#### Headers

- `"anthropic-version": optional string`

  The version of the Claude API you want to use.

  Read more about versioning and our version history [here](https://platform.claude.com/docs/en/api/versioning?sdk=http).

- `"anthropic-beta": array of AnthropicBeta`

  This endpoint is in beta: requests must send `efs-2026-10-01` in this header.

  - `string`

  - `"computer-use-2024-10-22"`

  - `"computer-use-2025-01-24"`

  - `"output-128k-2025-02-19"`

  - `"mcp-client-2025-04-04"`

  - `"mcp-client-2025-11-20"`

  - `"dev-full-thinking-2025-05-14"`

  - `"interleaved-thinking-2025-05-14"`

  - `"code-execution-2025-05-22"`

  - `"context-1m-2025-08-07"`

  - `"context-management-2025-06-27"`

  - `"model-context-window-exceeded-2025-08-26"`

  - `"fast-mode-2026-02-01"`

  - `"output-300k-2026-03-24"`

  - `"user-profiles-2026-03-24"`

  - `"user-profiles-2026-08-18"`

  - `"user-profiles-2026-09-04"`

  - `"advisor-tool-2026-03-01"`

  - `"managed-agents-2026-04-01"`

  - `"dreaming-2026-04-21"`

  - `"thinking-token-count-2026-05-13"`

  - `"server-side-fallback-2026-06-01"`

  - `"server-side-fallback-2026-07-01"`

  - `"fallback-credit-2026-06-01"`

  - `"fallback-credit-2026-07-01"`

  - `"agent-memory-2026-07-22"`

  - `"mid-conversation-tool-changes-2026-07-01"`

  - `"compact-2026-01-12"`

  - `"computer-use-2025-11-24"`

  - `"mcp-tunnels-2026-06-22"`

  - `"structured-outputs-2025-11-13"`

  - `"task-budgets-2026-03-13"`

  - `"thinking-display-updates-2026-08-18"`

  - `"mid-conversation-output-config-2026-07-01"`

  - `"thinking-binding-controls-2026-08-01"`

  - `"mid-conversation-system-clear-at-2026-08-21"`

  - `"compact-2026-09-04"`

  - `"inline-tools-2026-09-15"`

  - `"mcp-client-2026-09-15"`

  - `"ce-plugins-2026-09-01"`

  - `"spend-limit-reads-2026-09-26"`

  - `"telemetry-destinations-2026-08-11"`

  - `"webhooks-2026-10-07"`

  - `"admin-user-sign-out-2026-10-08"`

  - `"message-threads-2026-08-12"`

  - `"analytics-usage-cost-2026-08-24"`

  - `"experimental-claude-tag-2026-10-21"`

  - `"admin-ip-allowlist-2026-10-22"`

  - `"ce-claude-code-managed-settings-2026-10-06"`

  - `"ce-connectors-2026-09-16"`

  - `"ce-project-tags-2026-10-09"`

  - `"efs-2026-10-01"`

  - `"google-managed-data-controls-2026-09-01"`

  - `"mcp-client-2026-11-21"`

  - `"platform-efs-attestation-2026-11-05"`

  - `"resumption-2026-10-08"`

  - `"thinking-display-titles-2026-12-01"`

  - `"user-profiles-billing-2026-10-01"`

#### Returns

- `BetaExternalStorage object`

  A storage bucket in the organization's own cloud account. Anthropic writes
  inference data to it from each Workspace it is attached to.

  - `type: "external_storage"`

    default: external_storage

  - `id: string`

    The External Storage ID, which starts with `estrg_`. Through Claude Platform on AWS, storage whose `provider_config.type` is `aws` has its bucket ARN as its ID instead: `arn:<partition>:s3:::<bucket_name>`, where `<partition>` is the partition of the bucket's region.

  - `created_at: string`

    format: date-time

  - `display_name: string or null`

    Human-friendly display name. Null if none was set.

  - `provider_config: BetaAWSExternalStorageConfig or BetaGCPExternalStorageConfig`

    - `BetaAWSExternalStorageConfig object`

      An Amazon S3 bucket.

      - `type: "aws"`

        default: aws

      - `account_id: string`

        12-digit ID of the AWS account that owns the bucket.

      - `bucket_name: string`

        The bucket's name, without `s3://`.

      - `region: string`

        The bucket's AWS region.

    - `BetaGCPExternalStorageConfig object`

      A Google Cloud Storage bucket.

      - `type: "gcp"`

        default: gcp

      - `bucket_name: string`

        The bucket's name, without `gs://`.

      - `project_number: string`

        Number of the Google Cloud project that holds the bucket.

      - `region: string`

        The bucket's Google Cloud region.

  - `setup_template_version: string or null`

    The version of Anthropic's setup template whose IAM role names this storage was found to use at activation. Null if no version was recorded, as for storage not yet activated or not on S3.

  - `status: BetaPendingConfigurationExternalStorageStatus or BetaAvailableExternalStorageStatus or BetaActiveExternalStorageStatus or BetaDrainingExternalStorageStatus`

    - `BetaPendingConfigurationExternalStorageStatus object`

      The storage isn't verified yet.

      - `type: "pending_configuration"`

        default: pending_configuration

    - `BetaAvailableExternalStorageStatus object`

      The storage is verified, no Workspace has it attached, and Anthropic doesn't use
      the bucket.

      - `type: "available"`

        default: available

      - `healthy: boolean`

        Whether the bucket passed its latest recorded check. It can stay `true` after the bucket stops working, so don't use it for monitoring.

      - `last_checked_at: string`

        When the bucket's latest recorded check ran, in RFC 3339.

        format: date-time

    - `BetaActiveExternalStorageStatus object`

      At least one Workspace has the storage attached.

      - `type: "active"`

        default: active

      - `healthy: boolean`

        Whether the bucket passed its latest recorded check. It can stay `true` after the bucket stops working, so don't use it for monitoring.

      - `last_checked_at: string`

        When the bucket's latest recorded check ran, in RFC 3339.

        format: date-time

    - `BetaDrainingExternalStorageStatus object`

      No Workspace has the storage attached. A Workspace can attach it again, unless
      `removal_started` is true.

      - `type: "draining"`

        default: draining

      - `healthy: boolean`

        Whether the bucket passed its latest recorded check. It can stay `true` after the bucket stops working, so don't use it for monitoring.

      - `last_checked_at: string`

        When the bucket's latest recorded check ran, in RFC 3339.

        format: date-time

      - `removal_started: boolean`

        True once a delete has started removing this storage, which can't be undone. It then can't be attached, and another delete finishes the removal.

        default: false

  - `updated_at: string`

    format: date-time

  - `user_profile_id: string or null`

    The user profile the storage is bound to, or null.

#### Errors

Any method can also return the general [HTTP errors](https://platform.claude.com/docs/en/api/errors?sdk=http).

Each code below is the value of `error.details.error_code` in the response body.

- `invalid_storage_arn` (HTTP status 400)

  On Claude Platform on AWS, the External Storage ID in the request is neither a bucket ARN nor an `estrg_` ID, or is the `estrg_` ID of AWS storage. Name AWS storage by its bucket ARN, `arn:<partition>:s3:::<bucket_name>`, which responses return as its `id`.

#### Example

```bash
curl https://api.anthropic.com/v1/organizations/external_storage/$EXTERNAL_STORAGE_ID \
    -H 'anthropic-version: 2026-10-21' \
    -H 'anthropic-beta: efs-2026-10-01' \
    -H "Authorization: Bearer $ANTHROPIC_API_KEY"
```

##### Response (200)

```json
{
  "id": "estrg_01SDCCSbTxrXDpWc1phhtcfK",
  "created_at": "2024-10-30T23:58:27.427722Z",
  "display_name": "display_name",
  "provider_config": {
    "account_id": "111122223333",
    "bucket_name": "acme-safety-retention",
    "region": "us-east-1",
    "type": "aws"
  },
  "setup_template_version": "2",
  "status": {
    "type": "pending_configuration"
  },
  "type": "external_storage",
  "updated_at": "2024-10-30T23:58:27.427722Z",
  "user_profile_id": "uprof_01SDCCSbTxrXDpWc1phhtcfK"
}
```

#### Example (Claude Platform on AWS)

```bash
curl https://aws-external-anthropic.$AWS_REGION.api.aws/v1/organizations/external_storage/$EXTERNAL_STORAGE_ID \
    -H 'anthropic-version: 2026-10-21' \
    -H 'anthropic-beta: efs-2026-10-01' \
    --aws-sigv4 "aws:amz:$AWS_REGION:aws-external-anthropic" \
    --user "$AWS_ACCESS_KEY_ID:$AWS_SECRET_ACCESS_KEY" \
    -H "x-amz-security-token: $AWS_SESSION_TOKEN" \
    -H "anthropic-workspace-id: $ANTHROPIC_AWS_WORKSPACE_ID"
```

### Update External Storage

**POST** `/v1/organizations/external_storage/{external_storage_id}`

Rename External Storage or clear its name, in any status.

#### Path parameters

- `external_storage_id: string`

  The External Storage ID, which starts with `estrg_`. Through Claude Platform on AWS, storage whose `provider_config.type` is `aws` has its bucket ARN as its ID instead: `arn:<partition>:s3:::<bucket_name>`, where `<partition>` is the partition of the bucket's region.

#### Headers

- `"anthropic-version": optional string`

  The version of the Claude API you want to use.

  Read more about versioning and our version history [here](https://platform.claude.com/docs/en/api/versioning?sdk=http).

- `"anthropic-beta": array of AnthropicBeta`

  This endpoint is in beta: requests must send `efs-2026-10-01` in this header.

  - `string`

  - `"computer-use-2024-10-22"`

  - `"computer-use-2025-01-24"`

  - `"output-128k-2025-02-19"`

  - `"mcp-client-2025-04-04"`

  - `"mcp-client-2025-11-20"`

  - `"dev-full-thinking-2025-05-14"`

  - `"interleaved-thinking-2025-05-14"`

  - `"code-execution-2025-05-22"`

  - `"context-1m-2025-08-07"`

  - `"context-management-2025-06-27"`

  - `"model-context-window-exceeded-2025-08-26"`

  - `"fast-mode-2026-02-01"`

  - `"output-300k-2026-03-24"`

  - `"user-profiles-2026-03-24"`

  - `"user-profiles-2026-08-18"`

  - `"user-profiles-2026-09-04"`

  - `"advisor-tool-2026-03-01"`

  - `"managed-agents-2026-04-01"`

  - `"dreaming-2026-04-21"`

  - `"thinking-token-count-2026-05-13"`

  - `"server-side-fallback-2026-06-01"`

  - `"server-side-fallback-2026-07-01"`

  - `"fallback-credit-2026-06-01"`

  - `"fallback-credit-2026-07-01"`

  - `"agent-memory-2026-07-22"`

  - `"mid-conversation-tool-changes-2026-07-01"`

  - `"compact-2026-01-12"`

  - `"computer-use-2025-11-24"`

  - `"mcp-tunnels-2026-06-22"`

  - `"structured-outputs-2025-11-13"`

  - `"task-budgets-2026-03-13"`

  - `"thinking-display-updates-2026-08-18"`

  - `"mid-conversation-output-config-2026-07-01"`

  - `"thinking-binding-controls-2026-08-01"`

  - `"mid-conversation-system-clear-at-2026-08-21"`

  - `"compact-2026-09-04"`

  - `"inline-tools-2026-09-15"`

  - `"mcp-client-2026-09-15"`

  - `"ce-plugins-2026-09-01"`

  - `"spend-limit-reads-2026-09-26"`

  - `"telemetry-destinations-2026-08-11"`

  - `"webhooks-2026-10-07"`

  - `"admin-user-sign-out-2026-10-08"`

  - `"message-threads-2026-08-12"`

  - `"analytics-usage-cost-2026-08-24"`

  - `"experimental-claude-tag-2026-10-21"`

  - `"admin-ip-allowlist-2026-10-22"`

  - `"ce-claude-code-managed-settings-2026-10-06"`

  - `"ce-connectors-2026-09-16"`

  - `"ce-project-tags-2026-10-09"`

  - `"efs-2026-10-01"`

  - `"google-managed-data-controls-2026-09-01"`

  - `"mcp-client-2026-11-21"`

  - `"platform-efs-attestation-2026-11-05"`

  - `"resumption-2026-10-08"`

  - `"thinking-display-titles-2026-12-01"`

  - `"user-profiles-billing-2026-10-01"`

#### Body parameters

- `display_name: string or null`

  Human-friendly display name; null clears it.

  minLength: 1, maxLength: 255

#### Returns

- `BetaExternalStorage object`

  A storage bucket in the organization's own cloud account. Anthropic writes
  inference data to it from each Workspace it is attached to.

  - `type: "external_storage"`

    default: external_storage

  - `id: string`

    The External Storage ID, which starts with `estrg_`. Through Claude Platform on AWS, storage whose `provider_config.type` is `aws` has its bucket ARN as its ID instead: `arn:<partition>:s3:::<bucket_name>`, where `<partition>` is the partition of the bucket's region.

  - `created_at: string`

    format: date-time

  - `display_name: string or null`

    Human-friendly display name. Null if none was set.

  - `provider_config: BetaAWSExternalStorageConfig or BetaGCPExternalStorageConfig`

    - `BetaAWSExternalStorageConfig object`

      An Amazon S3 bucket.

      - `type: "aws"`

        default: aws

      - `account_id: string`

        12-digit ID of the AWS account that owns the bucket.

      - `bucket_name: string`

        The bucket's name, without `s3://`.

      - `region: string`

        The bucket's AWS region.

    - `BetaGCPExternalStorageConfig object`

      A Google Cloud Storage bucket.

      - `type: "gcp"`

        default: gcp

      - `bucket_name: string`

        The bucket's name, without `gs://`.

      - `project_number: string`

        Number of the Google Cloud project that holds the bucket.

      - `region: string`

        The bucket's Google Cloud region.

  - `setup_template_version: string or null`

    The version of Anthropic's setup template whose IAM role names this storage was found to use at activation. Null if no version was recorded, as for storage not yet activated or not on S3.

  - `status: BetaPendingConfigurationExternalStorageStatus or BetaAvailableExternalStorageStatus or BetaActiveExternalStorageStatus or BetaDrainingExternalStorageStatus`

    - `BetaPendingConfigurationExternalStorageStatus object`

      The storage isn't verified yet.

      - `type: "pending_configuration"`

        default: pending_configuration

    - `BetaAvailableExternalStorageStatus object`

      The storage is verified, no Workspace has it attached, and Anthropic doesn't use
      the bucket.

      - `type: "available"`

        default: available

      - `healthy: boolean`

        Whether the bucket passed its latest recorded check. It can stay `true` after the bucket stops working, so don't use it for monitoring.

      - `last_checked_at: string`

        When the bucket's latest recorded check ran, in RFC 3339.

        format: date-time

    - `BetaActiveExternalStorageStatus object`

      At least one Workspace has the storage attached.

      - `type: "active"`

        default: active

      - `healthy: boolean`

        Whether the bucket passed its latest recorded check. It can stay `true` after the bucket stops working, so don't use it for monitoring.

      - `last_checked_at: string`

        When the bucket's latest recorded check ran, in RFC 3339.

        format: date-time

    - `BetaDrainingExternalStorageStatus object`

      No Workspace has the storage attached. A Workspace can attach it again, unless
      `removal_started` is true.

      - `type: "draining"`

        default: draining

      - `healthy: boolean`

        Whether the bucket passed its latest recorded check. It can stay `true` after the bucket stops working, so don't use it for monitoring.

      - `last_checked_at: string`

        When the bucket's latest recorded check ran, in RFC 3339.

        format: date-time

      - `removal_started: boolean`

        True once a delete has started removing this storage, which can't be undone. It then can't be attached, and another delete finishes the removal.

        default: false

  - `updated_at: string`

    format: date-time

  - `user_profile_id: string or null`

    The user profile the storage is bound to, or null.

#### Errors

Any method can also return the general [HTTP errors](https://platform.claude.com/docs/en/api/errors?sdk=http).

Each code below is the value of `error.details.error_code` in the response body.

- `invalid_storage_arn` (HTTP status 400)

  On Claude Platform on AWS, the External Storage ID in the request is neither a bucket ARN nor an `estrg_` ID, or is the `estrg_` ID of AWS storage. Name AWS storage by its bucket ARN, `arn:<partition>:s3:::<bucket_name>`, which responses return as its `id`.

- `sandbox_egress_restricted` (HTTP status 403)

  The request came from a Claude sandbox with restricted network access, which is not allowed to make this request. Send it from outside the sandbox, or from a sandbox with unrestricted network access.

#### Example

```bash
curl https://api.anthropic.com/v1/organizations/external_storage/$EXTERNAL_STORAGE_ID \
    -H 'Content-Type: application/json' \
    -H 'anthropic-version: 2026-10-21' \
    -H 'anthropic-beta: efs-2026-10-01' \
    -H "Authorization: Bearer $ANTHROPIC_API_KEY" \
    -d '{
          "display_name": "x"
        }'
```

##### Response (200)

```json
{
  "id": "estrg_01SDCCSbTxrXDpWc1phhtcfK",
  "created_at": "2024-10-30T23:58:27.427722Z",
  "display_name": "display_name",
  "provider_config": {
    "account_id": "111122223333",
    "bucket_name": "acme-safety-retention",
    "region": "us-east-1",
    "type": "aws"
  },
  "setup_template_version": "2",
  "status": {
    "type": "pending_configuration"
  },
  "type": "external_storage",
  "updated_at": "2024-10-30T23:58:27.427722Z",
  "user_profile_id": "uprof_01SDCCSbTxrXDpWc1phhtcfK"
}
```

#### Example (Claude Platform on AWS)

```bash
curl https://aws-external-anthropic.$AWS_REGION.api.aws/v1/organizations/external_storage/$EXTERNAL_STORAGE_ID \
    -H 'Content-Type: application/json' \
    -H 'anthropic-version: 2026-10-21' \
    -H 'anthropic-beta: efs-2026-10-01' \
    --aws-sigv4 "aws:amz:$AWS_REGION:aws-external-anthropic" \
    --user "$AWS_ACCESS_KEY_ID:$AWS_SECRET_ACCESS_KEY" \
    -H "x-amz-security-token: $AWS_SESSION_TOKEN" \
    -H "anthropic-workspace-id: $ANTHROPIC_AWS_WORKSPACE_ID" \
    -d '{
          "display_name": "x"
        }'
```

### Delete External Storage

**DELETE** `/v1/organizations/external_storage/{external_storage_id}`

Delete External Storage. Storage that is pending configuration, available, or active
but never attached is deleted at once, unless an Enterprise Frontier Safeguards workspace
policy lists it. Other storage gets a 400 that says what to do next. On `draining`
storage that 400 can mean this delete started a removal that can't be undone. To check,
get the storage: if `status.removal_started` is true, delete it again later to finish.

#### Path parameters

- `external_storage_id: string`

  The External Storage ID, which starts with `estrg_`. Through Claude Platform on AWS, storage whose `provider_config.type` is `aws` has its bucket ARN as its ID instead: `arn:<partition>:s3:::<bucket_name>`, where `<partition>` is the partition of the bucket's region.

#### Headers

- `"anthropic-version": optional string`

  The version of the Claude API you want to use.

  Read more about versioning and our version history [here](https://platform.claude.com/docs/en/api/versioning?sdk=http).

- `"anthropic-beta": array of AnthropicBeta`

  This endpoint is in beta: requests must send `efs-2026-10-01` in this header.

  - `string`

  - `"computer-use-2024-10-22"`

  - `"computer-use-2025-01-24"`

  - `"output-128k-2025-02-19"`

  - `"mcp-client-2025-04-04"`

  - `"mcp-client-2025-11-20"`

  - `"dev-full-thinking-2025-05-14"`

  - `"interleaved-thinking-2025-05-14"`

  - `"code-execution-2025-05-22"`

  - `"context-1m-2025-08-07"`

  - `"context-management-2025-06-27"`

  - `"model-context-window-exceeded-2025-08-26"`

  - `"fast-mode-2026-02-01"`

  - `"output-300k-2026-03-24"`

  - `"user-profiles-2026-03-24"`

  - `"user-profiles-2026-08-18"`

  - `"user-profiles-2026-09-04"`

  - `"advisor-tool-2026-03-01"`

  - `"managed-agents-2026-04-01"`

  - `"dreaming-2026-04-21"`

  - `"thinking-token-count-2026-05-13"`

  - `"server-side-fallback-2026-06-01"`

  - `"server-side-fallback-2026-07-01"`

  - `"fallback-credit-2026-06-01"`

  - `"fallback-credit-2026-07-01"`

  - `"agent-memory-2026-07-22"`

  - `"mid-conversation-tool-changes-2026-07-01"`

  - `"compact-2026-01-12"`

  - `"computer-use-2025-11-24"`

  - `"mcp-tunnels-2026-06-22"`

  - `"structured-outputs-2025-11-13"`

  - `"task-budgets-2026-03-13"`

  - `"thinking-display-updates-2026-08-18"`

  - `"mid-conversation-output-config-2026-07-01"`

  - `"thinking-binding-controls-2026-08-01"`

  - `"mid-conversation-system-clear-at-2026-08-21"`

  - `"compact-2026-09-04"`

  - `"inline-tools-2026-09-15"`

  - `"mcp-client-2026-09-15"`

  - `"ce-plugins-2026-09-01"`

  - `"spend-limit-reads-2026-09-26"`

  - `"telemetry-destinations-2026-08-11"`

  - `"webhooks-2026-10-07"`

  - `"admin-user-sign-out-2026-10-08"`

  - `"message-threads-2026-08-12"`

  - `"analytics-usage-cost-2026-08-24"`

  - `"experimental-claude-tag-2026-10-21"`

  - `"admin-ip-allowlist-2026-10-22"`

  - `"ce-claude-code-managed-settings-2026-10-06"`

  - `"ce-connectors-2026-09-16"`

  - `"ce-project-tags-2026-10-09"`

  - `"efs-2026-10-01"`

  - `"google-managed-data-controls-2026-09-01"`

  - `"mcp-client-2026-11-21"`

  - `"platform-efs-attestation-2026-11-05"`

  - `"resumption-2026-10-08"`

  - `"thinking-display-titles-2026-12-01"`

  - `"user-profiles-billing-2026-10-01"`

#### Returns

- `BetaDeletedExternalStorage object`

  - `type: "external_storage_deleted"`

    default: external_storage_deleted

  - `external_storage_id: string`

    The External Storage ID, which starts with `estrg_`. Through Claude Platform on AWS, storage whose `provider_config.type` is `aws` has its bucket ARN as its ID instead: `arn:<partition>:s3:::<bucket_name>`, where `<partition>` is the partition of the bucket's region.

  - `id: string`

    **Deprecated**: Use `external_storage_id` instead; `id` always has the same value.

    The External Storage ID, which starts with `estrg_`. Through Claude Platform on AWS, storage whose `provider_config.type` is `aws` has its bucket ARN as its ID instead: `arn:<partition>:s3:::<bucket_name>`, where `<partition>` is the partition of the bucket's region.

#### Errors

Any method can also return the general [HTTP errors](https://platform.claude.com/docs/en/api/errors?sdk=http).

Each code below is the value of `error.details.error_code` in the response body.

- `external_storage_in_use` (HTTP status 400)

  The External Storage is `active` or `draining`, so this delete didn't erase it. The message says what to do next. On `draining` storage this delete may have started a removal that can't be undone: get the storage and read `status.removal_started`.

- `external_storage_in_workspace_policy` (HTTP status 400)

  The External Storage can't be deleted while an Enterprise Frontier Safeguards workspace policy lists it as allowed storage.

- `invalid_storage_arn` (HTTP status 400)

  On Claude Platform on AWS, the External Storage ID in the request is neither a bucket ARN nor an `estrg_` ID, or is the `estrg_` ID of AWS storage. Name AWS storage by its bucket ARN, `arn:<partition>:s3:::<bucket_name>`, which responses return as its `id`.

- `sandbox_egress_restricted` (HTTP status 403)

  The request came from a Claude sandbox with restricted network access, which is not allowed to make this request. Send it from outside the sandbox, or from a sandbox with unrestricted network access.

#### Example

```bash
curl https://api.anthropic.com/v1/organizations/external_storage/$EXTERNAL_STORAGE_ID \
    -X DELETE \
    -H 'anthropic-version: 2026-10-21' \
    -H 'anthropic-beta: efs-2026-10-01' \
    -H "Authorization: Bearer $ANTHROPIC_API_KEY"
```

##### Response (200)

```json
{
  "id": "estrg_01SDCCSbTxrXDpWc1phhtcfK",
  "external_storage_id": "estrg_01SDCCSbTxrXDpWc1phhtcfK",
  "type": "external_storage_deleted"
}
```

#### Example (Claude Platform on AWS)

```bash
curl https://aws-external-anthropic.$AWS_REGION.api.aws/v1/organizations/external_storage/$EXTERNAL_STORAGE_ID \
    -X DELETE \
    -H 'anthropic-version: 2026-10-21' \
    -H 'anthropic-beta: efs-2026-10-01' \
    --aws-sigv4 "aws:amz:$AWS_REGION:aws-external-anthropic" \
    --user "$AWS_ACCESS_KEY_ID:$AWS_SECRET_ACCESS_KEY" \
    -H "x-amz-security-token: $AWS_SESSION_TOKEN" \
    -H "anthropic-workspace-id: $ANTHROPIC_AWS_WORKSPACE_ID"
```

### Activate External Storage

**POST** `/v1/organizations/external_storage/{external_storage_id}/activate`

Verify pending External Storage and make it available. Storage that is
already available, active or draining comes back unchanged, without any
check.

#### Path parameters

- `external_storage_id: string`

  The External Storage ID, which starts with `estrg_`. Through Claude Platform on AWS, storage whose `provider_config.type` is `aws` has its bucket ARN as its ID instead: `arn:<partition>:s3:::<bucket_name>`, where `<partition>` is the partition of the bucket's region.

#### Headers

- `"anthropic-version": optional string`

  The version of the Claude API you want to use.

  Read more about versioning and our version history [here](https://platform.claude.com/docs/en/api/versioning?sdk=http).

- `"anthropic-beta": array of AnthropicBeta`

  This endpoint is in beta: requests must send `efs-2026-10-01` in this header.

  - `string`

  - `"computer-use-2024-10-22"`

  - `"computer-use-2025-01-24"`

  - `"output-128k-2025-02-19"`

  - `"mcp-client-2025-04-04"`

  - `"mcp-client-2025-11-20"`

  - `"dev-full-thinking-2025-05-14"`

  - `"interleaved-thinking-2025-05-14"`

  - `"code-execution-2025-05-22"`

  - `"context-1m-2025-08-07"`

  - `"context-management-2025-06-27"`

  - `"model-context-window-exceeded-2025-08-26"`

  - `"fast-mode-2026-02-01"`

  - `"output-300k-2026-03-24"`

  - `"user-profiles-2026-03-24"`

  - `"user-profiles-2026-08-18"`

  - `"user-profiles-2026-09-04"`

  - `"advisor-tool-2026-03-01"`

  - `"managed-agents-2026-04-01"`

  - `"dreaming-2026-04-21"`

  - `"thinking-token-count-2026-05-13"`

  - `"server-side-fallback-2026-06-01"`

  - `"server-side-fallback-2026-07-01"`

  - `"fallback-credit-2026-06-01"`

  - `"fallback-credit-2026-07-01"`

  - `"agent-memory-2026-07-22"`

  - `"mid-conversation-tool-changes-2026-07-01"`

  - `"compact-2026-01-12"`

  - `"computer-use-2025-11-24"`

  - `"mcp-tunnels-2026-06-22"`

  - `"structured-outputs-2025-11-13"`

  - `"task-budgets-2026-03-13"`

  - `"thinking-display-updates-2026-08-18"`

  - `"mid-conversation-output-config-2026-07-01"`

  - `"thinking-binding-controls-2026-08-01"`

  - `"mid-conversation-system-clear-at-2026-08-21"`

  - `"compact-2026-09-04"`

  - `"inline-tools-2026-09-15"`

  - `"mcp-client-2026-09-15"`

  - `"ce-plugins-2026-09-01"`

  - `"spend-limit-reads-2026-09-26"`

  - `"telemetry-destinations-2026-08-11"`

  - `"webhooks-2026-10-07"`

  - `"admin-user-sign-out-2026-10-08"`

  - `"message-threads-2026-08-12"`

  - `"analytics-usage-cost-2026-08-24"`

  - `"experimental-claude-tag-2026-10-21"`

  - `"admin-ip-allowlist-2026-10-22"`

  - `"ce-claude-code-managed-settings-2026-10-06"`

  - `"ce-connectors-2026-09-16"`

  - `"ce-project-tags-2026-10-09"`

  - `"efs-2026-10-01"`

  - `"google-managed-data-controls-2026-09-01"`

  - `"mcp-client-2026-11-21"`

  - `"platform-efs-attestation-2026-11-05"`

  - `"resumption-2026-10-08"`

  - `"thinking-display-titles-2026-12-01"`

  - `"user-profiles-billing-2026-10-01"`

#### Returns

- `BetaExternalStorage object`

  A storage bucket in the organization's own cloud account. Anthropic writes
  inference data to it from each Workspace it is attached to.

  - `type: "external_storage"`

    default: external_storage

  - `id: string`

    The External Storage ID, which starts with `estrg_`. Through Claude Platform on AWS, storage whose `provider_config.type` is `aws` has its bucket ARN as its ID instead: `arn:<partition>:s3:::<bucket_name>`, where `<partition>` is the partition of the bucket's region.

  - `created_at: string`

    format: date-time

  - `display_name: string or null`

    Human-friendly display name. Null if none was set.

  - `provider_config: BetaAWSExternalStorageConfig or BetaGCPExternalStorageConfig`

    - `BetaAWSExternalStorageConfig object`

      An Amazon S3 bucket.

      - `type: "aws"`

        default: aws

      - `account_id: string`

        12-digit ID of the AWS account that owns the bucket.

      - `bucket_name: string`

        The bucket's name, without `s3://`.

      - `region: string`

        The bucket's AWS region.

    - `BetaGCPExternalStorageConfig object`

      A Google Cloud Storage bucket.

      - `type: "gcp"`

        default: gcp

      - `bucket_name: string`

        The bucket's name, without `gs://`.

      - `project_number: string`

        Number of the Google Cloud project that holds the bucket.

      - `region: string`

        The bucket's Google Cloud region.

  - `setup_template_version: string or null`

    The version of Anthropic's setup template whose IAM role names this storage was found to use at activation. Null if no version was recorded, as for storage not yet activated or not on S3.

  - `status: BetaPendingConfigurationExternalStorageStatus or BetaAvailableExternalStorageStatus or BetaActiveExternalStorageStatus or BetaDrainingExternalStorageStatus`

    - `BetaPendingConfigurationExternalStorageStatus object`

      The storage isn't verified yet.

      - `type: "pending_configuration"`

        default: pending_configuration

    - `BetaAvailableExternalStorageStatus object`

      The storage is verified, no Workspace has it attached, and Anthropic doesn't use
      the bucket.

      - `type: "available"`

        default: available

      - `healthy: boolean`

        Whether the bucket passed its latest recorded check. It can stay `true` after the bucket stops working, so don't use it for monitoring.

      - `last_checked_at: string`

        When the bucket's latest recorded check ran, in RFC 3339.

        format: date-time

    - `BetaActiveExternalStorageStatus object`

      At least one Workspace has the storage attached.

      - `type: "active"`

        default: active

      - `healthy: boolean`

        Whether the bucket passed its latest recorded check. It can stay `true` after the bucket stops working, so don't use it for monitoring.

      - `last_checked_at: string`

        When the bucket's latest recorded check ran, in RFC 3339.

        format: date-time

    - `BetaDrainingExternalStorageStatus object`

      No Workspace has the storage attached. A Workspace can attach it again, unless
      `removal_started` is true.

      - `type: "draining"`

        default: draining

      - `healthy: boolean`

        Whether the bucket passed its latest recorded check. It can stay `true` after the bucket stops working, so don't use it for monitoring.

      - `last_checked_at: string`

        When the bucket's latest recorded check ran, in RFC 3339.

        format: date-time

      - `removal_started: boolean`

        True once a delete has started removing this storage, which can't be undone. It then can't be attached, and another delete finishes the removal.

        default: false

  - `updated_at: string`

    format: date-time

  - `user_profile_id: string or null`

    The user profile the storage is bound to, or null.

#### Errors

Any method can also return the general [HTTP errors](https://platform.claude.com/docs/en/api/errors?sdk=http).

Each code below is the value of `error.details.error_code` in the response body.

- `grant_required` (HTTP status 400)

  Anthropic has not approved External Storage for the organization, for the Workspace or, for storage bound to a user profile, for that user profile. Contact your Anthropic account team.

- `invalid_storage_arn` (HTTP status 400)

  On Claude Platform on AWS, the External Storage ID in the request is neither a bucket ARN nor an `estrg_` ID, or is the `estrg_` ID of AWS storage. Name AWS storage by its bucket ARN, `arn:<partition>:s3:::<bucket_name>`, which responses return as its `id`.

- `organization_not_eligible` (HTTP status 400)

  The feature isn't offered to this organization. The error's `message` names the kind of organization or, when it names none, says to contact your Anthropic account team.

- `provider_not_allowed` (HTTP status 400)

  The request can't use External Storage on this cloud provider. The error's message says why.

- `storage_verification_failed` (HTTP status 400)

  The External Storage failed verification, so the request changed nothing. `failed_checks` lists what to fix.

- `user_profile_not_found` (HTTP status 400)

  The request depends on a user profile that does not exist in the organization or is no longer active. The request either names this user profile by ID, or names a resource, such as an External Key, that is bound to it.

- `sandbox_egress_restricted` (HTTP status 403)

  The request came from a Claude sandbox with restricted network access, which is not allowed to make this request. Send it from outside the sandbox, or from a sandbox with unrestricted network access.

- `authorization_check_unavailable` (HTTP status 503)

  One of the organization's approvals from Anthropic could not be read right now, so nothing was done. Retry, after the `Retry-After` delay if the response gives one.

#### Example

```bash
curl https://api.anthropic.com/v1/organizations/external_storage/$EXTERNAL_STORAGE_ID/activate \
    -X POST \
    -H 'Content-Length: 0' \
    -H 'anthropic-version: 2026-10-21' \
    -H 'anthropic-beta: efs-2026-10-01' \
    -H "Authorization: Bearer $ANTHROPIC_API_KEY"
```

##### Response (200)

```json
{
  "id": "estrg_01SDCCSbTxrXDpWc1phhtcfK",
  "created_at": "2024-10-30T23:58:27.427722Z",
  "display_name": "display_name",
  "provider_config": {
    "account_id": "111122223333",
    "bucket_name": "acme-safety-retention",
    "region": "us-east-1",
    "type": "aws"
  },
  "setup_template_version": "2",
  "status": {
    "type": "pending_configuration"
  },
  "type": "external_storage",
  "updated_at": "2024-10-30T23:58:27.427722Z",
  "user_profile_id": "uprof_01SDCCSbTxrXDpWc1phhtcfK"
}
```

#### Example (Claude Platform on AWS)

```bash
curl https://aws-external-anthropic.$AWS_REGION.api.aws/v1/organizations/external_storage/$EXTERNAL_STORAGE_ID/activate \
    -X POST \
    -H 'anthropic-version: 2026-10-21' \
    -H 'anthropic-beta: efs-2026-10-01' \
    --aws-sigv4 "aws:amz:$AWS_REGION:aws-external-anthropic" \
    --user "$AWS_ACCESS_KEY_ID:$AWS_SECRET_ACCESS_KEY" \
    -H "x-amz-security-token: $AWS_SESSION_TOKEN" \
    -H "anthropic-workspace-id: $ANTHROPIC_AWS_WORKSPACE_ID"
```

## Beta › Organization › Providers › Google › Projects › Data Controls

### Get Google-Managed Project Data Controls

**GET** `/v1/organizations/providers/google/projects/{project_number}/data_controls`

Get a Google Cloud project's encryption keys and storage buckets for Claude on Google Cloud's Agent Platform, with each region's status.

Your organization must have proved that it owns the project.

#### Path parameters

- `project_number: string`

  The Google Cloud project's number, such as `123456789012`, not its project ID.

#### Headers

- `"anthropic-version": optional string`

  The version of the Claude API you want to use.

  Read more about versioning and our version history [here](https://platform.claude.com/docs/en/api/versioning?sdk=http).

- `"anthropic-beta": array of AnthropicBeta`

  This endpoint is in beta: requests must send `google-managed-data-controls-2026-09-01` in this header.

  - `string`

  - `"computer-use-2024-10-22"`

  - `"computer-use-2025-01-24"`

  - `"output-128k-2025-02-19"`

  - `"mcp-client-2025-04-04"`

  - `"mcp-client-2025-11-20"`

  - `"dev-full-thinking-2025-05-14"`

  - `"interleaved-thinking-2025-05-14"`

  - `"code-execution-2025-05-22"`

  - `"context-1m-2025-08-07"`

  - `"context-management-2025-06-27"`

  - `"model-context-window-exceeded-2025-08-26"`

  - `"fast-mode-2026-02-01"`

  - `"output-300k-2026-03-24"`

  - `"user-profiles-2026-03-24"`

  - `"user-profiles-2026-08-18"`

  - `"user-profiles-2026-09-04"`

  - `"advisor-tool-2026-03-01"`

  - `"managed-agents-2026-04-01"`

  - `"dreaming-2026-04-21"`

  - `"thinking-token-count-2026-05-13"`

  - `"server-side-fallback-2026-06-01"`

  - `"server-side-fallback-2026-07-01"`

  - `"fallback-credit-2026-06-01"`

  - `"fallback-credit-2026-07-01"`

  - `"agent-memory-2026-07-22"`

  - `"mid-conversation-tool-changes-2026-07-01"`

  - `"compact-2026-01-12"`

  - `"computer-use-2025-11-24"`

  - `"mcp-tunnels-2026-06-22"`

  - `"structured-outputs-2025-11-13"`

  - `"task-budgets-2026-03-13"`

  - `"thinking-display-updates-2026-08-18"`

  - `"mid-conversation-output-config-2026-07-01"`

  - `"thinking-binding-controls-2026-08-01"`

  - `"mid-conversation-system-clear-at-2026-08-21"`

  - `"compact-2026-09-04"`

  - `"inline-tools-2026-09-15"`

  - `"mcp-client-2026-09-15"`

  - `"ce-plugins-2026-09-01"`

  - `"spend-limit-reads-2026-09-26"`

  - `"telemetry-destinations-2026-08-11"`

  - `"webhooks-2026-10-07"`

  - `"admin-user-sign-out-2026-10-08"`

  - `"message-threads-2026-08-12"`

  - `"analytics-usage-cost-2026-08-24"`

  - `"experimental-claude-tag-2026-10-21"`

  - `"admin-ip-allowlist-2026-10-22"`

  - `"ce-claude-code-managed-settings-2026-10-06"`

  - `"ce-connectors-2026-09-16"`

  - `"ce-project-tags-2026-10-09"`

  - `"efs-2026-10-01"`

  - `"google-managed-data-controls-2026-09-01"`

  - `"mcp-client-2026-11-21"`

  - `"platform-efs-attestation-2026-11-05"`

  - `"resumption-2026-10-08"`

  - `"thinking-display-titles-2026-12-01"`

  - `"user-profiles-billing-2026-10-01"`

#### Returns

- `BetaGoogleManagedProjectDataControls object`

  A Google Cloud project's encryption key and storage bucket settings for Claude on Google Cloud's Agent Platform. Your organization has one of these objects for each Google Cloud project that it has proved it owns. You can read and update it, but not create or delete it. Keys and buckets are set for each region. A request's region depends on the Google endpoint it is sent to: `us` is the US multi-region endpoint and the regional endpoint of every location whose name starts with `us-`, `eu` is the EU multi-region endpoint and the regional endpoint of every location whose name starts with `europe-`, `sg` is the `asia-southeast1` regional endpoint, and `global` is the global endpoint, wherever Google serves the request. Anthropic may add regions.

  - `type: "google_managed_project_data_controls"`

    Object type. Always `google_managed_project_data_controls`.

    default: google_managed_project_data_controls

  - `cmek: BetaGoogleManagedProjectCMEKControl`

    The customer-managed encryption key control: the key in your Google Cloud KMS that is set for each region. It covers the project's requests that name no user profile, or a user profile that has no key of its own for the project.

    - `BetaGoogleManagedProjectCMEKDisabled object`

      The control is off and has no keys.

      - `type: "disabled"`

        default: disabled

      - `retired_keys: array of BetaGoogleManagedProjectRetiredKey`

        Keys that a region has retired, earliest `expires_at` first.

        - `expires_at: string`

          When this entry is removed, in RFC 3339 format.

          format: date-time

        - `external_key_id: string`

          The ID of the retired External Key (`ekey_...`).

        - `region: string`

          The code of the region that retired the key.

    - `BetaGoogleManagedProjectCMEKEnabled object`

      The control is on and has a key for at least one region.

      - `type: "enabled"`

        default: enabled

      - `external_key_ids: map[string]`

        The ID of the External Key configured for each region (`ekey_...`), keyed by region code. A region with no key is left out.

      - `retired_keys: array of BetaGoogleManagedProjectRetiredKey`

        Keys that a region has retired, earliest `expires_at` first.

        - `expires_at: string`

          When this entry is removed, in RFC 3339 format.

          format: date-time

        - `external_key_id: string`

          The ID of the retired External Key (`ekey_...`).

        - `region: string`

          The code of the region that retired the key.

      - `status: map[BetaGoogleManagedProjectCMEKRegionStatus]`

        Each region's status for the control, keyed by region code. A region that your organization is not offered may have no entry, and Anthropic may add regions.

        - `BetaGoogleManagedProjectCMEKRegionNotConfigured object`

          No key is set for this region.

          - `type: "not_configured"`

            default: not_configured

          - `effective_external_key_id: string or null`

            The ID of the External Key that the region applies now (`ekey_...`). While a replacement key is `pending` or `failed`, this is the previous key. `null` when the region applies no key.

        - `BetaGoogleManagedProjectCMEKRegionPending object`

          The region is validating the configured key, or the key has passed validation and the region has not started to apply it.

          - `type: "pending"`

            default: pending

          - `effective_external_key_id: string or null`

            The ID of the External Key that the region applies now (`ekey_...`). While a replacement key is `pending` or `failed`, this is the previous key. `null` when the region applies no key.

          - `error: string or null`

            Why the latest validation attempt failed. `null` when no attempt has failed.

        - `BetaGoogleManagedProjectCMEKRegionActive object`

          The configured key passed validation, and the region applies it.

          - `type: "active"`

            default: active

          - `effective_external_key_id: string or null`

            The ID of the External Key that the region applies now (`ekey_...`). While a replacement key is `pending` or `failed`, this is the previous key. `null` when the region applies no key.

          - `error: string or null`

            Why Google Cloud KMS refused the region's latest use of the key. `null` when the region has no refusal to report. A `null` does not mean that the key works.

          - `last_checked_at: string or null`

            When the region last got a successful answer from Google Cloud KMS for the key, in RFC 3339 format. `null` when it has none to report.

            format: date-time

          - `validated_at: string`

            When the status last became `active`, in RFC 3339 format.

            format: date-time

        - `BetaGoogleManagedProjectCMEKRegionFailed object`

          The region stopped retrying validation before the configured key passed. To restart validation, send the region a key again. It can be the same key.

          - `type: "failed"`

            default: failed

          - `effective_external_key_id: string or null`

            The ID of the External Key that the region applies now (`ekey_...`). While a replacement key is `pending` or `failed`, this is the previous key. `null` when the region applies no key.

          - `error: string`

            Why the region cannot use the configured key.

        - `BetaGoogleManagedProjectCMEKRegionSuspended object`

          Anthropic has withdrawn or paused its approval of customer-managed keys for this project, so the region does not apply the control.

          - `type: "suspended"`

            default: suspended

          - `effective_external_key_id: string or null`

            The ID of the External Key that the region applies now (`ekey_...`). While a replacement key is `pending` or `failed`, this is the previous key. `null` when the region applies no key.

  - `project_number: string`

    The number of the Google Cloud project that these controls belong to, in decimal.

  - `storage: BetaGoogleManagedProjectStorageControl`

    The customer-owned storage control: your Cloud Storage bucket that is set for each region. It covers the project's requests that name no user profile, or a user profile that has no bucket of its own for the project.

    - `BetaGoogleManagedProjectStorageDisabled object`

      The control is off and has no buckets.

      - `type: "disabled"`

        default: disabled

      - `retired_buckets: array of BetaGoogleManagedProjectRetiredBucket`

        Buckets that a region has retired, earliest `expires_at` first.

        - `bucket_name: string`

          The bucket's Cloud Storage name.

        - `expires_at: string`

          When this entry is removed, in RFC 3339 format.

          format: date-time

        - `project_number: string`

          The number of the Google Cloud project that holds the bucket, in decimal.

        - `region: string`

          The code of the region that retired the bucket.

    - `BetaGoogleManagedProjectStorageEnabled object`

      The control is on and has a bucket for at least one region.

      - `type: "enabled"`

        default: enabled

      - `buckets: map[BetaGoogleManagedProjectStorageBucket]`

        The bucket configured for each region, keyed by region code. A region with no bucket is left out.

        - `bucket_name: string`

          The bucket's Cloud Storage name.

        - `kms_key_name: string or null`

          The resource name of the Cloud KMS key that the bucket encrypts objects under by default. `null` until the region has confirmed the bucket, and when the bucket has no default key.

        - `location: string or null`

          The bucket's location, as Cloud Storage reports it. `null` until the region has confirmed the bucket.

        - `project_id: string or null`

          The ID of the project that holds the bucket. `null` until the region has confirmed the bucket.

        - `project_number: string`

          The number of the Google Cloud project that holds the bucket, in decimal.

      - `retired_buckets: array of BetaGoogleManagedProjectRetiredBucket`

        Buckets that a region has retired, earliest `expires_at` first.

        - `bucket_name: string`

          The bucket's Cloud Storage name.

        - `expires_at: string`

          When this entry is removed, in RFC 3339 format.

          format: date-time

        - `project_number: string`

          The number of the Google Cloud project that holds the bucket, in decimal.

        - `region: string`

          The code of the region that retired the bucket.

      - `status: map[BetaGoogleManagedProjectStorageRegionStatus]`

        Each region's status for the control, keyed by region code. A region that your organization is not offered may have no entry, and Anthropic may add regions.

        - `BetaGoogleManagedProjectStorageRegionNotConfigured object`

          No bucket is set for this region.

          - `type: "not_configured"`

            default: not_configured

          - `effective_bucket: BetaGoogleManagedProjectEffectiveBucket or null`

            The bucket that the region applies now. While a replacement bucket is `pending` or `failed`, this is the previous bucket. `null` when the region applies no bucket.

            - `bucket_name: string`

              The bucket's Cloud Storage name.

            - `project_number: string`

              The number of the Google Cloud project that holds the bucket, in decimal.

        - `BetaGoogleManagedProjectStorageRegionPending object`

          The region is verifying the configured bucket.

          - `type: "pending"`

            default: pending

          - `effective_bucket: BetaGoogleManagedProjectEffectiveBucket or null`

            The bucket that the region applies now. While a replacement bucket is `pending` or `failed`, this is the previous bucket. `null` when the region applies no bucket.

          - `failed_checks: array of BetaGoogleManagedProjectStorageFailedCheck`

            The checks that the latest reported verification attempt failed. Empty when none has failed.

            - `check: "bucket_settings" or "deletion_policy" or "encryption" or 8 more`

              Which check failed, such as `label_mismatch` or `grant_mismatch`. Anthropic may add values.

              - `"bucket_settings"`

              - `"deletion_policy"`

              - `"encryption"`

              - `"grant_mismatch"`

              - `"kms_key_refused"`

              - `"label_mismatch"`

              - `"lifecycle_rules"`

              - `"location_mismatch"`

              - `"probe_failed"`

              - `"project_not_verified"`

              - `"versioning"`

            - `message: string`

              What failed and, where you can fix it, what to change.

            - `role: "ingest" or "maintenance" or "media_erasure" or 2 more or null`

              On a check about one of the accounts that Anthropic uses to reach the bucket, that account's kind of access, such as `ingest`. `null` on any other check. Anthropic may add values.

              - `"ingest"`

              - `"maintenance"`

              - `"media_erasure"`

              - `"read"`

              - `"verify"`

        - `BetaGoogleManagedProjectStorageRegionActive object`

          The configured bucket passed verification, and the region applies it.

          - `type: "active"`

            default: active

          - `effective_bucket: BetaGoogleManagedProjectEffectiveBucket or null`

            The bucket that the region applies now. While a replacement bucket is `pending` or `failed`, this is the previous bucket. `null` when the region applies no bucket.

          - `failed_checks: array of BetaGoogleManagedProjectStorageFailedCheck`

            The checks that the latest reported daily verification failed. Empty when it passed.

            - `check: "bucket_settings" or "deletion_policy" or "encryption" or 8 more`

              Which check failed, such as `label_mismatch` or `grant_mismatch`. Anthropic may add values.

            - `message: string`

              What failed and, where you can fix it, what to change.

            - `role: "ingest" or "maintenance" or "media_erasure" or 2 more or null`

              On a check about one of the accounts that Anthropic uses to reach the bucket, that account's kind of access, such as `ingest`. `null` on any other check. Anthropic may add values.

          - `validated_at: string`

            When the status last became `active`, in RFC 3339 format.

            format: date-time

        - `BetaGoogleManagedProjectStorageRegionFailed object`

          The region stopped retrying verification before the configured bucket passed. To restart verification, send the region a bucket again. It can be the same bucket.

          - `type: "failed"`

            default: failed

          - `effective_bucket: BetaGoogleManagedProjectEffectiveBucket or null`

            The bucket that the region applies now. While a replacement bucket is `pending` or `failed`, this is the previous bucket. `null` when the region applies no bucket.

          - `failed_checks: array of BetaGoogleManagedProjectStorageFailedCheck`

            The checks that the last reported verification attempt failed.

            - `check: "bucket_settings" or "deletion_policy" or "encryption" or 8 more`

              Which check failed, such as `label_mismatch` or `grant_mismatch`. Anthropic may add values.

            - `message: string`

              What failed and, where you can fix it, what to change.

            - `role: "ingest" or "maintenance" or "media_erasure" or 2 more or null`

              On a check about one of the accounts that Anthropic uses to reach the bucket, that account's kind of access, such as `ingest`. `null` on any other check. Anthropic may add values.

        - `BetaGoogleManagedProjectStorageRegionSuspended object`

          Anthropic has withdrawn or paused its approval of customer-owned storage for this project, so the region does not apply the control.

          - `type: "suspended"`

            default: suspended

          - `effective_bucket: BetaGoogleManagedProjectEffectiveBucket or null`

            The bucket that the region applies now. While a replacement bucket is `pending` or `failed`, this is the previous bucket. `null` when the region applies no bucket.

  - `updated_at: string`

    When an update last changed a control, or a region's status last changed, in RFC 3339 format. A region that starts or stops reading `suspended`, a change to `last_checked_at` alone, and the removal of a retired entry do not count.

    format: date-time

#### Example

```bash
curl https://api.anthropic.com/v1/organizations/providers/google/projects/$PROJECT_NUMBER/data_controls \
    -H 'anthropic-version: 2026-10-21' \
    -H 'anthropic-beta: google-managed-data-controls-2026-09-01' \
    -H "Authorization: Bearer $ANTHROPIC_API_KEY"
```

##### Response (200)

```json
{
  "cmek": {
    "retired_keys": [
      {
        "expires_at": "2019-12-27T18:11:19.117Z",
        "external_key_id": "ekey_01SDCCSbTxrXDpWc1phhtcfK",
        "region": "us"
      }
    ],
    "type": "disabled"
  },
  "project_number": "123456789012",
  "storage": {
    "retired_buckets": [
      {
        "bucket_name": "bucket_name",
        "expires_at": "2019-12-27T18:11:19.117Z",
        "project_number": "project_number",
        "region": "us"
      }
    ],
    "type": "disabled"
  },
  "type": "google_managed_project_data_controls",
  "updated_at": "2019-12-27T18:11:19.117Z"
}
```

### Update Google-Managed Project Data Controls

**POST** `/v1/organizations/providers/google/projects/{project_number}/data_controls`

Turn a control on or off, or change the key or bucket set for a region. Controls and regions that you leave out stay as they are.

Your organization must have proved that it owns the project. Only one organization at a time can have controls turned on for a project.

**Requires a credential that identifies a user or a service account**: an OAuth access token with the `org:admin` scope, or an organization-scoped API key that belongs to a user or service account whose organization role can update these controls. The `admin`, `owner` and `primary_owner` roles can. An Admin API key gets a `403` error.

#### Path parameters

- `project_number: string`

  The Google Cloud project's number, such as `123456789012`, not its project ID.

#### Headers

- `"anthropic-version": optional string`

  The version of the Claude API you want to use.

  Read more about versioning and our version history [here](https://platform.claude.com/docs/en/api/versioning?sdk=http).

- `"anthropic-beta": array of AnthropicBeta`

  This endpoint is in beta: requests must send `google-managed-data-controls-2026-09-01` in this header.

  - `string`

  - `"computer-use-2024-10-22"`

  - `"computer-use-2025-01-24"`

  - `"output-128k-2025-02-19"`

  - `"mcp-client-2025-04-04"`

  - `"mcp-client-2025-11-20"`

  - `"dev-full-thinking-2025-05-14"`

  - `"interleaved-thinking-2025-05-14"`

  - `"code-execution-2025-05-22"`

  - `"context-1m-2025-08-07"`

  - `"context-management-2025-06-27"`

  - `"model-context-window-exceeded-2025-08-26"`

  - `"fast-mode-2026-02-01"`

  - `"output-300k-2026-03-24"`

  - `"user-profiles-2026-03-24"`

  - `"user-profiles-2026-08-18"`

  - `"user-profiles-2026-09-04"`

  - `"advisor-tool-2026-03-01"`

  - `"managed-agents-2026-04-01"`

  - `"dreaming-2026-04-21"`

  - `"thinking-token-count-2026-05-13"`

  - `"server-side-fallback-2026-06-01"`

  - `"server-side-fallback-2026-07-01"`

  - `"fallback-credit-2026-06-01"`

  - `"fallback-credit-2026-07-01"`

  - `"agent-memory-2026-07-22"`

  - `"mid-conversation-tool-changes-2026-07-01"`

  - `"compact-2026-01-12"`

  - `"computer-use-2025-11-24"`

  - `"mcp-tunnels-2026-06-22"`

  - `"structured-outputs-2025-11-13"`

  - `"task-budgets-2026-03-13"`

  - `"thinking-display-updates-2026-08-18"`

  - `"mid-conversation-output-config-2026-07-01"`

  - `"thinking-binding-controls-2026-08-01"`

  - `"mid-conversation-system-clear-at-2026-08-21"`

  - `"compact-2026-09-04"`

  - `"inline-tools-2026-09-15"`

  - `"mcp-client-2026-09-15"`

  - `"ce-plugins-2026-09-01"`

  - `"spend-limit-reads-2026-09-26"`

  - `"telemetry-destinations-2026-08-11"`

  - `"webhooks-2026-10-07"`

  - `"admin-user-sign-out-2026-10-08"`

  - `"message-threads-2026-08-12"`

  - `"analytics-usage-cost-2026-08-24"`

  - `"experimental-claude-tag-2026-10-21"`

  - `"admin-ip-allowlist-2026-10-22"`

  - `"ce-claude-code-managed-settings-2026-10-06"`

  - `"ce-connectors-2026-09-16"`

  - `"ce-project-tags-2026-10-09"`

  - `"efs-2026-10-01"`

  - `"google-managed-data-controls-2026-09-01"`

  - `"mcp-client-2026-11-21"`

  - `"platform-efs-attestation-2026-11-05"`

  - `"resumption-2026-10-08"`

  - `"thinking-display-titles-2026-12-01"`

  - `"user-profiles-billing-2026-10-01"`

#### Body parameters

- `cmek: optional BetaGoogleManagedProjectCMEKControlParams`

  The customer-managed encryption key control. Leave it out to keep the control as it is. Send `cmek`, `storage`, or both.

  - `BetaGoogleManagedProjectCMEKDisabledParams object`

    Turns the control off and removes every region's key.

    - `type: "disabled"`

  - `BetaGoogleManagedProjectCMEKEnabledParams object`

    Turns the control on, or changes its keys while it is on.

    - `type: "enabled"`

    - `external_key_ids: optional map[string]`

      The External Key to use in each region, keyed by region code, such as `us` or `eu`. An External Key ID (`ekey_...`) sets that region's key, `null` removes it, and a region you leave out keeps its key. While the control is on, at least one region must have a key.

- `storage: optional BetaGoogleManagedProjectStorageControlParams`

  The customer-owned storage control. Leave it out to keep the control as it is. Send `cmek`, `storage`, or both.

  - `BetaGoogleManagedProjectStorageDisabledParams object`

    Turns the control off and removes every region's bucket.

    - `type: "disabled"`

  - `BetaGoogleManagedProjectStorageEnabledParams object`

    Turns the control on, or changes its buckets while it is on.

    - `type: "enabled"`

    - `buckets: optional map[BetaGoogleManagedProjectBucketReference]`

      The bucket to use in each region, keyed by region code, such as `us` or `eu`. An object with `project_number` and `bucket_name` sets that region's bucket, `null` removes it, and a region you leave out keeps its bucket. A bucket can serve only one region. While the control is on, at least one region must have a bucket.

      - `bucket_name: string`

        The bucket's Cloud Storage name.

      - `project_number: string`

        The number of the Google Cloud project that holds the bucket, in decimal.

#### Returns

- `BetaGoogleManagedProjectDataControls object`

  A Google Cloud project's encryption key and storage bucket settings for Claude on Google Cloud's Agent Platform. Your organization has one of these objects for each Google Cloud project that it has proved it owns. You can read and update it, but not create or delete it. Keys and buckets are set for each region. A request's region depends on the Google endpoint it is sent to: `us` is the US multi-region endpoint and the regional endpoint of every location whose name starts with `us-`, `eu` is the EU multi-region endpoint and the regional endpoint of every location whose name starts with `europe-`, `sg` is the `asia-southeast1` regional endpoint, and `global` is the global endpoint, wherever Google serves the request. Anthropic may add regions.

  - `type: "google_managed_project_data_controls"`

    Object type. Always `google_managed_project_data_controls`.

    default: google_managed_project_data_controls

  - `cmek: BetaGoogleManagedProjectCMEKControl`

    The customer-managed encryption key control: the key in your Google Cloud KMS that is set for each region. It covers the project's requests that name no user profile, or a user profile that has no key of its own for the project.

    - `BetaGoogleManagedProjectCMEKDisabled object`

      The control is off and has no keys.

      - `type: "disabled"`

        default: disabled

      - `retired_keys: array of BetaGoogleManagedProjectRetiredKey`

        Keys that a region has retired, earliest `expires_at` first.

        - `expires_at: string`

          When this entry is removed, in RFC 3339 format.

          format: date-time

        - `external_key_id: string`

          The ID of the retired External Key (`ekey_...`).

        - `region: string`

          The code of the region that retired the key.

    - `BetaGoogleManagedProjectCMEKEnabled object`

      The control is on and has a key for at least one region.

      - `type: "enabled"`

        default: enabled

      - `external_key_ids: map[string]`

        The ID of the External Key configured for each region (`ekey_...`), keyed by region code. A region with no key is left out.

      - `retired_keys: array of BetaGoogleManagedProjectRetiredKey`

        Keys that a region has retired, earliest `expires_at` first.

        - `expires_at: string`

          When this entry is removed, in RFC 3339 format.

          format: date-time

        - `external_key_id: string`

          The ID of the retired External Key (`ekey_...`).

        - `region: string`

          The code of the region that retired the key.

      - `status: map[BetaGoogleManagedProjectCMEKRegionStatus]`

        Each region's status for the control, keyed by region code. A region that your organization is not offered may have no entry, and Anthropic may add regions.

        - `BetaGoogleManagedProjectCMEKRegionNotConfigured object`

          No key is set for this region.

          - `type: "not_configured"`

            default: not_configured

          - `effective_external_key_id: string or null`

            The ID of the External Key that the region applies now (`ekey_...`). While a replacement key is `pending` or `failed`, this is the previous key. `null` when the region applies no key.

        - `BetaGoogleManagedProjectCMEKRegionPending object`

          The region is validating the configured key, or the key has passed validation and the region has not started to apply it.

          - `type: "pending"`

            default: pending

          - `effective_external_key_id: string or null`

            The ID of the External Key that the region applies now (`ekey_...`). While a replacement key is `pending` or `failed`, this is the previous key. `null` when the region applies no key.

          - `error: string or null`

            Why the latest validation attempt failed. `null` when no attempt has failed.

        - `BetaGoogleManagedProjectCMEKRegionActive object`

          The configured key passed validation, and the region applies it.

          - `type: "active"`

            default: active

          - `effective_external_key_id: string or null`

            The ID of the External Key that the region applies now (`ekey_...`). While a replacement key is `pending` or `failed`, this is the previous key. `null` when the region applies no key.

          - `error: string or null`

            Why Google Cloud KMS refused the region's latest use of the key. `null` when the region has no refusal to report. A `null` does not mean that the key works.

          - `last_checked_at: string or null`

            When the region last got a successful answer from Google Cloud KMS for the key, in RFC 3339 format. `null` when it has none to report.

            format: date-time

          - `validated_at: string`

            When the status last became `active`, in RFC 3339 format.

            format: date-time

        - `BetaGoogleManagedProjectCMEKRegionFailed object`

          The region stopped retrying validation before the configured key passed. To restart validation, send the region a key again. It can be the same key.

          - `type: "failed"`

            default: failed

          - `effective_external_key_id: string or null`

            The ID of the External Key that the region applies now (`ekey_...`). While a replacement key is `pending` or `failed`, this is the previous key. `null` when the region applies no key.

          - `error: string`

            Why the region cannot use the configured key.

        - `BetaGoogleManagedProjectCMEKRegionSuspended object`

          Anthropic has withdrawn or paused its approval of customer-managed keys for this project, so the region does not apply the control.

          - `type: "suspended"`

            default: suspended

          - `effective_external_key_id: string or null`

            The ID of the External Key that the region applies now (`ekey_...`). While a replacement key is `pending` or `failed`, this is the previous key. `null` when the region applies no key.

  - `project_number: string`

    The number of the Google Cloud project that these controls belong to, in decimal.

  - `storage: BetaGoogleManagedProjectStorageControl`

    The customer-owned storage control: your Cloud Storage bucket that is set for each region. It covers the project's requests that name no user profile, or a user profile that has no bucket of its own for the project.

    - `BetaGoogleManagedProjectStorageDisabled object`

      The control is off and has no buckets.

      - `type: "disabled"`

        default: disabled

      - `retired_buckets: array of BetaGoogleManagedProjectRetiredBucket`

        Buckets that a region has retired, earliest `expires_at` first.

        - `bucket_name: string`

          The bucket's Cloud Storage name.

        - `expires_at: string`

          When this entry is removed, in RFC 3339 format.

          format: date-time

        - `project_number: string`

          The number of the Google Cloud project that holds the bucket, in decimal.

        - `region: string`

          The code of the region that retired the bucket.

    - `BetaGoogleManagedProjectStorageEnabled object`

      The control is on and has a bucket for at least one region.

      - `type: "enabled"`

        default: enabled

      - `buckets: map[BetaGoogleManagedProjectStorageBucket]`

        The bucket configured for each region, keyed by region code. A region with no bucket is left out.

        - `bucket_name: string`

          The bucket's Cloud Storage name.

        - `kms_key_name: string or null`

          The resource name of the Cloud KMS key that the bucket encrypts objects under by default. `null` until the region has confirmed the bucket, and when the bucket has no default key.

        - `location: string or null`

          The bucket's location, as Cloud Storage reports it. `null` until the region has confirmed the bucket.

        - `project_id: string or null`

          The ID of the project that holds the bucket. `null` until the region has confirmed the bucket.

        - `project_number: string`

          The number of the Google Cloud project that holds the bucket, in decimal.

      - `retired_buckets: array of BetaGoogleManagedProjectRetiredBucket`

        Buckets that a region has retired, earliest `expires_at` first.

        - `bucket_name: string`

          The bucket's Cloud Storage name.

        - `expires_at: string`

          When this entry is removed, in RFC 3339 format.

          format: date-time

        - `project_number: string`

          The number of the Google Cloud project that holds the bucket, in decimal.

        - `region: string`

          The code of the region that retired the bucket.

      - `status: map[BetaGoogleManagedProjectStorageRegionStatus]`

        Each region's status for the control, keyed by region code. A region that your organization is not offered may have no entry, and Anthropic may add regions.

        - `BetaGoogleManagedProjectStorageRegionNotConfigured object`

          No bucket is set for this region.

          - `type: "not_configured"`

            default: not_configured

          - `effective_bucket: BetaGoogleManagedProjectEffectiveBucket or null`

            The bucket that the region applies now. While a replacement bucket is `pending` or `failed`, this is the previous bucket. `null` when the region applies no bucket.

            - `bucket_name: string`

              The bucket's Cloud Storage name.

            - `project_number: string`

              The number of the Google Cloud project that holds the bucket, in decimal.

        - `BetaGoogleManagedProjectStorageRegionPending object`

          The region is verifying the configured bucket.

          - `type: "pending"`

            default: pending

          - `effective_bucket: BetaGoogleManagedProjectEffectiveBucket or null`

            The bucket that the region applies now. While a replacement bucket is `pending` or `failed`, this is the previous bucket. `null` when the region applies no bucket.

          - `failed_checks: array of BetaGoogleManagedProjectStorageFailedCheck`

            The checks that the latest reported verification attempt failed. Empty when none has failed.

            - `check: "bucket_settings" or "deletion_policy" or "encryption" or 8 more`

              Which check failed, such as `label_mismatch` or `grant_mismatch`. Anthropic may add values.

              - `"bucket_settings"`

              - `"deletion_policy"`

              - `"encryption"`

              - `"grant_mismatch"`

              - `"kms_key_refused"`

              - `"label_mismatch"`

              - `"lifecycle_rules"`

              - `"location_mismatch"`

              - `"probe_failed"`

              - `"project_not_verified"`

              - `"versioning"`

            - `message: string`

              What failed and, where you can fix it, what to change.

            - `role: "ingest" or "maintenance" or "media_erasure" or 2 more or null`

              On a check about one of the accounts that Anthropic uses to reach the bucket, that account's kind of access, such as `ingest`. `null` on any other check. Anthropic may add values.

              - `"ingest"`

              - `"maintenance"`

              - `"media_erasure"`

              - `"read"`

              - `"verify"`

        - `BetaGoogleManagedProjectStorageRegionActive object`

          The configured bucket passed verification, and the region applies it.

          - `type: "active"`

            default: active

          - `effective_bucket: BetaGoogleManagedProjectEffectiveBucket or null`

            The bucket that the region applies now. While a replacement bucket is `pending` or `failed`, this is the previous bucket. `null` when the region applies no bucket.

          - `failed_checks: array of BetaGoogleManagedProjectStorageFailedCheck`

            The checks that the latest reported daily verification failed. Empty when it passed.

            - `check: "bucket_settings" or "deletion_policy" or "encryption" or 8 more`

              Which check failed, such as `label_mismatch` or `grant_mismatch`. Anthropic may add values.

            - `message: string`

              What failed and, where you can fix it, what to change.

            - `role: "ingest" or "maintenance" or "media_erasure" or 2 more or null`

              On a check about one of the accounts that Anthropic uses to reach the bucket, that account's kind of access, such as `ingest`. `null` on any other check. Anthropic may add values.

          - `validated_at: string`

            When the status last became `active`, in RFC 3339 format.

            format: date-time

        - `BetaGoogleManagedProjectStorageRegionFailed object`

          The region stopped retrying verification before the configured bucket passed. To restart verification, send the region a bucket again. It can be the same bucket.

          - `type: "failed"`

            default: failed

          - `effective_bucket: BetaGoogleManagedProjectEffectiveBucket or null`

            The bucket that the region applies now. While a replacement bucket is `pending` or `failed`, this is the previous bucket. `null` when the region applies no bucket.

          - `failed_checks: array of BetaGoogleManagedProjectStorageFailedCheck`

            The checks that the last reported verification attempt failed.

            - `check: "bucket_settings" or "deletion_policy" or "encryption" or 8 more`

              Which check failed, such as `label_mismatch` or `grant_mismatch`. Anthropic may add values.

            - `message: string`

              What failed and, where you can fix it, what to change.

            - `role: "ingest" or "maintenance" or "media_erasure" or 2 more or null`

              On a check about one of the accounts that Anthropic uses to reach the bucket, that account's kind of access, such as `ingest`. `null` on any other check. Anthropic may add values.

        - `BetaGoogleManagedProjectStorageRegionSuspended object`

          Anthropic has withdrawn or paused its approval of customer-owned storage for this project, so the region does not apply the control.

          - `type: "suspended"`

            default: suspended

          - `effective_bucket: BetaGoogleManagedProjectEffectiveBucket or null`

            The bucket that the region applies now. While a replacement bucket is `pending` or `failed`, this is the previous bucket. `null` when the region applies no bucket.

  - `updated_at: string`

    When an update last changed a control, or a region's status last changed, in RFC 3339 format. A region that starts or stops reading `suspended`, a change to `last_checked_at` alone, and the removal of a retired entry do not count.

    format: date-time

#### Errors

Any method can also return the general [HTTP errors](https://platform.claude.com/docs/en/api/errors?sdk=http).

Each code below is the value of `error.details.error_code` in the response body.

- `cmek_not_approved` (HTTP status 400)

  Anthropic has not approved customer-managed encryption keys for the organization, project or user profile this request applies to, or has paused or withdrawn its approval. If you did not expect this, contact Anthropic.

- `external_key_not_found` (HTTP status 400)

  The organization has no active External Key with this ID. The message names the field.

- `external_key_provider_mismatch` (HTTP status 400)

  The External Key is held by a key management service that this endpoint does not take. The message names the field and the service it takes.

- `gcp_project_not_verified` (HTTP status 400)

  The organization has not proved that it owns the Google Cloud project that holds the key or bucket. The message names the field.

- `key_profile_mismatch` (HTTP status 400)

  After this request, the External Key and the Workspace would not have the same user profile. A key and its Workspace must have the same user profile, or both have none.

- `organization_not_eligible` (HTTP status 400)

  The feature isn't offered to this organization. The error's `message` names the kind of organization or, when it names none, says to contact your Anthropic account team.

- `region_not_supported` (HTTP status 400)

  The request names a region code that the control does not take from this organization. The message names the field.

- `storage_not_approved` (HTTP status 400)

  Anthropic has not approved keeping data in a customer-owned storage bucket for the organization, project or user profile this request applies to, or has paused or withdrawn its approval. If you did not expect this, contact Anthropic.

- `sandbox_egress_restricted` (HTTP status 403)

  The request came from a Claude sandbox with restricted network access, which is not allowed to make this request. Send it from outside the sandbox, or from a sandbox with unrestricted network access.

- `gcp_project_controlled_by_another_organization` (HTTP status 409)

  Another organization has data controls turned on for this Google Cloud project, or turned them off recently. The message says how long to wait.

- `storage_in_use` (HTTP status 409)

  The bucket is already in use, or was in use recently. Name a different bucket.

- `authorization_check_unavailable` (HTTP status 503)

  One of the organization's approvals from Anthropic could not be read right now, so nothing was done. Retry, after the `Retry-After` delay if the response gives one.

#### Example

```bash
curl https://api.anthropic.com/v1/organizations/providers/google/projects/$PROJECT_NUMBER/data_controls \
    -H 'Content-Type: application/json' \
    -H 'anthropic-version: 2026-10-21' \
    -H 'anthropic-beta: google-managed-data-controls-2026-09-01' \
    -H "Authorization: Bearer $ANTHROPIC_API_KEY" \
    -d '{}'
```

##### Response (200)

```json
{
  "cmek": {
    "retired_keys": [
      {
        "expires_at": "2019-12-27T18:11:19.117Z",
        "external_key_id": "ekey_01SDCCSbTxrXDpWc1phhtcfK",
        "region": "us"
      }
    ],
    "type": "disabled"
  },
  "project_number": "123456789012",
  "storage": {
    "retired_buckets": [
      {
        "bucket_name": "bucket_name",
        "expires_at": "2019-12-27T18:11:19.117Z",
        "project_number": "project_number",
        "region": "us"
      }
    ],
    "type": "disabled"
  },
  "type": "google_managed_project_data_controls",
  "updated_at": "2019-12-27T18:11:19.117Z"
}
```

## Beta › Organization › Users

### List Users

**GET** `/v1/organizations/users`

List the organization's members.

#### Query parameters

- `after_id: optional string`

  ID of the object to use as a cursor for pagination. When provided, returns the page of results immediately after this object.

- `before_id: optional string`

  ID of the object to use as a cursor for pagination. When provided, returns the page of results immediately before this object.

- `email: optional string`

  Filter by user email.

  format: email

- `limit: optional number`

  Number of items to return per page.

  Defaults to `20`. Ranges from `1` to `1000`.

  default: 20, minimum: 1, maximum: 1000

- `"roles[]": optional array of string`

  Filter to items whose `role` equals one of the supplied values. Repeatable; values are OR'ed together.

  Accepted values depend on the organization type: Console and API organizations accept `user`, `developer`, `billing`, `admin`, and `claude_code_user`; Claude Enterprise organizations accept `user`, `owner`, `primary_owner`, `membership_admin`, and `managed`.

#### Headers

- `"anthropic-version": optional string`

  The version of the Claude API you want to use.

  Read more about versioning and our version history [here](https://platform.claude.com/docs/en/api/versioning?sdk=http).

#### Returns

- `data: array of BetaOrganizationUser`

  - `type: "user"`

    Object type.

    For Users, this is always `"user"`.

    default: user

  - `id: string`

    ID of the User.

  - `added_at: string`

    RFC 3339 datetime string indicating when the User joined the Organization.

    format: date-time

  - `email: string`

    Email of the User.

  - `name: string`

    Name of the User.

  - `role: BetaOrganizationRole`

    Organization role of the User.

    - `"admin"`

    - `"billing"`

    - `"claude_code_user"`

    - `"developer"`

    - `"managed"`

    - `"membership_admin"`

    - `"owner"`

    - `"primary_owner"`

    - `"user"`

- `first_id: string or null`

  First ID in the `data` list. Can be used as the `before_id` for the previous page.

- `has_more: boolean`

  Indicates if there are more results in the requested page direction.

- `last_id: string or null`

  Last ID in the `data` list. Can be used as the `after_id` for the next page.

#### Example

```bash
curl https://api.anthropic.com/v1/organizations/users \
    -H 'anthropic-version: 2026-10-21' \
    -H "Authorization: Bearer $ANTHROPIC_API_KEY"
```

##### Response (200)

```json
{
  "data": [
    {
      "id": "user_01WxYzAbCdEfGhJkMnPqRsTu",
      "added_at": "2024-10-30T23:58:27.427722Z",
      "email": "user@example.com",
      "name": "Jane Doe",
      "role": "admin",
      "type": "user"
    }
  ],
  "first_id": "first_id",
  "has_more": true,
  "last_id": "last_id"
}
```

### Get User

**GET** `/v1/organizations/users/{user_id}`

Retrieve a member of the organization by user ID.

#### Path parameters

- `user_id: string`

  ID of the User.

#### Headers

- `"anthropic-version": optional string`

  The version of the Claude API you want to use.

  Read more about versioning and our version history [here](https://platform.claude.com/docs/en/api/versioning?sdk=http).

#### Returns

- `BetaOrganizationUser object`

  - `type: "user"`

    Object type.

    For Users, this is always `"user"`.

    default: user

  - `id: string`

    ID of the User.

  - `added_at: string`

    RFC 3339 datetime string indicating when the User joined the Organization.

    format: date-time

  - `email: string`

    Email of the User.

  - `name: string`

    Name of the User.

  - `role: BetaOrganizationRole`

    Organization role of the User.

    - `"admin"`

    - `"billing"`

    - `"claude_code_user"`

    - `"developer"`

    - `"managed"`

    - `"membership_admin"`

    - `"owner"`

    - `"primary_owner"`

    - `"user"`

#### Example

```bash
curl https://api.anthropic.com/v1/organizations/users/$USER_ID \
    -H 'anthropic-version: 2026-10-21' \
    -H "Authorization: Bearer $ANTHROPIC_API_KEY"
```

##### Response (200)

```json
{
  "id": "user_01WxYzAbCdEfGhJkMnPqRsTu",
  "added_at": "2024-10-30T23:58:27.427722Z",
  "email": "user@example.com",
  "name": "Jane Doe",
  "role": "admin",
  "type": "user"
}
```

### Update User

**POST** `/v1/organizations/users/{user_id}`

Update a member's organization role.

#### Path parameters

- `user_id: string`

  ID of the User.

#### Headers

- `"anthropic-version": optional string`

  The version of the Claude API you want to use.

  Read more about versioning and our version history [here](https://platform.claude.com/docs/en/api/versioning?sdk=http).

#### Body parameters

- `role: "billing" or "claude_code_user" or "developer" or 2 more`

  New role for the User.

  The accepted values depend on the organization type. Console and API organizations accept `user`, `developer`, `billing`, and `claude_code_user`; `admin` cannot be assigned through the API. Claude Enterprise organizations accept `user` and `managed`; changing a User's role to `managed` requires the `write:rbac_groups` scope in addition to `write:members`.

  - `"billing"`

  - `"claude_code_user"`

  - `"developer"`

  - `"managed"`

  - `"user"`

#### Returns

- `BetaOrganizationUser object`

  - `type: "user"`

    Object type.

    For Users, this is always `"user"`.

    default: user

  - `id: string`

    ID of the User.

  - `added_at: string`

    RFC 3339 datetime string indicating when the User joined the Organization.

    format: date-time

  - `email: string`

    Email of the User.

  - `name: string`

    Name of the User.

  - `role: BetaOrganizationRole`

    Organization role of the User.

    - `"admin"`

    - `"billing"`

    - `"claude_code_user"`

    - `"developer"`

    - `"managed"`

    - `"membership_admin"`

    - `"owner"`

    - `"primary_owner"`

    - `"user"`

#### Errors

Any method can also return the general [HTTP errors](https://platform.claude.com/docs/en/api/errors?sdk=http).

Each code below is the value of `error.details.error_code` in the response body.

- `sandbox_egress_restricted` (HTTP status 403)

  The request came from a Claude sandbox with restricted network access, which is not allowed to make this request. Send it from outside the sandbox, or from a sandbox with unrestricted network access.

#### Example

```bash
curl https://api.anthropic.com/v1/organizations/users/$USER_ID \
    -H 'Content-Type: application/json' \
    -H 'anthropic-version: 2026-10-21' \
    -H "Authorization: Bearer $ANTHROPIC_API_KEY" \
    -d '{
          "role": "user"
        }'
```

##### Response (200)

```json
{
  "id": "user_01WxYzAbCdEfGhJkMnPqRsTu",
  "added_at": "2024-10-30T23:58:27.427722Z",
  "email": "user@example.com",
  "name": "Jane Doe",
  "role": "admin",
  "type": "user"
}
```

### Remove User

**DELETE** `/v1/organizations/users/{user_id}`

Remove a member from the organization.

#### Path parameters

- `user_id: string`

  ID of the User.

#### Headers

- `"anthropic-version": optional string`

  The version of the Claude API you want to use.

  Read more about versioning and our version history [here](https://platform.claude.com/docs/en/api/versioning?sdk=http).

#### Returns

- `type: "user_deleted"`

  Deleted object type.

  For Users, this is always `"user_deleted"`.

  default: user_deleted

- `user_id: string`

  ID of the User.

- `id: string`

  **Deprecated**: Use `user_id` instead; `id` always has the same value.

  ID of the User.

#### Errors

Any method can also return the general [HTTP errors](https://platform.claude.com/docs/en/api/errors?sdk=http).

Each code below is the value of `error.details.error_code` in the response body.

- `cannot_remove_last_member` (HTTP status 400)

  The user is the organization's only member. Add another member before removing this one.

- `api_key_requester_unconfirmed` (HTTP status 403)

  The API could not confirm that this request came from your organization, so it refused a change to an API key. If you were updating an API key, the key did not change. If you were archiving a service account, it is archived, but some of its API keys are not. If you were removing a user, they are still a member, but they may be signed out and some of their API keys may be turned off. It is safe to send the same request again. If the error continues, contact Anthropic support and give them the `request_id` from this response.

- `sandbox_egress_restricted` (HTTP status 403)

  The request came from a Claude sandbox with restricted network access, which is not allowed to make this request. Send it from outside the sandbox, or from a sandbox with unrestricted network access.

- `concurrent_membership_change` (HTTP status 409)

  Another change to the organization's members is in progress. Retry the request once it completes.

#### Example

```bash
curl https://api.anthropic.com/v1/organizations/users/$USER_ID \
    -X DELETE \
    -H 'anthropic-version: 2026-10-21' \
    -H "Authorization: Bearer $ANTHROPIC_API_KEY"
```

##### Response (200)

```json
{
  "id": "user_01WxYzAbCdEfGhJkMnPqRsTu",
  "type": "user_deleted",
  "user_id": "user_01WxYzAbCdEfGhJkMnPqRsTu"
}
```

### Sign Out User

**POST** `/v1/organizations/users/{user_id}/sign_out`

Sign a member out of Claude everywhere, without removing them from the organization. This ends their sign-in sessions and removes their trusted devices wherever they use Claude, including other organizations and individual plans. It also ends the OAuth tokens issued to them for this organization, so apps such as Claude Code must sign in again.

A token can take up to an hour to stop working, though it almost always stops at once. The member keeps their role and can sign in again right away. To keep them out, remove them from the organization or, if your organization uses single sign-on, block them in your identity provider. Signing out does not end API keys, OAuth tokens that were not issued for this organization, or the member's Claude Code cloud sessions and routines.

You cannot sign out the organization's primary owner or the person your API key or token acts for, and a request to sign out another owner, a member with owner permissions, or a membership admin may be refused. A refused request returns a `400` or `403` error that says why. If the request returns `503`, send it again to finish; anything already ended stays ended.

Every request must include the beta header `anthropic-beta: admin-user-sign-out-2026-10-08`. A request without it returns `400`. Sign-out is in beta for Claude Enterprise organizations. In an organization where it is not enabled, a request returns `400` with `error_code` `organization_not_enrolled_in_beta`. In a Claude Enterprise organization, an API key needs the `write:members` scope; a key without it gets `403`.

#### Path parameters

- `user_id: string`

  ID of the User.

#### Headers

- `"anthropic-version": optional string`

  The version of the Claude API you want to use.

  Read more about versioning and our version history [here](https://platform.claude.com/docs/en/api/versioning?sdk=http).

- `"anthropic-beta": array of AnthropicBeta`

  This endpoint is in beta: requests must send `admin-user-sign-out-2026-10-08` in this header.

  - `string`

  - `"computer-use-2024-10-22"`

  - `"computer-use-2025-01-24"`

  - `"output-128k-2025-02-19"`

  - `"mcp-client-2025-04-04"`

  - `"mcp-client-2025-11-20"`

  - `"dev-full-thinking-2025-05-14"`

  - `"interleaved-thinking-2025-05-14"`

  - `"code-execution-2025-05-22"`

  - `"context-1m-2025-08-07"`

  - `"context-management-2025-06-27"`

  - `"model-context-window-exceeded-2025-08-26"`

  - `"fast-mode-2026-02-01"`

  - `"output-300k-2026-03-24"`

  - `"user-profiles-2026-03-24"`

  - `"user-profiles-2026-08-18"`

  - `"user-profiles-2026-09-04"`

  - `"advisor-tool-2026-03-01"`

  - `"managed-agents-2026-04-01"`

  - `"dreaming-2026-04-21"`

  - `"thinking-token-count-2026-05-13"`

  - `"server-side-fallback-2026-06-01"`

  - `"server-side-fallback-2026-07-01"`

  - `"fallback-credit-2026-06-01"`

  - `"fallback-credit-2026-07-01"`

  - `"agent-memory-2026-07-22"`

  - `"mid-conversation-tool-changes-2026-07-01"`

  - `"compact-2026-01-12"`

  - `"computer-use-2025-11-24"`

  - `"mcp-tunnels-2026-06-22"`

  - `"structured-outputs-2025-11-13"`

  - `"task-budgets-2026-03-13"`

  - `"thinking-display-updates-2026-08-18"`

  - `"mid-conversation-output-config-2026-07-01"`

  - `"thinking-binding-controls-2026-08-01"`

  - `"mid-conversation-system-clear-at-2026-08-21"`

  - `"compact-2026-09-04"`

  - `"inline-tools-2026-09-15"`

  - `"mcp-client-2026-09-15"`

  - `"ce-plugins-2026-09-01"`

  - `"spend-limit-reads-2026-09-26"`

  - `"telemetry-destinations-2026-08-11"`

  - `"webhooks-2026-10-07"`

  - `"admin-user-sign-out-2026-10-08"`

  - `"message-threads-2026-08-12"`

  - `"analytics-usage-cost-2026-08-24"`

  - `"experimental-claude-tag-2026-10-21"`

  - `"admin-ip-allowlist-2026-10-22"`

  - `"ce-claude-code-managed-settings-2026-10-06"`

  - `"ce-connectors-2026-09-16"`

  - `"ce-project-tags-2026-10-09"`

  - `"efs-2026-10-01"`

  - `"google-managed-data-controls-2026-09-01"`

  - `"mcp-client-2026-11-21"`

  - `"platform-efs-attestation-2026-11-05"`

  - `"resumption-2026-10-08"`

  - `"thinking-display-titles-2026-12-01"`

  - `"user-profiles-billing-2026-10-01"`

#### Returns

- `BetaOrganizationUser object`

  - `type: "user"`

    Object type.

    For Users, this is always `"user"`.

    default: user

  - `id: string`

    ID of the User.

  - `added_at: string`

    RFC 3339 datetime string indicating when the User joined the Organization.

    format: date-time

  - `email: string`

    Email of the User.

  - `name: string`

    Name of the User.

  - `role: BetaOrganizationRole`

    Organization role of the User.

    - `"admin"`

    - `"billing"`

    - `"claude_code_user"`

    - `"developer"`

    - `"managed"`

    - `"membership_admin"`

    - `"owner"`

    - `"primary_owner"`

    - `"user"`

#### Errors

Any method can also return the general [HTTP errors](https://platform.claude.com/docs/en/api/errors?sdk=http).

Each code below is the value of `error.details.error_code` in the response body.

- `cannot_sign_out_primary_owner` (HTTP status 400)

  The member is the organization's primary owner, whom no API key or token can sign out.

- `cannot_sign_out_self` (HTTP status 400)

  The member is the user the API key or token belongs to.

- `organization_not_enrolled_in_beta` (HTTP status 400)

  The beta that the endpoint requires is not enabled for the organization. The message names the beta value.

- `cannot_sign_out_managed_member` (HTTP status 403)

  The member has the `managed` role, and this API key or token cannot sign them out. The error message says which keys and tokens can.

- `cannot_sign_out_membership_admin` (HTTP status 403)

  The member is a membership admin, and the person the API key or token belongs to is not allowed to sign out membership admins.

- `cannot_sign_out_owner` (HTTP status 403)

  The member is an owner or has owner permissions, and this API key or token cannot sign them out. In a Claude Enterprise organization, an API key with the `write:members` scope can.

- `cannot_sign_out_privileged_member` (HTTP status 403)

  This OAuth token cannot sign out a membership admin or a member whose roles grant owner, user management, or identity and access management.

- `sandbox_egress_restricted` (HTTP status 403)

  The request came from a Claude sandbox with restricted network access, which is not allowed to make this request. Send it from outside the sandbox, or from a sandbox with unrestricted network access.

#### Example

```bash
curl https://api.anthropic.com/v1/organizations/users/$USER_ID/sign_out \
    -X POST \
    -H 'Content-Length: 0' \
    -H 'anthropic-version: 2026-10-21' \
    -H 'anthropic-beta: admin-user-sign-out-2026-10-08' \
    -H "Authorization: Bearer $ANTHROPIC_API_KEY"
```

##### Response (200)

```json
{
  "id": "user_01WxYzAbCdEfGhJkMnPqRsTu",
  "added_at": "2024-10-30T23:58:27.427722Z",
  "email": "user@example.com",
  "name": "Jane Doe",
  "role": "admin",
  "type": "user"
}
```

## Beta › Organization › Workspaces

### List Workspaces

**GET** `/v1/organizations/workspaces`

List Workspaces

#### Query parameters

- `after_id: optional string`

  ID of the object to use as a cursor for pagination. When provided, returns the page of results immediately after this object.

- `before_id: optional string`

  ID of the object to use as a cursor for pagination. When provided, returns the page of results immediately before this object.

- `"ids[]": optional array of string`

  Only the Workspaces with these IDs, at most 100. `include_archived` and `include_default` still apply, and IDs of Workspaces the caller can't list are left out.

- `include_archived: optional boolean`

  Whether to include Workspaces that have been archived in the response

  default: false

- `include_default: optional boolean`

  Whether to include the organization's default Workspace in the response

  default: false

- `limit: optional number`

  Number of items to return per page.

  Defaults to `20`. Ranges from `1` to `1000`.

  default: 20, minimum: 1, maximum: 1000

- `"user_profile_ids[]": optional array of string`

  Only the Workspaces with one of these user profiles (`uprof_...`) attached. At most 10 IDs. `before_id` isn't accepted with this filter; page forward with `after_id`.

  maxItems: 10

#### Headers

- `"anthropic-version": optional string`

  The version of the Claude API you want to use.

  Read more about versioning and our version history [here](https://platform.claude.com/docs/en/api/versioning?sdk=http).

- `"anthropic-beta": optional array of AnthropicBeta`

  Optional. Send `efs-2026-10-01` in this header to use this endpoint's beta features: additional parameters, accepted values and response fields.

  - `string`

  - `"computer-use-2024-10-22"`

  - `"computer-use-2025-01-24"`

  - `"output-128k-2025-02-19"`

  - `"mcp-client-2025-04-04"`

  - `"mcp-client-2025-11-20"`

  - `"dev-full-thinking-2025-05-14"`

  - `"interleaved-thinking-2025-05-14"`

  - `"code-execution-2025-05-22"`

  - `"context-1m-2025-08-07"`

  - `"context-management-2025-06-27"`

  - `"model-context-window-exceeded-2025-08-26"`

  - `"fast-mode-2026-02-01"`

  - `"output-300k-2026-03-24"`

  - `"user-profiles-2026-03-24"`

  - `"user-profiles-2026-08-18"`

  - `"user-profiles-2026-09-04"`

  - `"advisor-tool-2026-03-01"`

  - `"managed-agents-2026-04-01"`

  - `"dreaming-2026-04-21"`

  - `"thinking-token-count-2026-05-13"`

  - `"server-side-fallback-2026-06-01"`

  - `"server-side-fallback-2026-07-01"`

  - `"fallback-credit-2026-06-01"`

  - `"fallback-credit-2026-07-01"`

  - `"agent-memory-2026-07-22"`

  - `"mid-conversation-tool-changes-2026-07-01"`

  - `"compact-2026-01-12"`

  - `"computer-use-2025-11-24"`

  - `"mcp-tunnels-2026-06-22"`

  - `"structured-outputs-2025-11-13"`

  - `"task-budgets-2026-03-13"`

  - `"thinking-display-updates-2026-08-18"`

  - `"mid-conversation-output-config-2026-07-01"`

  - `"thinking-binding-controls-2026-08-01"`

  - `"mid-conversation-system-clear-at-2026-08-21"`

  - `"compact-2026-09-04"`

  - `"inline-tools-2026-09-15"`

  - `"mcp-client-2026-09-15"`

  - `"ce-plugins-2026-09-01"`

  - `"spend-limit-reads-2026-09-26"`

  - `"telemetry-destinations-2026-08-11"`

  - `"webhooks-2026-10-07"`

  - `"admin-user-sign-out-2026-10-08"`

  - `"message-threads-2026-08-12"`

  - `"analytics-usage-cost-2026-08-24"`

  - `"experimental-claude-tag-2026-10-21"`

  - `"admin-ip-allowlist-2026-10-22"`

  - `"ce-claude-code-managed-settings-2026-10-06"`

  - `"ce-connectors-2026-09-16"`

  - `"ce-project-tags-2026-10-09"`

  - `"efs-2026-10-01"`

  - `"google-managed-data-controls-2026-09-01"`

  - `"mcp-client-2026-11-21"`

  - `"platform-efs-attestation-2026-11-05"`

  - `"resumption-2026-10-08"`

  - `"thinking-display-titles-2026-12-01"`

  - `"user-profiles-billing-2026-10-01"`

#### Returns

- `data: array of BetaWorkspace`

  - `type: "workspace"`

    Object type.

    For Workspaces, this is always `"workspace"`.

    default: workspace

  - `id: string`

    ID of the Workspace.

  - `archived_at: string or null`

    RFC 3339 datetime string indicating when the Workspace was archived, or `null` if the Workspace is not archived.

    format: date-time

  - `compartment_id: string`

    Identifier for this Workspace's encryption compartment. When you configure an
    AWS KMS customer-managed encryption key (CMEK) that isn't bound to a user
    profile, reference this value in your KMS key-policy condition so the key is
    scoped to this compartment. On GCP and Azure, Anthropic enforces the compartment
    binding automatically; you do not need to reference this value in your key
    configuration. See the CMEK integration guide for the required key
    configuration; unless your organization is on Claude Platform on AWS, it
    includes a separate value used during key validation. On Claude Platform on AWS
    there is no separate validation value: your organization's own key is validated
    against this Workspace's own value when it is attached, so if its key policy
    uses the compartment condition, add this value to it before attaching the key.

  - `created_at: string`

    RFC 3339 datetime string indicating when the Workspace was created.

    format: date-time

  - `data_residency: BetaDataResidency`

    Data residency configuration.

    - `allowed_inference_geos: array of BetaAllowedInferenceGeo or "unrestricted"`

      Permitted inference geo values. 'unrestricted' means all geos are allowed.

      - `Geos = array of BetaAllowedInferenceGeo`

        - `"global"`

        - `"us"`

      - `"unrestricted"`

    - `default_inference_geo: "global" or "us"`

      Default inference geo applied when requests omit the parameter.

      - `"global"`

      - `"us"`

    - `workspace_geo: "us"`

      Geographic region for workspace data storage. Immutable after creation.

  - `display_color: string`

    Hex color code representing the Workspace in the Anthropic Console.

  - `external_key_id: string or null`

    ID of the customer-managed encryption key (CMEK) configuration to use for this
    Workspace. Setting this field requires CMEK to be enabled for your
    organization. When set, data stored for this Workspace is encrypted with the
    referenced key. Create key configurations with the External Keys API. On
    Claude Platform on AWS the value for an AWS KMS key is the key's ARN, and your
    organization's own key must be a single-Region key in the same Region as the
    Workspace. If that key is outside the Workspace's AWS account, it can be attached
    only by updating an active Workspace. On that platform the key is validated
    against this Workspace when it is attached, so a key-policy problem is reported
    as an error on this request. This field is write-once: once a key is attached to
    a Workspace it cannot be detached or replaced. To rotate key material, rotate
    the underlying key on your cloud KMS; the `external_key_id` stays the same.

  - `name: string`

    Name of the Workspace.

  - `tags: map[string]`

    User-defined tags as string key-value pairs. Keys may not begin with `anthropic`.

  - `user_profile_id: string or null`

    ID of the user profile attached to the Workspace, or null if it has none. Every inference request through a Workspace that has a user profile must name that profile.

  - `inference_data_privacy: optional BetaInferenceDataPrivacy`

    Where the Workspace's retained inference data and transcript copies go, and whether Anthropic's human review applies. The API returns this object only if you send `efs-2026-10-01` in the `anthropic-beta` header. The object includes `safeguards_storage` even if your organization doesn't have External Storage enabled. Each of the object's other fields appears only if the corresponding feature is enabled.

    - `human_review: optional BetaAnthropicHumanReview`

      The Workspace's human review setting. Human review is off only while this is `disabled` and Anthropic's approval stands.

      - `type: "disabled" or "enabled"`

        - `"disabled"`

        - `"enabled"`

    - `safeguards_storage: optional BetaStorageMember`

      Where the data Anthropic's safeguards systems retain for the Workspace goes. `external` sends it to the External Storage that `external_storage_id` names. `internal` means no External Storage: it goes to Anthropic's storage or, on a cloud provider's platform, to that provider's storage. `none` means that the organization's zero data retention applies, even if External Storage is still attached. A recent change may not have taken effect yet.

      - `BetaInternalStorage object`

        No External Storage for this purpose.

        - `type: "internal"`

          default: internal

      - `BetaExternalStorageMember object`

        The organization's External Storage that `external_storage_id` names.

        - `type: "external"`

          default: external

        - `external_storage_id: string`

          The External Storage ID, which starts with `estrg_`. Through Claude Platform on AWS, storage whose `provider_config.type` is `aws` has its bucket ARN as its ID instead: `arn:<partition>:s3:::<bucket_name>`, where `<partition>` is the partition of the bucket's region.

      - `BetaNoStorage object`

        The organization's zero data retention applies. For `safeguards_storage` only.

        - `type: "none"`

          default: none

    - `transcripts_storage: optional BetaStorageMember`

      Where copies of the Workspace's transcripts and its cases (Anthropic's safety findings about those transcripts) go. `external` sends them to the External Storage that `external_storage_id` names. `internal` means no External Storage, so no copies are made. A recent change may not have taken effect yet.

- `first_id: string or null`

  First ID in the `data` list. Can be used as the `before_id` for the previous page.

- `has_more: boolean`

  Indicates if there are more results in the requested page direction.

- `last_id: string or null`

  Last ID in the `data` list. Can be used as the `after_id` for the next page.

#### Example

```bash
curl https://api.anthropic.com/v1/organizations/workspaces \
    -H 'anthropic-version: 2026-10-21' \
    -H "Authorization: Bearer $ANTHROPIC_API_KEY"
```

##### Response (200)

```json
{
  "data": [
    {
      "id": "wrkspc_01AbCdEfGhJkLmNpQrStUvWx",
      "archived_at": "2024-11-01T23:59:27.427722Z",
      "compartment_id": "f8a7b6c5-4d3e-4f1a-8b9c-0d1e2f3a4b5c",
      "created_at": "2024-10-30T23:58:27.427722Z",
      "data_residency": {
        "allowed_inference_geos": "unrestricted",
        "default_inference_geo": "global",
        "workspace_geo": "us"
      },
      "display_color": "#6C5BB9",
      "external_key_id": "ekey_01SDCCSbTxrXDpWc1phhtcfK",
      "name": "Workspace Name",
      "tags": {
        "env": "prod",
        "team": "platform"
      },
      "type": "workspace",
      "user_profile_id": "uprof_01SDCCSbTxrXDpWc1phhtcfK",
      "inference_data_privacy": {
        "human_review": {
          "type": "disabled"
        },
        "safeguards_storage": {
          "type": "internal"
        },
        "transcripts_storage": {
          "type": "internal"
        }
      }
    }
  ],
  "first_id": "first_id",
  "has_more": true,
  "last_id": "last_id"
}
```

#### Example (Claude Platform on AWS)

```bash
curl https://aws-external-anthropic.$AWS_REGION.api.aws/v1/organizations/workspaces \
    -H 'anthropic-version: 2026-10-21' \
    --aws-sigv4 "aws:amz:$AWS_REGION:aws-external-anthropic" \
    --user "$AWS_ACCESS_KEY_ID:$AWS_SECRET_ACCESS_KEY" \
    -H "x-amz-security-token: $AWS_SESSION_TOKEN" \
    -H "anthropic-workspace-id: $ANTHROPIC_AWS_WORKSPACE_ID"
```

#### Example (Google Cloud, Anthropic managed)

```bash
curl https://claude.googleapis.com/v1/projects/$ANTHROPIC_GOOGLE_CLOUD_PROJECT/locations/global/claudeOrganization/invoke/v1/organizations/workspaces \
    -H 'anthropic-version: 2026-10-21' \
    -H "Authorization: Bearer $(gcloud auth application-default print-access-token)"
```

### Create Workspace

**POST** `/v1/organizations/workspaces`

Create Workspace

#### Headers

- `"anthropic-version": optional string`

  The version of the Claude API you want to use.

  Read more about versioning and our version history [here](https://platform.claude.com/docs/en/api/versioning?sdk=http).

- `"anthropic-beta": optional array of AnthropicBeta`

  Optional header to specify the beta version(s) you want to use.

  - `string`

  - `"computer-use-2024-10-22"`

  - `"computer-use-2025-01-24"`

  - `"output-128k-2025-02-19"`

  - `"mcp-client-2025-04-04"`

  - `"mcp-client-2025-11-20"`

  - `"dev-full-thinking-2025-05-14"`

  - `"interleaved-thinking-2025-05-14"`

  - `"code-execution-2025-05-22"`

  - `"context-1m-2025-08-07"`

  - `"context-management-2025-06-27"`

  - `"model-context-window-exceeded-2025-08-26"`

  - `"fast-mode-2026-02-01"`

  - `"output-300k-2026-03-24"`

  - `"user-profiles-2026-03-24"`

  - `"user-profiles-2026-08-18"`

  - `"user-profiles-2026-09-04"`

  - `"advisor-tool-2026-03-01"`

  - `"managed-agents-2026-04-01"`

  - `"dreaming-2026-04-21"`

  - `"thinking-token-count-2026-05-13"`

  - `"server-side-fallback-2026-06-01"`

  - `"server-side-fallback-2026-07-01"`

  - `"fallback-credit-2026-06-01"`

  - `"fallback-credit-2026-07-01"`

  - `"agent-memory-2026-07-22"`

  - `"mid-conversation-tool-changes-2026-07-01"`

  - `"compact-2026-01-12"`

  - `"computer-use-2025-11-24"`

  - `"mcp-tunnels-2026-06-22"`

  - `"structured-outputs-2025-11-13"`

  - `"task-budgets-2026-03-13"`

  - `"thinking-display-updates-2026-08-18"`

  - `"mid-conversation-output-config-2026-07-01"`

  - `"thinking-binding-controls-2026-08-01"`

  - `"mid-conversation-system-clear-at-2026-08-21"`

  - `"compact-2026-09-04"`

  - `"inline-tools-2026-09-15"`

  - `"mcp-client-2026-09-15"`

  - `"ce-plugins-2026-09-01"`

  - `"spend-limit-reads-2026-09-26"`

  - `"telemetry-destinations-2026-08-11"`

  - `"webhooks-2026-10-07"`

  - `"admin-user-sign-out-2026-10-08"`

  - `"message-threads-2026-08-12"`

  - `"analytics-usage-cost-2026-08-24"`

  - `"experimental-claude-tag-2026-10-21"`

  - `"admin-ip-allowlist-2026-10-22"`

  - `"ce-claude-code-managed-settings-2026-10-06"`

  - `"ce-connectors-2026-09-16"`

  - `"ce-project-tags-2026-10-09"`

  - `"efs-2026-10-01"`

  - `"google-managed-data-controls-2026-09-01"`

  - `"mcp-client-2026-11-21"`

  - `"platform-efs-attestation-2026-11-05"`

  - `"resumption-2026-10-08"`

  - `"thinking-display-titles-2026-12-01"`

  - `"user-profiles-billing-2026-10-01"`

#### Body parameters

- `name: string`

  Name of the Workspace.

  minLength: 1, maxLength: 255

- `data_residency: optional BetaDataResidencyCreateConfig or null`

  Data residency configuration for the workspace. If omitted, defaults to `workspace_geo: "us"`, `allowed_inference_geos: "unrestricted"`, and `default_inference_geo: "global"`.

  - `allowed_inference_geos: optional array of BetaAllowedInferenceGeo or "unrestricted" or null`

    Permitted inference geo values. Defaults to 'unrestricted' if omitted, which allows all geos. Use the string 'unrestricted' to allow all geos, or a list of specific geos.

    - `Geos = array of BetaAllowedInferenceGeo`

      - `"global"`

      - `"us"`

    - `"unrestricted"`

  - `default_inference_geo: optional "global" or "us" or null`

    Default inference geo applied when requests omit the parameter. Defaults to 'global' if omitted. Must be a member of `allowed_inference_geos` unless `allowed_inference_geos` is `"unrestricted"`.

    - `"global"`

    - `"us"`

  - `workspace_geo: optional "us" or null`

    Geographic region for workspace data storage. Immutable after creation. Defaults to 'us' if omitted.

- `display_color: optional string or null`

  Hex color code representing the Workspace in the Anthropic Console.

  maxLength: 7, pattern: ^#[0-9A-Fa-f]{6}$

- `external_key_id: optional string or null`

  ID of the customer-managed encryption key (CMEK) configuration to use for this
  Workspace. Setting this field requires CMEK to be enabled for your
  organization. When set, data stored for this Workspace is encrypted with the
  referenced key. Create key configurations with the External Keys API. On
  Claude Platform on AWS the value for an AWS KMS key is the key's ARN, and your
  organization's own key must be a single-Region key in the same Region as the
  Workspace. If that key is outside the Workspace's AWS account, it can be attached
  only by updating an active Workspace. On that platform the key is validated
  against this Workspace when it is attached, so a key-policy problem is reported
  as an error on this request. This field is write-once: once a key is attached to
  a Workspace it cannot be detached or replaced. To rotate key material, rotate
  the underlying key on your cloud KMS; the `external_key_id` stays the same.

- `inference_data_privacy: optional BetaInferenceDataPrivacyCreateParam`

  Where the Workspace's retained inference data and transcript copies go, and whether Anthropic's human review applies. Requires `efs-2026-10-01` in the `anthropic-beta` header. The field can't be null. If you omit it, `human_review` defaults to `enabled`, and both `safeguards_storage` and `transcripts_storage` default to `internal`. With zero data retention, `safeguards_storage` defaults to `none` instead. To set this field, use an OAuth token or an API key that belongs to a user or a service account. An Admin API key can only set `safeguards_storage` to `none`, and only if the organization is on zero data retention and the change doesn't detach storage.

  - `human_review: optional BetaAnthropicHumanReviewParam`

    Whether Anthropic's human review applies to the Workspace. `disabled` needs Anthropic's approval. When omitted, `enabled`. Cannot be null.

    - `type: "disabled" or "enabled"`

      - `"disabled"`

      - `"enabled"`

  - `safeguards_storage: optional BetaStorageMemberParam`

    Where the data Anthropic's safeguards systems retain for the Workspace goes. `external` sends it, once the attach takes effect, to the External Storage that `external_storage_id` names. `internal` means no External Storage: it goes to Anthropic's storage or, on a cloud provider's platform, to that provider's storage. Organizations with zero data retention must use the Console to change to `internal`. For these organizations, `none` turns retention off and detaches this field's External Storage, while changing to `external` turns retention on. If an existing Workspace can't change to `external`, create a new one with that storage. When omitted, `internal`, or `none` with zero data retention. Cannot be null.

    - `BetaInternalStorageParam object`

      No External Storage for this purpose.

      - `type: "internal"`

    - `BetaExternalStorageMemberParam object`

      The organization's External Storage that `external_storage_id` names.

      - `type: "external"`

      - `external_storage_id: string`

        The External Storage ID, which starts with `estrg_`. Through Claude Platform on AWS, storage whose `provider_config.type` is `aws` has its bucket ARN as its ID instead: `arn:<partition>:s3:::<bucket_name>`, where `<partition>` is the partition of the bucket's region.

    - `BetaNoStorageParam object`

      The organization's zero data retention applies. For `safeguards_storage` only.

      - `type: "none"`

  - `transcripts_storage: optional BetaStorageMemberParam`

    Where copies of the Workspace's transcripts and its cases (Anthropic's safety findings about those transcripts) go. `external` sends them, once the attach takes effect, to the External Storage that `external_storage_id` names. `internal` means no External Storage, so no copies are made. When omitted, `internal`. Cannot be null.

- `tags: optional map[string] or null`

  User-defined tags as string key-value pairs. Keys may not begin with `anthropic`.

- `user_profile_id: optional string or null`

  ID of a user profile to attach to the Workspace. Every inference request through the Workspace must then name this user profile; the API rejects a request that names none or a different one. The user profile can't be replaced or removed later, and it can't be deleted until every Workspace that has it is archived.

#### Returns

- `BetaWorkspace object`

  - `type: "workspace"`

    Object type.

    For Workspaces, this is always `"workspace"`.

    default: workspace

  - `id: string`

    ID of the Workspace.

  - `archived_at: string or null`

    RFC 3339 datetime string indicating when the Workspace was archived, or `null` if the Workspace is not archived.

    format: date-time

  - `compartment_id: string`

    Identifier for this Workspace's encryption compartment. When you configure an
    AWS KMS customer-managed encryption key (CMEK) that isn't bound to a user
    profile, reference this value in your KMS key-policy condition so the key is
    scoped to this compartment. On GCP and Azure, Anthropic enforces the compartment
    binding automatically; you do not need to reference this value in your key
    configuration. See the CMEK integration guide for the required key
    configuration; unless your organization is on Claude Platform on AWS, it
    includes a separate value used during key validation. On Claude Platform on AWS
    there is no separate validation value: your organization's own key is validated
    against this Workspace's own value when it is attached, so if its key policy
    uses the compartment condition, add this value to it before attaching the key.

  - `created_at: string`

    RFC 3339 datetime string indicating when the Workspace was created.

    format: date-time

  - `data_residency: BetaDataResidency`

    Data residency configuration.

    - `allowed_inference_geos: array of BetaAllowedInferenceGeo or "unrestricted"`

      Permitted inference geo values. 'unrestricted' means all geos are allowed.

      - `Geos = array of BetaAllowedInferenceGeo`

        - `"global"`

        - `"us"`

      - `"unrestricted"`

    - `default_inference_geo: "global" or "us"`

      Default inference geo applied when requests omit the parameter.

      - `"global"`

      - `"us"`

    - `workspace_geo: "us"`

      Geographic region for workspace data storage. Immutable after creation.

  - `display_color: string`

    Hex color code representing the Workspace in the Anthropic Console.

  - `external_key_id: string or null`

    ID of the customer-managed encryption key (CMEK) configuration to use for this
    Workspace. Setting this field requires CMEK to be enabled for your
    organization. When set, data stored for this Workspace is encrypted with the
    referenced key. Create key configurations with the External Keys API. On
    Claude Platform on AWS the value for an AWS KMS key is the key's ARN, and your
    organization's own key must be a single-Region key in the same Region as the
    Workspace. If that key is outside the Workspace's AWS account, it can be attached
    only by updating an active Workspace. On that platform the key is validated
    against this Workspace when it is attached, so a key-policy problem is reported
    as an error on this request. This field is write-once: once a key is attached to
    a Workspace it cannot be detached or replaced. To rotate key material, rotate
    the underlying key on your cloud KMS; the `external_key_id` stays the same.

  - `name: string`

    Name of the Workspace.

  - `tags: map[string]`

    User-defined tags as string key-value pairs. Keys may not begin with `anthropic`.

  - `user_profile_id: string or null`

    ID of the user profile attached to the Workspace, or null if it has none. Every inference request through a Workspace that has a user profile must name that profile.

  - `inference_data_privacy: optional BetaInferenceDataPrivacy`

    Where the Workspace's retained inference data and transcript copies go, and whether Anthropic's human review applies. The API returns this object only if you send `efs-2026-10-01` in the `anthropic-beta` header. The object includes `safeguards_storage` even if your organization doesn't have External Storage enabled. Each of the object's other fields appears only if the corresponding feature is enabled.

    - `human_review: optional BetaAnthropicHumanReview`

      The Workspace's human review setting. Human review is off only while this is `disabled` and Anthropic's approval stands.

      - `type: "disabled" or "enabled"`

        - `"disabled"`

        - `"enabled"`

    - `safeguards_storage: optional BetaStorageMember`

      Where the data Anthropic's safeguards systems retain for the Workspace goes. `external` sends it to the External Storage that `external_storage_id` names. `internal` means no External Storage: it goes to Anthropic's storage or, on a cloud provider's platform, to that provider's storage. `none` means that the organization's zero data retention applies, even if External Storage is still attached. A recent change may not have taken effect yet.

      - `BetaInternalStorage object`

        No External Storage for this purpose.

        - `type: "internal"`

          default: internal

      - `BetaExternalStorageMember object`

        The organization's External Storage that `external_storage_id` names.

        - `type: "external"`

          default: external

        - `external_storage_id: string`

          The External Storage ID, which starts with `estrg_`. Through Claude Platform on AWS, storage whose `provider_config.type` is `aws` has its bucket ARN as its ID instead: `arn:<partition>:s3:::<bucket_name>`, where `<partition>` is the partition of the bucket's region.

      - `BetaNoStorage object`

        The organization's zero data retention applies. For `safeguards_storage` only.

        - `type: "none"`

          default: none

    - `transcripts_storage: optional BetaStorageMember`

      Where copies of the Workspace's transcripts and its cases (Anthropic's safety findings about those transcripts) go. `external` sends them to the External Storage that `external_storage_id` names. `internal` means no External Storage, so no copies are made. A recent change may not have taken effect yet.

#### Errors

Any method can also return the general [HTTP errors](https://platform.claude.com/docs/en/api/errors?sdk=http).

Each code below is the value of `error.details.error_code` in the response body.

- `access_transparency_required` (HTTP status 400)

  The request needs Access Transparency, which is off, and can't turn it on. The error's `message` says what to do next.

- `approval_required` (HTTP status 400)

  Turning human review off needs Anthropic's approval for the organization, and the organization doesn't have it. Contact Anthropic support to request approval.

- `baa_confirmation_required` (HTTP status 400)

  The organization has a Business Associate Agreement (BAA), which does not cover Enterprise Frontier Safeguards, so the request changed nothing. Make the change in the Claude Console and confirm that no protected health information (PHI) will be sent to the Workspace.

- `external_key_validation_failed` (HTTP status 400)

  The External Key failed Anthropic's validation, so the request was refused. The message gives the reason, if there is one.

- `external_key_validation_timed_out` (HTTP status 400)

  Anthropic's validation of the External Key did not finish in time, so the request was refused. Wait a moment, then send the request again.

- `external_storage_not_available` (HTTP status 400)

  External Storage isn't available for this Workspace, so only `internal` storage is accepted. The error's `message` says why.

- `grant_required` (HTTP status 400)

  Anthropic has not approved External Storage for the organization, for the Workspace or, for storage bound to a user profile, for that user profile. Contact your Anthropic account team.

- `human_review_not_available` (HTTP status 400)

  Human review can't be set as requested on this Workspace, so the request changed nothing. The error's `message` says what to do instead.

- `human_review_on_with_external_storage` (HTTP status 400)

  The request would leave the Workspace with `inference_data_privacy.safeguards_storage` set to External Storage and `inference_data_privacy.human_review` enabled. Anthropic doesn't offer human review of data in a customer's own storage. Set `human_review` to `disabled`, or `safeguards_storage` to `internal`.

- `invalid_storage_arn` (HTTP status 400)

  On Claude Platform on AWS, the External Storage ID in the request is neither a bucket ARN nor an `estrg_` ID, or is the `estrg_` ID of AWS storage. Name AWS storage by its bucket ARN, `arn:<partition>:s3:::<bucket_name>`, which responses return as its `id`.

- `key_profile_mismatch` (HTTP status 400)

  After this request, the External Key and the Workspace would not have the same user profile. A key and its Workspace must have the same user profile, or both have none.

- `organization_not_eligible` (HTTP status 400)

  The feature isn't offered to this organization. The error's `message` names the kind of organization or, when it names none, says to contact your Anthropic account team.

- `storage_capacity_reached` (HTTP status 400)

  Anthropic has no room for this External Storage at the moment. Contact your Anthropic account team.

- `storage_not_attachable` (HTTP status 400)

  This External Storage can't be attached to the setting named in `field`. The error's `message` says why.

- `storage_profile_mismatch` (HTTP status 400)

  The Workspace's storage and its user profile don't match: the Workspace and its storage must have the same user profile, or both have none.

- `storage_verification_failed` (HTTP status 400)

  The External Storage failed verification, so the request changed nothing. `failed_checks` lists what to fix.

- `transcripts_storage_required` (HTTP status 400)

  The request would leave the Workspace with `inference_data_privacy.human_review` disabled and `inference_data_privacy.transcripts_storage` not set to External Storage. With human review disabled, the organization reviews its own flagged requests, and for this Workspace it can receive them only in that storage.

- `user_profile_not_found` (HTTP status 400)

  The request depends on a user profile that does not exist in the organization or is no longer active. The request either names this user profile by ID, or names a resource, such as an External Key, that is bound to it.

- `workspace_policy_violation` (HTTP status 400)

  The request breaks the organization's Workspace Policy. The message says which rule it broke; an organization admin can see and change the policy in the Console.

- `sandbox_egress_restricted` (HTTP status 403)

  The request came from a Claude sandbox with restricted network access, which is not allowed to make this request. Send it from outside the sandbox, or from a sandbox with unrestricted network access.

- `external_key_changed` (HTTP status 409)

  The external key changed while the request was validating it. Send the request again.

- `authorization_check_unavailable` (HTTP status 503)

  One of the organization's approvals from Anthropic could not be read right now, so nothing was done. Retry, after the `Retry-After` delay if the response gives one.

- `workspace_created_incomplete` (HTTP status 503)

  The Workspace was created, but some of what the request asked for did not take effect, or may not have. Don't send the create again. The error's `message` says what to do with the Workspace at `workspace_id`.

#### Example

```bash
curl https://api.anthropic.com/v1/organizations/workspaces \
    -H 'Content-Type: application/json' \
    -H 'anthropic-version: 2026-10-21' \
    -H "Authorization: Bearer $ANTHROPIC_API_KEY" \
    -d '{
          "name": "Workspace Name",
          "display_color": "#6C5BB9",
          "external_key_id": "ekey_01SDCCSbTxrXDpWc1phhtcfK",
          "tags": {
            "env": "prod",
            "team": "platform"
          },
          "user_profile_id": "uprof_01SDCCSbTxrXDpWc1phhtcfK"
        }'
```

##### Response (200)

```json
{
  "id": "wrkspc_01AbCdEfGhJkLmNpQrStUvWx",
  "archived_at": "2024-11-01T23:59:27.427722Z",
  "compartment_id": "f8a7b6c5-4d3e-4f1a-8b9c-0d1e2f3a4b5c",
  "created_at": "2024-10-30T23:58:27.427722Z",
  "data_residency": {
    "allowed_inference_geos": "unrestricted",
    "default_inference_geo": "global",
    "workspace_geo": "us"
  },
  "display_color": "#6C5BB9",
  "external_key_id": "ekey_01SDCCSbTxrXDpWc1phhtcfK",
  "name": "Workspace Name",
  "tags": {
    "env": "prod",
    "team": "platform"
  },
  "type": "workspace",
  "user_profile_id": "uprof_01SDCCSbTxrXDpWc1phhtcfK",
  "inference_data_privacy": {
    "human_review": {
      "type": "disabled"
    },
    "safeguards_storage": {
      "type": "internal"
    },
    "transcripts_storage": {
      "type": "internal"
    }
  }
}
```

#### Example (Claude Platform on AWS)

```bash
curl https://aws-external-anthropic.$AWS_REGION.api.aws/v1/organizations/workspaces \
    -H 'Content-Type: application/json' \
    -H 'anthropic-version: 2026-10-21' \
    --aws-sigv4 "aws:amz:$AWS_REGION:aws-external-anthropic" \
    --user "$AWS_ACCESS_KEY_ID:$AWS_SECRET_ACCESS_KEY" \
    -H "x-amz-security-token: $AWS_SESSION_TOKEN" \
    -H "anthropic-workspace-id: $ANTHROPIC_AWS_WORKSPACE_ID" \
    -d '{
          "name": "Workspace Name",
          "display_color": "#6C5BB9",
          "external_key_id": "ekey_01SDCCSbTxrXDpWc1phhtcfK",
          "tags": {
            "env": "prod",
            "team": "platform"
          },
          "user_profile_id": "uprof_01SDCCSbTxrXDpWc1phhtcfK"
        }'
```

#### Example (Google Cloud, Anthropic managed)

```bash
curl https://claude.googleapis.com/v1/projects/$ANTHROPIC_GOOGLE_CLOUD_PROJECT/locations/global/claudeOrganization/invoke/v1/organizations/workspaces \
    -H 'Content-Type: application/json' \
    -H 'anthropic-version: 2026-10-21' \
    -H "Authorization: Bearer $(gcloud auth application-default print-access-token)" \
    -d '{
          "name": "Workspace Name",
          "display_color": "#6C5BB9",
          "external_key_id": "ekey_01SDCCSbTxrXDpWc1phhtcfK",
          "tags": {
            "env": "prod",
            "team": "platform"
          },
          "user_profile_id": "uprof_01SDCCSbTxrXDpWc1phhtcfK"
        }'
```

### Get Workspace

**GET** `/v1/organizations/workspaces/{workspace_id}`

Get Workspace

#### Path parameters

- `workspace_id: string`

  ID of the Workspace.

#### Headers

- `"anthropic-version": optional string`

  The version of the Claude API you want to use.

  Read more about versioning and our version history [here](https://platform.claude.com/docs/en/api/versioning?sdk=http).

- `"anthropic-beta": optional array of AnthropicBeta`

  Optional. Send `efs-2026-10-01` in this header to use this endpoint's beta features: additional parameters, accepted values and response fields.

  - `string`

  - `"computer-use-2024-10-22"`

  - `"computer-use-2025-01-24"`

  - `"output-128k-2025-02-19"`

  - `"mcp-client-2025-04-04"`

  - `"mcp-client-2025-11-20"`

  - `"dev-full-thinking-2025-05-14"`

  - `"interleaved-thinking-2025-05-14"`

  - `"code-execution-2025-05-22"`

  - `"context-1m-2025-08-07"`

  - `"context-management-2025-06-27"`

  - `"model-context-window-exceeded-2025-08-26"`

  - `"fast-mode-2026-02-01"`

  - `"output-300k-2026-03-24"`

  - `"user-profiles-2026-03-24"`

  - `"user-profiles-2026-08-18"`

  - `"user-profiles-2026-09-04"`

  - `"advisor-tool-2026-03-01"`

  - `"managed-agents-2026-04-01"`

  - `"dreaming-2026-04-21"`

  - `"thinking-token-count-2026-05-13"`

  - `"server-side-fallback-2026-06-01"`

  - `"server-side-fallback-2026-07-01"`

  - `"fallback-credit-2026-06-01"`

  - `"fallback-credit-2026-07-01"`

  - `"agent-memory-2026-07-22"`

  - `"mid-conversation-tool-changes-2026-07-01"`

  - `"compact-2026-01-12"`

  - `"computer-use-2025-11-24"`

  - `"mcp-tunnels-2026-06-22"`

  - `"structured-outputs-2025-11-13"`

  - `"task-budgets-2026-03-13"`

  - `"thinking-display-updates-2026-08-18"`

  - `"mid-conversation-output-config-2026-07-01"`

  - `"thinking-binding-controls-2026-08-01"`

  - `"mid-conversation-system-clear-at-2026-08-21"`

  - `"compact-2026-09-04"`

  - `"inline-tools-2026-09-15"`

  - `"mcp-client-2026-09-15"`

  - `"ce-plugins-2026-09-01"`

  - `"spend-limit-reads-2026-09-26"`

  - `"telemetry-destinations-2026-08-11"`

  - `"webhooks-2026-10-07"`

  - `"admin-user-sign-out-2026-10-08"`

  - `"message-threads-2026-08-12"`

  - `"analytics-usage-cost-2026-08-24"`

  - `"experimental-claude-tag-2026-10-21"`

  - `"admin-ip-allowlist-2026-10-22"`

  - `"ce-claude-code-managed-settings-2026-10-06"`

  - `"ce-connectors-2026-09-16"`

  - `"ce-project-tags-2026-10-09"`

  - `"efs-2026-10-01"`

  - `"google-managed-data-controls-2026-09-01"`

  - `"mcp-client-2026-11-21"`

  - `"platform-efs-attestation-2026-11-05"`

  - `"resumption-2026-10-08"`

  - `"thinking-display-titles-2026-12-01"`

  - `"user-profiles-billing-2026-10-01"`

#### Returns

- `BetaWorkspace object`

  - `type: "workspace"`

    Object type.

    For Workspaces, this is always `"workspace"`.

    default: workspace

  - `id: string`

    ID of the Workspace.

  - `archived_at: string or null`

    RFC 3339 datetime string indicating when the Workspace was archived, or `null` if the Workspace is not archived.

    format: date-time

  - `compartment_id: string`

    Identifier for this Workspace's encryption compartment. When you configure an
    AWS KMS customer-managed encryption key (CMEK) that isn't bound to a user
    profile, reference this value in your KMS key-policy condition so the key is
    scoped to this compartment. On GCP and Azure, Anthropic enforces the compartment
    binding automatically; you do not need to reference this value in your key
    configuration. See the CMEK integration guide for the required key
    configuration; unless your organization is on Claude Platform on AWS, it
    includes a separate value used during key validation. On Claude Platform on AWS
    there is no separate validation value: your organization's own key is validated
    against this Workspace's own value when it is attached, so if its key policy
    uses the compartment condition, add this value to it before attaching the key.

  - `created_at: string`

    RFC 3339 datetime string indicating when the Workspace was created.

    format: date-time

  - `data_residency: BetaDataResidency`

    Data residency configuration.

    - `allowed_inference_geos: array of BetaAllowedInferenceGeo or "unrestricted"`

      Permitted inference geo values. 'unrestricted' means all geos are allowed.

      - `Geos = array of BetaAllowedInferenceGeo`

        - `"global"`

        - `"us"`

      - `"unrestricted"`

    - `default_inference_geo: "global" or "us"`

      Default inference geo applied when requests omit the parameter.

      - `"global"`

      - `"us"`

    - `workspace_geo: "us"`

      Geographic region for workspace data storage. Immutable after creation.

  - `display_color: string`

    Hex color code representing the Workspace in the Anthropic Console.

  - `external_key_id: string or null`

    ID of the customer-managed encryption key (CMEK) configuration to use for this
    Workspace. Setting this field requires CMEK to be enabled for your
    organization. When set, data stored for this Workspace is encrypted with the
    referenced key. Create key configurations with the External Keys API. On
    Claude Platform on AWS the value for an AWS KMS key is the key's ARN, and your
    organization's own key must be a single-Region key in the same Region as the
    Workspace. If that key is outside the Workspace's AWS account, it can be attached
    only by updating an active Workspace. On that platform the key is validated
    against this Workspace when it is attached, so a key-policy problem is reported
    as an error on this request. This field is write-once: once a key is attached to
    a Workspace it cannot be detached or replaced. To rotate key material, rotate
    the underlying key on your cloud KMS; the `external_key_id` stays the same.

  - `name: string`

    Name of the Workspace.

  - `tags: map[string]`

    User-defined tags as string key-value pairs. Keys may not begin with `anthropic`.

  - `user_profile_id: string or null`

    ID of the user profile attached to the Workspace, or null if it has none. Every inference request through a Workspace that has a user profile must name that profile.

  - `inference_data_privacy: optional BetaInferenceDataPrivacy`

    Where the Workspace's retained inference data and transcript copies go, and whether Anthropic's human review applies. The API returns this object only if you send `efs-2026-10-01` in the `anthropic-beta` header. The object includes `safeguards_storage` even if your organization doesn't have External Storage enabled. Each of the object's other fields appears only if the corresponding feature is enabled.

    - `human_review: optional BetaAnthropicHumanReview`

      The Workspace's human review setting. Human review is off only while this is `disabled` and Anthropic's approval stands.

      - `type: "disabled" or "enabled"`

        - `"disabled"`

        - `"enabled"`

    - `safeguards_storage: optional BetaStorageMember`

      Where the data Anthropic's safeguards systems retain for the Workspace goes. `external` sends it to the External Storage that `external_storage_id` names. `internal` means no External Storage: it goes to Anthropic's storage or, on a cloud provider's platform, to that provider's storage. `none` means that the organization's zero data retention applies, even if External Storage is still attached. A recent change may not have taken effect yet.

      - `BetaInternalStorage object`

        No External Storage for this purpose.

        - `type: "internal"`

          default: internal

      - `BetaExternalStorageMember object`

        The organization's External Storage that `external_storage_id` names.

        - `type: "external"`

          default: external

        - `external_storage_id: string`

          The External Storage ID, which starts with `estrg_`. Through Claude Platform on AWS, storage whose `provider_config.type` is `aws` has its bucket ARN as its ID instead: `arn:<partition>:s3:::<bucket_name>`, where `<partition>` is the partition of the bucket's region.

      - `BetaNoStorage object`

        The organization's zero data retention applies. For `safeguards_storage` only.

        - `type: "none"`

          default: none

    - `transcripts_storage: optional BetaStorageMember`

      Where copies of the Workspace's transcripts and its cases (Anthropic's safety findings about those transcripts) go. `external` sends them to the External Storage that `external_storage_id` names. `internal` means no External Storage, so no copies are made. A recent change may not have taken effect yet.

#### Example

```bash
curl https://api.anthropic.com/v1/organizations/workspaces/$WORKSPACE_ID \
    -H 'anthropic-version: 2026-10-21' \
    -H "Authorization: Bearer $ANTHROPIC_API_KEY"
```

##### Response (200)

```json
{
  "id": "wrkspc_01AbCdEfGhJkLmNpQrStUvWx",
  "archived_at": "2024-11-01T23:59:27.427722Z",
  "compartment_id": "f8a7b6c5-4d3e-4f1a-8b9c-0d1e2f3a4b5c",
  "created_at": "2024-10-30T23:58:27.427722Z",
  "data_residency": {
    "allowed_inference_geos": "unrestricted",
    "default_inference_geo": "global",
    "workspace_geo": "us"
  },
  "display_color": "#6C5BB9",
  "external_key_id": "ekey_01SDCCSbTxrXDpWc1phhtcfK",
  "name": "Workspace Name",
  "tags": {
    "env": "prod",
    "team": "platform"
  },
  "type": "workspace",
  "user_profile_id": "uprof_01SDCCSbTxrXDpWc1phhtcfK",
  "inference_data_privacy": {
    "human_review": {
      "type": "disabled"
    },
    "safeguards_storage": {
      "type": "internal"
    },
    "transcripts_storage": {
      "type": "internal"
    }
  }
}
```

#### Example (Claude Platform on AWS)

```bash
curl https://aws-external-anthropic.$AWS_REGION.api.aws/v1/organizations/workspaces/$WORKSPACE_ID \
    -H 'anthropic-version: 2026-10-21' \
    --aws-sigv4 "aws:amz:$AWS_REGION:aws-external-anthropic" \
    --user "$AWS_ACCESS_KEY_ID:$AWS_SECRET_ACCESS_KEY" \
    -H "x-amz-security-token: $AWS_SESSION_TOKEN" \
    -H "anthropic-workspace-id: $ANTHROPIC_AWS_WORKSPACE_ID"
```

#### Example (Google Cloud, Anthropic managed)

```bash
curl https://claude.googleapis.com/v1/projects/$ANTHROPIC_GOOGLE_CLOUD_PROJECT/locations/global/claudeOrganization/invoke/v1/organizations/workspaces/$WORKSPACE_ID \
    -H 'anthropic-version: 2026-10-21' \
    -H "Authorization: Bearer $(gcloud auth application-default print-access-token)"
```

### Update Workspace

**POST** `/v1/organizations/workspaces/{workspace_id}`

Update Workspace

#### Path parameters

- `workspace_id: string`

#### Headers

- `"anthropic-version": optional string`

  The version of the Claude API you want to use.

  Read more about versioning and our version history [here](https://platform.claude.com/docs/en/api/versioning?sdk=http).

- `"anthropic-beta": optional array of AnthropicBeta`

  Optional. Send `efs-2026-10-01` in this header to use this endpoint's beta features: additional parameters, accepted values and response fields.

  - `string`

  - `"computer-use-2024-10-22"`

  - `"computer-use-2025-01-24"`

  - `"output-128k-2025-02-19"`

  - `"mcp-client-2025-04-04"`

  - `"mcp-client-2025-11-20"`

  - `"dev-full-thinking-2025-05-14"`

  - `"interleaved-thinking-2025-05-14"`

  - `"code-execution-2025-05-22"`

  - `"context-1m-2025-08-07"`

  - `"context-management-2025-06-27"`

  - `"model-context-window-exceeded-2025-08-26"`

  - `"fast-mode-2026-02-01"`

  - `"output-300k-2026-03-24"`

  - `"user-profiles-2026-03-24"`

  - `"user-profiles-2026-08-18"`

  - `"user-profiles-2026-09-04"`

  - `"advisor-tool-2026-03-01"`

  - `"managed-agents-2026-04-01"`

  - `"dreaming-2026-04-21"`

  - `"thinking-token-count-2026-05-13"`

  - `"server-side-fallback-2026-06-01"`

  - `"server-side-fallback-2026-07-01"`

  - `"fallback-credit-2026-06-01"`

  - `"fallback-credit-2026-07-01"`

  - `"agent-memory-2026-07-22"`

  - `"mid-conversation-tool-changes-2026-07-01"`

  - `"compact-2026-01-12"`

  - `"computer-use-2025-11-24"`

  - `"mcp-tunnels-2026-06-22"`

  - `"structured-outputs-2025-11-13"`

  - `"task-budgets-2026-03-13"`

  - `"thinking-display-updates-2026-08-18"`

  - `"mid-conversation-output-config-2026-07-01"`

  - `"thinking-binding-controls-2026-08-01"`

  - `"mid-conversation-system-clear-at-2026-08-21"`

  - `"compact-2026-09-04"`

  - `"inline-tools-2026-09-15"`

  - `"mcp-client-2026-09-15"`

  - `"ce-plugins-2026-09-01"`

  - `"spend-limit-reads-2026-09-26"`

  - `"telemetry-destinations-2026-08-11"`

  - `"webhooks-2026-10-07"`

  - `"admin-user-sign-out-2026-10-08"`

  - `"message-threads-2026-08-12"`

  - `"analytics-usage-cost-2026-08-24"`

  - `"experimental-claude-tag-2026-10-21"`

  - `"admin-ip-allowlist-2026-10-22"`

  - `"ce-claude-code-managed-settings-2026-10-06"`

  - `"ce-connectors-2026-09-16"`

  - `"ce-project-tags-2026-10-09"`

  - `"efs-2026-10-01"`

  - `"google-managed-data-controls-2026-09-01"`

  - `"mcp-client-2026-11-21"`

  - `"platform-efs-attestation-2026-11-05"`

  - `"resumption-2026-10-08"`

  - `"thinking-display-titles-2026-12-01"`

  - `"user-profiles-billing-2026-10-01"`

#### Body parameters

- `data_residency: optional BetaDataResidencyUpdateConfig or null`

  Data residency configuration for the workspace.

  - `allowed_inference_geos: optional array of BetaAllowedInferenceGeo or "unrestricted" or null`

    Permitted inference geo values. Use 'unrestricted' to allow all geos, or a list of specific geos.

    - `Geos = array of BetaAllowedInferenceGeo`

      - `"global"`

      - `"us"`

    - `"unrestricted"`

  - `default_inference_geo: optional "global" or "us" or null`

    Default inference geo applied when requests omit the parameter. Must be a member of `allowed_inference_geos` unless `allowed_inference_geos` is `"unrestricted"`.

    - `"global"`

    - `"us"`

- `display_color: optional string`

  Hex color code representing the Workspace in the Anthropic Console.

  maxLength: 7, pattern: ^#[0-9A-Fa-f]{6}$

- `external_key_id: optional string`

  ID of the customer-managed encryption key (CMEK) configuration to use for this
  Workspace. Setting this field requires CMEK to be enabled for your
  organization. When set, data stored for this Workspace is encrypted with the
  referenced key. Create key configurations with the External Keys API. On
  Claude Platform on AWS the value for an AWS KMS key is the key's ARN, and your
  organization's own key must be a single-Region key in the same Region as the
  Workspace. If that key is outside the Workspace's AWS account, it can be attached
  only by updating an active Workspace. On that platform the key is validated
  against this Workspace when it is attached, so a key-policy problem is reported
  as an error on this request. This field is write-once: once a key is attached to
  a Workspace it cannot be detached or replaced. To rotate key material, rotate
  the underlying key on your cloud KMS; the `external_key_id` stays the same.

- `inference_data_privacy: optional BetaInferenceDataPrivacyUpdateParam`

  Changes to where the Workspace's retained inference data and transcript copies go, and to whether Anthropic's human review applies. Requires the `efs-2026-10-01` `anthropic-beta` value. An omitted member is unchanged. Cannot be null. To set this field, use an OAuth token or an API key that belongs to a user or a service account. An Admin API key can only set `safeguards_storage` to `none`, and only if the organization is on zero data retention and the change doesn't detach storage.

  - `human_review: optional BetaAnthropicHumanReviewParam`

    Whether Anthropic's human review applies to the Workspace from now on. `disabled` needs Anthropic's approval. When omitted, unchanged. Cannot be null.

    - `type: "disabled" or "enabled"`

      - `"disabled"`

      - `"enabled"`

  - `safeguards_storage: optional BetaStorageMemberParam`

    Where the data Anthropic's safeguards systems retain for the Workspace goes once the change takes effect. `external` sends it to the External Storage that `external_storage_id` names. `internal` means no External Storage: it goes to Anthropic's storage or, on a cloud provider's platform, to that provider's storage. Organizations with zero data retention must use the Console to change to `internal`. For these organizations, `none` turns retention off and detaches this field's External Storage, while changing to `external` turns retention on. If an existing Workspace can't change to `external`, create a new one with that storage. When omitted, unchanged. Cannot be null.

    - `BetaInternalStorageParam object`

      No External Storage for this purpose.

      - `type: "internal"`

    - `BetaExternalStorageMemberParam object`

      The organization's External Storage that `external_storage_id` names.

      - `type: "external"`

      - `external_storage_id: string`

        The External Storage ID, which starts with `estrg_`. Through Claude Platform on AWS, storage whose `provider_config.type` is `aws` has its bucket ARN as its ID instead: `arn:<partition>:s3:::<bucket_name>`, where `<partition>` is the partition of the bucket's region.

    - `BetaNoStorageParam object`

      The organization's zero data retention applies. For `safeguards_storage` only.

      - `type: "none"`

  - `transcripts_storage: optional BetaStorageMemberParam`

    Where copies of the Workspace's transcripts and its cases (Anthropic's safety findings about those transcripts) go once the change takes effect. `external` sends them to the External Storage that `external_storage_id` names. `internal` means no External Storage, so no more copies are made. When omitted, unchanged. Cannot be null.

- `name: optional string`

  Name of the Workspace.

  minLength: 1, maxLength: 255

- `tags: optional map[string] or null`

  User-defined tags as string key-value pairs. Keys may not begin with `anthropic`.

- `user_profile_id: optional string`

  ID of a user profile to attach to the Workspace. Every inference request through the Workspace must then name this user profile; the API rejects a request that names none or a different one. Once set, it can't be replaced or removed (sending the same ID again changes nothing), and the user profile can't be deleted until every Workspace that has it is archived. It can't be set on a Workspace whose External Key isn't bound to this user profile. The default Workspace can't have a user profile.

#### Returns

- `BetaWorkspace object`

  - `type: "workspace"`

    Object type.

    For Workspaces, this is always `"workspace"`.

    default: workspace

  - `id: string`

    ID of the Workspace.

  - `archived_at: string or null`

    RFC 3339 datetime string indicating when the Workspace was archived, or `null` if the Workspace is not archived.

    format: date-time

  - `compartment_id: string`

    Identifier for this Workspace's encryption compartment. When you configure an
    AWS KMS customer-managed encryption key (CMEK) that isn't bound to a user
    profile, reference this value in your KMS key-policy condition so the key is
    scoped to this compartment. On GCP and Azure, Anthropic enforces the compartment
    binding automatically; you do not need to reference this value in your key
    configuration. See the CMEK integration guide for the required key
    configuration; unless your organization is on Claude Platform on AWS, it
    includes a separate value used during key validation. On Claude Platform on AWS
    there is no separate validation value: your organization's own key is validated
    against this Workspace's own value when it is attached, so if its key policy
    uses the compartment condition, add this value to it before attaching the key.

  - `created_at: string`

    RFC 3339 datetime string indicating when the Workspace was created.

    format: date-time

  - `data_residency: BetaDataResidency`

    Data residency configuration.

    - `allowed_inference_geos: array of BetaAllowedInferenceGeo or "unrestricted"`

      Permitted inference geo values. 'unrestricted' means all geos are allowed.

      - `Geos = array of BetaAllowedInferenceGeo`

        - `"global"`

        - `"us"`

      - `"unrestricted"`

    - `default_inference_geo: "global" or "us"`

      Default inference geo applied when requests omit the parameter.

      - `"global"`

      - `"us"`

    - `workspace_geo: "us"`

      Geographic region for workspace data storage. Immutable after creation.

  - `display_color: string`

    Hex color code representing the Workspace in the Anthropic Console.

  - `external_key_id: string or null`

    ID of the customer-managed encryption key (CMEK) configuration to use for this
    Workspace. Setting this field requires CMEK to be enabled for your
    organization. When set, data stored for this Workspace is encrypted with the
    referenced key. Create key configurations with the External Keys API. On
    Claude Platform on AWS the value for an AWS KMS key is the key's ARN, and your
    organization's own key must be a single-Region key in the same Region as the
    Workspace. If that key is outside the Workspace's AWS account, it can be attached
    only by updating an active Workspace. On that platform the key is validated
    against this Workspace when it is attached, so a key-policy problem is reported
    as an error on this request. This field is write-once: once a key is attached to
    a Workspace it cannot be detached or replaced. To rotate key material, rotate
    the underlying key on your cloud KMS; the `external_key_id` stays the same.

  - `name: string`

    Name of the Workspace.

  - `tags: map[string]`

    User-defined tags as string key-value pairs. Keys may not begin with `anthropic`.

  - `user_profile_id: string or null`

    ID of the user profile attached to the Workspace, or null if it has none. Every inference request through a Workspace that has a user profile must name that profile.

  - `inference_data_privacy: optional BetaInferenceDataPrivacy`

    Where the Workspace's retained inference data and transcript copies go, and whether Anthropic's human review applies. The API returns this object only if you send `efs-2026-10-01` in the `anthropic-beta` header. The object includes `safeguards_storage` even if your organization doesn't have External Storage enabled. Each of the object's other fields appears only if the corresponding feature is enabled.

    - `human_review: optional BetaAnthropicHumanReview`

      The Workspace's human review setting. Human review is off only while this is `disabled` and Anthropic's approval stands.

      - `type: "disabled" or "enabled"`

        - `"disabled"`

        - `"enabled"`

    - `safeguards_storage: optional BetaStorageMember`

      Where the data Anthropic's safeguards systems retain for the Workspace goes. `external` sends it to the External Storage that `external_storage_id` names. `internal` means no External Storage: it goes to Anthropic's storage or, on a cloud provider's platform, to that provider's storage. `none` means that the organization's zero data retention applies, even if External Storage is still attached. A recent change may not have taken effect yet.

      - `BetaInternalStorage object`

        No External Storage for this purpose.

        - `type: "internal"`

          default: internal

      - `BetaExternalStorageMember object`

        The organization's External Storage that `external_storage_id` names.

        - `type: "external"`

          default: external

        - `external_storage_id: string`

          The External Storage ID, which starts with `estrg_`. Through Claude Platform on AWS, storage whose `provider_config.type` is `aws` has its bucket ARN as its ID instead: `arn:<partition>:s3:::<bucket_name>`, where `<partition>` is the partition of the bucket's region.

      - `BetaNoStorage object`

        The organization's zero data retention applies. For `safeguards_storage` only.

        - `type: "none"`

          default: none

    - `transcripts_storage: optional BetaStorageMember`

      Where copies of the Workspace's transcripts and its cases (Anthropic's safety findings about those transcripts) go. `external` sends them to the External Storage that `external_storage_id` names. `internal` means no External Storage, so no copies are made. A recent change may not have taken effect yet.

#### Errors

Any method can also return the general [HTTP errors](https://platform.claude.com/docs/en/api/errors?sdk=http).

Each code below is the value of `error.details.error_code` in the response body.

- `access_transparency_required` (HTTP status 400)

  The request needs Access Transparency, which is off, and can't turn it on. The error's `message` says what to do next.

- `approval_required` (HTTP status 400)

  Turning human review off needs Anthropic's approval for the organization, and the organization doesn't have it. Contact Anthropic support to request approval.

- `baa_confirmation_required` (HTTP status 400)

  The organization has a Business Associate Agreement (BAA), which does not cover Enterprise Frontier Safeguards, so the request changed nothing. Make the change in the Claude Console and confirm that no protected health information (PHI) will be sent to the Workspace.

- `external_key_validation_failed` (HTTP status 400)

  The External Key failed Anthropic's validation, so the request was refused. The message gives the reason, if there is one.

- `external_key_validation_timed_out` (HTTP status 400)

  Anthropic's validation of the External Key did not finish in time, so the request was refused. Wait a moment, then send the request again.

- `external_storage_not_available` (HTTP status 400)

  External Storage isn't available for this Workspace, so only `internal` storage is accepted. The error's `message` says why.

- `grant_required` (HTTP status 400)

  Anthropic has not approved External Storage for the organization, for the Workspace or, for storage bound to a user profile, for that user profile. Contact your Anthropic account team.

- `human_review_not_available` (HTTP status 400)

  Human review can't be set as requested on this Workspace, so the request changed nothing. The error's `message` says what to do instead.

- `human_review_on_with_external_storage` (HTTP status 400)

  The request would leave the Workspace with `inference_data_privacy.safeguards_storage` set to External Storage and `inference_data_privacy.human_review` enabled. Anthropic doesn't offer human review of data in a customer's own storage. Set `human_review` to `disabled`, or `safeguards_storage` to `internal`.

- `invalid_storage_arn` (HTTP status 400)

  On Claude Platform on AWS, the External Storage ID in the request is neither a bucket ARN nor an `estrg_` ID, or is the `estrg_` ID of AWS storage. Name AWS storage by its bucket ARN, `arn:<partition>:s3:::<bucket_name>`, which responses return as its `id`.

- `key_profile_mismatch` (HTTP status 400)

  After this request, the External Key and the Workspace would not have the same user profile. A key and its Workspace must have the same user profile, or both have none.

- `organization_not_eligible` (HTTP status 400)

  The feature isn't offered to this organization. The error's `message` names the kind of organization or, when it names none, says to contact your Anthropic account team.

- `storage_attach_limit_reached` (HTTP status 400)

  The Workspace has reached its limit of 100 different External Storage resources attached over its lifetime. Detached storage counts toward the limit until it is deleted.

- `storage_capacity_reached` (HTTP status 400)

  Anthropic has no room for this External Storage at the moment. Contact your Anthropic account team.

- `storage_not_attachable` (HTTP status 400)

  This External Storage can't be attached to the setting named in `field`. The error's `message` says why.

- `storage_profile_mismatch` (HTTP status 400)

  The Workspace's storage and its user profile don't match: the Workspace and its storage must have the same user profile, or both have none.

- `storage_profile_still_required` (HTTP status 400)

  This storage is bound to a different user profile from storage the Workspace has attached, or from active or draining storage it once had for safeguards data. Detaching storage the Workspace uses only for transcripts clears this. Detaching safeguards storage doesn't, so use a new Workspace instead.

- `storage_verification_failed` (HTTP status 400)

  The External Storage failed verification, so the request changed nothing. `failed_checks` lists what to fix.

- `transcripts_storage_required` (HTTP status 400)

  The request would leave the Workspace with `inference_data_privacy.human_review` disabled and `inference_data_privacy.transcripts_storage` not set to External Storage. With human review disabled, the organization reviews its own flagged requests, and for this Workspace it can receive them only in that storage.

- `user_profile_cleared` (HTTP status 400)

  An earlier delete of a user profile removed it from the Workspace, and a user profile can't be attached to that Workspace again. Create a new Workspace for the user profile.

- `user_profile_not_found` (HTTP status 400)

  The request depends on a user profile that does not exist in the organization or is no longer active. The request either names this user profile by ID, or names a resource, such as an External Key, that is bound to it.

- `workspace_policy_violation` (HTTP status 400)

  The request breaks the organization's Workspace Policy. The message says which rule it broke; an organization admin can see and change the policy in the Console.

- `sandbox_egress_restricted` (HTTP status 403)

  The request came from a Claude sandbox with restricted network access, which is not allowed to make this request. Send it from outside the sandbox, or from a sandbox with unrestricted network access.

- `external_key_changed` (HTTP status 409)

  The external key changed while the request was validating it. Send the request again.

- `storage_changed_concurrently` (HTTP status 409)

  Another request changed this storage setting while this one was running, so this request left it as it is. Read the Workspace and send the request again if you still want the change.

- `workspace_changed_concurrently` (HTTP status 409)

  Another request changed the Workspace, so this request left the setting named in `field` as it is. The error's `message` says which of this request's other changes are in place. Read the Workspace and send the request again if you still want the change.

- `authorization_check_unavailable` (HTTP status 503)

  One of the organization's approvals from Anthropic could not be read right now, so nothing was done. Retry, after the `Retry-After` delay if the response gives one.

- `change_outcome_unknown` (HTTP status 503)

  Some of the request's changes may have been saved and others not. Send the same request again to finish it; changes already saved aren't repeated.

#### Example

```bash
curl https://api.anthropic.com/v1/organizations/workspaces/$WORKSPACE_ID \
    -H 'Content-Type: application/json' \
    -H 'anthropic-version: 2026-10-21' \
    -H "Authorization: Bearer $ANTHROPIC_API_KEY" \
    -d '{
          "display_color": "#6C5BB9",
          "external_key_id": "ekey_01SDCCSbTxrXDpWc1phhtcfK",
          "name": "Workspace Name",
          "tags": {
            "env": "prod",
            "team": "platform"
          },
          "user_profile_id": "uprof_01SDCCSbTxrXDpWc1phhtcfK"
        }'
```

##### Response (200)

```json
{
  "id": "wrkspc_01AbCdEfGhJkLmNpQrStUvWx",
  "archived_at": "2024-11-01T23:59:27.427722Z",
  "compartment_id": "f8a7b6c5-4d3e-4f1a-8b9c-0d1e2f3a4b5c",
  "created_at": "2024-10-30T23:58:27.427722Z",
  "data_residency": {
    "allowed_inference_geos": "unrestricted",
    "default_inference_geo": "global",
    "workspace_geo": "us"
  },
  "display_color": "#6C5BB9",
  "external_key_id": "ekey_01SDCCSbTxrXDpWc1phhtcfK",
  "name": "Workspace Name",
  "tags": {
    "env": "prod",
    "team": "platform"
  },
  "type": "workspace",
  "user_profile_id": "uprof_01SDCCSbTxrXDpWc1phhtcfK",
  "inference_data_privacy": {
    "human_review": {
      "type": "disabled"
    },
    "safeguards_storage": {
      "type": "internal"
    },
    "transcripts_storage": {
      "type": "internal"
    }
  }
}
```

#### Example (Claude Platform on AWS)

```bash
curl https://aws-external-anthropic.$AWS_REGION.api.aws/v1/organizations/workspaces/$WORKSPACE_ID \
    -H 'Content-Type: application/json' \
    -H 'anthropic-version: 2026-10-21' \
    --aws-sigv4 "aws:amz:$AWS_REGION:aws-external-anthropic" \
    --user "$AWS_ACCESS_KEY_ID:$AWS_SECRET_ACCESS_KEY" \
    -H "x-amz-security-token: $AWS_SESSION_TOKEN" \
    -H "anthropic-workspace-id: $ANTHROPIC_AWS_WORKSPACE_ID" \
    -d '{
          "display_color": "#6C5BB9",
          "external_key_id": "ekey_01SDCCSbTxrXDpWc1phhtcfK",
          "name": "Workspace Name",
          "tags": {
            "env": "prod",
            "team": "platform"
          },
          "user_profile_id": "uprof_01SDCCSbTxrXDpWc1phhtcfK"
        }'
```

#### Example (Google Cloud, Anthropic managed)

```bash
curl https://claude.googleapis.com/v1/projects/$ANTHROPIC_GOOGLE_CLOUD_PROJECT/locations/global/claudeOrganization/invoke/v1/organizations/workspaces/$WORKSPACE_ID \
    -H 'Content-Type: application/json' \
    -H 'anthropic-version: 2026-10-21' \
    -H "Authorization: Bearer $(gcloud auth application-default print-access-token)" \
    -d '{
          "display_color": "#6C5BB9",
          "external_key_id": "ekey_01SDCCSbTxrXDpWc1phhtcfK",
          "name": "Workspace Name",
          "tags": {
            "env": "prod",
            "team": "platform"
          },
          "user_profile_id": "uprof_01SDCCSbTxrXDpWc1phhtcfK"
        }'
```

### Archive Workspace

**POST** `/v1/organizations/workspaces/{workspace_id}/archive`

Archive Workspace

#### Path parameters

- `workspace_id: string`

#### Headers

- `"anthropic-version": optional string`

  The version of the Claude API you want to use.

  Read more about versioning and our version history [here](https://platform.claude.com/docs/en/api/versioning?sdk=http).

- `"anthropic-beta": optional array of AnthropicBeta`

  Optional. Send `efs-2026-10-01` in this header to use this endpoint's beta features: additional parameters, accepted values and response fields.

  - `string`

  - `"computer-use-2024-10-22"`

  - `"computer-use-2025-01-24"`

  - `"output-128k-2025-02-19"`

  - `"mcp-client-2025-04-04"`

  - `"mcp-client-2025-11-20"`

  - `"dev-full-thinking-2025-05-14"`

  - `"interleaved-thinking-2025-05-14"`

  - `"code-execution-2025-05-22"`

  - `"context-1m-2025-08-07"`

  - `"context-management-2025-06-27"`

  - `"model-context-window-exceeded-2025-08-26"`

  - `"fast-mode-2026-02-01"`

  - `"output-300k-2026-03-24"`

  - `"user-profiles-2026-03-24"`

  - `"user-profiles-2026-08-18"`

  - `"user-profiles-2026-09-04"`

  - `"advisor-tool-2026-03-01"`

  - `"managed-agents-2026-04-01"`

  - `"dreaming-2026-04-21"`

  - `"thinking-token-count-2026-05-13"`

  - `"server-side-fallback-2026-06-01"`

  - `"server-side-fallback-2026-07-01"`

  - `"fallback-credit-2026-06-01"`

  - `"fallback-credit-2026-07-01"`

  - `"agent-memory-2026-07-22"`

  - `"mid-conversation-tool-changes-2026-07-01"`

  - `"compact-2026-01-12"`

  - `"computer-use-2025-11-24"`

  - `"mcp-tunnels-2026-06-22"`

  - `"structured-outputs-2025-11-13"`

  - `"task-budgets-2026-03-13"`

  - `"thinking-display-updates-2026-08-18"`

  - `"mid-conversation-output-config-2026-07-01"`

  - `"thinking-binding-controls-2026-08-01"`

  - `"mid-conversation-system-clear-at-2026-08-21"`

  - `"compact-2026-09-04"`

  - `"inline-tools-2026-09-15"`

  - `"mcp-client-2026-09-15"`

  - `"ce-plugins-2026-09-01"`

  - `"spend-limit-reads-2026-09-26"`

  - `"telemetry-destinations-2026-08-11"`

  - `"webhooks-2026-10-07"`

  - `"admin-user-sign-out-2026-10-08"`

  - `"message-threads-2026-08-12"`

  - `"analytics-usage-cost-2026-08-24"`

  - `"experimental-claude-tag-2026-10-21"`

  - `"admin-ip-allowlist-2026-10-22"`

  - `"ce-claude-code-managed-settings-2026-10-06"`

  - `"ce-connectors-2026-09-16"`

  - `"ce-project-tags-2026-10-09"`

  - `"efs-2026-10-01"`

  - `"google-managed-data-controls-2026-09-01"`

  - `"mcp-client-2026-11-21"`

  - `"platform-efs-attestation-2026-11-05"`

  - `"resumption-2026-10-08"`

  - `"thinking-display-titles-2026-12-01"`

  - `"user-profiles-billing-2026-10-01"`

#### Returns

- `BetaWorkspace object`

  - `type: "workspace"`

    Object type.

    For Workspaces, this is always `"workspace"`.

    default: workspace

  - `id: string`

    ID of the Workspace.

  - `archived_at: string or null`

    RFC 3339 datetime string indicating when the Workspace was archived, or `null` if the Workspace is not archived.

    format: date-time

  - `compartment_id: string`

    Identifier for this Workspace's encryption compartment. When you configure an
    AWS KMS customer-managed encryption key (CMEK) that isn't bound to a user
    profile, reference this value in your KMS key-policy condition so the key is
    scoped to this compartment. On GCP and Azure, Anthropic enforces the compartment
    binding automatically; you do not need to reference this value in your key
    configuration. See the CMEK integration guide for the required key
    configuration; unless your organization is on Claude Platform on AWS, it
    includes a separate value used during key validation. On Claude Platform on AWS
    there is no separate validation value: your organization's own key is validated
    against this Workspace's own value when it is attached, so if its key policy
    uses the compartment condition, add this value to it before attaching the key.

  - `created_at: string`

    RFC 3339 datetime string indicating when the Workspace was created.

    format: date-time

  - `data_residency: BetaDataResidency`

    Data residency configuration.

    - `allowed_inference_geos: array of BetaAllowedInferenceGeo or "unrestricted"`

      Permitted inference geo values. 'unrestricted' means all geos are allowed.

      - `Geos = array of BetaAllowedInferenceGeo`

        - `"global"`

        - `"us"`

      - `"unrestricted"`

    - `default_inference_geo: "global" or "us"`

      Default inference geo applied when requests omit the parameter.

      - `"global"`

      - `"us"`

    - `workspace_geo: "us"`

      Geographic region for workspace data storage. Immutable after creation.

  - `display_color: string`

    Hex color code representing the Workspace in the Anthropic Console.

  - `external_key_id: string or null`

    ID of the customer-managed encryption key (CMEK) configuration to use for this
    Workspace. Setting this field requires CMEK to be enabled for your
    organization. When set, data stored for this Workspace is encrypted with the
    referenced key. Create key configurations with the External Keys API. On
    Claude Platform on AWS the value for an AWS KMS key is the key's ARN, and your
    organization's own key must be a single-Region key in the same Region as the
    Workspace. If that key is outside the Workspace's AWS account, it can be attached
    only by updating an active Workspace. On that platform the key is validated
    against this Workspace when it is attached, so a key-policy problem is reported
    as an error on this request. This field is write-once: once a key is attached to
    a Workspace it cannot be detached or replaced. To rotate key material, rotate
    the underlying key on your cloud KMS; the `external_key_id` stays the same.

  - `name: string`

    Name of the Workspace.

  - `tags: map[string]`

    User-defined tags as string key-value pairs. Keys may not begin with `anthropic`.

  - `user_profile_id: string or null`

    ID of the user profile attached to the Workspace, or null if it has none. Every inference request through a Workspace that has a user profile must name that profile.

  - `inference_data_privacy: optional BetaInferenceDataPrivacy`

    Where the Workspace's retained inference data and transcript copies go, and whether Anthropic's human review applies. The API returns this object only if you send `efs-2026-10-01` in the `anthropic-beta` header. The object includes `safeguards_storage` even if your organization doesn't have External Storage enabled. Each of the object's other fields appears only if the corresponding feature is enabled.

    - `human_review: optional BetaAnthropicHumanReview`

      The Workspace's human review setting. Human review is off only while this is `disabled` and Anthropic's approval stands.

      - `type: "disabled" or "enabled"`

        - `"disabled"`

        - `"enabled"`

    - `safeguards_storage: optional BetaStorageMember`

      Where the data Anthropic's safeguards systems retain for the Workspace goes. `external` sends it to the External Storage that `external_storage_id` names. `internal` means no External Storage: it goes to Anthropic's storage or, on a cloud provider's platform, to that provider's storage. `none` means that the organization's zero data retention applies, even if External Storage is still attached. A recent change may not have taken effect yet.

      - `BetaInternalStorage object`

        No External Storage for this purpose.

        - `type: "internal"`

          default: internal

      - `BetaExternalStorageMember object`

        The organization's External Storage that `external_storage_id` names.

        - `type: "external"`

          default: external

        - `external_storage_id: string`

          The External Storage ID, which starts with `estrg_`. Through Claude Platform on AWS, storage whose `provider_config.type` is `aws` has its bucket ARN as its ID instead: `arn:<partition>:s3:::<bucket_name>`, where `<partition>` is the partition of the bucket's region.

      - `BetaNoStorage object`

        The organization's zero data retention applies. For `safeguards_storage` only.

        - `type: "none"`

          default: none

    - `transcripts_storage: optional BetaStorageMember`

      Where copies of the Workspace's transcripts and its cases (Anthropic's safety findings about those transcripts) go. `external` sends them to the External Storage that `external_storage_id` names. `internal` means no External Storage, so no copies are made. A recent change may not have taken effect yet.

#### Errors

Any method can also return the general [HTTP errors](https://platform.claude.com/docs/en/api/errors?sdk=http).

Each code below is the value of `error.details.error_code` in the response body.

- `sandbox_egress_restricted` (HTTP status 403)

  The request came from a Claude sandbox with restricted network access, which is not allowed to make this request. Send it from outside the sandbox, or from a sandbox with unrestricted network access.

- `storage_attached_during_archive` (HTTP status 409)

  The Workspace was archived, but External Storage was attached to it during the archive and is still attached. To detach it, archive the Workspace again as a caller with the `data-controls:external-storage:attach` permission.

#### Example

```bash
curl https://api.anthropic.com/v1/organizations/workspaces/$WORKSPACE_ID/archive \
    -X POST \
    -H 'Content-Length: 0' \
    -H 'anthropic-version: 2026-10-21' \
    -H "Authorization: Bearer $ANTHROPIC_API_KEY"
```

##### Response (200)

```json
{
  "id": "wrkspc_01AbCdEfGhJkLmNpQrStUvWx",
  "archived_at": "2024-11-01T23:59:27.427722Z",
  "compartment_id": "f8a7b6c5-4d3e-4f1a-8b9c-0d1e2f3a4b5c",
  "created_at": "2024-10-30T23:58:27.427722Z",
  "data_residency": {
    "allowed_inference_geos": "unrestricted",
    "default_inference_geo": "global",
    "workspace_geo": "us"
  },
  "display_color": "#6C5BB9",
  "external_key_id": "ekey_01SDCCSbTxrXDpWc1phhtcfK",
  "name": "Workspace Name",
  "tags": {
    "env": "prod",
    "team": "platform"
  },
  "type": "workspace",
  "user_profile_id": "uprof_01SDCCSbTxrXDpWc1phhtcfK",
  "inference_data_privacy": {
    "human_review": {
      "type": "disabled"
    },
    "safeguards_storage": {
      "type": "internal"
    },
    "transcripts_storage": {
      "type": "internal"
    }
  }
}
```

#### Example (Claude Platform on AWS)

```bash
curl https://aws-external-anthropic.$AWS_REGION.api.aws/v1/organizations/workspaces/$WORKSPACE_ID/archive \
    -X POST \
    -H 'anthropic-version: 2026-10-21' \
    --aws-sigv4 "aws:amz:$AWS_REGION:aws-external-anthropic" \
    --user "$AWS_ACCESS_KEY_ID:$AWS_SECRET_ACCESS_KEY" \
    -H "x-amz-security-token: $AWS_SESSION_TOKEN" \
    -H "anthropic-workspace-id: $ANTHROPIC_AWS_WORKSPACE_ID"
```

#### Example (Google Cloud, Anthropic managed)

```bash
curl https://claude.googleapis.com/v1/projects/$ANTHROPIC_GOOGLE_CLOUD_PROJECT/locations/global/claudeOrganization/invoke/v1/organizations/workspaces/$WORKSPACE_ID/archive \
    -X POST \
    -H 'Content-Length: 0' \
    -H 'anthropic-version: 2026-10-21' \
    -H "Authorization: Bearer $(gcloud auth application-default print-access-token)"
```

## Beta › Organization › Workspaces › Rate Limits

### List Workspace Rate Limits

**GET** `/v1/organizations/workspaces/{workspace_id}/rate_limits`

List a workspace's rate limits.

By default, returns only the groups and limiter types that have a
workspace-level override. With `include_inherited=true`, returns every
group with organization-level limits the workspace can see, listing for
each the values it inherits from the organization as well as its own
overrides. Each value's `source` says which it is.

When `limit` is omitted, every matching entry is returned in a single
page; when `limit` truncates the result, follow `next_page` to fetch
the remaining entries.

#### Path parameters

- `workspace_id: string`

  The ID of the workspace.

#### Query parameters

- `group_type: optional "batch" or "files" or "model_group" or 3 more`

  Filter by group type.

  - `"batch"`

  - `"files"`

  - `"model_group"`

  - `"skills"`

  - `"token_count"`

  - `"web_search"`

- `include_inherited: optional boolean`

  Also list the limiter values the workspace inherits from the organization, including groups with no workspace-level override.

  default: false

- `limit: optional number`

  Maximum number of items to return per page. Ranges from `1` to `1000`.

  When omitted, every remaining entry is returned in a single page and `next_page` is `null`.

  minimum: 1, maximum: 1000

- `page: optional string`

  Opaque cursor from a previous response's `next_page`.

#### Headers

- `"anthropic-version": optional string`

  The version of the Claude API you want to use.

  Read more about versioning and our version history [here](https://platform.claude.com/docs/en/api/versioning?sdk=http).

#### Returns

- `data: array of BetaWorkspaceRateLimit`

  Rate-limit entries for the workspace: one per group with at least one override, or, with `include_inherited` set to `true`, one per group the workspace can see that has organization-level limits.

  - `type: "workspace_rate_limit"`

    Object type. Always `workspace_rate_limit` for workspace rate-limit entries.

    default: workspace_rate_limit

  - `group: BetaOrganizationRateLimitModelGroup or BetaOrganizationRateLimitBatchGroup or BetaOrganizationRateLimitTokenCountGroup or 3 more`

    The rate-limit group this entry's limits apply to.

    - `BetaOrganizationRateLimitModelGroup object`

      - `type: "model_group"`

        Always `model_group`: a family of models.

        default: model_group

      - `id: string`

        Opaque identifier of the rate-limit group (for example, `rlg_01VPTCmyiu5ZLsWkcxYG2pY8`). It is the same in every organization and never changes, unlike the entry's own identifier, which differs per organization.

      - `display_name: string`

        Human-readable name of the model group (for example, `Claude Sonnet 4.x`). For display only; it may change.

    - `BetaOrganizationRateLimitBatchGroup object`

      - `type: "batch"`

        Always `batch`: the Message Batches API.

        default: batch

      - `id: string`

        Opaque identifier of the rate-limit group (for example, `rlg_01VPTCmyiu5ZLsWkcxYG2pY8`). It is the same in every organization and never changes, unlike the entry's own identifier, which differs per organization.

    - `BetaOrganizationRateLimitTokenCountGroup object`

      - `type: "token_count"`

        Always `token_count`: the Token Count API.

        default: token_count

      - `id: string`

        Opaque identifier of the rate-limit group (for example, `rlg_01VPTCmyiu5ZLsWkcxYG2pY8`). It is the same in every organization and never changes, unlike the entry's own identifier, which differs per organization.

    - `BetaOrganizationRateLimitFilesGroup object`

      - `type: "files"`

        Always `files`: the Files API.

        default: files

      - `id: string`

        Opaque identifier of the rate-limit group (for example, `rlg_01VPTCmyiu5ZLsWkcxYG2pY8`). It is the same in every organization and never changes, unlike the entry's own identifier, which differs per organization.

    - `BetaOrganizationRateLimitSkillsGroup object`

      - `type: "skills"`

        Always `skills`: the Skills API.

        default: skills

      - `id: string`

        Opaque identifier of the rate-limit group (for example, `rlg_01VPTCmyiu5ZLsWkcxYG2pY8`). It is the same in every organization and never changes, unlike the entry's own identifier, which differs per organization.

    - `BetaOrganizationRateLimitWebSearchGroup object`

      - `type: "web_search"`

        Always `web_search`: the Messages API web search tool.

        default: web_search

      - `id: string`

        Opaque identifier of the rate-limit group (for example, `rlg_01VPTCmyiu5ZLsWkcxYG2pY8`). It is the same in every organization and never changes, unlike the entry's own identifier, which differs per organization.

  - `limits: array of BetaWorkspaceRateLimitValue`

    The workspace's limiter values for this group. By default only the limiter types with a workspace-level override are listed. With `include_inherited` set to `true`, the limiter types the workspace inherits from the organization are listed too, each marked by `source`.

    - `type: string`

      The limiter type (for example, `requests_per_minute` or `input_tokens_per_minute_cache_aware`).

    - `org_limit: number or null`

      The organization-level value for the same limiter type, for reference. `null` when the organization has no limit configured for this limiter type.

    - `source: BetaWorkspaceRateLimitWorkspaceSource or BetaWorkspaceRateLimitOrganizationSource`

      Where `value` comes from. `organization` values are listed only when `include_inherited` is `true`, and then `value` equals `org_limit`.

      - `BetaWorkspaceRateLimitWorkspaceSource object`

        - `type: "workspace"`

          Always `workspace`: a workspace-level override is stored.

          default: workspace

      - `BetaWorkspaceRateLimitOrganizationSource object`

        - `type: "organization"`

          Always `organization`: no workspace-level override is stored, so the organization's value applies.

          default: organization

    - `value: number`

      The workspace's value for this limiter type: the workspace-level override when `source.type` is `workspace`, otherwise the organization's value.

  - `models: array of string or null`

    Model names this entry's limits apply to, including aliases. `null` when `group.type` is not `"model_group"`. The list covers the models this workspace has access to, so it can differ between workspaces.

  - `rate_limit_id: string`

    The `id` of the organization's RateLimit entry this entry applies to.

  - `workspace_id: string`

    ID of the Workspace this entry applies to.

- `next_page: string or null`

  Opaque cursor for the next page of results, or `null` when no entries remain beyond this response.

#### Example

```bash
curl https://api.anthropic.com/v1/organizations/workspaces/$WORKSPACE_ID/rate_limits \
    -H 'anthropic-version: 2026-10-21' \
    -H "Authorization: Bearer $ANTHROPIC_API_KEY"
```

##### Response (200)

```json
{
  "data": [
    {
      "group": {
        "id": "id",
        "display_name": "display_name",
        "type": "model_group"
      },
      "limits": [
        {
          "org_limit": 0,
          "source": {
            "type": "workspace"
          },
          "type": "type",
          "value": 0
        }
      ],
      "models": [
        "string"
      ],
      "rate_limit_id": "rate_limit_id",
      "type": "workspace_rate_limit",
      "workspace_id": "workspace_id"
    }
  ],
  "next_page": "next_page"
}
```

#### Example (Claude Platform on AWS)

```bash
curl https://aws-external-anthropic.$AWS_REGION.api.aws/v1/organizations/workspaces/$WORKSPACE_ID/rate_limits \
    -H 'anthropic-version: 2026-10-21' \
    --aws-sigv4 "aws:amz:$AWS_REGION:aws-external-anthropic" \
    --user "$AWS_ACCESS_KEY_ID:$AWS_SECRET_ACCESS_KEY" \
    -H "x-amz-security-token: $AWS_SESSION_TOKEN" \
    -H "anthropic-workspace-id: $ANTHROPIC_AWS_WORKSPACE_ID"
```

#### Example (Google Cloud, Anthropic managed)

```bash
curl https://claude.googleapis.com/v1/projects/$ANTHROPIC_GOOGLE_CLOUD_PROJECT/locations/global/claudeOrganization/invoke/v1/organizations/workspaces/$WORKSPACE_ID/rate_limits \
    -H 'anthropic-version: 2026-10-21' \
    -H "Authorization: Bearer $(gcloud auth application-default print-access-token)"
```

### Set Workspace Rate Limits

**POST** `/v1/organizations/workspaces/{workspace_id}/rate_limits/{rate_limit_id}`

Set or clear rate-limit overrides for one rate-limit group in a workspace.

Only the limiter types named in `limits` change: an integer `value` sets
that type's override and `null` clears it. Types not named keep their
current value. A value above the organization's own limit is stored, but
the organization limit still applies, so the lower of the two is
enforced.

Returns the targeted group's entry with this request applied, in the shape
`GET /v1/organizations/workspaces/{workspace_id}/rate_limits` returns.
Changes take effect within about an hour.

#### Path parameters

- `workspace_id: string`

  The ID of the workspace.

- `rate_limit_id: string`

  The `id` of the organization's rate-limit entry to set overrides for.

#### Headers

- `"anthropic-version": optional string`

  The version of the Claude API you want to use.

  Read more about versioning and our version history [here](https://platform.claude.com/docs/en/api/versioning?sdk=http).

#### Body parameters

- `limits: array of BetaWorkspaceRateLimitUpdateValue`

  Limits to set or clear. Unspecified limit types are unchanged.

  minItems: 1, maxItems: 16

  - `type: BetaWorkspaceRateLimitType`

    Rate limiter type. `input_tokens_per_minute` counts every input token, cache reads included. `input_tokens_per_minute_cache_aware` does not count cache reads, and on current models the organization's input-token limit usually has this type. A workspace limit of either type applies alongside the organization's limit, not in place of it. Because cache reads count toward an `input_tokens_per_minute` limit, it can reject requests that read mostly from the cache while the organization's limit still has room.

    - `"fast_itpmca"`

    - `"fast_otpm"`

    - `"input_tokens_per_minute"`

    - `"input_tokens_per_minute_cache_aware"`

    - `"output_tokens_per_minute"`

    - `"requests_per_minute"`

    - `"tokens_per_day"`

    - `"tokens_per_minute"`

    - `"tool_uses_per_second"`

  - `value: number or null`

    New limit value. Set to null to clear the workspace override and fall back to the organization limit.

    minimum: 0, maximum: 9007199254740991

#### Returns

- `BetaWorkspaceRateLimit object`

  - `type: "workspace_rate_limit"`

    Object type. Always `workspace_rate_limit` for workspace rate-limit entries.

    default: workspace_rate_limit

  - `group: BetaOrganizationRateLimitModelGroup or BetaOrganizationRateLimitBatchGroup or BetaOrganizationRateLimitTokenCountGroup or 3 more`

    The rate-limit group this entry's limits apply to.

    - `BetaOrganizationRateLimitModelGroup object`

      - `type: "model_group"`

        Always `model_group`: a family of models.

        default: model_group

      - `id: string`

        Opaque identifier of the rate-limit group (for example, `rlg_01VPTCmyiu5ZLsWkcxYG2pY8`). It is the same in every organization and never changes, unlike the entry's own identifier, which differs per organization.

      - `display_name: string`

        Human-readable name of the model group (for example, `Claude Sonnet 4.x`). For display only; it may change.

    - `BetaOrganizationRateLimitBatchGroup object`

      - `type: "batch"`

        Always `batch`: the Message Batches API.

        default: batch

      - `id: string`

        Opaque identifier of the rate-limit group (for example, `rlg_01VPTCmyiu5ZLsWkcxYG2pY8`). It is the same in every organization and never changes, unlike the entry's own identifier, which differs per organization.

    - `BetaOrganizationRateLimitTokenCountGroup object`

      - `type: "token_count"`

        Always `token_count`: the Token Count API.

        default: token_count

      - `id: string`

        Opaque identifier of the rate-limit group (for example, `rlg_01VPTCmyiu5ZLsWkcxYG2pY8`). It is the same in every organization and never changes, unlike the entry's own identifier, which differs per organization.

    - `BetaOrganizationRateLimitFilesGroup object`

      - `type: "files"`

        Always `files`: the Files API.

        default: files

      - `id: string`

        Opaque identifier of the rate-limit group (for example, `rlg_01VPTCmyiu5ZLsWkcxYG2pY8`). It is the same in every organization and never changes, unlike the entry's own identifier, which differs per organization.

    - `BetaOrganizationRateLimitSkillsGroup object`

      - `type: "skills"`

        Always `skills`: the Skills API.

        default: skills

      - `id: string`

        Opaque identifier of the rate-limit group (for example, `rlg_01VPTCmyiu5ZLsWkcxYG2pY8`). It is the same in every organization and never changes, unlike the entry's own identifier, which differs per organization.

    - `BetaOrganizationRateLimitWebSearchGroup object`

      - `type: "web_search"`

        Always `web_search`: the Messages API web search tool.

        default: web_search

      - `id: string`

        Opaque identifier of the rate-limit group (for example, `rlg_01VPTCmyiu5ZLsWkcxYG2pY8`). It is the same in every organization and never changes, unlike the entry's own identifier, which differs per organization.

  - `limits: array of BetaWorkspaceRateLimitValue`

    The workspace's limiter values for this group. By default only the limiter types with a workspace-level override are listed. With `include_inherited` set to `true`, the limiter types the workspace inherits from the organization are listed too, each marked by `source`.

    - `type: string`

      The limiter type (for example, `requests_per_minute` or `input_tokens_per_minute_cache_aware`).

    - `org_limit: number or null`

      The organization-level value for the same limiter type, for reference. `null` when the organization has no limit configured for this limiter type.

    - `source: BetaWorkspaceRateLimitWorkspaceSource or BetaWorkspaceRateLimitOrganizationSource`

      Where `value` comes from. `organization` values are listed only when `include_inherited` is `true`, and then `value` equals `org_limit`.

      - `BetaWorkspaceRateLimitWorkspaceSource object`

        - `type: "workspace"`

          Always `workspace`: a workspace-level override is stored.

          default: workspace

      - `BetaWorkspaceRateLimitOrganizationSource object`

        - `type: "organization"`

          Always `organization`: no workspace-level override is stored, so the organization's value applies.

          default: organization

    - `value: number`

      The workspace's value for this limiter type: the workspace-level override when `source.type` is `workspace`, otherwise the organization's value.

  - `models: array of string or null`

    Model names this entry's limits apply to, including aliases. `null` when `group.type` is not `"model_group"`. The list covers the models this workspace has access to, so it can differ between workspaces.

  - `rate_limit_id: string`

    The `id` of the organization's RateLimit entry this entry applies to.

  - `workspace_id: string`

    ID of the Workspace this entry applies to.

#### Errors

Any method can also return the general [HTTP errors](https://platform.claude.com/docs/en/api/errors?sdk=http).

Each code below is the value of `error.details.error_code` in the response body.

- `sandbox_egress_restricted` (HTTP status 403)

  The request came from a Claude sandbox with restricted network access, which is not allowed to make this request. Send it from outside the sandbox, or from a sandbox with unrestricted network access.

#### Example

```bash
curl https://api.anthropic.com/v1/organizations/workspaces/$WORKSPACE_ID/rate_limits/$RATE_LIMIT_ID \
    -H 'Content-Type: application/json' \
    -H 'anthropic-version: 2026-10-21' \
    -H "Authorization: Bearer $ANTHROPIC_API_KEY" \
    -d '{
          "limits": [
            {
              "type": "fast_itpmca",
              "value": 0
            }
          ]
        }'
```

##### Response (200)

```json
{
  "group": {
    "id": "id",
    "display_name": "display_name",
    "type": "model_group"
  },
  "limits": [
    {
      "org_limit": 0,
      "source": {
        "type": "workspace"
      },
      "type": "type",
      "value": 0
    }
  ],
  "models": [
    "string"
  ],
  "rate_limit_id": "rate_limit_id",
  "type": "workspace_rate_limit",
  "workspace_id": "workspace_id"
}
```

#### Example (Claude Platform on AWS)

```bash
curl https://aws-external-anthropic.$AWS_REGION.api.aws/v1/organizations/workspaces/$WORKSPACE_ID/rate_limits/$RATE_LIMIT_ID \
    -H 'Content-Type: application/json' \
    -H 'anthropic-version: 2026-10-21' \
    --aws-sigv4 "aws:amz:$AWS_REGION:aws-external-anthropic" \
    --user "$AWS_ACCESS_KEY_ID:$AWS_SECRET_ACCESS_KEY" \
    -H "x-amz-security-token: $AWS_SESSION_TOKEN" \
    -H "anthropic-workspace-id: $ANTHROPIC_AWS_WORKSPACE_ID" \
    -d '{
          "limits": [
            {
              "type": "fast_itpmca",
              "value": 0
            }
          ]
        }'
```

## Beta › Organization › Workspaces › Members

### List Workspace Members

**GET** `/v1/organizations/workspaces/{workspace_id}/members`

List Workspace Members

#### Path parameters

- `workspace_id: string`

  ID of the Workspace.

#### Query parameters

- `after_id: optional string`

  ID of the object to use as a cursor for pagination. When provided, returns the page of results immediately after this object.

- `before_id: optional string`

  ID of the object to use as a cursor for pagination. When provided, returns the page of results immediately before this object.

- `limit: optional number`

  Number of items to return per page.

  Defaults to `20`. Ranges from `1` to `1000`.

  default: 20, minimum: 1, maximum: 1000

#### Headers

- `"anthropic-version": optional string`

  The version of the Claude API you want to use.

  Read more about versioning and our version history [here](https://platform.claude.com/docs/en/api/versioning?sdk=http).

#### Returns

- `data: array of BetaWorkspaceMember`

  - `type: "workspace_member"`

    Object type.

    For Workspace Members, this is always `"workspace_member"`.

    default: workspace_member

  - `user_id: string`

    ID of the User.

  - `workspace_id: string`

    ID of the Workspace.

  - `workspace_role: BetaWorkspaceRole`

    Role of the Workspace Member.

    - `"workspace_admin"`

    - `"workspace_billing"`

    - `"workspace_developer"`

    - `"workspace_restricted_developer"`

    - `"workspace_user"`

- `first_id: string or null`

  First ID in the `data` list. Can be used as the `before_id` for the previous page.

- `has_more: boolean`

  Indicates if there are more results in the requested page direction.

- `last_id: string or null`

  Last ID in the `data` list. Can be used as the `after_id` for the next page.

#### Example

```bash
curl https://api.anthropic.com/v1/organizations/workspaces/$WORKSPACE_ID/members \
    -H 'anthropic-version: 2026-10-21' \
    -H "Authorization: Bearer $ANTHROPIC_API_KEY"
```

##### Response (200)

```json
{
  "data": [
    {
      "type": "workspace_member",
      "user_id": "user_01WxYzAbCdEfGhJkMnPqRsTu",
      "workspace_id": "wrkspc_01AbCdEfGhJkLmNpQrStUvWx",
      "workspace_role": "workspace_admin"
    }
  ],
  "first_id": "first_id",
  "has_more": true,
  "last_id": "last_id"
}
```

### Create Workspace Member

**POST** `/v1/organizations/workspaces/{workspace_id}/members`

Create Workspace Member

#### Path parameters

- `workspace_id: string`

  ID of the Workspace.

#### Headers

- `"anthropic-version": optional string`

  The version of the Claude API you want to use.

  Read more about versioning and our version history [here](https://platform.claude.com/docs/en/api/versioning?sdk=http).

#### Body parameters

- `user_id: string`

  ID of the User.

- `workspace_role: BetaNoBillingWorkspaceRole`

  Role of the new Workspace Member. Cannot be `workspace_billing`.

  - `"workspace_admin"`

  - `"workspace_developer"`

  - `"workspace_restricted_developer"`

  - `"workspace_user"`

#### Returns

- `BetaWorkspaceMember object`

  - `type: "workspace_member"`

    Object type.

    For Workspace Members, this is always `"workspace_member"`.

    default: workspace_member

  - `user_id: string`

    ID of the User.

  - `workspace_id: string`

    ID of the Workspace.

  - `workspace_role: BetaWorkspaceRole`

    Role of the Workspace Member.

    - `"workspace_admin"`

    - `"workspace_billing"`

    - `"workspace_developer"`

    - `"workspace_restricted_developer"`

    - `"workspace_user"`

#### Errors

Any method can also return the general [HTTP errors](https://platform.claude.com/docs/en/api/errors?sdk=http).

Each code below is the value of `error.details.error_code` in the response body.

- `workspace_member_limit_exceeded` (HTTP status 400)

  The workspace has reached the member limit that Anthropic set for it.

- `sandbox_egress_restricted` (HTTP status 403)

  The request came from a Claude sandbox with restricted network access, which is not allowed to make this request. Send it from outside the sandbox, or from a sandbox with unrestricted network access.

#### Example

```bash
curl https://api.anthropic.com/v1/organizations/workspaces/$WORKSPACE_ID/members \
    -H 'Content-Type: application/json' \
    -H 'anthropic-version: 2026-10-21' \
    -H "Authorization: Bearer $ANTHROPIC_API_KEY" \
    -d '{
          "user_id": "user_01WxYzAbCdEfGhJkMnPqRsTu",
          "workspace_role": "workspace_admin"
        }'
```

##### Response (200)

```json
{
  "type": "workspace_member",
  "user_id": "user_01WxYzAbCdEfGhJkMnPqRsTu",
  "workspace_id": "wrkspc_01AbCdEfGhJkLmNpQrStUvWx",
  "workspace_role": "workspace_admin"
}
```

### Get Workspace Member

**GET** `/v1/organizations/workspaces/{workspace_id}/members/{user_id}`

Get Workspace Member

#### Path parameters

- `workspace_id: string`

  ID of the Workspace.

- `user_id: string`

  ID of the User.

#### Headers

- `"anthropic-version": optional string`

  The version of the Claude API you want to use.

  Read more about versioning and our version history [here](https://platform.claude.com/docs/en/api/versioning?sdk=http).

#### Returns

- `BetaWorkspaceMember object`

  - `type: "workspace_member"`

    Object type.

    For Workspace Members, this is always `"workspace_member"`.

    default: workspace_member

  - `user_id: string`

    ID of the User.

  - `workspace_id: string`

    ID of the Workspace.

  - `workspace_role: BetaWorkspaceRole`

    Role of the Workspace Member.

    - `"workspace_admin"`

    - `"workspace_billing"`

    - `"workspace_developer"`

    - `"workspace_restricted_developer"`

    - `"workspace_user"`

#### Example

```bash
curl https://api.anthropic.com/v1/organizations/workspaces/$WORKSPACE_ID/members/$USER_ID \
    -H 'anthropic-version: 2026-10-21' \
    -H "Authorization: Bearer $ANTHROPIC_API_KEY"
```

##### Response (200)

```json
{
  "type": "workspace_member",
  "user_id": "user_01WxYzAbCdEfGhJkMnPqRsTu",
  "workspace_id": "wrkspc_01AbCdEfGhJkLmNpQrStUvWx",
  "workspace_role": "workspace_admin"
}
```

### Update Workspace Member

**POST** `/v1/organizations/workspaces/{workspace_id}/members/{user_id}`

Update Workspace Member

#### Path parameters

- `workspace_id: string`

  ID of the Workspace.

- `user_id: string`

  ID of the User.

#### Headers

- `"anthropic-version": optional string`

  The version of the Claude API you want to use.

  Read more about versioning and our version history [here](https://platform.claude.com/docs/en/api/versioning?sdk=http).

#### Body parameters

- `workspace_role: BetaWorkspaceRole`

  New workspace role for the User.

  - `"workspace_admin"`

  - `"workspace_billing"`

  - `"workspace_developer"`

  - `"workspace_restricted_developer"`

  - `"workspace_user"`

#### Returns

- `BetaWorkspaceMember object`

  - `type: "workspace_member"`

    Object type.

    For Workspace Members, this is always `"workspace_member"`.

    default: workspace_member

  - `user_id: string`

    ID of the User.

  - `workspace_id: string`

    ID of the Workspace.

  - `workspace_role: BetaWorkspaceRole`

    Role of the Workspace Member.

    - `"workspace_admin"`

    - `"workspace_billing"`

    - `"workspace_developer"`

    - `"workspace_restricted_developer"`

    - `"workspace_user"`

#### Errors

Any method can also return the general [HTTP errors](https://platform.claude.com/docs/en/api/errors?sdk=http).

Each code below is the value of `error.details.error_code` in the response body.

- `workspace_member_limit_exceeded` (HTTP status 400)

  The workspace has reached the member limit that Anthropic set for it.

- `sandbox_egress_restricted` (HTTP status 403)

  The request came from a Claude sandbox with restricted network access, which is not allowed to make this request. Send it from outside the sandbox, or from a sandbox with unrestricted network access.

#### Example

```bash
curl https://api.anthropic.com/v1/organizations/workspaces/$WORKSPACE_ID/members/$USER_ID \
    -H 'Content-Type: application/json' \
    -H 'anthropic-version: 2026-10-21' \
    -H "Authorization: Bearer $ANTHROPIC_API_KEY" \
    -d '{
          "workspace_role": "workspace_admin"
        }'
```

##### Response (200)

```json
{
  "type": "workspace_member",
  "user_id": "user_01WxYzAbCdEfGhJkMnPqRsTu",
  "workspace_id": "wrkspc_01AbCdEfGhJkLmNpQrStUvWx",
  "workspace_role": "workspace_admin"
}
```

### Delete Workspace Member

**DELETE** `/v1/organizations/workspaces/{workspace_id}/members/{user_id}`

Delete Workspace Member

#### Path parameters

- `workspace_id: string`

  ID of the Workspace.

- `user_id: string`

  ID of the User.

#### Headers

- `"anthropic-version": optional string`

  The version of the Claude API you want to use.

  Read more about versioning and our version history [here](https://platform.claude.com/docs/en/api/versioning?sdk=http).

#### Returns

- `type: "workspace_member_deleted"`

  Deleted object type.

  For Workspace Members, this is always `"workspace_member_deleted"`.

  default: workspace_member_deleted

- `user_id: string`

  ID of the User.

- `workspace_id: string`

  ID of the Workspace.

#### Errors

Any method can also return the general [HTTP errors](https://platform.claude.com/docs/en/api/errors?sdk=http).

Each code below is the value of `error.details.error_code` in the response body.

- `sandbox_egress_restricted` (HTTP status 403)

  The request came from a Claude sandbox with restricted network access, which is not allowed to make this request. Send it from outside the sandbox, or from a sandbox with unrestricted network access.

#### Example

```bash
curl https://api.anthropic.com/v1/organizations/workspaces/$WORKSPACE_ID/members/$USER_ID \
    -X DELETE \
    -H 'anthropic-version: 2026-10-21' \
    -H "Authorization: Bearer $ANTHROPIC_API_KEY"
```

##### Response (200)

```json
{
  "type": "workspace_member_deleted",
  "user_id": "user_01WxYzAbCdEfGhJkMnPqRsTu",
  "workspace_id": "wrkspc_01AbCdEfGhJkLmNpQrStUvWx"
}
```

## Beta › Organization › Workspaces › Service Accounts

### List Service Account Workspace Members

**GET** `/v1/organizations/workspaces/{workspace_id}/service_accounts`

**Requires an OAuth access token with the `org:admin` scope**, from `ant auth login --scope org:admin` or a workload identity federation rule; Admin API keys are not accepted. See [Manage WIF with the Admin API](https://platform.claude.com/docs/en/manage-claude/wif-admin-api?sdk=http).

List the service accounts that are members of a workspace.

Each entry includes the service account's `workspace_role`. Use `limit`
and the `next_page` cursor to paginate. Archived workspaces return 400;
use `GET /service_accounts/{id}/workspaces` to audit memberships of an
archived workspace. The implicit default-workspace membership is not
included in this list. Memberships of archived service accounts are
omitted from the results.

#### Path parameters

- `workspace_id: string`

  ID of the workspace.

#### Query parameters

- `limit: optional number`

  Number of results per page.

  default: 20, minimum: 1, maximum: 100

- `page: optional string`

  Opaque cursor from a previous response's `next_page`.

#### Headers

- `"anthropic-version": optional string`

  The version of the Claude API you want to use.

  Read more about versioning and our version history [here](https://platform.claude.com/docs/en/api/versioning?sdk=http).

- `"anthropic-beta": optional array of AnthropicBeta`

  Optional header to specify the beta version(s) you want to use.

  - `string`

  - `"computer-use-2024-10-22"`

  - `"computer-use-2025-01-24"`

  - `"output-128k-2025-02-19"`

  - `"mcp-client-2025-04-04"`

  - `"mcp-client-2025-11-20"`

  - `"dev-full-thinking-2025-05-14"`

  - `"interleaved-thinking-2025-05-14"`

  - `"code-execution-2025-05-22"`

  - `"context-1m-2025-08-07"`

  - `"context-management-2025-06-27"`

  - `"model-context-window-exceeded-2025-08-26"`

  - `"fast-mode-2026-02-01"`

  - `"output-300k-2026-03-24"`

  - `"user-profiles-2026-03-24"`

  - `"user-profiles-2026-08-18"`

  - `"user-profiles-2026-09-04"`

  - `"advisor-tool-2026-03-01"`

  - `"managed-agents-2026-04-01"`

  - `"dreaming-2026-04-21"`

  - `"thinking-token-count-2026-05-13"`

  - `"server-side-fallback-2026-06-01"`

  - `"server-side-fallback-2026-07-01"`

  - `"fallback-credit-2026-06-01"`

  - `"fallback-credit-2026-07-01"`

  - `"agent-memory-2026-07-22"`

  - `"mid-conversation-tool-changes-2026-07-01"`

  - `"compact-2026-01-12"`

  - `"computer-use-2025-11-24"`

  - `"mcp-tunnels-2026-06-22"`

  - `"structured-outputs-2025-11-13"`

  - `"task-budgets-2026-03-13"`

  - `"thinking-display-updates-2026-08-18"`

  - `"mid-conversation-output-config-2026-07-01"`

  - `"thinking-binding-controls-2026-08-01"`

  - `"mid-conversation-system-clear-at-2026-08-21"`

  - `"compact-2026-09-04"`

  - `"inline-tools-2026-09-15"`

  - `"mcp-client-2026-09-15"`

  - `"ce-plugins-2026-09-01"`

  - `"spend-limit-reads-2026-09-26"`

  - `"telemetry-destinations-2026-08-11"`

  - `"webhooks-2026-10-07"`

  - `"admin-user-sign-out-2026-10-08"`

  - `"message-threads-2026-08-12"`

  - `"analytics-usage-cost-2026-08-24"`

  - `"experimental-claude-tag-2026-10-21"`

  - `"admin-ip-allowlist-2026-10-22"`

  - `"ce-claude-code-managed-settings-2026-10-06"`

  - `"ce-connectors-2026-09-16"`

  - `"ce-project-tags-2026-10-09"`

  - `"efs-2026-10-01"`

  - `"google-managed-data-controls-2026-09-01"`

  - `"mcp-client-2026-11-21"`

  - `"platform-efs-attestation-2026-11-05"`

  - `"resumption-2026-10-08"`

  - `"thinking-display-titles-2026-12-01"`

  - `"user-profiles-billing-2026-10-01"`

#### Returns

- `data: array of BetaServiceAccountWorkspaceMember`

  - `type: "service_account_workspace_member"`

    default: service_account_workspace_member

  - `created_by_actor_id: string or null`

    Tagged ID (`user_...`/`svac_...`) of the actor who created this membership.

  - `implicit: boolean or null`

    True when this is the implicit default-workspace membership every service account has when no explicit membership exists. Implicit memberships have role `workspace_user` and cannot be removed.

  - `service_account_id: string`

    Tagged service account ID (`svac_...`).

  - `workspace_id: string`

    Tagged workspace ID (`wrkspc_...`).

  - `workspace_role: BetaWorkspaceRole`

    Role of the service account in this workspace. Service accounts cannot hold the `workspace_billing` role.

    - `"workspace_admin"`

    - `"workspace_billing"`

    - `"workspace_developer"`

    - `"workspace_restricted_developer"`

    - `"workspace_user"`

- `next_page: string or null`

  Opaque cursor for the next page, or null if no more results.

#### Example

```bash
curl https://api.anthropic.com/v1/organizations/workspaces/$WORKSPACE_ID/service_accounts \
    -H 'anthropic-version: 2026-10-21' \
    -H "Authorization: Bearer $ANTHROPIC_API_KEY"
```

##### Response (200)

```json
{
  "data": [
    {
      "created_by_actor_id": "created_by_actor_id",
      "implicit": true,
      "service_account_id": "service_account_id",
      "type": "service_account_workspace_member",
      "workspace_id": "workspace_id",
      "workspace_role": "workspace_admin"
    }
  ],
  "next_page": "next_page"
}
```

### Create Service Account Workspace Member

**POST** `/v1/organizations/workspaces/{workspace_id}/service_accounts`

**Requires an OAuth access token with the `org:admin` scope**, from `ant auth login --scope org:admin` or a workload identity federation rule; Admin API keys are not accepted. See [Manage WIF with the Admin API](https://platform.claude.com/docs/en/manage-claude/wif-admin-api?sdk=http).

Add a service account to a workspace with the given `workspace_role`.

The role determines what the service account can do in the workspace and
which workspace-scoped permissions it can be granted when authenticating
through federation. Every service account is already an implicit
`workspace_user` member of the default workspace; adding it explicitly
assigns a chosen role. If the service account is already an explicit
member of the workspace, its `workspace_role` is replaced with the
value supplied here. Archived workspaces return 400. Archived service
accounts cannot be added and are rejected.

#### Path parameters

- `workspace_id: string`

  ID of the workspace.

#### Headers

- `"anthropic-version": optional string`

  The version of the Claude API you want to use.

  Read more about versioning and our version history [here](https://platform.claude.com/docs/en/api/versioning?sdk=http).

- `"anthropic-beta": optional array of AnthropicBeta`

  Optional header to specify the beta version(s) you want to use.

  - `string`

  - `"computer-use-2024-10-22"`

  - `"computer-use-2025-01-24"`

  - `"output-128k-2025-02-19"`

  - `"mcp-client-2025-04-04"`

  - `"mcp-client-2025-11-20"`

  - `"dev-full-thinking-2025-05-14"`

  - `"interleaved-thinking-2025-05-14"`

  - `"code-execution-2025-05-22"`

  - `"context-1m-2025-08-07"`

  - `"context-management-2025-06-27"`

  - `"model-context-window-exceeded-2025-08-26"`

  - `"fast-mode-2026-02-01"`

  - `"output-300k-2026-03-24"`

  - `"user-profiles-2026-03-24"`

  - `"user-profiles-2026-08-18"`

  - `"user-profiles-2026-09-04"`

  - `"advisor-tool-2026-03-01"`

  - `"managed-agents-2026-04-01"`

  - `"dreaming-2026-04-21"`

  - `"thinking-token-count-2026-05-13"`

  - `"server-side-fallback-2026-06-01"`

  - `"server-side-fallback-2026-07-01"`

  - `"fallback-credit-2026-06-01"`

  - `"fallback-credit-2026-07-01"`

  - `"agent-memory-2026-07-22"`

  - `"mid-conversation-tool-changes-2026-07-01"`

  - `"compact-2026-01-12"`

  - `"computer-use-2025-11-24"`

  - `"mcp-tunnels-2026-06-22"`

  - `"structured-outputs-2025-11-13"`

  - `"task-budgets-2026-03-13"`

  - `"thinking-display-updates-2026-08-18"`

  - `"mid-conversation-output-config-2026-07-01"`

  - `"thinking-binding-controls-2026-08-01"`

  - `"mid-conversation-system-clear-at-2026-08-21"`

  - `"compact-2026-09-04"`

  - `"inline-tools-2026-09-15"`

  - `"mcp-client-2026-09-15"`

  - `"ce-plugins-2026-09-01"`

  - `"spend-limit-reads-2026-09-26"`

  - `"telemetry-destinations-2026-08-11"`

  - `"webhooks-2026-10-07"`

  - `"admin-user-sign-out-2026-10-08"`

  - `"message-threads-2026-08-12"`

  - `"analytics-usage-cost-2026-08-24"`

  - `"experimental-claude-tag-2026-10-21"`

  - `"admin-ip-allowlist-2026-10-22"`

  - `"ce-claude-code-managed-settings-2026-10-06"`

  - `"ce-connectors-2026-09-16"`

  - `"ce-project-tags-2026-10-09"`

  - `"efs-2026-10-01"`

  - `"google-managed-data-controls-2026-09-01"`

  - `"mcp-client-2026-11-21"`

  - `"platform-efs-attestation-2026-11-05"`

  - `"resumption-2026-10-08"`

  - `"thinking-display-titles-2026-12-01"`

  - `"user-profiles-billing-2026-10-01"`

#### Body parameters

- `service_account_id: string`

  Tagged service account ID to add.

- `workspace_role: BetaNoBillingWorkspaceRole`

  Role to assign to the service account in this workspace.

  - `"workspace_admin"`

  - `"workspace_developer"`

  - `"workspace_restricted_developer"`

  - `"workspace_user"`

#### Returns

- `BetaServiceAccountWorkspaceMember object`

  - `type: "service_account_workspace_member"`

    default: service_account_workspace_member

  - `created_by_actor_id: string or null`

    Tagged ID (`user_...`/`svac_...`) of the actor who created this membership.

  - `implicit: boolean or null`

    True when this is the implicit default-workspace membership every service account has when no explicit membership exists. Implicit memberships have role `workspace_user` and cannot be removed.

  - `service_account_id: string`

    Tagged service account ID (`svac_...`).

  - `workspace_id: string`

    Tagged workspace ID (`wrkspc_...`).

  - `workspace_role: BetaWorkspaceRole`

    Role of the service account in this workspace. Service accounts cannot hold the `workspace_billing` role.

    - `"workspace_admin"`

    - `"workspace_billing"`

    - `"workspace_developer"`

    - `"workspace_restricted_developer"`

    - `"workspace_user"`

#### Errors

Any method can also return the general [HTTP errors](https://platform.claude.com/docs/en/api/errors?sdk=http).

Each code below is the value of `error.details.error_code` in the response body.

- `sandbox_egress_restricted` (HTTP status 403)

  The request came from a Claude sandbox with restricted network access, which is not allowed to make this request. Send it from outside the sandbox, or from a sandbox with unrestricted network access.

#### Example

```bash
curl https://api.anthropic.com/v1/organizations/workspaces/$WORKSPACE_ID/service_accounts \
    -H 'Content-Type: application/json' \
    -H 'anthropic-version: 2026-10-21' \
    -H "Authorization: Bearer $ANTHROPIC_API_KEY" \
    -d '{
          "service_account_id": "svac_01SDCCSbTxrXDpWc1phhtcfK",
          "workspace_role": "workspace_admin"
        }'
```

##### Response (200)

```json
{
  "created_by_actor_id": "created_by_actor_id",
  "implicit": true,
  "service_account_id": "service_account_id",
  "type": "service_account_workspace_member",
  "workspace_id": "workspace_id",
  "workspace_role": "workspace_admin"
}
```

### Get Service Account Workspace Member

**GET** `/v1/organizations/workspaces/{workspace_id}/service_accounts/{service_account_id}`

**Requires an OAuth access token with the `org:admin` scope**, from `ant auth login --scope org:admin` or a workload identity federation rule; Admin API keys are not accepted. See [Manage WIF with the Admin API](https://platform.claude.com/docs/en/manage-claude/wif-admin-api?sdk=http).

Retrieve a service account's membership in a workspace.

Returns the membership record, including the service account's
`workspace_role` in this workspace. Archived workspaces return 400. For
the default workspace, returns the implicit (`implicit: true`)
membership when no explicit membership exists; an explicitly added
membership is returned with its assigned role. An archived service
account returns 404.

#### Path parameters

- `workspace_id: string`

  ID of the workspace.

- `service_account_id: string`

  ID of the service account.

#### Headers

- `"anthropic-version": optional string`

  The version of the Claude API you want to use.

  Read more about versioning and our version history [here](https://platform.claude.com/docs/en/api/versioning?sdk=http).

- `"anthropic-beta": optional array of AnthropicBeta`

  Optional header to specify the beta version(s) you want to use.

  - `string`

  - `"computer-use-2024-10-22"`

  - `"computer-use-2025-01-24"`

  - `"output-128k-2025-02-19"`

  - `"mcp-client-2025-04-04"`

  - `"mcp-client-2025-11-20"`

  - `"dev-full-thinking-2025-05-14"`

  - `"interleaved-thinking-2025-05-14"`

  - `"code-execution-2025-05-22"`

  - `"context-1m-2025-08-07"`

  - `"context-management-2025-06-27"`

  - `"model-context-window-exceeded-2025-08-26"`

  - `"fast-mode-2026-02-01"`

  - `"output-300k-2026-03-24"`

  - `"user-profiles-2026-03-24"`

  - `"user-profiles-2026-08-18"`

  - `"user-profiles-2026-09-04"`

  - `"advisor-tool-2026-03-01"`

  - `"managed-agents-2026-04-01"`

  - `"dreaming-2026-04-21"`

  - `"thinking-token-count-2026-05-13"`

  - `"server-side-fallback-2026-06-01"`

  - `"server-side-fallback-2026-07-01"`

  - `"fallback-credit-2026-06-01"`

  - `"fallback-credit-2026-07-01"`

  - `"agent-memory-2026-07-22"`

  - `"mid-conversation-tool-changes-2026-07-01"`

  - `"compact-2026-01-12"`

  - `"computer-use-2025-11-24"`

  - `"mcp-tunnels-2026-06-22"`

  - `"structured-outputs-2025-11-13"`

  - `"task-budgets-2026-03-13"`

  - `"thinking-display-updates-2026-08-18"`

  - `"mid-conversation-output-config-2026-07-01"`

  - `"thinking-binding-controls-2026-08-01"`

  - `"mid-conversation-system-clear-at-2026-08-21"`

  - `"compact-2026-09-04"`

  - `"inline-tools-2026-09-15"`

  - `"mcp-client-2026-09-15"`

  - `"ce-plugins-2026-09-01"`

  - `"spend-limit-reads-2026-09-26"`

  - `"telemetry-destinations-2026-08-11"`

  - `"webhooks-2026-10-07"`

  - `"admin-user-sign-out-2026-10-08"`

  - `"message-threads-2026-08-12"`

  - `"analytics-usage-cost-2026-08-24"`

  - `"experimental-claude-tag-2026-10-21"`

  - `"admin-ip-allowlist-2026-10-22"`

  - `"ce-claude-code-managed-settings-2026-10-06"`

  - `"ce-connectors-2026-09-16"`

  - `"ce-project-tags-2026-10-09"`

  - `"efs-2026-10-01"`

  - `"google-managed-data-controls-2026-09-01"`

  - `"mcp-client-2026-11-21"`

  - `"platform-efs-attestation-2026-11-05"`

  - `"resumption-2026-10-08"`

  - `"thinking-display-titles-2026-12-01"`

  - `"user-profiles-billing-2026-10-01"`

#### Returns

- `BetaServiceAccountWorkspaceMember object`

  - `type: "service_account_workspace_member"`

    default: service_account_workspace_member

  - `created_by_actor_id: string or null`

    Tagged ID (`user_...`/`svac_...`) of the actor who created this membership.

  - `implicit: boolean or null`

    True when this is the implicit default-workspace membership every service account has when no explicit membership exists. Implicit memberships have role `workspace_user` and cannot be removed.

  - `service_account_id: string`

    Tagged service account ID (`svac_...`).

  - `workspace_id: string`

    Tagged workspace ID (`wrkspc_...`).

  - `workspace_role: BetaWorkspaceRole`

    Role of the service account in this workspace. Service accounts cannot hold the `workspace_billing` role.

    - `"workspace_admin"`

    - `"workspace_billing"`

    - `"workspace_developer"`

    - `"workspace_restricted_developer"`

    - `"workspace_user"`

#### Example

```bash
curl https://api.anthropic.com/v1/organizations/workspaces/$WORKSPACE_ID/service_accounts/$SERVICE_ACCOUNT_ID \
    -H 'anthropic-version: 2026-10-21' \
    -H "Authorization: Bearer $ANTHROPIC_API_KEY"
```

##### Response (200)

```json
{
  "created_by_actor_id": "created_by_actor_id",
  "implicit": true,
  "service_account_id": "service_account_id",
  "type": "service_account_workspace_member",
  "workspace_id": "workspace_id",
  "workspace_role": "workspace_admin"
}
```

### Update Service Account Workspace Member

**POST** `/v1/organizations/workspaces/{workspace_id}/service_accounts/{service_account_id}`

**Requires an OAuth access token with the `org:admin` scope**, from `ant auth login --scope org:admin` or a workload identity federation rule; Admin API keys are not accepted. See [Manage WIF with the Admin API](https://platform.claude.com/docs/en/manage-claude/wif-admin-api?sdk=http).

Change a service account's role in a workspace.

The new `workspace_role` replaces the current one. Only explicit
memberships can be updated; to set a role on the implicit
default-workspace membership, add the service account explicitly with
`POST /workspaces/{workspace_id}/service_accounts`. Archived workspaces
return 400. Archived service accounts cannot be updated and are
rejected.

#### Path parameters

- `workspace_id: string`

  ID of the workspace.

- `service_account_id: string`

  ID of the service account.

#### Headers

- `"anthropic-version": optional string`

  The version of the Claude API you want to use.

  Read more about versioning and our version history [here](https://platform.claude.com/docs/en/api/versioning?sdk=http).

- `"anthropic-beta": optional array of AnthropicBeta`

  Optional header to specify the beta version(s) you want to use.

  - `string`

  - `"computer-use-2024-10-22"`

  - `"computer-use-2025-01-24"`

  - `"output-128k-2025-02-19"`

  - `"mcp-client-2025-04-04"`

  - `"mcp-client-2025-11-20"`

  - `"dev-full-thinking-2025-05-14"`

  - `"interleaved-thinking-2025-05-14"`

  - `"code-execution-2025-05-22"`

  - `"context-1m-2025-08-07"`

  - `"context-management-2025-06-27"`

  - `"model-context-window-exceeded-2025-08-26"`

  - `"fast-mode-2026-02-01"`

  - `"output-300k-2026-03-24"`

  - `"user-profiles-2026-03-24"`

  - `"user-profiles-2026-08-18"`

  - `"user-profiles-2026-09-04"`

  - `"advisor-tool-2026-03-01"`

  - `"managed-agents-2026-04-01"`

  - `"dreaming-2026-04-21"`

  - `"thinking-token-count-2026-05-13"`

  - `"server-side-fallback-2026-06-01"`

  - `"server-side-fallback-2026-07-01"`

  - `"fallback-credit-2026-06-01"`

  - `"fallback-credit-2026-07-01"`

  - `"agent-memory-2026-07-22"`

  - `"mid-conversation-tool-changes-2026-07-01"`

  - `"compact-2026-01-12"`

  - `"computer-use-2025-11-24"`

  - `"mcp-tunnels-2026-06-22"`

  - `"structured-outputs-2025-11-13"`

  - `"task-budgets-2026-03-13"`

  - `"thinking-display-updates-2026-08-18"`

  - `"mid-conversation-output-config-2026-07-01"`

  - `"thinking-binding-controls-2026-08-01"`

  - `"mid-conversation-system-clear-at-2026-08-21"`

  - `"compact-2026-09-04"`

  - `"inline-tools-2026-09-15"`

  - `"mcp-client-2026-09-15"`

  - `"ce-plugins-2026-09-01"`

  - `"spend-limit-reads-2026-09-26"`

  - `"telemetry-destinations-2026-08-11"`

  - `"webhooks-2026-10-07"`

  - `"admin-user-sign-out-2026-10-08"`

  - `"message-threads-2026-08-12"`

  - `"analytics-usage-cost-2026-08-24"`

  - `"experimental-claude-tag-2026-10-21"`

  - `"admin-ip-allowlist-2026-10-22"`

  - `"ce-claude-code-managed-settings-2026-10-06"`

  - `"ce-connectors-2026-09-16"`

  - `"ce-project-tags-2026-10-09"`

  - `"efs-2026-10-01"`

  - `"google-managed-data-controls-2026-09-01"`

  - `"mcp-client-2026-11-21"`

  - `"platform-efs-attestation-2026-11-05"`

  - `"resumption-2026-10-08"`

  - `"thinking-display-titles-2026-12-01"`

  - `"user-profiles-billing-2026-10-01"`

#### Body parameters

- `workspace_role: BetaNoBillingWorkspaceRole`

  New role for the service account in this workspace.

  - `"workspace_admin"`

  - `"workspace_developer"`

  - `"workspace_restricted_developer"`

  - `"workspace_user"`

#### Returns

- `BetaServiceAccountWorkspaceMember object`

  - `type: "service_account_workspace_member"`

    default: service_account_workspace_member

  - `created_by_actor_id: string or null`

    Tagged ID (`user_...`/`svac_...`) of the actor who created this membership.

  - `implicit: boolean or null`

    True when this is the implicit default-workspace membership every service account has when no explicit membership exists. Implicit memberships have role `workspace_user` and cannot be removed.

  - `service_account_id: string`

    Tagged service account ID (`svac_...`).

  - `workspace_id: string`

    Tagged workspace ID (`wrkspc_...`).

  - `workspace_role: BetaWorkspaceRole`

    Role of the service account in this workspace. Service accounts cannot hold the `workspace_billing` role.

    - `"workspace_admin"`

    - `"workspace_billing"`

    - `"workspace_developer"`

    - `"workspace_restricted_developer"`

    - `"workspace_user"`

#### Errors

Any method can also return the general [HTTP errors](https://platform.claude.com/docs/en/api/errors?sdk=http).

Each code below is the value of `error.details.error_code` in the response body.

- `sandbox_egress_restricted` (HTTP status 403)

  The request came from a Claude sandbox with restricted network access, which is not allowed to make this request. Send it from outside the sandbox, or from a sandbox with unrestricted network access.

#### Example

```bash
curl https://api.anthropic.com/v1/organizations/workspaces/$WORKSPACE_ID/service_accounts/$SERVICE_ACCOUNT_ID \
    -H 'Content-Type: application/json' \
    -H 'anthropic-version: 2026-10-21' \
    -H "Authorization: Bearer $ANTHROPIC_API_KEY" \
    -d '{
          "workspace_role": "workspace_admin"
        }'
```

##### Response (200)

```json
{
  "created_by_actor_id": "created_by_actor_id",
  "implicit": true,
  "service_account_id": "service_account_id",
  "type": "service_account_workspace_member",
  "workspace_id": "workspace_id",
  "workspace_role": "workspace_admin"
}
```

### Delete Service Account Workspace Member

**DELETE** `/v1/organizations/workspaces/{workspace_id}/service_accounts/{service_account_id}`

**Requires an OAuth access token with the `org:admin` scope**, from `ant auth login --scope org:admin` or a workload identity federation rule; Admin API keys are not accepted. See [Manage WIF with the Admin API](https://platform.claude.com/docs/en/manage-claude/wif-admin-api?sdk=http).

Remove a service account from a workspace.

Removal is idempotent (returns 200 even if the membership was already
removed). A DELETE against the implicit default-workspace membership
returns 200 but is a no-op and the membership persists; deleting an
explicit default-workspace row reverts to the implicit `workspace_user`
membership. Archived workspaces return 400.

#### Path parameters

- `workspace_id: string`

  ID of the workspace.

- `service_account_id: string`

  ID of the service account.

#### Headers

- `"anthropic-version": optional string`

  The version of the Claude API you want to use.

  Read more about versioning and our version history [here](https://platform.claude.com/docs/en/api/versioning?sdk=http).

- `"anthropic-beta": optional array of AnthropicBeta`

  Optional header to specify the beta version(s) you want to use.

  - `string`

  - `"computer-use-2024-10-22"`

  - `"computer-use-2025-01-24"`

  - `"output-128k-2025-02-19"`

  - `"mcp-client-2025-04-04"`

  - `"mcp-client-2025-11-20"`

  - `"dev-full-thinking-2025-05-14"`

  - `"interleaved-thinking-2025-05-14"`

  - `"code-execution-2025-05-22"`

  - `"context-1m-2025-08-07"`

  - `"context-management-2025-06-27"`

  - `"model-context-window-exceeded-2025-08-26"`

  - `"fast-mode-2026-02-01"`

  - `"output-300k-2026-03-24"`

  - `"user-profiles-2026-03-24"`

  - `"user-profiles-2026-08-18"`

  - `"user-profiles-2026-09-04"`

  - `"advisor-tool-2026-03-01"`

  - `"managed-agents-2026-04-01"`

  - `"dreaming-2026-04-21"`

  - `"thinking-token-count-2026-05-13"`

  - `"server-side-fallback-2026-06-01"`

  - `"server-side-fallback-2026-07-01"`

  - `"fallback-credit-2026-06-01"`

  - `"fallback-credit-2026-07-01"`

  - `"agent-memory-2026-07-22"`

  - `"mid-conversation-tool-changes-2026-07-01"`

  - `"compact-2026-01-12"`

  - `"computer-use-2025-11-24"`

  - `"mcp-tunnels-2026-06-22"`

  - `"structured-outputs-2025-11-13"`

  - `"task-budgets-2026-03-13"`

  - `"thinking-display-updates-2026-08-18"`

  - `"mid-conversation-output-config-2026-07-01"`

  - `"thinking-binding-controls-2026-08-01"`

  - `"mid-conversation-system-clear-at-2026-08-21"`

  - `"compact-2026-09-04"`

  - `"inline-tools-2026-09-15"`

  - `"mcp-client-2026-09-15"`

  - `"ce-plugins-2026-09-01"`

  - `"spend-limit-reads-2026-09-26"`

  - `"telemetry-destinations-2026-08-11"`

  - `"webhooks-2026-10-07"`

  - `"admin-user-sign-out-2026-10-08"`

  - `"message-threads-2026-08-12"`

  - `"analytics-usage-cost-2026-08-24"`

  - `"experimental-claude-tag-2026-10-21"`

  - `"admin-ip-allowlist-2026-10-22"`

  - `"ce-claude-code-managed-settings-2026-10-06"`

  - `"ce-connectors-2026-09-16"`

  - `"ce-project-tags-2026-10-09"`

  - `"efs-2026-10-01"`

  - `"google-managed-data-controls-2026-09-01"`

  - `"mcp-client-2026-11-21"`

  - `"platform-efs-attestation-2026-11-05"`

  - `"resumption-2026-10-08"`

  - `"thinking-display-titles-2026-12-01"`

  - `"user-profiles-billing-2026-10-01"`

#### Returns

- `type: "service_account_workspace_member_deleted"`

  default: service_account_workspace_member_deleted

- `service_account_id: string`

  Tagged service account ID (`svac_...`) named in the delete request. Removal is idempotent; see the endpoint description for the implicit-membership no-op.

- `workspace_id: string`

  Tagged workspace ID (`wrkspc_...`) named in the delete request.

#### Errors

Any method can also return the general [HTTP errors](https://platform.claude.com/docs/en/api/errors?sdk=http).

Each code below is the value of `error.details.error_code` in the response body.

- `sandbox_egress_restricted` (HTTP status 403)

  The request came from a Claude sandbox with restricted network access, which is not allowed to make this request. Send it from outside the sandbox, or from a sandbox with unrestricted network access.

#### Example

```bash
curl https://api.anthropic.com/v1/organizations/workspaces/$WORKSPACE_ID/service_accounts/$SERVICE_ACCOUNT_ID \
    -X DELETE \
    -H 'anthropic-version: 2026-10-21' \
    -H "Authorization: Bearer $ANTHROPIC_API_KEY"
```

##### Response (200)

```json
{
  "service_account_id": "service_account_id",
  "type": "service_account_workspace_member_deleted",
  "workspace_id": "workspace_id"
}
```

## Beta › Organization › Rate Limits

### List Organization Rate Limits

**GET** `/v1/organizations/rate_limits`

List Messages API rate limits for your organization.

Each entry corresponds to one rate-limit group (either a model family
or an API-surface category such as the Message Batches API or the web
search tool) and contains the set of limiter values that apply to it.

When `limit` is omitted, every matching entry is returned in a single
page; when `limit` truncates the result, follow `next_page` to fetch
the remaining entries.

#### Query parameters

- `group_type: optional "batch" or "files" or "model_group" or 3 more`

  Filter by group type.

  - `"batch"`

  - `"files"`

  - `"model_group"`

  - `"skills"`

  - `"token_count"`

  - `"web_search"`

- `limit: optional number`

  Maximum number of items to return per page. Ranges from `1` to `1000`.

  When omitted, every remaining entry is returned in a single page and `next_page` is `null`.

  minimum: 1, maximum: 1000

- `model: optional string`

  Filter to the single entry containing this model. Accepts full model names and aliases. Returns 404 if the model is not found or has no rate limits for this organization.

- `page: optional string`

  Opaque cursor from a previous response's `next_page`.

#### Headers

- `"anthropic-version": optional string`

  The version of the Claude API you want to use.

  Read more about versioning and our version history [here](https://platform.claude.com/docs/en/api/versioning?sdk=http).

#### Returns

- `data: array of BetaOrganizationRateLimit`

  Rate-limit entries for the organization, one per group.

  - `type: "rate_limit"`

    Object type. Always `rate_limit` for organization rate-limit entries.

    default: rate_limit

  - `id: string`

    Identifier of this rate-limit entry. It is stable within the organization and differs between organizations; the group's own identifier is `group.id`. Pass it as `rate_limit_id` to set a workspace's overrides for this group.

  - `group: BetaOrganizationRateLimitModelGroup or BetaOrganizationRateLimitBatchGroup or BetaOrganizationRateLimitTokenCountGroup or 3 more`

    The rate-limit group this entry's limits apply to.

    - `BetaOrganizationRateLimitModelGroup object`

      - `type: "model_group"`

        Always `model_group`: a family of models.

        default: model_group

      - `id: string`

        Opaque identifier of the rate-limit group (for example, `rlg_01VPTCmyiu5ZLsWkcxYG2pY8`). It is the same in every organization and never changes, unlike the entry's own identifier, which differs per organization.

      - `display_name: string`

        Human-readable name of the model group (for example, `Claude Sonnet 4.x`). For display only; it may change.

    - `BetaOrganizationRateLimitBatchGroup object`

      - `type: "batch"`

        Always `batch`: the Message Batches API.

        default: batch

      - `id: string`

        Opaque identifier of the rate-limit group (for example, `rlg_01VPTCmyiu5ZLsWkcxYG2pY8`). It is the same in every organization and never changes, unlike the entry's own identifier, which differs per organization.

    - `BetaOrganizationRateLimitTokenCountGroup object`

      - `type: "token_count"`

        Always `token_count`: the Token Count API.

        default: token_count

      - `id: string`

        Opaque identifier of the rate-limit group (for example, `rlg_01VPTCmyiu5ZLsWkcxYG2pY8`). It is the same in every organization and never changes, unlike the entry's own identifier, which differs per organization.

    - `BetaOrganizationRateLimitFilesGroup object`

      - `type: "files"`

        Always `files`: the Files API.

        default: files

      - `id: string`

        Opaque identifier of the rate-limit group (for example, `rlg_01VPTCmyiu5ZLsWkcxYG2pY8`). It is the same in every organization and never changes, unlike the entry's own identifier, which differs per organization.

    - `BetaOrganizationRateLimitSkillsGroup object`

      - `type: "skills"`

        Always `skills`: the Skills API.

        default: skills

      - `id: string`

        Opaque identifier of the rate-limit group (for example, `rlg_01VPTCmyiu5ZLsWkcxYG2pY8`). It is the same in every organization and never changes, unlike the entry's own identifier, which differs per organization.

    - `BetaOrganizationRateLimitWebSearchGroup object`

      - `type: "web_search"`

        Always `web_search`: the Messages API web search tool.

        default: web_search

      - `id: string`

        Opaque identifier of the rate-limit group (for example, `rlg_01VPTCmyiu5ZLsWkcxYG2pY8`). It is the same in every organization and never changes, unlike the entry's own identifier, which differs per organization.

  - `limits: array of BetaOrganizationRateLimitValue`

    The limiter values that apply to this group.

    - `type: string`

      The limiter type (for example, `requests_per_minute` or `input_tokens_per_minute_cache_aware`).

    - `value: number`

      The configured limit value for this limiter type.

  - `models: array of string or null`

    Model names this entry's limits apply to, including aliases. `null` when `group.type` is not `"model_group"`. The list covers the models your organization has access to, so it can differ between organizations.

- `next_page: string or null`

  Opaque cursor for the next page of results, or `null` when no entries remain beyond this response.

#### Example

```bash
curl https://api.anthropic.com/v1/organizations/rate_limits \
    -H 'anthropic-version: 2026-10-21' \
    -H "Authorization: Bearer $ANTHROPIC_API_KEY"
```

##### Response (200)

```json
{
  "data": [
    {
      "id": "id",
      "group": {
        "id": "id",
        "display_name": "display_name",
        "type": "model_group"
      },
      "limits": [
        {
          "type": "type",
          "value": 0
        }
      ],
      "models": [
        "string"
      ],
      "type": "rate_limit"
    }
  ],
  "next_page": "next_page"
}
```

#### Example (Claude Platform on AWS)

```bash
curl https://aws-external-anthropic.$AWS_REGION.api.aws/v1/organizations/rate_limits \
    -H 'anthropic-version: 2026-10-21' \
    --aws-sigv4 "aws:amz:$AWS_REGION:aws-external-anthropic" \
    --user "$AWS_ACCESS_KEY_ID:$AWS_SECRET_ACCESS_KEY" \
    -H "x-amz-security-token: $AWS_SESSION_TOKEN" \
    -H "anthropic-workspace-id: $ANTHROPIC_AWS_WORKSPACE_ID"
```

#### Example (Google Cloud, Anthropic managed)

```bash
curl https://claude.googleapis.com/v1/projects/$ANTHROPIC_GOOGLE_CLOUD_PROJECT/locations/global/claudeOrganization/invoke/v1/organizations/rate_limits \
    -H 'anthropic-version: 2026-10-21' \
    -H "Authorization: Bearer $(gcloud auth application-default print-access-token)"
```

## Beta › Organization › Compliance Settings

### Get Compliance Settings

**GET** `/v1/organizations/compliance_settings`

Retrieve your organization's Compliance Settings.

Compliance Settings is a singleton resource: there is exactly one per
organization, addressed without an identifier. The `state` field reflects
whether the Compliance API is enabled. An organization with a parent
organization reads the state inherited from the parent's configuration, or
`enabled` if the Compliance API is on for that organization by itself.

#### Headers

- `"anthropic-version": optional string`

  The version of the Claude API you want to use.

  Read more about versioning and our version history [here](https://platform.claude.com/docs/en/api/versioning?sdk=http).

- `"anthropic-beta": optional array of AnthropicBeta`

  Optional. Send `efs-2026-10-01` in this header to use this endpoint's beta features: additional parameters, accepted values and response fields.

  - `string`

  - `"computer-use-2024-10-22"`

  - `"computer-use-2025-01-24"`

  - `"output-128k-2025-02-19"`

  - `"mcp-client-2025-04-04"`

  - `"mcp-client-2025-11-20"`

  - `"dev-full-thinking-2025-05-14"`

  - `"interleaved-thinking-2025-05-14"`

  - `"code-execution-2025-05-22"`

  - `"context-1m-2025-08-07"`

  - `"context-management-2025-06-27"`

  - `"model-context-window-exceeded-2025-08-26"`

  - `"fast-mode-2026-02-01"`

  - `"output-300k-2026-03-24"`

  - `"user-profiles-2026-03-24"`

  - `"user-profiles-2026-08-18"`

  - `"user-profiles-2026-09-04"`

  - `"advisor-tool-2026-03-01"`

  - `"managed-agents-2026-04-01"`

  - `"dreaming-2026-04-21"`

  - `"thinking-token-count-2026-05-13"`

  - `"server-side-fallback-2026-06-01"`

  - `"server-side-fallback-2026-07-01"`

  - `"fallback-credit-2026-06-01"`

  - `"fallback-credit-2026-07-01"`

  - `"agent-memory-2026-07-22"`

  - `"mid-conversation-tool-changes-2026-07-01"`

  - `"compact-2026-01-12"`

  - `"computer-use-2025-11-24"`

  - `"mcp-tunnels-2026-06-22"`

  - `"structured-outputs-2025-11-13"`

  - `"task-budgets-2026-03-13"`

  - `"thinking-display-updates-2026-08-18"`

  - `"mid-conversation-output-config-2026-07-01"`

  - `"thinking-binding-controls-2026-08-01"`

  - `"mid-conversation-system-clear-at-2026-08-21"`

  - `"compact-2026-09-04"`

  - `"inline-tools-2026-09-15"`

  - `"mcp-client-2026-09-15"`

  - `"ce-plugins-2026-09-01"`

  - `"spend-limit-reads-2026-09-26"`

  - `"telemetry-destinations-2026-08-11"`

  - `"webhooks-2026-10-07"`

  - `"admin-user-sign-out-2026-10-08"`

  - `"message-threads-2026-08-12"`

  - `"analytics-usage-cost-2026-08-24"`

  - `"experimental-claude-tag-2026-10-21"`

  - `"admin-ip-allowlist-2026-10-22"`

  - `"ce-claude-code-managed-settings-2026-10-06"`

  - `"ce-connectors-2026-09-16"`

  - `"ce-project-tags-2026-10-09"`

  - `"efs-2026-10-01"`

  - `"google-managed-data-controls-2026-09-01"`

  - `"mcp-client-2026-11-21"`

  - `"platform-efs-attestation-2026-11-05"`

  - `"resumption-2026-10-08"`

  - `"thinking-display-titles-2026-12-01"`

  - `"user-profiles-billing-2026-10-01"`

#### Returns

- `BetaComplianceSettings object`

  - `type: "compliance_settings"`

    default: compliance_settings

  - `state: BetaComplianceSettingsState`

    Whether the Compliance API is enabled for this organization.

    - `BetaComplianceSettingsStateEnabled object`

      - `type: "enabled"`

        default: enabled

    - `BetaComplianceSettingsStateDisabled object`

      - `type: "disabled"`

        default: disabled

  - `access_transparency: optional BetaAccessTransparency`

    Read-only. Whether Access Transparency is on for the organization. Returned only when the request sends the `anthropic-beta: efs-2026-10-01` header and Access Transparency is available to the organization; otherwise omitted. If the status can't be read, getting Compliance Settings returns an error; an update still saves, but then reports `disabled` whatever the real status, so get the settings again to check it.

    - `type: "disabled" or "enabled"`

      - `"disabled"`

      - `"enabled"`

#### Example

```bash
curl https://api.anthropic.com/v1/organizations/compliance_settings \
    -H 'anthropic-version: 2026-10-21' \
    -H "Authorization: Bearer $ANTHROPIC_API_KEY"
```

##### Response (200)

```json
{
  "state": {
    "type": "enabled"
  },
  "type": "compliance_settings",
  "access_transparency": {
    "type": "disabled"
  }
}
```

#### Example (Claude Platform on AWS)

```bash
curl https://aws-external-anthropic.$AWS_REGION.api.aws/v1/organizations/compliance_settings \
    -H 'anthropic-version: 2026-10-21' \
    --aws-sigv4 "aws:amz:$AWS_REGION:aws-external-anthropic" \
    --user "$AWS_ACCESS_KEY_ID:$AWS_SECRET_ACCESS_KEY" \
    -H "x-amz-security-token: $AWS_SESSION_TOKEN" \
    -H "anthropic-workspace-id: $ANTHROPIC_AWS_WORKSPACE_ID"
```

### Update Compliance Settings

**POST** `/v1/organizations/compliance_settings`

Update your organization's Compliance Settings.

Setting `state` to `enabled` turns on the Compliance API and begins
capturing organization activity events. Setting it to `disabled` turns
both off. Access Transparency events are an exception: they are still
captured while the Compliance API is disabled, and the Compliance API
activity feed returns them once it is enabled again. `state` reflects
whether the Compliance API is enabled.

A request that sets `state` to its current value succeeds and leaves the
resource unchanged. Automated provisioning never disables compliance
settings.

A `disabled` request that would turn the Compliance API off can be refused
with a 400 error (`error_code` `compliance_api_in_use`) if the organization
has a feature that requires it. The error message says which feature.

#### Headers

- `"anthropic-version": optional string`

  The version of the Claude API you want to use.

  Read more about versioning and our version history [here](https://platform.claude.com/docs/en/api/versioning?sdk=http).

- `"anthropic-beta": optional array of AnthropicBeta`

  Optional. Send `efs-2026-10-01` in this header to use this endpoint's beta features: additional parameters, accepted values and response fields.

  - `string`

  - `"computer-use-2024-10-22"`

  - `"computer-use-2025-01-24"`

  - `"output-128k-2025-02-19"`

  - `"mcp-client-2025-04-04"`

  - `"mcp-client-2025-11-20"`

  - `"dev-full-thinking-2025-05-14"`

  - `"interleaved-thinking-2025-05-14"`

  - `"code-execution-2025-05-22"`

  - `"context-1m-2025-08-07"`

  - `"context-management-2025-06-27"`

  - `"model-context-window-exceeded-2025-08-26"`

  - `"fast-mode-2026-02-01"`

  - `"output-300k-2026-03-24"`

  - `"user-profiles-2026-03-24"`

  - `"user-profiles-2026-08-18"`

  - `"user-profiles-2026-09-04"`

  - `"advisor-tool-2026-03-01"`

  - `"managed-agents-2026-04-01"`

  - `"dreaming-2026-04-21"`

  - `"thinking-token-count-2026-05-13"`

  - `"server-side-fallback-2026-06-01"`

  - `"server-side-fallback-2026-07-01"`

  - `"fallback-credit-2026-06-01"`

  - `"fallback-credit-2026-07-01"`

  - `"agent-memory-2026-07-22"`

  - `"mid-conversation-tool-changes-2026-07-01"`

  - `"compact-2026-01-12"`

  - `"computer-use-2025-11-24"`

  - `"mcp-tunnels-2026-06-22"`

  - `"structured-outputs-2025-11-13"`

  - `"task-budgets-2026-03-13"`

  - `"thinking-display-updates-2026-08-18"`

  - `"mid-conversation-output-config-2026-07-01"`

  - `"thinking-binding-controls-2026-08-01"`

  - `"mid-conversation-system-clear-at-2026-08-21"`

  - `"compact-2026-09-04"`

  - `"inline-tools-2026-09-15"`

  - `"mcp-client-2026-09-15"`

  - `"ce-plugins-2026-09-01"`

  - `"spend-limit-reads-2026-09-26"`

  - `"telemetry-destinations-2026-08-11"`

  - `"webhooks-2026-10-07"`

  - `"admin-user-sign-out-2026-10-08"`

  - `"message-threads-2026-08-12"`

  - `"analytics-usage-cost-2026-08-24"`

  - `"experimental-claude-tag-2026-10-21"`

  - `"admin-ip-allowlist-2026-10-22"`

  - `"ce-claude-code-managed-settings-2026-10-06"`

  - `"ce-connectors-2026-09-16"`

  - `"ce-project-tags-2026-10-09"`

  - `"efs-2026-10-01"`

  - `"google-managed-data-controls-2026-09-01"`

  - `"mcp-client-2026-11-21"`

  - `"platform-efs-attestation-2026-11-05"`

  - `"resumption-2026-10-08"`

  - `"thinking-display-titles-2026-12-01"`

  - `"user-profiles-billing-2026-10-01"`

#### Body parameters

- `state: BetaComplianceSettingsStateParam`

  Desired state. Accepts the string shorthand "enabled" or "disabled" in place of the object form; the response always returns the canonical object form.

  - `BetaComplianceSettingsStateEnabledParam object`

    - `type: "enabled"`

  - `BetaComplianceSettingsStateDisabledParam object`

    - `type: "disabled"`

#### Returns

- `BetaComplianceSettings object`

  - `type: "compliance_settings"`

    default: compliance_settings

  - `state: BetaComplianceSettingsState`

    Whether the Compliance API is enabled for this organization.

    - `BetaComplianceSettingsStateEnabled object`

      - `type: "enabled"`

        default: enabled

    - `BetaComplianceSettingsStateDisabled object`

      - `type: "disabled"`

        default: disabled

  - `access_transparency: optional BetaAccessTransparency`

    Read-only. Whether Access Transparency is on for the organization. Returned only when the request sends the `anthropic-beta: efs-2026-10-01` header and Access Transparency is available to the organization; otherwise omitted. If the status can't be read, getting Compliance Settings returns an error; an update still saves, but then reports `disabled` whatever the real status, so get the settings again to check it.

    - `type: "disabled" or "enabled"`

      - `"disabled"`

      - `"enabled"`

#### Errors

Any method can also return the general [HTTP errors](https://platform.claude.com/docs/en/api/errors?sdk=http).

Each code below is the value of `error.details.error_code` in the response body.

- `compliance_api_in_use` (HTTP status 400)

  The Compliance API can't be disabled because the organization has a feature that requires it. The error message says which feature. For help, contact Anthropic support.

- `sandbox_egress_restricted` (HTTP status 403)

  The request came from a Claude sandbox with restricted network access, which is not allowed to make this request. Send it from outside the sandbox, or from a sandbox with unrestricted network access.

#### Example

```bash
curl https://api.anthropic.com/v1/organizations/compliance_settings \
    -H 'Content-Type: application/json' \
    -H 'anthropic-version: 2026-10-21' \
    -H "Authorization: Bearer $ANTHROPIC_API_KEY" \
    -d '{
          "state": {
            "type": "enabled"
          }
        }'
```

##### Response (200)

```json
{
  "state": {
    "type": "enabled"
  },
  "type": "compliance_settings",
  "access_transparency": {
    "type": "disabled"
  }
}
```

#### Example (Claude Platform on AWS)

```bash
curl https://aws-external-anthropic.$AWS_REGION.api.aws/v1/organizations/compliance_settings \
    -H 'Content-Type: application/json' \
    -H 'anthropic-version: 2026-10-21' \
    --aws-sigv4 "aws:amz:$AWS_REGION:aws-external-anthropic" \
    --user "$AWS_ACCESS_KEY_ID:$AWS_SECRET_ACCESS_KEY" \
    -H "x-amz-security-token: $AWS_SESSION_TOKEN" \
    -H "anthropic-workspace-id: $ANTHROPIC_AWS_WORKSPACE_ID" \
    -d '{
          "state": {
            "type": "enabled"
          }
        }'
```

## Beta › Organization › IP Allowlist

### Get IP Allowlist

**GET** `/v1/organizations/ip_allowlist`

Retrieve the organization's IP allowlist and whether it is enforced.

**Accepted credentials:** in a Claude Enterprise organization, an organization-level Admin API key with the `read:ip_allowlist`, `write:ip_allowlist` or `read:org_audit` scope. In a Claude Console organization, an Admin API key, an OAuth access token with the `org:admin` scope, or a personal key or service account key that isn't scoped to a workspace and whose linked account has the admin role.

While the list is enforced and holds a range, a request from an address outside it returns `403`.

Every request must include the beta header `anthropic-beta: admin-ip-allowlist-2026-10-22`. A request without it, or from an organization not enabled for this beta, returns `404`. The IP Allowlist API is in beta and is available to Claude Enterprise and Claude Console organizations. It is not available to organizations managed through a cloud provider.

#### Headers

- `"anthropic-version": optional string`

  The version of the Claude API you want to use.

  Read more about versioning and our version history [here](https://platform.claude.com/docs/en/api/versioning?sdk=http).

- `"anthropic-beta": array of AnthropicBeta`

  This endpoint is in beta: requests must send `admin-ip-allowlist-2026-10-22` in this header.

  - `string`

  - `"computer-use-2024-10-22"`

  - `"computer-use-2025-01-24"`

  - `"output-128k-2025-02-19"`

  - `"mcp-client-2025-04-04"`

  - `"mcp-client-2025-11-20"`

  - `"dev-full-thinking-2025-05-14"`

  - `"interleaved-thinking-2025-05-14"`

  - `"code-execution-2025-05-22"`

  - `"context-1m-2025-08-07"`

  - `"context-management-2025-06-27"`

  - `"model-context-window-exceeded-2025-08-26"`

  - `"fast-mode-2026-02-01"`

  - `"output-300k-2026-03-24"`

  - `"user-profiles-2026-03-24"`

  - `"user-profiles-2026-08-18"`

  - `"user-profiles-2026-09-04"`

  - `"advisor-tool-2026-03-01"`

  - `"managed-agents-2026-04-01"`

  - `"dreaming-2026-04-21"`

  - `"thinking-token-count-2026-05-13"`

  - `"server-side-fallback-2026-06-01"`

  - `"server-side-fallback-2026-07-01"`

  - `"fallback-credit-2026-06-01"`

  - `"fallback-credit-2026-07-01"`

  - `"agent-memory-2026-07-22"`

  - `"mid-conversation-tool-changes-2026-07-01"`

  - `"compact-2026-01-12"`

  - `"computer-use-2025-11-24"`

  - `"mcp-tunnels-2026-06-22"`

  - `"structured-outputs-2025-11-13"`

  - `"task-budgets-2026-03-13"`

  - `"thinking-display-updates-2026-08-18"`

  - `"mid-conversation-output-config-2026-07-01"`

  - `"thinking-binding-controls-2026-08-01"`

  - `"mid-conversation-system-clear-at-2026-08-21"`

  - `"compact-2026-09-04"`

  - `"inline-tools-2026-09-15"`

  - `"mcp-client-2026-09-15"`

  - `"ce-plugins-2026-09-01"`

  - `"spend-limit-reads-2026-09-26"`

  - `"telemetry-destinations-2026-08-11"`

  - `"webhooks-2026-10-07"`

  - `"admin-user-sign-out-2026-10-08"`

  - `"message-threads-2026-08-12"`

  - `"analytics-usage-cost-2026-08-24"`

  - `"experimental-claude-tag-2026-10-21"`

  - `"admin-ip-allowlist-2026-10-22"`

  - `"ce-claude-code-managed-settings-2026-10-06"`

  - `"ce-connectors-2026-09-16"`

  - `"ce-project-tags-2026-10-09"`

  - `"efs-2026-10-01"`

  - `"google-managed-data-controls-2026-09-01"`

  - `"mcp-client-2026-11-21"`

  - `"platform-efs-attestation-2026-11-05"`

  - `"resumption-2026-10-08"`

  - `"thinking-display-titles-2026-12-01"`

  - `"user-profiles-billing-2026-10-01"`

#### Returns

- `BetaIPAllowlist object`

  The organization's IP allowlist.

  - `type: "ip_allowlist"`

    default: ip_allowlist

  - `enforcement: BetaIPAllowlistEnforcement`

    Whether the list is enforced. Read-only: turn enforcement on or off in the organization's settings.

    - `BetaIPAllowlistEnforcementEnabled object`

      The organization's allowlist is enforced.

      - `type: "enabled"`

        default: enabled

      - `admin_access: BetaIPAllowlistAdminAccess`

        Whether people who manage the list may open its settings page from an address outside it, where that page is available. This does not exempt API keys.

        - `BetaIPAllowlistAdminAccessAnyAddress object`

          People who manage the list may open its settings page from any address.

          - `type: "any_address"`

            default: any_address

        - `BetaIPAllowlistAdminAccessListedAddressesOnly object`

          People who manage the list must open its settings page from a listed address.

          - `type: "listed_addresses_only"`

            default: listed_addresses_only

    - `BetaIPAllowlistEnforcementDisabled object`

      The organization's allowlist is not enforced.

      - `type: "disabled"`

        default: disabled

  - `ip_ranges: array of string`

    The allowed ranges in CIDR notation, sorted by their text.

  - `ip_ranges_version: string`

    An opaque version of `ip_ranges`. Send it with a replace, so that the replace cannot overwrite a change made since this read.

#### Errors

Any method can also return the general [HTTP errors](https://platform.claude.com/docs/en/api/errors?sdk=http).

Each code below is the value of `error.details.error_code` in the response body.

- `organization_type_not_supported` (HTTP status 400)

  The endpoint does not support the organization's type. Each endpoint's description says which organization types it supports.

- `ip_not_in_allowed_range` (HTTP status 403)

  The organization's IP allowlist is enforced, and the request came from an address outside it or from an unknown address.

- `sandbox_egress_restricted` (HTTP status 403)

  The request came from a Claude sandbox with restricted network access, which is not allowed to make this request. Send it from outside the sandbox, or from a sandbox with unrestricted network access.

#### Example

```bash
curl https://api.anthropic.com/v1/organizations/ip_allowlist \
    -H 'anthropic-version: 2026-10-21' \
    -H 'anthropic-beta: admin-ip-allowlist-2026-10-22' \
    -H "Authorization: Bearer $ANTHROPIC_API_KEY"
```

##### Response (200)

```json
{
  "enforcement": {
    "admin_access": {
      "type": "any_address"
    },
    "type": "enabled"
  },
  "ip_ranges": [
    "192.0.2.0/24",
    "2001:db8::/48"
  ],
  "ip_ranges_version": "308c1d686d21b8f5ba8ad995ce27a5c68ffb2278b0979e6446406b4fdb02a5ae",
  "type": "ip_allowlist"
}
```

### Replace IP Allowlist

**POST** `/v1/organizations/ip_allowlist`

Replace the organization's IP allowlist with a new list, in one atomic write. Ranges the request leaves out are removed. This does not turn enforcement on or off.

Send the `ip_ranges_version` from the read the change is based on. If the list has changed since then and the request would change it, the request returns `409` with the error code `ip_allowlist_version_mismatch`: read the list again, reapply your change to it, and send the new version.

While the list is enforced, it cannot be empty and must include the address the request comes from. Only that address is checked, so a replace can shut out your other systems. A change normally applies within about 15 minutes and can take longer. Until then, a removed range can still be accepted and an added one refused, so wait before you move traffic to a new range.

A request cannot grow the list past 1,000 ranges, and a new range can be no broader than `/8` in IPv4 or `/32` in IPv6. One request can add and remove up to 450 ranges in total, so make a larger change over several requests.

An SDK can retry a request by itself, so an error can follow an attempt that applied. Wait a few seconds and read the list before you retry.

**Accepted credentials:** in a Claude Enterprise organization, an organization-level Admin API key with the `write:ip_allowlist` scope. In a Claude Console organization, an Admin API key, an OAuth access token with the `org:admin` scope, or a personal key or service account key that isn't scoped to a workspace and whose linked account has the admin role.

While the list is enforced and holds a range, a request from an address outside it returns `403`.

Every request must include the beta header `anthropic-beta: admin-ip-allowlist-2026-10-22`. A request without it, or from an organization not enabled for this beta, returns `404`. The IP Allowlist API is in beta and is available to Claude Enterprise and Claude Console organizations. It is not available to organizations managed through a cloud provider.

#### Headers

- `"anthropic-version": optional string`

  The version of the Claude API you want to use.

  Read more about versioning and our version history [here](https://platform.claude.com/docs/en/api/versioning?sdk=http).

- `"anthropic-beta": array of AnthropicBeta`

  This endpoint is in beta: requests must send `admin-ip-allowlist-2026-10-22` in this header.

  - `string`

  - `"computer-use-2024-10-22"`

  - `"computer-use-2025-01-24"`

  - `"output-128k-2025-02-19"`

  - `"mcp-client-2025-04-04"`

  - `"mcp-client-2025-11-20"`

  - `"dev-full-thinking-2025-05-14"`

  - `"interleaved-thinking-2025-05-14"`

  - `"code-execution-2025-05-22"`

  - `"context-1m-2025-08-07"`

  - `"context-management-2025-06-27"`

  - `"model-context-window-exceeded-2025-08-26"`

  - `"fast-mode-2026-02-01"`

  - `"output-300k-2026-03-24"`

  - `"user-profiles-2026-03-24"`

  - `"user-profiles-2026-08-18"`

  - `"user-profiles-2026-09-04"`

  - `"advisor-tool-2026-03-01"`

  - `"managed-agents-2026-04-01"`

  - `"dreaming-2026-04-21"`

  - `"thinking-token-count-2026-05-13"`

  - `"server-side-fallback-2026-06-01"`

  - `"server-side-fallback-2026-07-01"`

  - `"fallback-credit-2026-06-01"`

  - `"fallback-credit-2026-07-01"`

  - `"agent-memory-2026-07-22"`

  - `"mid-conversation-tool-changes-2026-07-01"`

  - `"compact-2026-01-12"`

  - `"computer-use-2025-11-24"`

  - `"mcp-tunnels-2026-06-22"`

  - `"structured-outputs-2025-11-13"`

  - `"task-budgets-2026-03-13"`

  - `"thinking-display-updates-2026-08-18"`

  - `"mid-conversation-output-config-2026-07-01"`

  - `"thinking-binding-controls-2026-08-01"`

  - `"mid-conversation-system-clear-at-2026-08-21"`

  - `"compact-2026-09-04"`

  - `"inline-tools-2026-09-15"`

  - `"mcp-client-2026-09-15"`

  - `"ce-plugins-2026-09-01"`

  - `"spend-limit-reads-2026-09-26"`

  - `"telemetry-destinations-2026-08-11"`

  - `"webhooks-2026-10-07"`

  - `"admin-user-sign-out-2026-10-08"`

  - `"message-threads-2026-08-12"`

  - `"analytics-usage-cost-2026-08-24"`

  - `"experimental-claude-tag-2026-10-21"`

  - `"admin-ip-allowlist-2026-10-22"`

  - `"ce-claude-code-managed-settings-2026-10-06"`

  - `"ce-connectors-2026-09-16"`

  - `"ce-project-tags-2026-10-09"`

  - `"efs-2026-10-01"`

  - `"google-managed-data-controls-2026-09-01"`

  - `"mcp-client-2026-11-21"`

  - `"platform-efs-attestation-2026-11-05"`

  - `"resumption-2026-10-08"`

  - `"thinking-display-titles-2026-12-01"`

  - `"user-profiles-billing-2026-10-01"`

#### Body parameters

- `ip_ranges: array of string`

  Every range the list should hold, each an IPv4 or IPv6 range in CIDR notation or a single address. The response returns each range in a normalized form, so `10.0.0.5/24` becomes `10.0.0.0/24`.

  maxItems: 5000

- `ip_ranges_version: string`

  The `ip_ranges_version` from the read or replace this change is based on.

#### Returns

- `BetaIPAllowlist object`

  The organization's IP allowlist.

  - `type: "ip_allowlist"`

    default: ip_allowlist

  - `enforcement: BetaIPAllowlistEnforcement`

    Whether the list is enforced. Read-only: turn enforcement on or off in the organization's settings.

    - `BetaIPAllowlistEnforcementEnabled object`

      The organization's allowlist is enforced.

      - `type: "enabled"`

        default: enabled

      - `admin_access: BetaIPAllowlistAdminAccess`

        Whether people who manage the list may open its settings page from an address outside it, where that page is available. This does not exempt API keys.

        - `BetaIPAllowlistAdminAccessAnyAddress object`

          People who manage the list may open its settings page from any address.

          - `type: "any_address"`

            default: any_address

        - `BetaIPAllowlistAdminAccessListedAddressesOnly object`

          People who manage the list must open its settings page from a listed address.

          - `type: "listed_addresses_only"`

            default: listed_addresses_only

    - `BetaIPAllowlistEnforcementDisabled object`

      The organization's allowlist is not enforced.

      - `type: "disabled"`

        default: disabled

  - `ip_ranges: array of string`

    The allowed ranges in CIDR notation, sorted by their text.

  - `ip_ranges_version: string`

    An opaque version of `ip_ranges`. Send it with a replace, so that the replace cannot overwrite a change made since this read.

#### Errors

Any method can also return the general [HTTP errors](https://platform.claude.com/docs/en/api/errors?sdk=http).

Each code below is the value of `error.details.error_code` in the response body.

- `ip_allowlist_cannot_remove_last_range` (HTTP status 400)

  The list cannot be empty while it is enforced. Add a range, or turn enforcement off first.

- `ip_allowlist_duplicate_range` (HTTP status 400)

  Two elements of `ip_ranges` are the same network.

- `ip_allowlist_range_too_broad` (HTTP status 400)

  A range the request adds is broader than the API accepts.

- `ip_allowlist_too_many_changes` (HTTP status 400)

  The request adds and removes more ranges than one request can. Make the change over several requests.

- `ip_allowlist_too_many_ranges` (HTTP status 400)

  The list would grow past the most ranges it can hold.

- `ip_allowlist_would_lock_out` (HTTP status 400)

  The list is enforced, and the new list leaves out the address the request came from.

- `organization_type_not_supported` (HTTP status 400)

  The endpoint does not support the organization's type. Each endpoint's description says which organization types it supports.

- `ip_allowlist_changes_disabled` (HTTP status 403)

  Anthropic sets this organization's IP allowlist, so only Anthropic support can change it.

- `ip_not_in_allowed_range` (HTTP status 403)

  The organization's IP allowlist is enforced, and the request came from an address outside it or from an unknown address.

- `sandbox_egress_restricted` (HTTP status 403)

  The request came from a Claude sandbox with restricted network access, which is not allowed to make this request. Send it from outside the sandbox, or from a sandbox with unrestricted network access.

- `ip_allowlist_busy` (HTTP status 409)

  Other changes to the organization were in progress, so nothing was saved. Repeat the request.

- `ip_allowlist_version_mismatch` (HTTP status 409)

  The list has changed since `ip_ranges_version` was read, so nothing was saved. Read the list again.

#### Example

```bash
curl https://api.anthropic.com/v1/organizations/ip_allowlist \
    -H 'Content-Type: application/json' \
    -H 'anthropic-version: 2026-10-21' \
    -H 'anthropic-beta: admin-ip-allowlist-2026-10-22' \
    -H "Authorization: Bearer $ANTHROPIC_API_KEY" \
    -d '{
          "ip_ranges": [
            "192.0.2.0/24",
            "2001:db8::/48"
          ],
          "ip_ranges_version": "308c1d686d21b8f5ba8ad995ce27a5c68ffb2278b0979e6446406b4fdb02a5ae"
        }'
```

##### Response (200)

```json
{
  "enforcement": {
    "admin_access": {
      "type": "any_address"
    },
    "type": "enabled"
  },
  "ip_ranges": [
    "192.0.2.0/24",
    "2001:db8::/48"
  ],
  "ip_ranges_version": "308c1d686d21b8f5ba8ad995ce27a5c68ffb2278b0979e6446406b4fdb02a5ae",
  "type": "ip_allowlist"
}
```

## Beta › Organization › Usage Report

### Get Messages Usage Report

**GET** `/v1/organizations/usage_report/messages`

[Legacy] Get a report of your organization's Messages API usage, aggregated into time buckets.

This endpoint is part of the legacy Usage and Cost API. For new integrations, use [`GET /v1/organizations/analytics/usage`](https://platform.claude.com/docs/en/api/beta/organization/analytics/usage/list?sdk=http) in the Usage and Cost Analytics API instead. To move an existing integration, see [Migrate from the Usage and Cost API](https://platform.claude.com/docs/en/manage-claude/usage-cost-analytics-api?sdk=http#migrate-from-usage-cost-api).

#### Query parameters

- `starting_at: string`

  Time buckets that start on or after this RFC 3339 timestamp will be returned.
  Each time bucket will be snapped to the start of the minute/hour/day in UTC.

  format: date-time

- `"account_ids[]": optional array of string`

  Restrict usage returned to the specified user account ID(s).

- `"api_key_ids[]": optional array of string`

  Restrict usage returned to the specified API key ID(s).

- `bucket_width: optional "1d" or "1h" or "1m"`

  Time granularity of the response data.

  default: 1d

  - `"1d"`

  - `"1h"`

  - `"1m"`

- `"context_window[]": optional array of BetaAnalyticsContextWindow`

  Restrict usage returned to the specified context window(s). See the `context_window` response field for how a request is classified.

  - `"0-200k"`

  - `"200k-1M"`

- `ending_at: optional string`

  Time buckets that end before this RFC 3339 timestamp will be returned.

  format: date-time

- `"group_by[]": optional array of "account_id" or "api_key_id" or "context_window" or 6 more`

  Group by any subset of the available options.

  - `"account_id"`

  - `"api_key_id"`

  - `"context_window"`

  - `"inference_geo"`

  - `"model"`

  - `"service_account_id"`

  - `"service_tier"`

  - `"speed"`

  - `"workspace_id"`

- `"inference_geos[]": optional array of BetaAnalyticsInferenceGeoFilter`

  Restrict usage returned to the specified inference geo(s). Use `not_available` for models that do not support specifying `inference_geo`.

  - `"global"`

  - `"not_available"`

  - `"us"`

- `limit: optional number`

  Maximum number of time buckets to return in the response.

  The default and max limits depend on `bucket_width`:
  • `"1d"`: Default of 7 days, maximum of 31 days
  • `"1h"`: Default of 24 hours, maximum of 168 hours
  • `"1m"`: Default of 60 minutes, maximum of 1440 minutes

- `"models[]": optional array of string`

  Restrict usage returned to the specified model(s).

- `page: optional string`

  Optionally set to the `next_page` token from the previous response.

- `"service_account_ids[]": optional array of string`

  Restrict usage returned to the specified service account ID(s).

- `"service_tiers[]": optional array of BetaAnalyticsServiceTier`

  Restrict usage returned to the specified service tier(s).

  - `"batch"`

  - `"flex"`

  - `"flex_discount"`

  - `"priority"`

  - `"priority_on_demand"`

  - `"standard"`

- `"speeds[]": optional array of "standard" or "fast"`

  Restrict usage returned to the specified speed(s).

  - `"standard"`

  - `"fast"`

- `"workspace_ids[]": optional array of string`

  Restrict usage returned to the specified workspace ID(s).

#### Headers

- `"anthropic-version": optional string`

  The version of the Claude API you want to use.

  Read more about versioning and our version history [here](https://platform.claude.com/docs/en/api/versioning?sdk=http).

- `"anthropic-beta": optional array of AnthropicBeta`

  Optional header to specify the beta version(s) you want to use.

  - `string`

  - `"computer-use-2024-10-22"`

  - `"computer-use-2025-01-24"`

  - `"output-128k-2025-02-19"`

  - `"mcp-client-2025-04-04"`

  - `"mcp-client-2025-11-20"`

  - `"dev-full-thinking-2025-05-14"`

  - `"interleaved-thinking-2025-05-14"`

  - `"code-execution-2025-05-22"`

  - `"context-1m-2025-08-07"`

  - `"context-management-2025-06-27"`

  - `"model-context-window-exceeded-2025-08-26"`

  - `"fast-mode-2026-02-01"`

  - `"output-300k-2026-03-24"`

  - `"user-profiles-2026-03-24"`

  - `"user-profiles-2026-08-18"`

  - `"user-profiles-2026-09-04"`

  - `"advisor-tool-2026-03-01"`

  - `"managed-agents-2026-04-01"`

  - `"dreaming-2026-04-21"`

  - `"thinking-token-count-2026-05-13"`

  - `"server-side-fallback-2026-06-01"`

  - `"server-side-fallback-2026-07-01"`

  - `"fallback-credit-2026-06-01"`

  - `"fallback-credit-2026-07-01"`

  - `"agent-memory-2026-07-22"`

  - `"mid-conversation-tool-changes-2026-07-01"`

  - `"compact-2026-01-12"`

  - `"computer-use-2025-11-24"`

  - `"mcp-tunnels-2026-06-22"`

  - `"structured-outputs-2025-11-13"`

  - `"task-budgets-2026-03-13"`

  - `"thinking-display-updates-2026-08-18"`

  - `"mid-conversation-output-config-2026-07-01"`

  - `"thinking-binding-controls-2026-08-01"`

  - `"mid-conversation-system-clear-at-2026-08-21"`

  - `"compact-2026-09-04"`

  - `"inline-tools-2026-09-15"`

  - `"mcp-client-2026-09-15"`

  - `"ce-plugins-2026-09-01"`

  - `"spend-limit-reads-2026-09-26"`

  - `"telemetry-destinations-2026-08-11"`

  - `"webhooks-2026-10-07"`

  - `"admin-user-sign-out-2026-10-08"`

  - `"message-threads-2026-08-12"`

  - `"analytics-usage-cost-2026-08-24"`

  - `"experimental-claude-tag-2026-10-21"`

  - `"admin-ip-allowlist-2026-10-22"`

  - `"ce-claude-code-managed-settings-2026-10-06"`

  - `"ce-connectors-2026-09-16"`

  - `"ce-project-tags-2026-10-09"`

  - `"efs-2026-10-01"`

  - `"google-managed-data-controls-2026-09-01"`

  - `"mcp-client-2026-11-21"`

  - `"platform-efs-attestation-2026-11-05"`

  - `"resumption-2026-10-08"`

  - `"thinking-display-titles-2026-12-01"`

  - `"user-profiles-billing-2026-10-01"`

#### Returns

- `BetaMessagesUsageReport object`

  - `data: array of object`

    List of time buckets for this page, oldest first: one per `bucket_width` interval, including intervals with no usage (their `results` list is empty). A page holds at most `limit` buckets.

    - `ending_at: string`

      End of the time bucket (exclusive) in RFC 3339 format.

      format: date-time

    - `results: array of object`

      List of usage items for this time bucket.  There may be multiple items if one or more `group_by[]` parameters are specified.

      - `account_id: string or null`

        ID of the user account that made the request. `null` if not grouping by account or if no user account made the request.

      - `api_key_id: string or null`

        ID of the API key used. `null` if not grouping by API key or if the request did not use an API key, as with usage in the Claude Console or from most Claude Managed Agents sessions.

      - `cache_creation: BetaCacheCreation`

        The number of input tokens for cache creation.

        - `ephemeral_1h_input_tokens: number`

          The number of input tokens used to create the 1 hour cache entry.

          default: 0, minimum: 0

        - `ephemeral_5m_input_tokens: number`

          The number of input tokens used to create the 5 minute cache entry.

          default: 0, minimum: 0

      - `cache_read_input_tokens: number`

        The number of input tokens read from the cache.

      - `context_window: BetaAnalyticsContextWindow or null`

        Context window used. `null` if not grouping by context window.

        A request is classified by comparing its prompt size with its model's own long-context boundary, the same boundary that billing uses. The two values are labels for the two classes, not literal ranges: where a model's boundary is below 200k, a request whose prompt exceeds that boundary is reported under `200k-1M`, and a `0-200k` filter does not return it. Where the report cannot determine a model's boundary, it uses 200k instead. Usage stored before this classification took effect may still be reported under its earlier value, at any `bucket_width`, until it expires. Billed amounts are not affected.

        - `"0-200k"`

        - `"200k-1M"`

      - `inference_geo: BetaAnalyticsInferenceGeoFilter or null`

        Inference geo used matching requests' `inference_geo` parameter if set, otherwise the workspace's `default_inference_geo`.
        For models that do not support specifying `inference_geo` the value is `"not_available"`. Always `null` if not grouping by inference geo.

        - `"global"`

        - `"not_available"`

        - `"us"`

      - `model: string or null`

        Model used. `null` if not grouping by model.

      - `output_tokens: number`

        The number of output tokens generated.

      - `server_tool_use: BetaAnalyticsServerToolUse`

        Server-side tool usage metrics.

        - `web_search_requests: number`

          The number of web search requests made.

      - `service_account_id: string or null`

        ID of the service account that made the request. `null` if not grouping by service account or if no service account made the request. This can be the ID of an Anthropic-managed service account, such as one that runs Claude Managed Agents sessions, which the Service Accounts endpoints do not return.

      - `service_tier: BetaAnalyticsServiceTier or null`

        Service tier used. `null` if not grouping by service tier.

        - `"batch"`

        - `"flex"`

        - `"flex_discount"`

        - `"priority"`

        - `"priority_on_demand"`

        - `"standard"`

      - `speed: "standard" or "fast" or null`

        Speed of the usage. `null` if not grouping by speed.

        - `"standard"`

        - `"fast"`

      - `uncached_input_tokens: number`

        The number of uncached input tokens processed.

      - `workspace_id: string or null`

        ID of the Workspace used. `null` if not grouping by workspace or for the default workspace.

    - `starting_at: string`

      Start of the time bucket (inclusive) in RFC 3339 format.

      format: date-time

  - `has_more: boolean`

    Indicates if there are more results.

  - `next_page: string or null`

    Opaque cursor for the next page, or `null` when `has_more` is false. Pass it as the `page` parameter in the next request.

#### Example

```bash
curl -G https://api.anthropic.com/v1/organizations/usage_report/messages \
    -H 'anthropic-version: 2026-10-21' \
    -H "Authorization: Bearer $ANTHROPIC_API_KEY" \
    -d 'starting_at=2024-10-30T23:58:27.427722Z'
```

##### Response (200)

```json
{
  "data": [
    {
      "ending_at": "2025-08-02T00:00:00Z",
      "results": [
        {
          "account_id": "user_01WxYzAbCdEfGhJkMnPqRsTu",
          "api_key_id": "apikey_01BcDeFgHjKmNpQrStUvWxYz",
          "cache_creation": {
            "ephemeral_1h_input_tokens": 0,
            "ephemeral_5m_input_tokens": 0
          },
          "cache_read_input_tokens": 200,
          "context_window": "0-200k",
          "inference_geo": "global",
          "model": "claude-opus-5-5",
          "output_tokens": 500,
          "server_tool_use": {
            "web_search_requests": 10
          },
          "service_account_id": "svac_01Hk3R9TWxq7CfQak00OiVw4",
          "service_tier": "standard",
          "speed": "standard",
          "uncached_input_tokens": 1500,
          "workspace_id": "wrkspc_01AbCdEfGhJkLmNpQrStUvWx"
        }
      ],
      "starting_at": "2025-08-01T00:00:00Z"
    }
  ],
  "has_more": true,
  "next_page": "page_MjAyNS0wNS0xNFQwMDowMDowMFo="
}
```

#### Example (Google Cloud, Anthropic managed)

```bash
curl -G https://claude.googleapis.com/v1/projects/$ANTHROPIC_GOOGLE_CLOUD_PROJECT/locations/global/claudeOrganization/invoke/v1/organizations/usage_report/messages \
    -H 'anthropic-version: 2026-10-21' \
    -H "Authorization: Bearer $(gcloud auth application-default print-access-token)" \
    -d 'starting_at=2024-10-30T23:58:27.427722Z'
```

### Get Claude Code Usage Report

**GET** `/v1/organizations/usage_report/claude_code`

Retrieve daily aggregated usage metrics for Claude Code users.
Enables organizations to analyze developer productivity and build custom dashboards.

#### Query parameters

- `starting_at: string`

  UTC date in YYYY-MM-DD format. Returns metrics for this single day only.

  format: date, pattern: ^\d{4}-\d{2}-\d{2}$

- `limit: optional number`

  Number of records per page (default: 20, max: 1000).

  default: 20, minimum: 1, maximum: 1000

- `page: optional string`

  Opaque cursor token from previous response's `next_page` field.

#### Headers

- `"anthropic-version": optional string`

  The version of the Claude API you want to use.

  Read more about versioning and our version history [here](https://platform.claude.com/docs/en/api/versioning?sdk=http).

#### Returns

- `BetaClaudeCodeUsageReport object`

  - `data: array of object`

    List of Claude Code usage records for the requested date.

    - `actor: UserActor or APIActor`

      The user or API key that performed the Claude Code actions.

      - `UserActor object`

        - `type: "user_actor"`

          Actor type. Always `"user_actor"` for a user.

        - `email_address: string`

          Email address of the user who performed Claude Code actions.

      - `APIActor object`

        - `type: "api_actor"`

          Actor type. Always `"api_actor"` for an API key.

        - `api_key_name: string`

          Name of the API key used to perform Claude Code actions.

    - `core_metrics: object`

      Core productivity metrics measuring Claude Code usage and impact.

      - `commits_by_claude_code: number`

        Number of git commits created through Claude Code's commit functionality.

      - `lines_of_code: object`

        Statistics on code changes made through Claude Code.

        - `added: number`

          Total number of lines of code added across all files by Claude Code.

        - `removed: number`

          Total number of lines of code removed across all files by Claude Code.

      - `num_sessions: number`

        Number of distinct Claude Code sessions initiated by this actor.

      - `pull_requests_by_claude_code: number`

        Number of pull requests created through Claude Code's PR functionality.

    - `customer_type: "api" or "subscription"`

      Type of customer account (api for API customers, subscription for Pro/Team customers).

      - `"api"`

      - `"subscription"`

    - `date: string`

      UTC day the usage metrics cover, as an RFC 3339 timestamp at midnight UTC
      (for example `2025-08-08T00:00:00Z`).

      format: date-time

    - `is_remote: boolean`

      Whether the usage came from remote Claude Code sessions, such as Claude Code
      on the web. Remote and local usage are reported as separate rows.

    - `model_breakdown: array of object`

      Token usage and cost breakdown by AI model used.

      - `estimated_cost: object`

        Estimated cost for using this model

        - `amount: number`

          Estimated cost amount in minor currency units (e.g., cents for USD).

        - `currency: string`

          Currency code for the estimated cost (e.g., 'USD').

      - `model: string`

        Name of the AI model used for Claude Code interactions.

      - `tokens: object`

        Token usage breakdown for this model

        - `cache_creation: number`

          Number of cache creation tokens consumed by this model.

        - `cache_read: number`

          Number of cache read tokens consumed by this model.

        - `input: number`

          Number of input tokens consumed by this model.

        - `output: number`

          Number of output tokens generated by this model.

    - `organization_id: string`

      ID of the organization that owns the Claude Code usage.

    - `terminal_type: string`

      Type of terminal or environment where Claude Code was used.

    - `tool_actions: map[object]`

      Breakdown of tool action acceptance and rejection rates by tool type.

      - `accepted: number`

        Number of tool action proposals that the user accepted.

      - `rejected: number`

        Number of tool action proposals that the user rejected.

    - `subscription_type: optional "enterprise" or "team" or null`

      Subscription tier for subscription customers. `null` for API customers.

      - `"enterprise"`

      - `"team"`

  - `has_more: boolean`

    True if there are more records available beyond the current page.

  - `next_page: string or null`

    Opaque cursor token for fetching the next page of results, or null if no more pages are available.

#### Example

```bash
curl -G https://api.anthropic.com/v1/organizations/usage_report/claude_code \
    -H 'anthropic-version: 2026-10-21' \
    -H "Authorization: Bearer $ANTHROPIC_API_KEY" \
    -d 'starting_at=2026-07-01'
```

##### Response (200)

```json
{
  "data": [
    {
      "actor": {
        "email_address": "user@example.com",
        "type": "user_actor"
      },
      "core_metrics": {
        "commits_by_claude_code": 8,
        "lines_of_code": {
          "added": 342,
          "removed": 128
        },
        "num_sessions": 15,
        "pull_requests_by_claude_code": 2
      },
      "customer_type": "api",
      "date": "2025-08-08T00:00:00Z",
      "is_remote": false,
      "model_breakdown": [
        {
          "estimated_cost": {
            "amount": 186,
            "currency": "USD"
          },
          "model": "claude-opus-5-5",
          "tokens": {
            "cache_creation": 2340,
            "cache_read": 8790,
            "input": 45230,
            "output": 12450
          }
        },
        {
          "estimated_cost": {
            "amount": 42,
            "currency": "USD"
          },
          "model": "claude-sonnet-5-5",
          "tokens": {
            "cache_creation": 890,
            "cache_read": 3420,
            "input": 23100,
            "output": 5680
          }
        }
      ],
      "organization_id": "12345678-1234-5678-1234-567812345678",
      "terminal_type": "iTerm.app",
      "tool_actions": {
        "edit_tool": {
          "accepted": 25,
          "rejected": 3
        },
        "multi_edit_tool": {
          "accepted": 12,
          "rejected": 1
        },
        "notebook_edit_tool": {
          "accepted": 5,
          "rejected": 2
        },
        "write_tool": {
          "accepted": 8,
          "rejected": 0
        }
      },
      "subscription_type": "enterprise"
    }
  ],
  "has_more": true,
  "next_page": "page_MjAyNS0wNS0xNFQwMDowMDowMFo="
}
```

## Beta › Organization › Cost Report

### Get Cost Report

**GET** `/v1/organizations/cost_report`

[Legacy] Get a report of your organization's Claude API costs in USD, aggregated into daily buckets.

This endpoint is part of the legacy Usage and Cost API. For new integrations, use [`GET /v1/organizations/analytics/cost`](https://platform.claude.com/docs/en/api/beta/organization/analytics/cost/list?sdk=http) in the Usage and Cost Analytics API instead. To move an existing integration, see [Migrate from the Usage and Cost API](https://platform.claude.com/docs/en/manage-claude/usage-cost-analytics-api?sdk=http#migrate-from-usage-cost-api).

#### Query parameters

- `starting_at: string`

  Time buckets that start on or after this RFC 3339 timestamp will be returned.
  Each time bucket will be snapped to the start of the minute/hour/day in UTC.

  format: date-time

- `bucket_width: optional "1d"`

  Time granularity of the response data.

  default: 1d

- `ending_at: optional string`

  Time buckets that end before this RFC 3339 timestamp will be returned.

  format: date-time

- `"group_by[]": optional array of "description" or "workspace_id"`

  Group by any subset of the available options.

  - `"description"`

  - `"workspace_id"`

- `limit: optional number`

  Maximum number of time buckets to return in the response.

  default: 7, minimum: 1, maximum: 31

- `page: optional string`

  Optionally set to the `next_page` token from the previous response.

#### Headers

- `"anthropic-version": optional string`

  The version of the Claude API you want to use.

  Read more about versioning and our version history [here](https://platform.claude.com/docs/en/api/versioning?sdk=http).

- `"anthropic-beta": optional array of AnthropicBeta`

  Optional header to specify the beta version(s) you want to use.

  - `string`

  - `"computer-use-2024-10-22"`

  - `"computer-use-2025-01-24"`

  - `"output-128k-2025-02-19"`

  - `"mcp-client-2025-04-04"`

  - `"mcp-client-2025-11-20"`

  - `"dev-full-thinking-2025-05-14"`

  - `"interleaved-thinking-2025-05-14"`

  - `"code-execution-2025-05-22"`

  - `"context-1m-2025-08-07"`

  - `"context-management-2025-06-27"`

  - `"model-context-window-exceeded-2025-08-26"`

  - `"fast-mode-2026-02-01"`

  - `"output-300k-2026-03-24"`

  - `"user-profiles-2026-03-24"`

  - `"user-profiles-2026-08-18"`

  - `"user-profiles-2026-09-04"`

  - `"advisor-tool-2026-03-01"`

  - `"managed-agents-2026-04-01"`

  - `"dreaming-2026-04-21"`

  - `"thinking-token-count-2026-05-13"`

  - `"server-side-fallback-2026-06-01"`

  - `"server-side-fallback-2026-07-01"`

  - `"fallback-credit-2026-06-01"`

  - `"fallback-credit-2026-07-01"`

  - `"agent-memory-2026-07-22"`

  - `"mid-conversation-tool-changes-2026-07-01"`

  - `"compact-2026-01-12"`

  - `"computer-use-2025-11-24"`

  - `"mcp-tunnels-2026-06-22"`

  - `"structured-outputs-2025-11-13"`

  - `"task-budgets-2026-03-13"`

  - `"thinking-display-updates-2026-08-18"`

  - `"mid-conversation-output-config-2026-07-01"`

  - `"thinking-binding-controls-2026-08-01"`

  - `"mid-conversation-system-clear-at-2026-08-21"`

  - `"compact-2026-09-04"`

  - `"inline-tools-2026-09-15"`

  - `"mcp-client-2026-09-15"`

  - `"ce-plugins-2026-09-01"`

  - `"spend-limit-reads-2026-09-26"`

  - `"telemetry-destinations-2026-08-11"`

  - `"webhooks-2026-10-07"`

  - `"admin-user-sign-out-2026-10-08"`

  - `"message-threads-2026-08-12"`

  - `"analytics-usage-cost-2026-08-24"`

  - `"experimental-claude-tag-2026-10-21"`

  - `"admin-ip-allowlist-2026-10-22"`

  - `"ce-claude-code-managed-settings-2026-10-06"`

  - `"ce-connectors-2026-09-16"`

  - `"ce-project-tags-2026-10-09"`

  - `"efs-2026-10-01"`

  - `"google-managed-data-controls-2026-09-01"`

  - `"mcp-client-2026-11-21"`

  - `"platform-efs-attestation-2026-11-05"`

  - `"resumption-2026-10-08"`

  - `"thinking-display-titles-2026-12-01"`

  - `"user-profiles-billing-2026-10-01"`

#### Returns

- `BetaCostReport object`

  - `data: array of object`

    List of time buckets for this page, oldest first: one per `bucket_width` interval, including intervals with no costs (their `results` list is empty). A page holds at most `limit` buckets.

    - `ending_at: string`

      End of the time bucket (exclusive) in RFC 3339 format.

      format: date-time

    - `results: array of object`

      List of cost items for this time bucket. There may be multiple items if one or more `group_by[]` parameters are specified.

      - `amount: string`

        Cost amount in lowest currency units (e.g. cents) as a decimal string. For example, `"123.45"` in `"USD"` represents `$1.23`.

      - `context_window: BetaAnalyticsContextWindow or null`

        Input context window used. `null` if not grouping by description or for non-token costs.

        - `"0-200k"`

        - `"200k-1M"`

      - `cost_type: "code_execution" or "session_usage" or "tokens" or "web_search" or null`

        Type of cost. `null` if not grouping by description.

        - `"code_execution"`

        - `"session_usage"`

        - `"tokens"`

        - `"web_search"`

      - `currency: string`

        Currency code for the cost amount. Currently always `"USD"`.

      - `description: string or null`

        Description of the cost item. `null` if not grouping by description.

      - `inference_geo: BetaAnalyticsInferenceGeoFilter or null`

        Inference geo used matching requests' `inference_geo` parameter if set, otherwise the workspace's `default_inference_geo`.
        For models that do not support specifying `inference_geo` the value is `"not_available"`. Always `null` if not grouping by inference geo.

        - `"global"`

        - `"not_available"`

        - `"us"`

      - `model: string or null`

        Model name used. `null` if not grouping by description, for non-token costs, or for token costs with no model ID.

      - `service_tier: "batch" or "standard" or null`

        Service tier used. `null` if not grouping by description or for non-token costs.

        - `"batch"`

        - `"standard"`

      - `speed: "standard" or "fast" or null`

        Speed used. `null` if not grouping by description, or for non-token costs.

        - `"standard"`

        - `"fast"`

      - `token_type: BetaAnalyticsTokenType or null`

        Type of token. `null` if not grouping by description or for non-token costs.

        - `"cache_creation.ephemeral_1h_input_tokens"`

        - `"cache_creation.ephemeral_5m_input_tokens"`

        - `"cache_read_input_tokens"`

        - `"output_tokens"`

        - `"uncached_input_tokens"`

      - `workspace_id: string or null`

        ID of the Workspace this cost is associated with. `null` if not grouping by workspace or for the default workspace.

    - `starting_at: string`

      Start of the time bucket (inclusive) in RFC 3339 format.

      format: date-time

  - `has_more: boolean`

    Indicates if there are more results.

  - `next_page: string or null`

    Opaque cursor for the next page, or `null` when `has_more` is false. Pass it as the `page` parameter in the next request.

#### Errors

Any method can also return the general [HTTP errors](https://platform.claude.com/docs/en/api/errors?sdk=http).

Each code below is the value of `error.details.error_code` in the response body.

- `report_page_too_large` (HTTP status 400)

  The requested page of the report has more usage than one page can hold. Send a lower `limit` and page through the rest.

- `too_many_report_groups` (HTTP status 400)

  A day in the report has usage in more groups than the report can return. The error message names the endpoint to use instead.

#### Example

```bash
curl -G https://api.anthropic.com/v1/organizations/cost_report \
    -H 'anthropic-version: 2026-10-21' \
    -H "Authorization: Bearer $ANTHROPIC_API_KEY" \
    -d 'starting_at=2024-10-30T23:58:27.427722Z'
```

##### Response (200)

```json
{
  "data": [
    {
      "ending_at": "2025-08-02T00:00:00Z",
      "results": [
        {
          "amount": "123.78912",
          "context_window": "0-200k",
          "cost_type": "tokens",
          "currency": "USD",
          "description": "Claude Opus 5.5 Usage - Input Tokens",
          "inference_geo": "global",
          "model": "claude-opus-5-5",
          "service_tier": "standard",
          "speed": "standard",
          "token_type": "cache_creation.ephemeral_1h_input_tokens",
          "workspace_id": "wrkspc_01AbCdEfGhJkLmNpQrStUvWx"
        }
      ],
      "starting_at": "2025-08-01T00:00:00Z"
    }
  ],
  "has_more": true,
  "next_page": "page_MjAyNS0wNS0xNFQwMDowMDowMFo="
}
```

## Beta › Organization › MCP Tunnels

### List Tunnels

**GET** `/v1/organizations/tunnels`

**Deprecated**

**Deprecated.** This Admin API endpoint is superseded by `/v1/tunnels` on the Claude API and will be removed after a migration window. New integrations should use [`/v1/tunnels`](https://platform.claude.com/docs/en/api/beta/tunnels?sdk=http) with the `anthropic-beta: mcp-tunnels-2026-06-22` header and a WIF token carrying the `workspace:manage_tunnels` scope. Existing integrations continue to work with the `mcp-tunnels-2026-05-19` header and `org:manage_tunnels` scope during the migration window.

List the organization's tunnels.

Results span the caller's organization, ordered by creation time
(newest first). Use `workspace_id` to filter to a single workspace;
archived tunnels are excluded unless `include_archived` is set.

#### Query parameters

- `include_archived: optional boolean`

  Include archived tunnels in the results. Archived tunnels are excluded by
  default.

  default: false

- `limit: optional number`

  Maximum number of tunnels to return in a single page.

  default: 20, minimum: 1, maximum: 1000

- `page: optional string`

  Opaque pagination cursor from a previous response's `next_page`. Omit to
  fetch the first page.

- `workspace_id: optional string`

  Return only tunnels in this Workspace. Accepts a `wrkspc_`-prefixed
  Workspace ID; omit to list tunnels across all Workspaces.

#### Headers

- `"anthropic-version": optional string`

  The version of the Claude API you want to use.

  Read more about versioning and our version history [here](https://platform.claude.com/docs/en/api/versioning?sdk=http).

- `"anthropic-beta": array of AnthropicBeta`

  This endpoint is in beta: requests must send `mcp-tunnels-2026-05-19` in this header.

  - `string`

  - `"computer-use-2024-10-22"`

  - `"computer-use-2025-01-24"`

  - `"output-128k-2025-02-19"`

  - `"mcp-client-2025-04-04"`

  - `"mcp-client-2025-11-20"`

  - `"dev-full-thinking-2025-05-14"`

  - `"interleaved-thinking-2025-05-14"`

  - `"code-execution-2025-05-22"`

  - `"context-1m-2025-08-07"`

  - `"context-management-2025-06-27"`

  - `"model-context-window-exceeded-2025-08-26"`

  - `"fast-mode-2026-02-01"`

  - `"output-300k-2026-03-24"`

  - `"user-profiles-2026-03-24"`

  - `"user-profiles-2026-08-18"`

  - `"user-profiles-2026-09-04"`

  - `"advisor-tool-2026-03-01"`

  - `"managed-agents-2026-04-01"`

  - `"dreaming-2026-04-21"`

  - `"thinking-token-count-2026-05-13"`

  - `"server-side-fallback-2026-06-01"`

  - `"server-side-fallback-2026-07-01"`

  - `"fallback-credit-2026-06-01"`

  - `"fallback-credit-2026-07-01"`

  - `"agent-memory-2026-07-22"`

  - `"mid-conversation-tool-changes-2026-07-01"`

  - `"compact-2026-01-12"`

  - `"computer-use-2025-11-24"`

  - `"mcp-tunnels-2026-06-22"`

  - `"structured-outputs-2025-11-13"`

  - `"task-budgets-2026-03-13"`

  - `"thinking-display-updates-2026-08-18"`

  - `"mid-conversation-output-config-2026-07-01"`

  - `"thinking-binding-controls-2026-08-01"`

  - `"mid-conversation-system-clear-at-2026-08-21"`

  - `"compact-2026-09-04"`

  - `"inline-tools-2026-09-15"`

  - `"mcp-client-2026-09-15"`

  - `"ce-plugins-2026-09-01"`

  - `"spend-limit-reads-2026-09-26"`

  - `"telemetry-destinations-2026-08-11"`

  - `"webhooks-2026-10-07"`

  - `"admin-user-sign-out-2026-10-08"`

  - `"message-threads-2026-08-12"`

  - `"analytics-usage-cost-2026-08-24"`

  - `"experimental-claude-tag-2026-10-21"`

  - `"admin-ip-allowlist-2026-10-22"`

  - `"ce-claude-code-managed-settings-2026-10-06"`

  - `"ce-connectors-2026-09-16"`

  - `"ce-project-tags-2026-10-09"`

  - `"efs-2026-10-01"`

  - `"google-managed-data-controls-2026-09-01"`

  - `"mcp-client-2026-11-21"`

  - `"platform-efs-attestation-2026-11-05"`

  - `"resumption-2026-10-08"`

  - `"thinking-display-titles-2026-12-01"`

  - `"user-profiles-billing-2026-10-01"`

#### Returns

- `data: array of BetaOrganizationTunnel`

  - `type: "tunnel"`

    Object type. Always `tunnel` for Tunnels.

    default: tunnel

  - `id: string`

    ID of the Tunnel.

  - `archived_at: string or null`

    RFC 3339 datetime string indicating when the Tunnel was archived, or
    `null` if it is not archived.

    format: date-time

  - `created_at: string`

    RFC 3339 datetime string indicating when the Tunnel was created.

    format: date-time

  - `display_name: string or null`

    Human-readable name for the Tunnel (1–255 characters), or `null` if unset or
    withheld.

  - `domain: string`

    Anthropic-assigned hostname for the Tunnel. MCP server URLs whose host is a
    subdomain of this value are routed through the Tunnel. Globally unique and
    never reused, even after the Tunnel is archived.

  - `workspace_id: string or null`

    ID of the Workspace this Tunnel belongs to. May be `null` for a Tunnel in
    the default Workspace. A Tunnel never moves to another Workspace.

- `next_page: string or null`

  Opaque cursor for the next page, or `null` if there are no more results.

#### Errors

Any method can also return the general [HTTP errors](https://platform.claude.com/docs/en/api/errors?sdk=http).

Each code below is the value of `error.details.error_code` in the response body.

- `sandbox_egress_restricted` (HTTP status 403)

  The request came from a Claude sandbox with restricted network access, which is not allowed to make this request. Send it from outside the sandbox, or from a sandbox with unrestricted network access.

#### Example

```bash
curl https://api.anthropic.com/v1/organizations/tunnels \
    -H 'anthropic-version: 2026-10-21' \
    -H 'anthropic-beta: mcp-tunnels-2026-05-19' \
    -H "Authorization: Bearer $ANTHROPIC_API_KEY"
```

##### Response (200)

```json
{
  "data": [
    {
      "id": "tnl_01Hx9Kp2RtQvMn3sWbYdLcF8",
      "archived_at": "2024-11-01T23:59:27.427722Z",
      "created_at": "2024-10-30T23:58:27.427722Z",
      "display_name": "Production",
      "domain": "a1b2c3d4.tunnel.anthropic.com",
      "type": "tunnel",
      "workspace_id": "wrkspc_01AbCdEfGhJkLmNpQrStUvWx"
    }
  ],
  "next_page": "page_MjAyNS0wNS0xNFQwMDowMDowMFo="
}
```

### Get Tunnel

**GET** `/v1/organizations/tunnels/{tunnel_id}`

**Deprecated**

**Deprecated.** This Admin API endpoint is superseded by `/v1/tunnels` on the Claude API and will be removed after a migration window. New integrations should use [`/v1/tunnels`](https://platform.claude.com/docs/en/api/beta/tunnels?sdk=http) with the `anthropic-beta: mcp-tunnels-2026-06-22` header and a WIF token carrying the `workspace:manage_tunnels` scope. Existing integrations continue to work with the `mcp-tunnels-2026-05-19` header and `org:manage_tunnels` scope during the migration window.

Retrieve a single tunnel in the caller's organization by ID.

#### Path parameters

- `tunnel_id: string`

  ID of the Tunnel.

#### Headers

- `"anthropic-version": optional string`

  The version of the Claude API you want to use.

  Read more about versioning and our version history [here](https://platform.claude.com/docs/en/api/versioning?sdk=http).

- `"anthropic-beta": array of AnthropicBeta`

  This endpoint is in beta: requests must send `mcp-tunnels-2026-05-19` in this header.

  - `string`

  - `"computer-use-2024-10-22"`

  - `"computer-use-2025-01-24"`

  - `"output-128k-2025-02-19"`

  - `"mcp-client-2025-04-04"`

  - `"mcp-client-2025-11-20"`

  - `"dev-full-thinking-2025-05-14"`

  - `"interleaved-thinking-2025-05-14"`

  - `"code-execution-2025-05-22"`

  - `"context-1m-2025-08-07"`

  - `"context-management-2025-06-27"`

  - `"model-context-window-exceeded-2025-08-26"`

  - `"fast-mode-2026-02-01"`

  - `"output-300k-2026-03-24"`

  - `"user-profiles-2026-03-24"`

  - `"user-profiles-2026-08-18"`

  - `"user-profiles-2026-09-04"`

  - `"advisor-tool-2026-03-01"`

  - `"managed-agents-2026-04-01"`

  - `"dreaming-2026-04-21"`

  - `"thinking-token-count-2026-05-13"`

  - `"server-side-fallback-2026-06-01"`

  - `"server-side-fallback-2026-07-01"`

  - `"fallback-credit-2026-06-01"`

  - `"fallback-credit-2026-07-01"`

  - `"agent-memory-2026-07-22"`

  - `"mid-conversation-tool-changes-2026-07-01"`

  - `"compact-2026-01-12"`

  - `"computer-use-2025-11-24"`

  - `"mcp-tunnels-2026-06-22"`

  - `"structured-outputs-2025-11-13"`

  - `"task-budgets-2026-03-13"`

  - `"thinking-display-updates-2026-08-18"`

  - `"mid-conversation-output-config-2026-07-01"`

  - `"thinking-binding-controls-2026-08-01"`

  - `"mid-conversation-system-clear-at-2026-08-21"`

  - `"compact-2026-09-04"`

  - `"inline-tools-2026-09-15"`

  - `"mcp-client-2026-09-15"`

  - `"ce-plugins-2026-09-01"`

  - `"spend-limit-reads-2026-09-26"`

  - `"telemetry-destinations-2026-08-11"`

  - `"webhooks-2026-10-07"`

  - `"admin-user-sign-out-2026-10-08"`

  - `"message-threads-2026-08-12"`

  - `"analytics-usage-cost-2026-08-24"`

  - `"experimental-claude-tag-2026-10-21"`

  - `"admin-ip-allowlist-2026-10-22"`

  - `"ce-claude-code-managed-settings-2026-10-06"`

  - `"ce-connectors-2026-09-16"`

  - `"ce-project-tags-2026-10-09"`

  - `"efs-2026-10-01"`

  - `"google-managed-data-controls-2026-09-01"`

  - `"mcp-client-2026-11-21"`

  - `"platform-efs-attestation-2026-11-05"`

  - `"resumption-2026-10-08"`

  - `"thinking-display-titles-2026-12-01"`

  - `"user-profiles-billing-2026-10-01"`

#### Returns

- `BetaOrganizationTunnel object`

  - `type: "tunnel"`

    Object type. Always `tunnel` for Tunnels.

    default: tunnel

  - `id: string`

    ID of the Tunnel.

  - `archived_at: string or null`

    RFC 3339 datetime string indicating when the Tunnel was archived, or
    `null` if it is not archived.

    format: date-time

  - `created_at: string`

    RFC 3339 datetime string indicating when the Tunnel was created.

    format: date-time

  - `display_name: string or null`

    Human-readable name for the Tunnel (1–255 characters), or `null` if unset or
    withheld.

  - `domain: string`

    Anthropic-assigned hostname for the Tunnel. MCP server URLs whose host is a
    subdomain of this value are routed through the Tunnel. Globally unique and
    never reused, even after the Tunnel is archived.

  - `workspace_id: string or null`

    ID of the Workspace this Tunnel belongs to. May be `null` for a Tunnel in
    the default Workspace. A Tunnel never moves to another Workspace.

#### Errors

Any method can also return the general [HTTP errors](https://platform.claude.com/docs/en/api/errors?sdk=http).

Each code below is the value of `error.details.error_code` in the response body.

- `sandbox_egress_restricted` (HTTP status 403)

  The request came from a Claude sandbox with restricted network access, which is not allowed to make this request. Send it from outside the sandbox, or from a sandbox with unrestricted network access.

#### Example

```bash
curl https://api.anthropic.com/v1/organizations/tunnels/$TUNNEL_ID \
    -H 'anthropic-version: 2026-10-21' \
    -H 'anthropic-beta: mcp-tunnels-2026-05-19' \
    -H "Authorization: Bearer $ANTHROPIC_API_KEY"
```

##### Response (200)

```json
{
  "id": "tnl_01Hx9Kp2RtQvMn3sWbYdLcF8",
  "archived_at": "2024-11-01T23:59:27.427722Z",
  "created_at": "2024-10-30T23:58:27.427722Z",
  "display_name": "Production",
  "domain": "a1b2c3d4.tunnel.anthropic.com",
  "type": "tunnel",
  "workspace_id": "wrkspc_01AbCdEfGhJkLmNpQrStUvWx"
}
```

### Archive Tunnel

**POST** `/v1/organizations/tunnels/{tunnel_id}/archive`

**Deprecated**

**Deprecated.** This Admin API endpoint is superseded by `/v1/tunnels` on the Claude API and will be removed after a migration window. New integrations should use [`/v1/tunnels`](https://platform.claude.com/docs/en/api/beta/tunnels?sdk=http) with the `anthropic-beta: mcp-tunnels-2026-06-22` header and a WIF token carrying the `workspace:manage_tunnels` scope. Existing integrations continue to work with the `mcp-tunnels-2026-05-19` header and `org:manage_tunnels` scope during the migration window.

Archive a tunnel. Archival is irreversible.

Every non-archived certificate on the tunnel is archived in the same
operation, the hostname is retired and never re-allocated, and the
tunnel token is invalidated. Retrying against an already-archived
tunnel changes nothing and returns the tunnel.

#### Path parameters

- `tunnel_id: string`

  ID of the Tunnel.

#### Headers

- `"anthropic-version": optional string`

  The version of the Claude API you want to use.

  Read more about versioning and our version history [here](https://platform.claude.com/docs/en/api/versioning?sdk=http).

- `"anthropic-beta": array of AnthropicBeta`

  This endpoint is in beta: requests must send `mcp-tunnels-2026-05-19` in this header.

  - `string`

  - `"computer-use-2024-10-22"`

  - `"computer-use-2025-01-24"`

  - `"output-128k-2025-02-19"`

  - `"mcp-client-2025-04-04"`

  - `"mcp-client-2025-11-20"`

  - `"dev-full-thinking-2025-05-14"`

  - `"interleaved-thinking-2025-05-14"`

  - `"code-execution-2025-05-22"`

  - `"context-1m-2025-08-07"`

  - `"context-management-2025-06-27"`

  - `"model-context-window-exceeded-2025-08-26"`

  - `"fast-mode-2026-02-01"`

  - `"output-300k-2026-03-24"`

  - `"user-profiles-2026-03-24"`

  - `"user-profiles-2026-08-18"`

  - `"user-profiles-2026-09-04"`

  - `"advisor-tool-2026-03-01"`

  - `"managed-agents-2026-04-01"`

  - `"dreaming-2026-04-21"`

  - `"thinking-token-count-2026-05-13"`

  - `"server-side-fallback-2026-06-01"`

  - `"server-side-fallback-2026-07-01"`

  - `"fallback-credit-2026-06-01"`

  - `"fallback-credit-2026-07-01"`

  - `"agent-memory-2026-07-22"`

  - `"mid-conversation-tool-changes-2026-07-01"`

  - `"compact-2026-01-12"`

  - `"computer-use-2025-11-24"`

  - `"mcp-tunnels-2026-06-22"`

  - `"structured-outputs-2025-11-13"`

  - `"task-budgets-2026-03-13"`

  - `"thinking-display-updates-2026-08-18"`

  - `"mid-conversation-output-config-2026-07-01"`

  - `"thinking-binding-controls-2026-08-01"`

  - `"mid-conversation-system-clear-at-2026-08-21"`

  - `"compact-2026-09-04"`

  - `"inline-tools-2026-09-15"`

  - `"mcp-client-2026-09-15"`

  - `"ce-plugins-2026-09-01"`

  - `"spend-limit-reads-2026-09-26"`

  - `"telemetry-destinations-2026-08-11"`

  - `"webhooks-2026-10-07"`

  - `"admin-user-sign-out-2026-10-08"`

  - `"message-threads-2026-08-12"`

  - `"analytics-usage-cost-2026-08-24"`

  - `"experimental-claude-tag-2026-10-21"`

  - `"admin-ip-allowlist-2026-10-22"`

  - `"ce-claude-code-managed-settings-2026-10-06"`

  - `"ce-connectors-2026-09-16"`

  - `"ce-project-tags-2026-10-09"`

  - `"efs-2026-10-01"`

  - `"google-managed-data-controls-2026-09-01"`

  - `"mcp-client-2026-11-21"`

  - `"platform-efs-attestation-2026-11-05"`

  - `"resumption-2026-10-08"`

  - `"thinking-display-titles-2026-12-01"`

  - `"user-profiles-billing-2026-10-01"`

#### Returns

- `BetaOrganizationTunnel object`

  - `type: "tunnel"`

    Object type. Always `tunnel` for Tunnels.

    default: tunnel

  - `id: string`

    ID of the Tunnel.

  - `archived_at: string or null`

    RFC 3339 datetime string indicating when the Tunnel was archived, or
    `null` if it is not archived.

    format: date-time

  - `created_at: string`

    RFC 3339 datetime string indicating when the Tunnel was created.

    format: date-time

  - `display_name: string or null`

    Human-readable name for the Tunnel (1–255 characters), or `null` if unset or
    withheld.

  - `domain: string`

    Anthropic-assigned hostname for the Tunnel. MCP server URLs whose host is a
    subdomain of this value are routed through the Tunnel. Globally unique and
    never reused, even after the Tunnel is archived.

  - `workspace_id: string or null`

    ID of the Workspace this Tunnel belongs to. May be `null` for a Tunnel in
    the default Workspace. A Tunnel never moves to another Workspace.

#### Errors

Any method can also return the general [HTTP errors](https://platform.claude.com/docs/en/api/errors?sdk=http).

Each code below is the value of `error.details.error_code` in the response body.

- `sandbox_egress_restricted` (HTTP status 403)

  The request came from a Claude sandbox with restricted network access, which is not allowed to make this request. Send it from outside the sandbox, or from a sandbox with unrestricted network access.

#### Example

```bash
curl https://api.anthropic.com/v1/organizations/tunnels/$TUNNEL_ID/archive \
    -X POST \
    -H 'Content-Length: 0' \
    -H 'anthropic-version: 2026-10-21' \
    -H 'anthropic-beta: mcp-tunnels-2026-05-19' \
    -H "Authorization: Bearer $ANTHROPIC_API_KEY"
```

##### Response (200)

```json
{
  "id": "tnl_01Hx9Kp2RtQvMn3sWbYdLcF8",
  "archived_at": "2024-11-01T23:59:27.427722Z",
  "created_at": "2024-10-30T23:58:27.427722Z",
  "display_name": "Production",
  "domain": "a1b2c3d4.tunnel.anthropic.com",
  "type": "tunnel",
  "workspace_id": "wrkspc_01AbCdEfGhJkLmNpQrStUvWx"
}
```

### Reveal Tunnel Token

**POST** `/v1/organizations/tunnels/{tunnel_id}/reveal_token`

**Deprecated**

**Deprecated.** This Admin API endpoint is superseded by `/v1/tunnels` on the Claude API and will be removed after a migration window. New integrations should use [`/v1/tunnels`](https://platform.claude.com/docs/en/api/beta/tunnels?sdk=http) with the `anthropic-beta: mcp-tunnels-2026-06-22` header and a WIF token carrying the `workspace:manage_tunnels` scope. Existing integrations continue to work with the `mcp-tunnels-2026-05-19` header and `org:manage_tunnels` scope during the migration window.

Return the tunnel's current connection token.

The value is fetched live on each call; Anthropic does not store it.
Repeated calls return the same value until the token is rotated.
Exposed as `POST` so the token does not appear in intermediary
access logs.

#### Path parameters

- `tunnel_id: string`

  ID of the Tunnel.

#### Headers

- `"anthropic-version": optional string`

  The version of the Claude API you want to use.

  Read more about versioning and our version history [here](https://platform.claude.com/docs/en/api/versioning?sdk=http).

- `"anthropic-beta": array of AnthropicBeta`

  This endpoint is in beta: requests must send `mcp-tunnels-2026-05-19` in this header.

  - `string`

  - `"computer-use-2024-10-22"`

  - `"computer-use-2025-01-24"`

  - `"output-128k-2025-02-19"`

  - `"mcp-client-2025-04-04"`

  - `"mcp-client-2025-11-20"`

  - `"dev-full-thinking-2025-05-14"`

  - `"interleaved-thinking-2025-05-14"`

  - `"code-execution-2025-05-22"`

  - `"context-1m-2025-08-07"`

  - `"context-management-2025-06-27"`

  - `"model-context-window-exceeded-2025-08-26"`

  - `"fast-mode-2026-02-01"`

  - `"output-300k-2026-03-24"`

  - `"user-profiles-2026-03-24"`

  - `"user-profiles-2026-08-18"`

  - `"user-profiles-2026-09-04"`

  - `"advisor-tool-2026-03-01"`

  - `"managed-agents-2026-04-01"`

  - `"dreaming-2026-04-21"`

  - `"thinking-token-count-2026-05-13"`

  - `"server-side-fallback-2026-06-01"`

  - `"server-side-fallback-2026-07-01"`

  - `"fallback-credit-2026-06-01"`

  - `"fallback-credit-2026-07-01"`

  - `"agent-memory-2026-07-22"`

  - `"mid-conversation-tool-changes-2026-07-01"`

  - `"compact-2026-01-12"`

  - `"computer-use-2025-11-24"`

  - `"mcp-tunnels-2026-06-22"`

  - `"structured-outputs-2025-11-13"`

  - `"task-budgets-2026-03-13"`

  - `"thinking-display-updates-2026-08-18"`

  - `"mid-conversation-output-config-2026-07-01"`

  - `"thinking-binding-controls-2026-08-01"`

  - `"mid-conversation-system-clear-at-2026-08-21"`

  - `"compact-2026-09-04"`

  - `"inline-tools-2026-09-15"`

  - `"mcp-client-2026-09-15"`

  - `"ce-plugins-2026-09-01"`

  - `"spend-limit-reads-2026-09-26"`

  - `"telemetry-destinations-2026-08-11"`

  - `"webhooks-2026-10-07"`

  - `"admin-user-sign-out-2026-10-08"`

  - `"message-threads-2026-08-12"`

  - `"analytics-usage-cost-2026-08-24"`

  - `"experimental-claude-tag-2026-10-21"`

  - `"admin-ip-allowlist-2026-10-22"`

  - `"ce-claude-code-managed-settings-2026-10-06"`

  - `"ce-connectors-2026-09-16"`

  - `"ce-project-tags-2026-10-09"`

  - `"efs-2026-10-01"`

  - `"google-managed-data-controls-2026-09-01"`

  - `"mcp-client-2026-11-21"`

  - `"platform-efs-attestation-2026-11-05"`

  - `"resumption-2026-10-08"`

  - `"thinking-display-titles-2026-12-01"`

  - `"user-profiles-billing-2026-10-01"`

#### Returns

- `BetaOrganizationTunnelToken object`

  - `type: "tunnel_token"`

    Object type. Always `tunnel_token` for Tunnel Tokens.

    default: tunnel_token

  - `id: string`

    Stable identifier for the current token value. Changes when the token is
    rotated.

  - `tunnel_token: string`

    The tunnel's connection token.

#### Errors

Any method can also return the general [HTTP errors](https://platform.claude.com/docs/en/api/errors?sdk=http).

Each code below is the value of `error.details.error_code` in the response body.

- `sandbox_egress_restricted` (HTTP status 403)

  The request came from a Claude sandbox with restricted network access, which is not allowed to make this request. Send it from outside the sandbox, or from a sandbox with unrestricted network access.

#### Example

```bash
curl https://api.anthropic.com/v1/organizations/tunnels/$TUNNEL_ID/reveal_token \
    -X POST \
    -H 'Content-Length: 0' \
    -H 'anthropic-version: 2026-10-21' \
    -H 'anthropic-beta: mcp-tunnels-2026-05-19' \
    -H "Authorization: Bearer $ANTHROPIC_API_KEY"
```

##### Response (200)

```json
{
  "id": "ttkn_bb97000eaec162831399ca9b6684a4fdf5be49ace5683057b017aab5c87e19e0",
  "tunnel_token": "eyJhIjoiRVhBTVBMRSIsInQiOiJFWEFNUExFIiwicyI6IkVYQU1QTEUifQ==",
  "type": "tunnel_token"
}
```

### Rotate Tunnel Token

**POST** `/v1/organizations/tunnels/{tunnel_id}/rotate_token`

**Deprecated**

**Deprecated.** This Admin API endpoint is superseded by `/v1/tunnels` on the Claude API and will be removed after a migration window. New integrations should use [`/v1/tunnels`](https://platform.claude.com/docs/en/api/beta/tunnels?sdk=http) with the `anthropic-beta: mcp-tunnels-2026-06-22` header and a WIF token carrying the `workspace:manage_tunnels` scope. Existing integrations continue to work with the `mcp-tunnels-2026-05-19` header and `org:manage_tunnels` scope during the migration window.

Invalidate the tunnel's current token for new connections and return a fresh value.

Established connections are not severed by rotation; a connector
restarted after rotation must use the new value. An optional
`reason` is captured for operational context.

#### Path parameters

- `tunnel_id: string`

  ID of the Tunnel.

#### Headers

- `"anthropic-version": optional string`

  The version of the Claude API you want to use.

  Read more about versioning and our version history [here](https://platform.claude.com/docs/en/api/versioning?sdk=http).

- `"anthropic-beta": array of AnthropicBeta`

  This endpoint is in beta: requests must send `mcp-tunnels-2026-05-19` in this header.

  - `string`

  - `"computer-use-2024-10-22"`

  - `"computer-use-2025-01-24"`

  - `"output-128k-2025-02-19"`

  - `"mcp-client-2025-04-04"`

  - `"mcp-client-2025-11-20"`

  - `"dev-full-thinking-2025-05-14"`

  - `"interleaved-thinking-2025-05-14"`

  - `"code-execution-2025-05-22"`

  - `"context-1m-2025-08-07"`

  - `"context-management-2025-06-27"`

  - `"model-context-window-exceeded-2025-08-26"`

  - `"fast-mode-2026-02-01"`

  - `"output-300k-2026-03-24"`

  - `"user-profiles-2026-03-24"`

  - `"user-profiles-2026-08-18"`

  - `"user-profiles-2026-09-04"`

  - `"advisor-tool-2026-03-01"`

  - `"managed-agents-2026-04-01"`

  - `"dreaming-2026-04-21"`

  - `"thinking-token-count-2026-05-13"`

  - `"server-side-fallback-2026-06-01"`

  - `"server-side-fallback-2026-07-01"`

  - `"fallback-credit-2026-06-01"`

  - `"fallback-credit-2026-07-01"`

  - `"agent-memory-2026-07-22"`

  - `"mid-conversation-tool-changes-2026-07-01"`

  - `"compact-2026-01-12"`

  - `"computer-use-2025-11-24"`

  - `"mcp-tunnels-2026-06-22"`

  - `"structured-outputs-2025-11-13"`

  - `"task-budgets-2026-03-13"`

  - `"thinking-display-updates-2026-08-18"`

  - `"mid-conversation-output-config-2026-07-01"`

  - `"thinking-binding-controls-2026-08-01"`

  - `"mid-conversation-system-clear-at-2026-08-21"`

  - `"compact-2026-09-04"`

  - `"inline-tools-2026-09-15"`

  - `"mcp-client-2026-09-15"`

  - `"ce-plugins-2026-09-01"`

  - `"spend-limit-reads-2026-09-26"`

  - `"telemetry-destinations-2026-08-11"`

  - `"webhooks-2026-10-07"`

  - `"admin-user-sign-out-2026-10-08"`

  - `"message-threads-2026-08-12"`

  - `"analytics-usage-cost-2026-08-24"`

  - `"experimental-claude-tag-2026-10-21"`

  - `"admin-ip-allowlist-2026-10-22"`

  - `"ce-claude-code-managed-settings-2026-10-06"`

  - `"ce-connectors-2026-09-16"`

  - `"ce-project-tags-2026-10-09"`

  - `"efs-2026-10-01"`

  - `"google-managed-data-controls-2026-09-01"`

  - `"mcp-client-2026-11-21"`

  - `"platform-efs-attestation-2026-11-05"`

  - `"resumption-2026-10-08"`

  - `"thinking-display-titles-2026-12-01"`

  - `"user-profiles-billing-2026-10-01"`

#### Body parameters

- `reason: optional string or null`

  Optional free-text reason for the rotation, recorded for audit.

  maxLength: 1024

#### Returns

- `BetaOrganizationTunnelToken object`

  - `type: "tunnel_token"`

    Object type. Always `tunnel_token` for Tunnel Tokens.

    default: tunnel_token

  - `id: string`

    Stable identifier for the current token value. Changes when the token is
    rotated.

  - `tunnel_token: string`

    The tunnel's connection token.

#### Errors

Any method can also return the general [HTTP errors](https://platform.claude.com/docs/en/api/errors?sdk=http).

Each code below is the value of `error.details.error_code` in the response body.

- `sandbox_egress_restricted` (HTTP status 403)

  The request came from a Claude sandbox with restricted network access, which is not allowed to make this request. Send it from outside the sandbox, or from a sandbox with unrestricted network access.

#### Example

```bash
curl https://api.anthropic.com/v1/organizations/tunnels/$TUNNEL_ID/rotate_token \
    -X POST \
    -H 'anthropic-version: 2026-10-21' \
    -H 'anthropic-beta: mcp-tunnels-2026-05-19' \
    -H "Authorization: Bearer $ANTHROPIC_API_KEY"
```

##### Response (200)

```json
{
  "id": "ttkn_bb97000eaec162831399ca9b6684a4fdf5be49ace5683057b017aab5c87e19e0",
  "tunnel_token": "eyJhIjoiRVhBTVBMRSIsInQiOiJFWEFNUExFIiwicyI6IkVYQU1QTEUifQ==",
  "type": "tunnel_token"
}
```

## Beta › Organization › MCP Tunnels › Tunnel Certificates

### Create Tunnel Certificate

**POST** `/v1/organizations/tunnels/{tunnel_id}/certificates`

**Deprecated**

**Deprecated.** This Admin API endpoint is superseded by `/v1/tunnels` on the Claude API and will be removed after a migration window. New integrations should use [`/v1/tunnels`](https://platform.claude.com/docs/en/api/beta/tunnels?sdk=http) with the `anthropic-beta: mcp-tunnels-2026-06-22` header and a WIF token carrying the `workspace:manage_tunnels` scope. Existing integrations continue to work with the `mcp-tunnels-2026-05-19` header and `org:manage_tunnels` scope during the migration window.

Register a public CA certificate for the tunnel.

Anthropic verifies the gateway's server certificate against this CA
when it terminates the inner TLS session. The PEM body must contain
exactly one X.509 certificate and no private-key material. A tunnel
holds at most two non-archived certificates.

#### Path parameters

- `tunnel_id: string`

  ID of the Tunnel.

#### Headers

- `"anthropic-version": optional string`

  The version of the Claude API you want to use.

  Read more about versioning and our version history [here](https://platform.claude.com/docs/en/api/versioning?sdk=http).

- `"anthropic-beta": array of AnthropicBeta`

  This endpoint is in beta: requests must send `mcp-tunnels-2026-05-19` in this header.

  - `string`

  - `"computer-use-2024-10-22"`

  - `"computer-use-2025-01-24"`

  - `"output-128k-2025-02-19"`

  - `"mcp-client-2025-04-04"`

  - `"mcp-client-2025-11-20"`

  - `"dev-full-thinking-2025-05-14"`

  - `"interleaved-thinking-2025-05-14"`

  - `"code-execution-2025-05-22"`

  - `"context-1m-2025-08-07"`

  - `"context-management-2025-06-27"`

  - `"model-context-window-exceeded-2025-08-26"`

  - `"fast-mode-2026-02-01"`

  - `"output-300k-2026-03-24"`

  - `"user-profiles-2026-03-24"`

  - `"user-profiles-2026-08-18"`

  - `"user-profiles-2026-09-04"`

  - `"advisor-tool-2026-03-01"`

  - `"managed-agents-2026-04-01"`

  - `"dreaming-2026-04-21"`

  - `"thinking-token-count-2026-05-13"`

  - `"server-side-fallback-2026-06-01"`

  - `"server-side-fallback-2026-07-01"`

  - `"fallback-credit-2026-06-01"`

  - `"fallback-credit-2026-07-01"`

  - `"agent-memory-2026-07-22"`

  - `"mid-conversation-tool-changes-2026-07-01"`

  - `"compact-2026-01-12"`

  - `"computer-use-2025-11-24"`

  - `"mcp-tunnels-2026-06-22"`

  - `"structured-outputs-2025-11-13"`

  - `"task-budgets-2026-03-13"`

  - `"thinking-display-updates-2026-08-18"`

  - `"mid-conversation-output-config-2026-07-01"`

  - `"thinking-binding-controls-2026-08-01"`

  - `"mid-conversation-system-clear-at-2026-08-21"`

  - `"compact-2026-09-04"`

  - `"inline-tools-2026-09-15"`

  - `"mcp-client-2026-09-15"`

  - `"ce-plugins-2026-09-01"`

  - `"spend-limit-reads-2026-09-26"`

  - `"telemetry-destinations-2026-08-11"`

  - `"webhooks-2026-10-07"`

  - `"admin-user-sign-out-2026-10-08"`

  - `"message-threads-2026-08-12"`

  - `"analytics-usage-cost-2026-08-24"`

  - `"experimental-claude-tag-2026-10-21"`

  - `"admin-ip-allowlist-2026-10-22"`

  - `"ce-claude-code-managed-settings-2026-10-06"`

  - `"ce-connectors-2026-09-16"`

  - `"ce-project-tags-2026-10-09"`

  - `"efs-2026-10-01"`

  - `"google-managed-data-controls-2026-09-01"`

  - `"mcp-client-2026-11-21"`

  - `"platform-efs-attestation-2026-11-05"`

  - `"resumption-2026-10-08"`

  - `"thinking-display-titles-2026-12-01"`

  - `"user-profiles-billing-2026-10-01"`

#### Body parameters

- `ca_certificate_pem: string`

  PEM-encoded X.509 CA certificate. Must contain exactly one certificate and
  no private-key material.

  maxLength: 8192

#### Returns

- `BetaOrganizationTunnelCertificate object`

  - `type: "tunnel_certificate"`

    Object type. Always `tunnel_certificate` for Tunnel Certificates.

    default: tunnel_certificate

  - `id: string`

    ID of the Tunnel Certificate.

  - `archived_at: string or null`

    RFC 3339 datetime string indicating when the certificate was archived, or
    `null` if it is not archived.

    format: date-time

  - `created_at: string`

    RFC 3339 datetime string indicating when the certificate was registered.

    format: date-time

  - `expires_at: string or null`

    RFC 3339 datetime string indicating when the certificate expires, or
    `null` if it does not expire.

    format: date-time

  - `fingerprint: string`

    The certificate's SHA-256 fingerprint, as a lowercase hex string.

  - `tunnel_id: string`

    ID of the Tunnel this certificate is registered against.

#### Errors

Any method can also return the general [HTTP errors](https://platform.claude.com/docs/en/api/errors?sdk=http).

Each code below is the value of `error.details.error_code` in the response body.

- `sandbox_egress_restricted` (HTTP status 403)

  The request came from a Claude sandbox with restricted network access, which is not allowed to make this request. Send it from outside the sandbox, or from a sandbox with unrestricted network access.

#### Example

```bash
curl https://api.anthropic.com/v1/organizations/tunnels/$TUNNEL_ID/certificates \
    -H 'Content-Type: application/json' \
    -H 'anthropic-version: 2026-10-21' \
    -H 'anthropic-beta: mcp-tunnels-2026-05-19' \
    -H "Authorization: Bearer $ANTHROPIC_API_KEY" \
    -d '{
          "ca_certificate_pem": "-----BEGIN CERTIFICATE-----\nMIIBexampleEXAMPLEexampleEXAMPLEexampleEXAMPLEexampleEXAMPLEexa\n...illustrative placeholder, not a real certificate...\n-----END CERTIFICATE-----\n"
        }'
```

##### Response (200)

```json
{
  "id": "tcrt_01JmWq4ZxnBvR7tKpY2sLdH9",
  "archived_at": "2024-11-01T23:59:27.427722Z",
  "created_at": "2024-10-30T23:58:27.427722Z",
  "expires_at": "2024-10-30T23:58:27.427722Z",
  "fingerprint": "9f86d081884c7d659a2feaa0c55ad015a3bf4f1b2b0b822cd15d6c15b0f00a08",
  "tunnel_id": "tnl_01Hx9Kp2RtQvMn3sWbYdLcF8",
  "type": "tunnel_certificate"
}
```

### List Tunnel Certificates

**GET** `/v1/organizations/tunnels/{tunnel_id}/certificates`

**Deprecated**

**Deprecated.** This Admin API endpoint is superseded by `/v1/tunnels` on the Claude API and will be removed after a migration window. New integrations should use [`/v1/tunnels`](https://platform.claude.com/docs/en/api/beta/tunnels?sdk=http) with the `anthropic-beta: mcp-tunnels-2026-06-22` header and a WIF token carrying the `workspace:manage_tunnels` scope. Existing integrations continue to work with the `mcp-tunnels-2026-05-19` header and `org:manage_tunnels` scope during the migration window.

List the certificates registered on a tunnel.

Archived certificates are excluded unless `include_archived` is set.

#### Path parameters

- `tunnel_id: string`

  ID of the Tunnel.

#### Query parameters

- `include_archived: optional boolean`

  Include archived certificates in the results. Archived certificates are
  excluded by default.

  default: false

- `limit: optional number`

  Maximum number of certificates to return.

  default: 20, minimum: 1, maximum: 1000

- `page: optional string`

  A tunnel has at most two active certificates, so this list is not
  paginated.

#### Headers

- `"anthropic-version": optional string`

  The version of the Claude API you want to use.

  Read more about versioning and our version history [here](https://platform.claude.com/docs/en/api/versioning?sdk=http).

- `"anthropic-beta": array of AnthropicBeta`

  This endpoint is in beta: requests must send `mcp-tunnels-2026-05-19` in this header.

  - `string`

  - `"computer-use-2024-10-22"`

  - `"computer-use-2025-01-24"`

  - `"output-128k-2025-02-19"`

  - `"mcp-client-2025-04-04"`

  - `"mcp-client-2025-11-20"`

  - `"dev-full-thinking-2025-05-14"`

  - `"interleaved-thinking-2025-05-14"`

  - `"code-execution-2025-05-22"`

  - `"context-1m-2025-08-07"`

  - `"context-management-2025-06-27"`

  - `"model-context-window-exceeded-2025-08-26"`

  - `"fast-mode-2026-02-01"`

  - `"output-300k-2026-03-24"`

  - `"user-profiles-2026-03-24"`

  - `"user-profiles-2026-08-18"`

  - `"user-profiles-2026-09-04"`

  - `"advisor-tool-2026-03-01"`

  - `"managed-agents-2026-04-01"`

  - `"dreaming-2026-04-21"`

  - `"thinking-token-count-2026-05-13"`

  - `"server-side-fallback-2026-06-01"`

  - `"server-side-fallback-2026-07-01"`

  - `"fallback-credit-2026-06-01"`

  - `"fallback-credit-2026-07-01"`

  - `"agent-memory-2026-07-22"`

  - `"mid-conversation-tool-changes-2026-07-01"`

  - `"compact-2026-01-12"`

  - `"computer-use-2025-11-24"`

  - `"mcp-tunnels-2026-06-22"`

  - `"structured-outputs-2025-11-13"`

  - `"task-budgets-2026-03-13"`

  - `"thinking-display-updates-2026-08-18"`

  - `"mid-conversation-output-config-2026-07-01"`

  - `"thinking-binding-controls-2026-08-01"`

  - `"mid-conversation-system-clear-at-2026-08-21"`

  - `"compact-2026-09-04"`

  - `"inline-tools-2026-09-15"`

  - `"mcp-client-2026-09-15"`

  - `"ce-plugins-2026-09-01"`

  - `"spend-limit-reads-2026-09-26"`

  - `"telemetry-destinations-2026-08-11"`

  - `"webhooks-2026-10-07"`

  - `"admin-user-sign-out-2026-10-08"`

  - `"message-threads-2026-08-12"`

  - `"analytics-usage-cost-2026-08-24"`

  - `"experimental-claude-tag-2026-10-21"`

  - `"admin-ip-allowlist-2026-10-22"`

  - `"ce-claude-code-managed-settings-2026-10-06"`

  - `"ce-connectors-2026-09-16"`

  - `"ce-project-tags-2026-10-09"`

  - `"efs-2026-10-01"`

  - `"google-managed-data-controls-2026-09-01"`

  - `"mcp-client-2026-11-21"`

  - `"platform-efs-attestation-2026-11-05"`

  - `"resumption-2026-10-08"`

  - `"thinking-display-titles-2026-12-01"`

  - `"user-profiles-billing-2026-10-01"`

#### Returns

- `data: array of BetaOrganizationTunnelCertificate`

  - `type: "tunnel_certificate"`

    Object type. Always `tunnel_certificate` for Tunnel Certificates.

    default: tunnel_certificate

  - `id: string`

    ID of the Tunnel Certificate.

  - `archived_at: string or null`

    RFC 3339 datetime string indicating when the certificate was archived, or
    `null` if it is not archived.

    format: date-time

  - `created_at: string`

    RFC 3339 datetime string indicating when the certificate was registered.

    format: date-time

  - `expires_at: string or null`

    RFC 3339 datetime string indicating when the certificate expires, or
    `null` if it does not expire.

    format: date-time

  - `fingerprint: string`

    The certificate's SHA-256 fingerprint, as a lowercase hex string.

  - `tunnel_id: string`

    ID of the Tunnel this certificate is registered against.

- `next_page: string or null`

  Opaque cursor for the next page, or `null` if there are no more results.

#### Errors

Any method can also return the general [HTTP errors](https://platform.claude.com/docs/en/api/errors?sdk=http).

Each code below is the value of `error.details.error_code` in the response body.

- `sandbox_egress_restricted` (HTTP status 403)

  The request came from a Claude sandbox with restricted network access, which is not allowed to make this request. Send it from outside the sandbox, or from a sandbox with unrestricted network access.

#### Example

```bash
curl https://api.anthropic.com/v1/organizations/tunnels/$TUNNEL_ID/certificates \
    -H 'anthropic-version: 2026-10-21' \
    -H 'anthropic-beta: mcp-tunnels-2026-05-19' \
    -H "Authorization: Bearer $ANTHROPIC_API_KEY"
```

##### Response (200)

```json
{
  "data": [
    {
      "id": "tcrt_01JmWq4ZxnBvR7tKpY2sLdH9",
      "archived_at": "2024-11-01T23:59:27.427722Z",
      "created_at": "2024-10-30T23:58:27.427722Z",
      "expires_at": "2024-10-30T23:58:27.427722Z",
      "fingerprint": "9f86d081884c7d659a2feaa0c55ad015a3bf4f1b2b0b822cd15d6c15b0f00a08",
      "tunnel_id": "tnl_01Hx9Kp2RtQvMn3sWbYdLcF8",
      "type": "tunnel_certificate"
    }
  ],
  "next_page": "page_MjAyNS0wNS0xNFQwMDowMDowMFo="
}
```

### Get Tunnel Certificate

**GET** `/v1/organizations/tunnels/{tunnel_id}/certificates/{certificate_id}`

**Deprecated**

**Deprecated.** This Admin API endpoint is superseded by `/v1/tunnels` on the Claude API and will be removed after a migration window. New integrations should use [`/v1/tunnels`](https://platform.claude.com/docs/en/api/beta/tunnels?sdk=http) with the `anthropic-beta: mcp-tunnels-2026-06-22` header and a WIF token carrying the `workspace:manage_tunnels` scope. Existing integrations continue to work with the `mcp-tunnels-2026-05-19` header and `org:manage_tunnels` scope during the migration window.

Retrieve a single certificate registered on a tunnel by ID.

#### Path parameters

- `tunnel_id: string`

  ID of the Tunnel.

- `certificate_id: string`

  ID of the Tunnel Certificate.

#### Headers

- `"anthropic-version": optional string`

  The version of the Claude API you want to use.

  Read more about versioning and our version history [here](https://platform.claude.com/docs/en/api/versioning?sdk=http).

- `"anthropic-beta": array of AnthropicBeta`

  This endpoint is in beta: requests must send `mcp-tunnels-2026-05-19` in this header.

  - `string`

  - `"computer-use-2024-10-22"`

  - `"computer-use-2025-01-24"`

  - `"output-128k-2025-02-19"`

  - `"mcp-client-2025-04-04"`

  - `"mcp-client-2025-11-20"`

  - `"dev-full-thinking-2025-05-14"`

  - `"interleaved-thinking-2025-05-14"`

  - `"code-execution-2025-05-22"`

  - `"context-1m-2025-08-07"`

  - `"context-management-2025-06-27"`

  - `"model-context-window-exceeded-2025-08-26"`

  - `"fast-mode-2026-02-01"`

  - `"output-300k-2026-03-24"`

  - `"user-profiles-2026-03-24"`

  - `"user-profiles-2026-08-18"`

  - `"user-profiles-2026-09-04"`

  - `"advisor-tool-2026-03-01"`

  - `"managed-agents-2026-04-01"`

  - `"dreaming-2026-04-21"`

  - `"thinking-token-count-2026-05-13"`

  - `"server-side-fallback-2026-06-01"`

  - `"server-side-fallback-2026-07-01"`

  - `"fallback-credit-2026-06-01"`

  - `"fallback-credit-2026-07-01"`

  - `"agent-memory-2026-07-22"`

  - `"mid-conversation-tool-changes-2026-07-01"`

  - `"compact-2026-01-12"`

  - `"computer-use-2025-11-24"`

  - `"mcp-tunnels-2026-06-22"`

  - `"structured-outputs-2025-11-13"`

  - `"task-budgets-2026-03-13"`

  - `"thinking-display-updates-2026-08-18"`

  - `"mid-conversation-output-config-2026-07-01"`

  - `"thinking-binding-controls-2026-08-01"`

  - `"mid-conversation-system-clear-at-2026-08-21"`

  - `"compact-2026-09-04"`

  - `"inline-tools-2026-09-15"`

  - `"mcp-client-2026-09-15"`

  - `"ce-plugins-2026-09-01"`

  - `"spend-limit-reads-2026-09-26"`

  - `"telemetry-destinations-2026-08-11"`

  - `"webhooks-2026-10-07"`

  - `"admin-user-sign-out-2026-10-08"`

  - `"message-threads-2026-08-12"`

  - `"analytics-usage-cost-2026-08-24"`

  - `"experimental-claude-tag-2026-10-21"`

  - `"admin-ip-allowlist-2026-10-22"`

  - `"ce-claude-code-managed-settings-2026-10-06"`

  - `"ce-connectors-2026-09-16"`

  - `"ce-project-tags-2026-10-09"`

  - `"efs-2026-10-01"`

  - `"google-managed-data-controls-2026-09-01"`

  - `"mcp-client-2026-11-21"`

  - `"platform-efs-attestation-2026-11-05"`

  - `"resumption-2026-10-08"`

  - `"thinking-display-titles-2026-12-01"`

  - `"user-profiles-billing-2026-10-01"`

#### Returns

- `BetaOrganizationTunnelCertificate object`

  - `type: "tunnel_certificate"`

    Object type. Always `tunnel_certificate` for Tunnel Certificates.

    default: tunnel_certificate

  - `id: string`

    ID of the Tunnel Certificate.

  - `archived_at: string or null`

    RFC 3339 datetime string indicating when the certificate was archived, or
    `null` if it is not archived.

    format: date-time

  - `created_at: string`

    RFC 3339 datetime string indicating when the certificate was registered.

    format: date-time

  - `expires_at: string or null`

    RFC 3339 datetime string indicating when the certificate expires, or
    `null` if it does not expire.

    format: date-time

  - `fingerprint: string`

    The certificate's SHA-256 fingerprint, as a lowercase hex string.

  - `tunnel_id: string`

    ID of the Tunnel this certificate is registered against.

#### Errors

Any method can also return the general [HTTP errors](https://platform.claude.com/docs/en/api/errors?sdk=http).

Each code below is the value of `error.details.error_code` in the response body.

- `sandbox_egress_restricted` (HTTP status 403)

  The request came from a Claude sandbox with restricted network access, which is not allowed to make this request. Send it from outside the sandbox, or from a sandbox with unrestricted network access.

#### Example

```bash
curl https://api.anthropic.com/v1/organizations/tunnels/$TUNNEL_ID/certificates/$CERTIFICATE_ID \
    -H 'anthropic-version: 2026-10-21' \
    -H 'anthropic-beta: mcp-tunnels-2026-05-19' \
    -H "Authorization: Bearer $ANTHROPIC_API_KEY"
```

##### Response (200)

```json
{
  "id": "tcrt_01JmWq4ZxnBvR7tKpY2sLdH9",
  "archived_at": "2024-11-01T23:59:27.427722Z",
  "created_at": "2024-10-30T23:58:27.427722Z",
  "expires_at": "2024-10-30T23:58:27.427722Z",
  "fingerprint": "9f86d081884c7d659a2feaa0c55ad015a3bf4f1b2b0b822cd15d6c15b0f00a08",
  "tunnel_id": "tnl_01Hx9Kp2RtQvMn3sWbYdLcF8",
  "type": "tunnel_certificate"
}
```

### Archive Tunnel Certificate

**POST** `/v1/organizations/tunnels/{tunnel_id}/certificates/{certificate_id}/archive`

**Deprecated**

**Deprecated.** This Admin API endpoint is superseded by `/v1/tunnels` on the Claude API and will be removed after a migration window. New integrations should use [`/v1/tunnels`](https://platform.claude.com/docs/en/api/beta/tunnels?sdk=http) with the `anthropic-beta: mcp-tunnels-2026-06-22` header and a WIF token carrying the `workspace:manage_tunnels` scope. Existing integrations continue to work with the `mcp-tunnels-2026-05-19` header and `org:manage_tunnels` scope during the migration window.

Archive a certificate, removing it from the set Anthropic trusts for this tunnel.

The certificate record is retained. Archiving the last non-archived
certificate is permitted; the tunnel rejects MCP traffic until a new
certificate is added.

#### Path parameters

- `tunnel_id: string`

  ID of the Tunnel.

- `certificate_id: string`

  ID of the Tunnel Certificate.

#### Headers

- `"anthropic-version": optional string`

  The version of the Claude API you want to use.

  Read more about versioning and our version history [here](https://platform.claude.com/docs/en/api/versioning?sdk=http).

- `"anthropic-beta": array of AnthropicBeta`

  This endpoint is in beta: requests must send `mcp-tunnels-2026-05-19` in this header.

  - `string`

  - `"computer-use-2024-10-22"`

  - `"computer-use-2025-01-24"`

  - `"output-128k-2025-02-19"`

  - `"mcp-client-2025-04-04"`

  - `"mcp-client-2025-11-20"`

  - `"dev-full-thinking-2025-05-14"`

  - `"interleaved-thinking-2025-05-14"`

  - `"code-execution-2025-05-22"`

  - `"context-1m-2025-08-07"`

  - `"context-management-2025-06-27"`

  - `"model-context-window-exceeded-2025-08-26"`

  - `"fast-mode-2026-02-01"`

  - `"output-300k-2026-03-24"`

  - `"user-profiles-2026-03-24"`

  - `"user-profiles-2026-08-18"`

  - `"user-profiles-2026-09-04"`

  - `"advisor-tool-2026-03-01"`

  - `"managed-agents-2026-04-01"`

  - `"dreaming-2026-04-21"`

  - `"thinking-token-count-2026-05-13"`

  - `"server-side-fallback-2026-06-01"`

  - `"server-side-fallback-2026-07-01"`

  - `"fallback-credit-2026-06-01"`

  - `"fallback-credit-2026-07-01"`

  - `"agent-memory-2026-07-22"`

  - `"mid-conversation-tool-changes-2026-07-01"`

  - `"compact-2026-01-12"`

  - `"computer-use-2025-11-24"`

  - `"mcp-tunnels-2026-06-22"`

  - `"structured-outputs-2025-11-13"`

  - `"task-budgets-2026-03-13"`

  - `"thinking-display-updates-2026-08-18"`

  - `"mid-conversation-output-config-2026-07-01"`

  - `"thinking-binding-controls-2026-08-01"`

  - `"mid-conversation-system-clear-at-2026-08-21"`

  - `"compact-2026-09-04"`

  - `"inline-tools-2026-09-15"`

  - `"mcp-client-2026-09-15"`

  - `"ce-plugins-2026-09-01"`

  - `"spend-limit-reads-2026-09-26"`

  - `"telemetry-destinations-2026-08-11"`

  - `"webhooks-2026-10-07"`

  - `"admin-user-sign-out-2026-10-08"`

  - `"message-threads-2026-08-12"`

  - `"analytics-usage-cost-2026-08-24"`

  - `"experimental-claude-tag-2026-10-21"`

  - `"admin-ip-allowlist-2026-10-22"`

  - `"ce-claude-code-managed-settings-2026-10-06"`

  - `"ce-connectors-2026-09-16"`

  - `"ce-project-tags-2026-10-09"`

  - `"efs-2026-10-01"`

  - `"google-managed-data-controls-2026-09-01"`

  - `"mcp-client-2026-11-21"`

  - `"platform-efs-attestation-2026-11-05"`

  - `"resumption-2026-10-08"`

  - `"thinking-display-titles-2026-12-01"`

  - `"user-profiles-billing-2026-10-01"`

#### Returns

- `BetaOrganizationTunnelCertificate object`

  - `type: "tunnel_certificate"`

    Object type. Always `tunnel_certificate` for Tunnel Certificates.

    default: tunnel_certificate

  - `id: string`

    ID of the Tunnel Certificate.

  - `archived_at: string or null`

    RFC 3339 datetime string indicating when the certificate was archived, or
    `null` if it is not archived.

    format: date-time

  - `created_at: string`

    RFC 3339 datetime string indicating when the certificate was registered.

    format: date-time

  - `expires_at: string or null`

    RFC 3339 datetime string indicating when the certificate expires, or
    `null` if it does not expire.

    format: date-time

  - `fingerprint: string`

    The certificate's SHA-256 fingerprint, as a lowercase hex string.

  - `tunnel_id: string`

    ID of the Tunnel this certificate is registered against.

#### Errors

Any method can also return the general [HTTP errors](https://platform.claude.com/docs/en/api/errors?sdk=http).

Each code below is the value of `error.details.error_code` in the response body.

- `sandbox_egress_restricted` (HTTP status 403)

  The request came from a Claude sandbox with restricted network access, which is not allowed to make this request. Send it from outside the sandbox, or from a sandbox with unrestricted network access.

#### Example

```bash
curl https://api.anthropic.com/v1/organizations/tunnels/$TUNNEL_ID/certificates/$CERTIFICATE_ID/archive \
    -X POST \
    -H 'Content-Length: 0' \
    -H 'anthropic-version: 2026-10-21' \
    -H 'anthropic-beta: mcp-tunnels-2026-05-19' \
    -H "Authorization: Bearer $ANTHROPIC_API_KEY"
```

##### Response (200)

```json
{
  "id": "tcrt_01JmWq4ZxnBvR7tKpY2sLdH9",
  "archived_at": "2024-11-01T23:59:27.427722Z",
  "created_at": "2024-10-30T23:58:27.427722Z",
  "expires_at": "2024-10-30T23:58:27.427722Z",
  "fingerprint": "9f86d081884c7d659a2feaa0c55ad015a3bf4f1b2b0b822cd15d6c15b0f00a08",
  "tunnel_id": "tnl_01Hx9Kp2RtQvMn3sWbYdLcF8",
  "type": "tunnel_certificate"
}
```

## Beta › Organization › Analytics › Summaries

### Get Activity Summaries

**GET** `/v1/organizations/analytics/summaries`

Get organization-wide activity summaries for a date range.

Returns one entry per day from `starting_date` (inclusive) to `ending_date`
(exclusive) in `data`, the same `data` / `next_page` envelope as the other
analytics list endpoints; the series is currently returned in full, so
`next_page` is always null.
Data is typically available with a 1-day lag and may be revised by a few
percent over the following days: when `ending_date` is omitted it
defaults to the most recent available day + 1, so the last entry covers
the most recent available day. The series can be scoped to an RBAC group
via `filter[]=rbac_group_id:{id}`. Available to organizations on a Claude
Enterprise plan. Requires an API key with the `read:analytics` scope.

#### Query parameters

- `starting_date: string`

  UTC date in YYYY-MM-DD format. Start of the date range (inclusive). Data is typically available with a 1-day lag (varies by query; the error for a too-recent date names the latest available day) and may be revised by a few percent over the following days. No earlier than 2026-01-01.

  format: date

- `ending_date: optional string`

  UTC date in YYYY-MM-DD format. End of the date range (exclusive). Data is typically available with a 1-day lag, so this can be at most today — which is also the default when omitted, making the last entry cover the most recent available day. Data may be revised by a few percent over the following days. The range may span at most 366 days.

  format: date

- `"filter[]": optional array of string`

  Filters as `dimension:value`. Only `rbac_group_id` is supported (e.g. `filter[]=rbac_group_id:{id}`); repeat the param to OR across groups. Scopes the whole day series to members of the matching group(s), re-aggregated from member-level activity — org-wide seat/invite fields and the adoption rates derived from them are null on scoped rows. `rbac_group_id` accepts the tagged id (`rbac_group_...`, as emitted in responses and by the spend-limits API) or a bare group UUID, and matches users who held the group at any point during each UTC day (time-of-usage attribution). At most 100 entries.

  maxItems: 100

- `limit: optional number`

  Number of results per page (1-1000, default 100). The day series (at most 366 entries) is currently returned in full in a single page, so `limit` does not yet shorten it.

  minimum: 1, maximum: 1000

- `page: optional string`

  Opaque cursor from a previous response's `next_page` field. `next_page` is currently always null, so there is never a cursor to send.

#### Headers

- `"anthropic-version": optional string`

  The version of the Claude API you want to use.

  Read more about versioning and our version history [here](https://platform.claude.com/docs/en/api/versioning?sdk=http).

#### Returns

- `data: array of BetaAnalyticsSingleDayActivitySummary`

  One entry per day in the requested range, ascending by date.

  - `assigned_seat_count: number or null`

    Number of seats currently assigned to members. Null when the response is scoped to an RBAC group — seat assignment is org-wide and has no per-group analogue.

  - `cowork_daily_active_user_count: number`

    Number of users with Cowork activity on the requested day

  - `cowork_monthly_active_user_count: number`

    Number of users with Cowork activity in the 30-day rolling window

  - `cowork_weekly_active_user_count: number`

    Number of users with Cowork activity in the 7-day rolling window

  - `daily_active_user_count: number`

    Number of users with token consumption on the requested day

  - `daily_adoption_rate: number or null`

    Percentage of assigned seats with activity on the requested day (`DAU / assigned_seat_count * 100`). Null when the response is scoped to an RBAC group.

  - `ending_at: string`

    End of the aggregation period (exclusive), UTC midnight in RFC 3339 format (e.g. `2026-01-16T00:00:00Z`).

    format: date-time

  - `monthly_active_user_count: number`

    Number of users with token consumption in the 30-day rolling window

  - `monthly_adoption_rate: number or null`

    Percentage of assigned seats with activity in the 30-day rolling window (`MAU / assigned_seat_count * 100`). Null when the response is scoped to an RBAC group.

  - `pending_invite_count: number or null`

    Number of pending invitations to join the organization. Null when the response is scoped to an RBAC group.

  - `starting_at: string`

    Start of the aggregation period (inclusive), UTC midnight in RFC 3339 format (e.g. `2026-01-15T00:00:00Z`).

    format: date-time

  - `weekly_active_user_count: number`

    Number of users with token consumption in the 7-day rolling window

  - `weekly_adoption_rate: number or null`

    Percentage of assigned seats with activity in the 7-day rolling window (`WAU / assigned_seat_count * 100`). Null when the response is scoped to an RBAC group.

  - `chat_cowork_unified_daily_active_user_count: optional number or null`

    Number of users with activity in Chat and Cowork unified on the requested day. Omitted from the response where Chat and Cowork unified is not available.

  - `chat_cowork_unified_monthly_active_user_count: optional number or null`

    Number of users with activity in Chat and Cowork unified in the 28-day rolling window (30 days when the request filters by `rbac_group_id`). Omitted from the response where Chat and Cowork unified is not available.

  - `chat_cowork_unified_weekly_active_user_count: optional number or null`

    Number of users with activity in Chat and Cowork unified in the 7-day rolling window. Omitted from the response where Chat and Cowork unified is not available.

  - `chat_daily_active_user_count: optional number or null`

    Number of users with claude.ai (chat) activity on the requested day. Omitted from the response while the per-product breakdown is not enabled for this organization.

  - `chat_monthly_active_user_count: optional number or null`

    Number of users with claude.ai (chat) activity in the 30-day rolling window. Omitted from the response while the per-product breakdown is not enabled for this organization.

  - `chat_weekly_active_user_count: optional number or null`

    Number of users with claude.ai (chat) activity in the 7-day rolling window. Omitted from the response while the per-product breakdown is not enabled for this organization.

  - `claude_code_daily_active_user_count: optional number or null`

    Number of users with Claude Code activity on the requested day. Omitted from the response while the per-product breakdown is not enabled for this organization.

  - `claude_code_monthly_active_user_count: optional number or null`

    Number of users with Claude Code activity in the 30-day rolling window. Omitted from the response while the per-product breakdown is not enabled for this organization.

  - `claude_code_weekly_active_user_count: optional number or null`

    Number of users with Claude Code activity in the 7-day rolling window. Omitted from the response while the per-product breakdown is not enabled for this organization.

  - `claude_design_daily_active_user_count: optional number or null`

    Number of users with Claude Design activity on the requested day. Omitted from the response while the per-product breakdown is not enabled for this organization.

  - `claude_design_monthly_active_user_count: optional number or null`

    Number of users with Claude Design activity in the 30-day rolling window. Omitted from the response while the per-product breakdown is not enabled for this organization.

  - `claude_design_weekly_active_user_count: optional number or null`

    Number of users with Claude Design activity in the 7-day rolling window. Omitted from the response while the per-product breakdown is not enabled for this organization.

  - `claude_tag_daily_active_user_count: optional number or null`

    Number of Slack users active in Claude Tag on the requested day. Counts distinct Slack users, including users who have not linked a Claude account, so it can exceed `daily_active_user_count` and `assigned_seat_count`. Null on a day with no measured value, when Claude Tag data cannot be read for the request, and when the response is scoped to an RBAC group, because an unlinked user belongs to no group. Omitted from the response on deployments that do not offer Claude Tag reporting.

  - `claude_tag_monthly_active_user_count: optional number or null`

    Number of Slack users active in Claude Tag in the 28-day rolling window. Counts distinct Slack users, including users who have not linked a Claude account, so it can exceed `daily_active_user_count` and `assigned_seat_count`. Null on a day with no measured value, when Claude Tag data cannot be read for the request, and when the response is scoped to an RBAC group, because an unlinked user belongs to no group. Omitted from the response on deployments that do not offer Claude Tag reporting.

  - `claude_tag_weekly_active_user_count: optional number or null`

    Number of Slack users active in Claude Tag in the 7-day rolling window. Counts distinct Slack users, including users who have not linked a Claude account, so it can exceed `daily_active_user_count` and `assigned_seat_count`. Null on a day with no measured value, when Claude Tag data cannot be read for the request, and when the response is scoped to an RBAC group, because an unlinked user belongs to no group. Omitted from the response on deployments that do not offer Claude Tag reporting.

  - `office_agent_daily_active_user_count: optional number or null`

    Number of users with Claude in Office activity on the requested day. Omitted from the response while the per-product breakdown is not enabled for this organization.

  - `office_agent_monthly_active_user_count: optional number or null`

    Number of users with Claude in Office activity in the 30-day rolling window. Omitted from the response while the per-product breakdown is not enabled for this organization.

  - `office_agent_weekly_active_user_count: optional number or null`

    Number of users with Claude in Office activity in the 7-day rolling window. Omitted from the response while the per-product breakdown is not enabled for this organization.

  - `science_daily_active_user_count: optional number or null`

    Number of users with Claude Science activity on the requested day. Omitted from the response while the per-product breakdown is not enabled for this organization.

  - `science_entitled_user_count: optional number or null`

    Number of users with a Claude Science seat entitlement (per-seat RBAC) at the time of the daily snapshot. The funnel top; independent of the org-level Claude Science toggle. Null when the response is scoped to an RBAC group — entitlement is org-wide and has no per-group analogue. Omitted from the response while the per-product breakdown is not enabled for this organization.

  - `science_monthly_active_user_count: optional number or null`

    Number of users with Claude Science activity in the 30-day rolling window. Omitted from the response while the per-product breakdown is not enabled for this organization.

  - `science_weekly_active_user_count: optional number or null`

    Number of users with Claude Science activity in the 7-day rolling window. Omitted from the response while the per-product breakdown is not enabled for this organization.

- `next_page: string or null`

  Opaque cursor for the next page, or null if no more results. Currently always null: the day series is returned in full.

#### Example

```bash
curl -G https://api.anthropic.com/v1/organizations/analytics/summaries \
    -H 'anthropic-version: 2026-10-21' \
    -H "Authorization: Bearer $ANTHROPIC_API_KEY" \
    -d 'starting_date=2026-09-01'
```

##### Response (200)

```json
{
  "data": [
    {
      "assigned_seat_count": 0,
      "cowork_daily_active_user_count": 0,
      "cowork_monthly_active_user_count": 0,
      "cowork_weekly_active_user_count": 0,
      "daily_active_user_count": 0,
      "daily_adoption_rate": 0,
      "ending_at": "2019-12-27T18:11:19.117Z",
      "monthly_active_user_count": 0,
      "monthly_adoption_rate": 0,
      "pending_invite_count": 0,
      "starting_at": "2019-12-27T18:11:19.117Z",
      "weekly_active_user_count": 0,
      "weekly_adoption_rate": 0,
      "chat_cowork_unified_daily_active_user_count": 0,
      "chat_cowork_unified_monthly_active_user_count": 0,
      "chat_cowork_unified_weekly_active_user_count": 0,
      "chat_daily_active_user_count": 0,
      "chat_monthly_active_user_count": 0,
      "chat_weekly_active_user_count": 0,
      "claude_code_daily_active_user_count": 0,
      "claude_code_monthly_active_user_count": 0,
      "claude_code_weekly_active_user_count": 0,
      "claude_design_daily_active_user_count": 0,
      "claude_design_monthly_active_user_count": 0,
      "claude_design_weekly_active_user_count": 0,
      "claude_tag_daily_active_user_count": 0,
      "claude_tag_monthly_active_user_count": 0,
      "claude_tag_weekly_active_user_count": 0,
      "office_agent_daily_active_user_count": 0,
      "office_agent_monthly_active_user_count": 0,
      "office_agent_weekly_active_user_count": 0,
      "science_daily_active_user_count": 0,
      "science_entitled_user_count": 0,
      "science_monthly_active_user_count": 0,
      "science_weekly_active_user_count": 0
    }
  ],
  "next_page": "next_page"
}
```

## Beta › Organization › Analytics › Users

### List User Activity

**GET** `/v1/organizations/analytics/users`

Get per-user activity for a given day, with cursor-based pagination.

Returns activity metrics for each user in the organization, sorted by email
address. Use `group_by[]` for per-RBAC-group aggregates, or `filter[]` to
scope results to specific members, groups, or a chat project. Available
to organizations on a Claude Enterprise plan. Requires an API key with
the `read:analytics` scope.

#### Query parameters

- `date: optional string`

  UTC date in YYYY-MM-DD format. The day to get user activity for. Data is typically available with a 1-day lag (varies by query; the error for a too-recent date names the latest available day) and may be revised by a few percent over the following days. No earlier than 2026-01-01.

  format: date

- `ending_date: optional string`

  UTC date in YYYY-MM-DD format. End of the date range (exclusive); only valid with `starting_date`. Data is typically available with a 1-day lag (varies by query; the error for a too-recent date names the latest available day), so this can be at most today — which is also the default when omitted, resolved once when the first page is served and reused for the rest of the pagination sequence. At most 366 days after `starting_date`.

  format: date

- `"filter[]": optional array of string`

  Filters as `dimension:value`, e.g. `filter[]=rbac_group_id:{id}`. Repeat the param for OR within a dimension and across dimensions for AND. Supported dimensions on this endpoint: `project_id`, `rbac_group_id`, `user_id`. Value forms: `project_id` takes a tagged project id (`claude_proj_...`); `rbac_group_id` takes the tagged id (`rbac_group_...`, as emitted in responses and by the spend-limits API) or a bare group UUID, and matches users who held the group at any point during each covered UTC day (time-of-usage attribution); `user_id` takes a tagged user id (`user_...`), as emitted in responses. An unsupported dimension returns 400. At most 100 entries. A `project_id` filter limits each member's row to their claude.ai chat activity in that project and cannot be combined with `group_by[]` or an `rbac_group_id` filter. On these rows, every count in `chat_cowork_unified_metrics.sessions` is 0, because sessions are not measured per project. On any day a member sent a chat message in Chat and Cowork unified, all of that member's project activity for the day is counted in `chat_cowork_unified_metrics.chat` instead of `chat_metrics`.

  maxItems: 100

- `"group_by[]": optional array of BetaAnalyticsUserGroupBy`

  Dimensions to break results out by (e.g. `group_by[]=rbac_group_id`). Supported on this endpoint: `rbac_group_id`. Rows are already per-member, so the one supported grouping aggregates them per RBAC group instead. Grouped rows carry the requested dimension values as additional fields and paginate like ungrouped responses via `next_page`; an unsupported dimension returns 400. `rbac_group_id` attributes a user to every group they held at any point during each covered UTC day, so grouped rows are not an exclusive partition and can sum above org-level totals. At most 100 entries.

  maxItems: 100

- `limit: optional number`

  Number of results per page (1-1000, default 100).

  minimum: 1, maximum: 1000

- `order: optional BetaAnalyticsOrder`

  Sort direction: `asc` or `desc`. Defaults to `asc` for the endpoint's sort column and to `desc` when `order_by` names a metric (a top-N ranking). Applies to `order_by`, or to the endpoint's default sort field when `order_by` is omitted.

  - `"asc"`

  - `"desc"`

- `order_by: optional string`

  Sort field. Supported on this endpoint: `email_address`, `chat_cowork_unified_metrics.chat.message_count`, `chat_cowork_unified_metrics.sessions.action_count`, `chat_cowork_unified_metrics.sessions.artifacts_created_count`, `chat_cowork_unified_metrics.sessions.file_edit_count`, `chat_cowork_unified_metrics.sessions.message_count`, `chat_metrics.distinct_skills_used_count`, `chat_metrics.message_count`, `claude_code_metrics.core_metrics.artifacts_created_count`, `claude_code_metrics.core_metrics.commit_count`, `claude_code_metrics.core_metrics.distinct_session_count`, `claude_code_metrics.core_metrics.lines_of_code.added_count`, `claude_code_metrics.core_metrics.lines_of_code.removed_count`, `claude_code_metrics.core_metrics.pull_request_count`, `cowork_metrics.action_count`, `cowork_metrics.artifacts_created_count`, `cowork_metrics.distinct_connectors_used_count`, `cowork_metrics.distinct_plugins_used_count`, `cowork_metrics.distinct_session_count`, `cowork_metrics.file_edit_count`, `cowork_metrics.message_count`, `design_metrics.distinct_projects_used_count`, `design_metrics.distinct_session_count`, `design_metrics.message_count`, `last_activity_date`, `office_metrics.excel.distinct_session_count`, `office_metrics.excel.message_count`, `office_metrics.outlook.distinct_session_count`, `office_metrics.outlook.message_count`, `office_metrics.powerpoint.distinct_session_count`, `office_metrics.powerpoint.message_count`, `office_metrics.word.distinct_session_count`, `office_metrics.word.message_count`, `web_search_count`. An unsupported value returns 400. The default is `email_address`. Sending it, or `order` without `order_by`, returns 400 if the request also has `group_by[]`. `last_activity_date` can be used only with `starting_date`. The `chat_cowork_unified_metrics` values can be used only where Chat and Cowork unified is available. With a `project_id` filter, the only metrics supported are `chat_metrics.message_count`, `chat_cowork_unified_metrics.chat.message_count`, and `last_activity_date`.

- `page: optional string`

  Opaque cursor from a previous response's `next_page` field.

- `starting_date: optional string`

  UTC date in YYYY-MM-DD format. Start of a date range (inclusive). Enables rollup mode: one row per entity aggregated over the whole range — addable counters are summed across days, and a distinct count is never summed where summing could double-count (a field's range value is recomputed exactly over the window, approximate with typical error under 2%, null, or — for the creation-event counts, whose per-day values cannot overlap — a per-day sum that is itself exact; each field's own description says which). Use either `date` or `starting_date`, not both. Data is typically available with a 1-day lag (varies by query; the error for a too-recent date names the latest available day) and may be revised by a few percent over the following days. No earlier than 2026-01-01.

  format: date

#### Headers

- `"anthropic-version": optional string`

  The version of the Claude API you want to use.

  Read more about versioning and our version history [here](https://platform.claude.com/docs/en/api/versioning?sdk=http).

#### Returns

- `data: array of BetaAnalyticsUserActivity`

  - `chat_metrics: BetaAnalyticsChatMetrics`

    Claude.ai activity metrics for a single user on a given day.

    - `connectors_used_count: number`

      Number of MCP connector invocations.

    - `distinct_artifacts_created_count: number`

      Number of distinct artifacts created. Exact in date-range mode: a creation belongs to exactly one day, so the per-day counts never overlap and their sum over the window is the exact count of distinct creations in it.

    - `distinct_connectors_used_count: number or null`

      Distinct claude.ai connectors this user used. Excludes calls whose connector could not be identified and all calls from organizations with zero data retention. Approximate (typical error <2%) in date-range mode. Null on aggregated rows where a distinct count cannot be computed.

    - `distinct_conversation_count: number or null`

      Number of distinct conversations the user participated in. Approximate (typical error <2%) in date-range mode. Null on aggregated rows where a distinct count cannot be computed.

    - `distinct_files_uploaded_count: number or null`

      Number of distinct files linked to the user. This includes files they upload and images Claude's tools return while it works, but usually not files Claude delivers to them in Chat. An image or PDF uploaded to a chat while code execution and file creation is on often counts as two files. Long text pasted into Chat usually counts as one file. Approximate (typical error <2%) in date-range mode. Null on aggregated rows where a distinct count cannot be computed.

    - `distinct_projects_created_count: number`

      Number of distinct projects created. Exact in date-range mode: a creation belongs to exactly one day, so the per-day counts never overlap and their sum over the window is the exact count of distinct creations in it.

    - `distinct_projects_used_count: number or null`

      Number of distinct projects used. Approximate (typical error <2%) in date-range mode. Null on aggregated rows where a distinct count cannot be computed.

    - `distinct_shared_artifacts_viewed_count: number or null`

      Number of distinct shared artifacts the user viewed. Approximate (typical error <2%) in date-range mode. Null on aggregated rows where a distinct count cannot be computed.

    - `distinct_skills_used_count: number or null`

      Number of distinct skills used. Approximate (typical error <2%) in date-range mode. Null on aggregated rows where a distinct count cannot be computed.

    - `message_count: number`

      Number of messages sent

    - `shared_conversations_viewed_count: number`

      Number of times the user opened a shared conversation in a project

    - `thinking_message_count: number`

      Number of messages that used extended thinking

  - `claude_apps_tagged_request_count: number or null`

    Number of the user's requests to Claude models that ran under a tag, across all products. A request in a project counts if the project has a tag. Any other request counts if its chat or session has one. A recent day's count can still grow. Null if tags aren't available to the organization, the date range is over 31 days, rows are grouped, the request filters by `rbac_group_id` or `project_id`, or the counts can't be read.

  - `claude_code_metrics: BetaAnalyticsClaudeCodeMetrics`

    Claude Code activity metrics for a single user on a given day.

    - `core_metrics: BetaAnalyticsCoreCodeMetrics`

      Core Claude Code activity metrics for a single user on a given day.

      - `artifacts_created_count: number`

        Number of artifacts created in Claude Code sessions: an artifact counts once, on the day a session first saves it. Counted from 2026-08-17; 0 on earlier days. Exact in date-range mode: a creation belongs to exactly one day, so the per-day counts never overlap and their sum over the window is the exact count of distinct creations in it.

      - `commit_count: number`

        Number of commits made via Claude Code

      - `distinct_session_count: number or null`

        Number of distinct Claude Code sessions. On aggregated rows and in date-range mode: summed per-day distinct counts. A session essentially never spans a UTC day, so the sum is in practice the true distinct count.

      - `lines_of_code: BetaAnalyticsLinesOfCode`

        Lines of code added and removed via Claude Code.

        - `added_count: number`

          Lines of code added

        - `removed_count: number`

          Lines of code removed

      - `pull_request_count: number`

        Number of pull requests created via Claude Code

    - `tool_actions: BetaAnalyticsToolActions`

      Per-tool accepted/rejected counts for Claude Code file modification tools.

      - `edit_tool: BetaAnalyticsToolActionCounts`

        Accepted/rejected counts for a single Claude Code tool type.

        - `accepted_count: number`

          Number of tool proposals accepted

        - `rejected_count: number`

          Number of tool proposals rejected

      - `multi_edit_tool: BetaAnalyticsToolActionCounts`

        Accepted/rejected counts for a single Claude Code tool type.

      - `notebook_edit_tool: BetaAnalyticsToolActionCounts`

        Accepted/rejected counts for a single Claude Code tool type.

      - `write_tool: BetaAnalyticsToolActionCounts`

        Accepted/rejected counts for a single Claude Code tool type.

  - `connector_file_download_count: number or null`

    Number of completed connector file downloads by the user, into any product. File content that a connector takes or returns inside a tool call does not count, which leaves out the Google Drive, Gmail and Microsoft 365 connectors. A transfer on a day when the user had no other activity is not reported. Null if the organization has a customer-managed encryption key, on a row filtered by project, when no covered day was measured, and when the value cannot be read for the request. Counted from 2026-12-14; a date range that starts earlier covers only the days since.

  - `connector_file_upload_count: number or null`

    Number of completed connector file uploads by the user, from any product. File content that a connector takes or returns inside a tool call does not count, which leaves out the Google Drive, Gmail and Microsoft 365 connectors. A transfer on a day when the user had no other activity is not reported. Null if the organization has a customer-managed encryption key, on a row filtered by project, when no covered day was measured, and when the value cannot be read for the request. Counted from 2026-12-14; a date range that starts earlier covers only the days since.

  - `cowork_metrics: BetaAnalyticsCoworkMetrics`

    Cowork activity metrics for a single user on a given day.

    - `action_count: number`

      Number of tool actions completed in Cowork sessions

    - `artifacts_created_count: number`

      Number of artifacts created in Cowork sessions: an artifact counts once, on the day a session first saves it. Counted from 2026-08-17; 0 on earlier days. Exact in date-range mode: a creation belongs to exactly one day, so the per-day counts never overlap and their sum over the window is the exact count of distinct creations in it.

    - `connectors_used_count: number`

      Total number of connector invocations in Cowork sessions

    - `dispatch_turn_count: number`

      Number of Dispatch (background agent) turns completed

    - `distinct_connectors_used_count: number or null`

      Number of distinct connectors used in Cowork sessions. Approximate (typical error <2%) in date-range mode. Null on aggregated rows where a distinct count cannot be computed.

    - `distinct_plugins_used_count: number or null`

      Number of distinct plugins used in Cowork sessions. Null while Cowork plugin-use metrics are not enabled for this organization. Approximate (typical error <2%) in date-range mode. Null on aggregated rows where a distinct count cannot be computed.

    - `distinct_session_count: number or null`

      Number of distinct Cowork sessions. Approximate (typical error <2%) in date-range mode. Null on aggregated rows where a distinct count cannot be computed.

    - `distinct_skills_used_count: number or null`

      Number of distinct skills used in Cowork sessions. Approximate (typical error <2%) in date-range mode. Null on aggregated rows where a distinct count cannot be computed.

    - `edit_tool_count: number or null`

      Number of successful Edit tool calls in Cowork sessions. Null while the file-edit metrics are not enabled for this organization.

    - `file_edit_count: number or null`

      Number of successful file-edit tool calls (Edit, MultiEdit, Write, NotebookEdit) in Cowork sessions. Null, never 0, while the file-edit metrics are not enabled for this organization.

    - `message_count: number`

      Number of messages sent in Cowork sessions

    - `multi_edit_tool_count: number or null`

      Number of successful MultiEdit tool calls in Cowork sessions. Null while the file-edit metrics are not enabled for this organization.

    - `notebook_edit_tool_count: number or null`

      Number of successful NotebookEdit tool calls in Cowork sessions. Null while the file-edit metrics are not enabled for this organization.

    - `plugins_used_count: number or null`

      Total number of plugin invocations in Cowork sessions. Null while Cowork plugin-use metrics are not enabled for this organization.

    - `sessions_with_file_edits_count: number or null`

      Number of distinct Cowork sessions with at least one successful file-edit tool call. Null while the file-edit metrics are not enabled for this organization. Approximate (typical error <2%) in date-range mode. Null on aggregated rows where a distinct count cannot be computed.

    - `skills_used_count: number`

      Total number of skill invocations in Cowork sessions

    - `write_tool_count: number or null`

      Number of successful Write tool calls in Cowork sessions. Null while the file-edit metrics are not enabled for this organization.

  - `design_metrics: BetaAnalyticsDesignMetrics`

    Claude Design activity metrics for a single user on a given day.

    - `distinct_projects_created_count: number`

      Number of distinct Claude Design projects created. Exact in date-range mode: a creation belongs to exactly one day, so the per-day counts never overlap and their sum over the window is the exact count of distinct creations in it.

    - `distinct_projects_used_count: number or null`

      Number of distinct Claude Design projects the user worked in. Approximate (typical error <2%) in date-range mode. Null on aggregated rows where a distinct count cannot be computed.

    - `distinct_session_count: number or null`

      Number of distinct Claude Design sessions. Approximate (typical error <2%) in date-range mode. Null on aggregated rows where a distinct count cannot be computed.

    - `message_count: number`

      Number of messages sent in Claude Design sessions

  - `distinct_user_count: number or null`

    Number of distinct active users represented by this row. Only set for grouped rollups (`group_by[]`); null for per-user rows. In date-range mode, recomputed as an exact distinct count of the group's active members over the requested window, never a sum of per-day values.

  - `office_metrics: BetaAnalyticsOfficeMetrics`

    Office Agent activity metrics for a single user on a given day, broken out by Office product.

    - `excel: BetaAnalyticsOfficeProductMetrics`

      Office Agent activity metrics for a single user on a given day within one Office product.

      - `connectors_used_count: number`

        Number of MCP connector invocations

      - `distinct_connectors_used_count: number or null`

        Number of distinct MCP connectors used. Approximate (typical error <2%) in date-range mode. Null on aggregated rows where a distinct count cannot be computed.

      - `distinct_session_count: number or null`

        Number of distinct Office Agent sessions. Approximate (typical error <2%) in date-range mode. Null on aggregated rows where a distinct count cannot be computed.

      - `distinct_skills_used_count: number or null`

        Number of distinct skills used. Approximate (typical error <2%) in date-range mode. Null on aggregated rows where a distinct count cannot be computed.

      - `message_count: number`

        Number of messages sent

      - `skills_used_count: number`

        Number of skill invocations

    - `outlook: BetaAnalyticsOfficeProductMetrics`

      Office Agent activity metrics for a single user on a given day within one Office product.

    - `powerpoint: BetaAnalyticsOfficeProductMetrics`

      Office Agent activity metrics for a single user on a given day within one Office product.

    - `word: BetaAnalyticsOfficeProductMetrics`

      Office Agent activity metrics for a single user on a given day within one Office product.

  - `science_metrics: BetaAnalyticsScienceMetrics`

    Claude Science activity metrics for a single user on a given day.

    - `delegation_count: number`

      Number of delegations (handoffs to a specialized agent) in Claude Science sessions

    - `distinct_session_count: number or null`

      Number of distinct Claude Science sessions. Approximate (typical error <2%) in date-range mode. Null on aggregated rows where a distinct count cannot be computed.

    - `message_count: number`

      Number of messages sent in Claude Science sessions

    - `remote_compute_job_count: number`

      Number of remote compute jobs launched from Claude Science sessions

    - `skills_used_count: number`

      Total number of skill invocations in Claude Science sessions

  - `user: BetaAnalyticsUser or null`

    The user this row describes. Null on rows aggregated across users.

    - `type: "user"`

      Object type. Always `user`.

      default: user

    - `id: string`

      Tagged user identifier (e.g. `user_...`)

    - `email_address: string`

      Email address of the user

  - `web_search_count: number`

    Number of web searches performed

  - `chat_cowork_unified_metrics: optional BetaAnalyticsChatCoworkUnifiedMetrics or null`

    Activity recorded while the member had Chat and Cowork unified (Cowork's features inside claude.ai chat) turned on, split into `chat` (chat activity) and `sessions` (Cowork activity). Omitted from the response where Chat and Cowork unified is not available.

    - `chat: BetaAnalyticsChatCoworkUnifiedChatMetrics`

      Chat activity recorded while members had Chat and Cowork unified turned
      on.

      - `connectors_used_count: number`

        Same measure as `chat_metrics.connectors_used_count`, for activity recorded while members had Chat and Cowork unified turned on.

      - `distinct_artifacts_created_count: number`

        Same measure as `chat_metrics.distinct_artifacts_created_count`, for activity recorded while members had Chat and Cowork unified turned on. Exact in date-range mode: a creation belongs to exactly one day, so the per-day counts never overlap and their sum over the window is the exact count of distinct creations in it.

      - `distinct_connectors_used_count: number or null`

        Same measure as `chat_metrics.distinct_connectors_used_count`, for activity recorded while members had Chat and Cowork unified turned on. Approximate (typical error <2%) in date-range mode. Null on aggregated rows where a distinct count cannot be computed.

      - `distinct_conversation_count: number or null`

        Number of distinct chat conversations the user participated in while they had Chat and Cowork unified turned on. A chat can be left out on a day when all its messages count in `sessions.message_count`. Approximate (typical error <2%) in date-range mode. Null on aggregated rows where a distinct count cannot be computed.

      - `distinct_files_uploaded_count: number or null`

        Number of distinct files linked to the user while they had Chat and Cowork unified turned on, such as files they upload and images Claude's tools return while it works. Unlike `chat_metrics.distinct_files_uploaded_count`, it often includes files Claude delivers to them in Chat. Long text pasted into Chat usually counts as one file. Approximate (typical error <2%) in date-range mode. Null on aggregated rows where a distinct count cannot be computed.

      - `distinct_projects_created_count: number`

        Same measure as `chat_metrics.distinct_projects_created_count`, for activity recorded while members had Chat and Cowork unified turned on. Exact in date-range mode: a creation belongs to exactly one day, so the per-day counts never overlap and their sum over the window is the exact count of distinct creations in it.

      - `distinct_projects_used_count: number or null`

        Same measure as `chat_metrics.distinct_projects_used_count`, for activity recorded while members had Chat and Cowork unified turned on. Approximate (typical error <2%) in date-range mode. Null on aggregated rows where a distinct count cannot be computed.

      - `distinct_shared_artifacts_viewed_count: number or null`

        Always null: shared-artifact views are not currently measured.

      - `distinct_skills_used_count: number or null`

        Same measure as `chat_metrics.distinct_skills_used_count`, for activity recorded while members had Chat and Cowork unified turned on. Approximate (typical error <2%) in date-range mode. Null on aggregated rows where a distinct count cannot be computed.

      - `message_count: number`

        Number of chat messages sent while members had Chat and Cowork unified
        turned on. A chat can start counting as a Cowork session, for example when
        Claude runs code or edits a file in it. Later messages in that chat can then
        count in `sessions.message_count` instead of here. So don't compare this
        count directly with `chat_metrics.message_count`.

      - `shared_conversations_viewed_count: number`

        Same measure as `chat_metrics.shared_conversations_viewed_count`, for activity recorded while members had Chat and Cowork unified turned on.

      - `thinking_message_count: number`

        Number of chat messages that used extended thinking while members had
        Chat and Cowork unified turned on. It leaves out messages that count in
        `sessions.message_count`, and `sessions` has no thinking count.

    - `sessions: BetaAnalyticsChatCoworkUnifiedSessionsMetrics`

      Cowork session activity recorded while members had Chat and Cowork
      unified turned on.

      - `action_count: number`

        Same measure as `cowork_metrics.action_count`, for activity recorded while members had Chat and Cowork unified turned on.

      - `artifacts_created_count: number`

        Same measure as `cowork_metrics.artifacts_created_count`, for activity recorded while members had Chat and Cowork unified turned on. Exact in date-range mode: a creation belongs to exactly one day, so the per-day counts never overlap and their sum over the window is the exact count of distinct creations in it.

      - `connectors_used_count: number`

        Same measure as `cowork_metrics.connectors_used_count`, for activity recorded while members had Chat and Cowork unified turned on.

      - `dispatch_turn_count: number`

        Same measure as `cowork_metrics.dispatch_turn_count`, for activity recorded while members had Chat and Cowork unified turned on.

      - `distinct_connectors_used_count: number or null`

        Same measure as `cowork_metrics.distinct_connectors_used_count`, for activity recorded while members had Chat and Cowork unified turned on. Approximate (typical error <2%) in date-range mode. Null on aggregated rows where a distinct count cannot be computed.

      - `distinct_plugins_used_count: number or null`

        Same measure as `cowork_metrics.distinct_plugins_used_count`, for activity recorded while members had Chat and Cowork unified turned on. Approximate (typical error <2%) in date-range mode. Null on aggregated rows where a distinct count cannot be computed.

      - `distinct_session_count: number or null`

        Same measure as `cowork_metrics.distinct_session_count`, for activity recorded while members had Chat and Cowork unified turned on. Approximate (typical error <2%) in date-range mode. Null on aggregated rows where a distinct count cannot be computed.

      - `distinct_skills_used_count: number or null`

        Same measure as `cowork_metrics.distinct_skills_used_count`, for activity recorded while members had Chat and Cowork unified turned on. Approximate (typical error <2%) in date-range mode. Null on aggregated rows where a distinct count cannot be computed.

      - `edit_tool_count: number or null`

        Same measure as `cowork_metrics.edit_tool_count`, for activity recorded while members had Chat and Cowork unified turned on.

      - `file_edit_count: number or null`

        Same measure as `cowork_metrics.file_edit_count`, for activity recorded while members had Chat and Cowork unified turned on.

      - `message_count: number`

        Same measure as `cowork_metrics.message_count`, for activity recorded while members had Chat and Cowork unified turned on.

      - `multi_edit_tool_count: number or null`

        Same measure as `cowork_metrics.multi_edit_tool_count`, for activity recorded while members had Chat and Cowork unified turned on. Claude no longer has a multi-edit tool, so expect 0 when not null; each edit is now a separate Edit tool call, counted in `edit_tool_count` and `file_edit_count`.

      - `notebook_edit_tool_count: number or null`

        Same measure as `cowork_metrics.notebook_edit_tool_count`, for activity recorded while members had Chat and Cowork unified turned on.

      - `plugins_used_count: number or null`

        Same measure as `cowork_metrics.plugins_used_count`, for activity recorded while members had Chat and Cowork unified turned on.

      - `sessions_with_file_edits_count: number or null`

        Same measure as `cowork_metrics.sessions_with_file_edits_count`, for activity recorded while members had Chat and Cowork unified turned on. Approximate (typical error <2%) in date-range mode. Null on aggregated rows where a distinct count cannot be computed.

      - `skills_used_count: number`

        Same measure as `cowork_metrics.skills_used_count`, for activity recorded while members had Chat and Cowork unified turned on.

      - `write_tool_count: number or null`

        Same measure as `cowork_metrics.write_tool_count`, for activity recorded while members had Chat and Cowork unified turned on.

  - `claude_tag_metrics: optional BetaAnalyticsClaudeTagMetrics or null`

    Claude Tag activity in Slack by a user who has linked a Claude account. Activity by Slack users who have not linked an account appears only in the `/summaries` Claude Tag counts, so these rows do not add up to those counts. Omitted from the response on deployments that do not offer Claude Tag reporting.

    - `active_day_count: number or null`

      1 on a day the user was active in Claude Tag in Slack, otherwise 0. Summed over the window in date-range mode, so it is the number of active days; on grouped rows, the total of each member's active days. Null when Claude Tag data cannot be read for the request. Otherwise, 0 on a row filtered by project, and null on any other row when no covered day was measured.

    - `active_message_count: number or null`

      Number of the user's Slack messages that made them active: @-mentions, direct messages, group direct message asks, and thread posts Claude answered. Other messages are not counted. Null when Claude Tag data cannot be read for the request. Otherwise, 0 on a row filtered by project, and null on any other row when no covered day was measured.

  - `last_activity_date: optional string or null`

    Most recent UTC day (YYYY-MM-DD) on which the user had any counted activity, within the requested window: equal to the requested `date` in single-day mode, and to the latest active day from `starting_date` (inclusive) to `ending_date` (exclusive) in date-range rollup mode — never a day earlier than the window start. On filtered requests (`filter[]`) only days matching the filter count: with `filter[]=rbac_group_id:{id}` it is the last day the user was active while a member of that group, consistent with the row's other metrics. On grouped (`group_by[]`) rows it is the latest day any member of the group was active (the requested `date` in single-day mode). Omitted from the response while last-activity reporting is not enabled for this organization.

    format: date

  - `rbac_group_id: optional string or null`

    Tagged RBAC group identifier (`rbac_group_...`), matching the spend-limits API spelling. Present only when the request grouped by `rbac_group_id`.

  - `rbac_group_name: optional string or null`

    Resolved RBAC group display name, alongside `rbac_group_id` when name resolution is available. Null if the group has been deleted or its name could not be resolved; `rbac_group_id` remains the stable key.

- `next_page: string or null`

  Opaque cursor for the next page, or null if no more results

#### Example

```bash
curl https://api.anthropic.com/v1/organizations/analytics/users \
    -H 'anthropic-version: 2026-10-21' \
    -H "Authorization: Bearer $ANTHROPIC_API_KEY"
```

##### Response (200)

```json
{
  "data": [
    {
      "chat_metrics": {
        "connectors_used_count": 0,
        "distinct_artifacts_created_count": 0,
        "distinct_connectors_used_count": 0,
        "distinct_conversation_count": 0,
        "distinct_files_uploaded_count": 0,
        "distinct_projects_created_count": 0,
        "distinct_projects_used_count": 0,
        "distinct_shared_artifacts_viewed_count": 0,
        "distinct_skills_used_count": 0,
        "message_count": 0,
        "shared_conversations_viewed_count": 0,
        "thinking_message_count": 0
      },
      "claude_apps_tagged_request_count": 0,
      "claude_code_metrics": {
        "core_metrics": {
          "artifacts_created_count": 0,
          "commit_count": 0,
          "distinct_session_count": 0,
          "lines_of_code": {
            "added_count": 0,
            "removed_count": 0
          },
          "pull_request_count": 0
        },
        "tool_actions": {
          "edit_tool": {
            "accepted_count": 0,
            "rejected_count": 0
          },
          "multi_edit_tool": {
            "accepted_count": 0,
            "rejected_count": 0
          },
          "notebook_edit_tool": {
            "accepted_count": 0,
            "rejected_count": 0
          },
          "write_tool": {
            "accepted_count": 0,
            "rejected_count": 0
          }
        }
      },
      "connector_file_download_count": 0,
      "connector_file_upload_count": 0,
      "cowork_metrics": {
        "action_count": 0,
        "artifacts_created_count": 0,
        "connectors_used_count": 0,
        "dispatch_turn_count": 0,
        "distinct_connectors_used_count": 0,
        "distinct_plugins_used_count": 0,
        "distinct_session_count": 0,
        "distinct_skills_used_count": 0,
        "edit_tool_count": 0,
        "file_edit_count": 0,
        "message_count": 0,
        "multi_edit_tool_count": 0,
        "notebook_edit_tool_count": 0,
        "plugins_used_count": 0,
        "sessions_with_file_edits_count": 0,
        "skills_used_count": 0,
        "write_tool_count": 0
      },
      "design_metrics": {
        "distinct_projects_created_count": 0,
        "distinct_projects_used_count": 0,
        "distinct_session_count": 0,
        "message_count": 0
      },
      "distinct_user_count": 0,
      "office_metrics": {
        "excel": {
          "connectors_used_count": 0,
          "distinct_connectors_used_count": 0,
          "distinct_session_count": 0,
          "distinct_skills_used_count": 0,
          "message_count": 0,
          "skills_used_count": 0
        },
        "outlook": {
          "connectors_used_count": 0,
          "distinct_connectors_used_count": 0,
          "distinct_session_count": 0,
          "distinct_skills_used_count": 0,
          "message_count": 0,
          "skills_used_count": 0
        },
        "powerpoint": {
          "connectors_used_count": 0,
          "distinct_connectors_used_count": 0,
          "distinct_session_count": 0,
          "distinct_skills_used_count": 0,
          "message_count": 0,
          "skills_used_count": 0
        },
        "word": {
          "connectors_used_count": 0,
          "distinct_connectors_used_count": 0,
          "distinct_session_count": 0,
          "distinct_skills_used_count": 0,
          "message_count": 0,
          "skills_used_count": 0
        }
      },
      "science_metrics": {
        "delegation_count": 0,
        "distinct_session_count": 0,
        "message_count": 0,
        "remote_compute_job_count": 0,
        "skills_used_count": 0
      },
      "user": {
        "id": "id",
        "email_address": "email_address",
        "type": "user"
      },
      "web_search_count": 0,
      "chat_cowork_unified_metrics": {
        "chat": {
          "connectors_used_count": 0,
          "distinct_artifacts_created_count": 0,
          "distinct_connectors_used_count": 0,
          "distinct_conversation_count": 0,
          "distinct_files_uploaded_count": 0,
          "distinct_projects_created_count": 0,
          "distinct_projects_used_count": 0,
          "distinct_shared_artifacts_viewed_count": 0,
          "distinct_skills_used_count": 0,
          "message_count": 0,
          "shared_conversations_viewed_count": 0,
          "thinking_message_count": 0
        },
        "sessions": {
          "action_count": 0,
          "artifacts_created_count": 0,
          "connectors_used_count": 0,
          "dispatch_turn_count": 0,
          "distinct_connectors_used_count": 0,
          "distinct_plugins_used_count": 0,
          "distinct_session_count": 0,
          "distinct_skills_used_count": 0,
          "edit_tool_count": 0,
          "file_edit_count": 0,
          "message_count": 0,
          "multi_edit_tool_count": 0,
          "notebook_edit_tool_count": 0,
          "plugins_used_count": 0,
          "sessions_with_file_edits_count": 0,
          "skills_used_count": 0,
          "write_tool_count": 0
        }
      },
      "claude_tag_metrics": {
        "active_day_count": 0,
        "active_message_count": 0
      },
      "last_activity_date": "2019-12-27",
      "rbac_group_id": "rbac_group_id",
      "rbac_group_name": "rbac_group_name"
    }
  ],
  "next_page": "next_page"
}
```

## Beta › Organization › Analytics › Apps › Chat › Projects

### Get Chat Project Usage

**GET** `/v1/organizations/analytics/apps/chat/projects`

Get per-project activity for a given day, with cursor-based pagination.

Returns activity metrics for each project in the organization, sorted by
project ID. Use `group_by[]` to break projects out per member or per RBAC
group, and `filter[]` to scope results; the parameter descriptions list the
supported dimensions. Available to organizations on a Claude Enterprise
plan. Requires an API key with the `read:analytics` scope.

#### Query parameters

- `date: optional string`

  UTC date in YYYY-MM-DD format. The day to get project activity for. Data is typically available with a 1-day lag (varies by query; the error for a too-recent date names the latest available day) and may be revised by a few percent over the following days. No earlier than 2026-01-01.

  format: date

- `ending_date: optional string`

  UTC date in YYYY-MM-DD format. End of the date range (exclusive); only valid with `starting_date`. Data is typically available with a 1-day lag (varies by query; the error for a too-recent date names the latest available day), so this can be at most today — which is also the default when omitted, resolved once when the first page is served and reused for the rest of the pagination sequence. At most 366 days after `starting_date`.

  format: date

- `"filter[]": optional array of string`

  Filters as `dimension:value`, e.g. `filter[]=rbac_group_id:{id}`. Repeat the param for OR within a dimension and across dimensions for AND. Supported dimensions on this endpoint: `project_id`, `rbac_group_id`, `user_id`. Value forms: `project_id` takes a tagged project id (`claude_proj_...`); `rbac_group_id` takes the tagged id (`rbac_group_...`, as emitted in responses and by the spend-limits API) or a bare group UUID, and matches users who held the group at any point during each covered UTC day (time-of-usage attribution); `user_id` takes a tagged user id (`user_...`), as emitted in responses. An unsupported dimension returns 400. At most 100 entries.

  maxItems: 100

- `"group_by[]": optional array of BetaAnalyticsProjectGroupBy`

  Dimensions to break results out by (e.g. `group_by[]=user_id`). Supported on this endpoint: `rbac_group_id`, `user_id`. Grouped rows carry the requested dimension values as additional fields and paginate like ungrouped responses via `next_page`; an unsupported dimension returns 400. `rbac_group_id` attributes a user to every group they held at any point during each covered UTC day, so grouped rows are not an exclusive partition and can sum above org-level totals. At most 100 entries.

  maxItems: 100

  - `"rbac_group_id"`

  - `"user_id"`

- `limit: optional number`

  Number of results per page (1-1000, default 100).

  minimum: 1, maximum: 1000

- `order: optional BetaAnalyticsOrder`

  Sort direction: `asc` or `desc`. Defaults to `asc` for the endpoint's sort column and to `desc` when `order_by` names a metric (a top-N ranking). Applies to `order_by`, or to the endpoint's default sort field when `order_by` is omitted.

  - `"asc"`

  - `"desc"`

- `order_by: optional string`

  Sort field. Supported on this endpoint: `project_id`. An unsupported value returns 400. The default is `project_id`. Sending it, or `order` without `order_by`, returns 400 if the request also has `group_by[]` or a filter on `rbac_group_id` or `user_id`.

- `page: optional string`

  Opaque cursor from a previous response's `next_page` field.

- `starting_date: optional string`

  UTC date in YYYY-MM-DD format. Start of a date range (inclusive). Enables rollup mode: one row per entity aggregated over the whole range — addable counters are summed across days, and a distinct count is never summed where summing could double-count (a field's range value is recomputed exactly over the window, approximate with typical error under 2%, null, or — for the creation-event counts, whose per-day values cannot overlap — a per-day sum that is itself exact; each field's own description says which). Use either `date` or `starting_date`, not both. Data is typically available with a 1-day lag (varies by query; the error for a too-recent date names the latest available day) and may be revised by a few percent over the following days. No earlier than 2026-01-01.

  format: date

#### Headers

- `"anthropic-version": optional string`

  The version of the Claude API you want to use.

  Read more about versioning and our version history [here](https://platform.claude.com/docs/en/api/versioning?sdk=http).

#### Returns

- `data: array of BetaAnalyticsProjectActivity`

  - `created_at: string or null`

    Project creation timestamp in RFC 3339 format. Null if the project was deleted before attribution was recorded.

    format: date-time

  - `created_by: BetaAnalyticsUser or null`

    User who created the project. Null if the project was deleted before attribution was recorded, or if the creator's account no longer exists.

    - `type: "user"`

      Object type. Always `user`.

      default: user

    - `id: string`

      Tagged user identifier (e.g. `user_...`)

    - `email_address: string`

      Email address of the user

  - `distinct_conversation_count: number or null`

    Number of distinct conversations in the project. Null on aggregated rows where a distinct count cannot be computed.

  - `distinct_user_count: number`

    Number of distinct users who used the project on the requested day, or, in date-range mode, over the requested window — recomputed as an exact distinct count over the window, never a sum of per-day values.

  - `message_count: number`

    Number of messages sent in the project on the requested day

  - `project_id: string`

    Tagged project identifier (e.g. `claude_proj_...`)

  - `project_name: string`

    Name of the project

  - `rbac_group_id: optional string or null`

    Tagged RBAC group identifier (`rbac_group_...`), matching the spend-limits API spelling. Present only when the request grouped by `rbac_group_id`.

  - `rbac_group_name: optional string or null`

    Resolved RBAC group display name, alongside `rbac_group_id` when name resolution is available. Null if the group has been deleted or its name could not be resolved; `rbac_group_id` remains the stable key.

  - `user_id: optional string or null`

    Tagged user identifier (e.g. `user_...`). Present only when the request grouped by `user_id`.

- `next_page: string or null`

  Opaque cursor for the next page, or null if no more results

#### Example

```bash
curl https://api.anthropic.com/v1/organizations/analytics/apps/chat/projects \
    -H 'anthropic-version: 2026-10-21' \
    -H "Authorization: Bearer $ANTHROPIC_API_KEY"
```

##### Response (200)

```json
{
  "data": [
    {
      "created_at": "2019-12-27T18:11:19.117Z",
      "created_by": {
        "id": "id",
        "email_address": "email_address",
        "type": "user"
      },
      "distinct_conversation_count": 0,
      "distinct_user_count": 0,
      "message_count": 0,
      "project_id": "project_id",
      "project_name": "project_name",
      "rbac_group_id": "rbac_group_id",
      "rbac_group_name": "rbac_group_name",
      "user_id": "user_id"
    }
  ],
  "next_page": "next_page"
}
```

## Beta › Organization › Analytics › Projects

### Get Project Usage

**GET** `/v1/organizations/analytics/projects`

Get per-project activity for a given day, with cursor-based pagination.

Returns activity metrics for each project in the new projects experience,
sorted by project ID. Classic projects are reported by
`/apps/chat/projects` instead. Use `group_by[]` to break projects out per
member or per RBAC group, and `filter[]` to scope results; the parameter
descriptions list the supported dimensions. Available to organizations on
a Claude Enterprise plan. Requires an API key with the `read:analytics`
scope.

#### Query parameters

- `date: optional string`

  UTC date in YYYY-MM-DD format. The day to get project activity for. Data is typically available with a 1-day lag (varies by query; the error for a too-recent date names the latest available day) and may be revised by a few percent over the following days. No earlier than 2026-01-01.

  format: date

- `ending_date: optional string`

  UTC date in YYYY-MM-DD format. End of the date range (exclusive); only valid with `starting_date`. Data is typically available with a 1-day lag (varies by query; the error for a too-recent date names the latest available day), so this can be at most today — which is also the default when omitted, resolved once when the first page is served and reused for the rest of the pagination sequence. At most 366 days after `starting_date`.

  format: date

- `"filter[]": optional array of string`

  Filters as `dimension:value`, e.g. `filter[]=rbac_group_id:{id}`. Repeat the param for OR within a dimension and across dimensions for AND. Supported dimensions on this endpoint: `project_id`, `rbac_group_id`, `user_id`. Value forms: `project_id` takes a tagged project id (`chan_...`); `rbac_group_id` takes the tagged id (`rbac_group_...`, as emitted in responses and by the spend-limits API) or a bare group UUID, and matches users who held the group at any point during each covered UTC day (time-of-usage attribution); `user_id` takes a tagged user id (`user_...`), as emitted in responses. An unsupported dimension returns 400. At most 100 entries.

  maxItems: 100

- `"group_by[]": optional array of BetaAnalyticsSessionProjectGroupBy`

  Dimensions to break results out by (e.g. `group_by[]=user_id`). Supported on this endpoint: `rbac_group_id`, `user_id`. Grouped rows carry the requested dimension values as additional fields and paginate like ungrouped responses via `next_page`; an unsupported dimension returns 400. `rbac_group_id` attributes a user to every group they held at any point during each covered UTC day, so grouped rows are not an exclusive partition and can sum above org-level totals. At most 100 entries.

  maxItems: 100

  - `"rbac_group_id"`

  - `"user_id"`

- `limit: optional number`

  Number of results per page (1-1000, default 100).

  minimum: 1, maximum: 1000

- `order: optional BetaAnalyticsOrder`

  Sort direction: `asc` or `desc`. Defaults to `asc` for the endpoint's sort column and to `desc` when `order_by` names a metric (a top-N ranking). Applies to `order_by`, or to the endpoint's default sort field when `order_by` is omitted.

  - `"asc"`

  - `"desc"`

- `order_by: optional string`

  Sort field. Supported on this endpoint: `project_id`, `attributed_list_price`, `estimated_overage_spend`. An unsupported value returns 400. The default is `project_id`. Sending it, or `order` without `order_by`, returns 400 if the request also has `group_by[]` or a filter on `rbac_group_id` or `user_id`. `attributed_list_price` and `estimated_overage_spend` can be used only with `starting_date`.

- `page: optional string`

  Opaque cursor from a previous response's `next_page` field.

- `starting_date: optional string`

  UTC date in YYYY-MM-DD format. Start of a date range (inclusive). Enables rollup mode: one row per entity aggregated over the whole range — addable counters are summed across days, and a distinct count is never summed where summing could double-count (a field's range value is recomputed exactly over the window, approximate with typical error under 2%, null, or — for the creation-event counts, whose per-day values cannot overlap — a per-day sum that is itself exact; each field's own description says which). Use either `date` or `starting_date`, not both. Data is typically available with a 1-day lag (varies by query; the error for a too-recent date names the latest available day) and may be revised by a few percent over the following days. No earlier than 2026-01-01.

  format: date

#### Headers

- `"anthropic-version": optional string`

  The version of the Claude API you want to use.

  Read more about versioning and our version history [here](https://platform.claude.com/docs/en/api/versioning?sdk=http).

#### Returns

- `data: array of BetaAnalyticsSessionProjectActivity`

  - `attributed_list_price: string or null`

    List-price (rate-card) value of the requests sessions made in this project, as a decimal string in the minor unit of `currency`. Undiscounted, and it does not tie to billed spend. Null under the same conditions as `estimated_overage_spend`.

  - `created_at: string or null`

    Project creation timestamp in RFC 3339 format. Null if no creation was recorded.

    format: date-time

  - `created_by: BetaAnalyticsProjectCreatorActor or null`

    User who created the project. Null if no creation was recorded, or if the creator's account no longer exists.

    - `type: "user_actor"`

      Actor type. Always `user_actor`.

      default: user_actor

    - `email_address: string`

      Email address of the user

    - `user_id: string`

      Tagged user identifier (e.g. `user_...`)

  - `currency: string or null`

    Currency for this row's monetary fields (`estimated_overage_spend` and `attributed_list_price`), as an uppercase ISO-4217 code. Always "USD" when either amount is populated; null whenever both amounts are null.

  - `distinct_session_count: number or null`

    Number of sessions (the project chat or a thread) that made at least one request to Claude. A failed or cancelled request counts only if its list price is above zero. Null on aggregated rows where a distinct count cannot be computed.

  - `distinct_user_count: number`

    Number of distinct users with activity in the project on the requested day, or, in date-range mode, over the requested window — recomputed as an exact distinct count over the window, never a sum of per-day values. A user has activity if they sent a message, or if a session or routine they started made a request to Claude. A failed or cancelled request counts only if its list price is above zero.

  - `estimated_overage_spend: string or null`

    Estimated overage spend attributed to this project, as a decimal string in the minor unit of `currency` (cents for USD): an allocation of each member's daily post-discount, pre-credit metered overage spend on each product these sessions billed under, across that member's projects, in proportion to the list price of the requests their sessions made in each. Usage outside a project is not represented. An estimate, not a billing number. Null when spend reporting is not enabled for this organization or spend data is temporarily unavailable. Date-range rollup mode returns the window's sum.

  - `message_count: number`

    Number of messages users sent in the project on the requested day

  - `project_id: string`

    Tagged project identifier (e.g. `chan_...`)

  - `project_name: string or null`

    Name a member gave the project. Null when there is no name to show: the project has no name, is private, is deleted, or cannot be resolved.

  - `project_status: BetaAnalyticsSessionProjectStatus or null`

    State of the project now, not on the requested day. `active` or `archived`, or null when the project is deleted or cannot be resolved. More values may be added.

    - `"active"`

    - `"archived"`

  - `product: optional string or null`

    Product the project's usage bills under for its whole life, set when the project is created: `claude_code` or `chat_cowork_unified` (Chat and Cowork unified). Omitted when the product is not known. More values may be added. Not a `group_by[]` or `filter[]` dimension here.

  - `rbac_group_id: optional string or null`

    Tagged RBAC group identifier (`rbac_group_...`), matching the spend-limits API spelling. Present only when the request grouped by `rbac_group_id`.

  - `rbac_group_name: optional string or null`

    Resolved RBAC group display name, alongside `rbac_group_id` when name resolution is available. Null if the group has been deleted or its name could not be resolved; `rbac_group_id` remains the stable key.

  - `user_id: optional string or null`

    Tagged user identifier (e.g. `user_...`). Present only when the request grouped by `user_id`.

- `next_page: string or null`

  Opaque cursor for the next page, or null if no more results

#### Example

```bash
curl https://api.anthropic.com/v1/organizations/analytics/projects \
    -H 'anthropic-version: 2026-10-21' \
    -H "Authorization: Bearer $ANTHROPIC_API_KEY"
```

##### Response (200)

```json
{
  "data": [
    {
      "attributed_list_price": "attributed_list_price",
      "created_at": "2019-12-27T18:11:19.117Z",
      "created_by": {
        "email_address": "email_address",
        "type": "user_actor",
        "user_id": "user_id"
      },
      "currency": "currency",
      "distinct_session_count": 0,
      "distinct_user_count": 0,
      "estimated_overage_spend": "estimated_overage_spend",
      "message_count": 0,
      "project_id": "project_id",
      "project_name": "project_name",
      "project_status": "active",
      "product": "product",
      "rbac_group_id": "rbac_group_id",
      "rbac_group_name": "rbac_group_name",
      "user_id": "user_id"
    }
  ],
  "next_page": "next_page"
}
```

## Beta › Organization › Analytics › Connectors

### Get Connector Usage

**GET** `/v1/organizations/analytics/connectors`

Get per-connector usage for a given day, with cursor-based pagination.

Returns connector usage metrics for the organization, sorted by connector
name. Connector names are normalized from their various sources — for
example, "Atlassian MCP server" and "mcp-atlassian" both appear as
"atlassian". Use `group_by[]` to break usage out per member, per RBAC
group, or per product surface, and `filter[]` to scope results; the
parameter descriptions list the supported dimensions. Available to
organizations on a Claude Enterprise plan. Requires an API key with the
`read:analytics` scope.

#### Query parameters

- `date: optional string`

  UTC date in YYYY-MM-DD format. The day to get connector usage for. Data is typically available with a 1-day lag (varies by query; the error for a too-recent date names the latest available day) and may be revised by a few percent over the following days. No earlier than 2026-01-01.

  format: date

- `ending_date: optional string`

  UTC date in YYYY-MM-DD format. End of the date range (exclusive); only valid with `starting_date`. Data is typically available with a 1-day lag (varies by query; the error for a too-recent date names the latest available day), so this can be at most today — which is also the default when omitted, resolved once when the first page is served and reused for the rest of the pagination sequence. At most 366 days after `starting_date`.

  format: date

- `"filter[]": optional array of string`

  Filters as `dimension:value`, e.g. `filter[]=rbac_group_id:{id}`. Repeat the param for OR within a dimension and across dimensions for AND. Supported dimensions on this endpoint: `connector_name`, `product`, `rbac_group_id`, `user_id`. Value forms: `connector_name` matches case-insensitively, a display name such as 'GitHub MCP' also matches its normalized stored form ('github'), and for rows whose `connector_name` is an opaque connector id the connector's display name (`connector_display_name`) also matches; `product` is one of `chat_cowork_unified`, `chat`, `claude_code`, `cowork`, or `office_agent`; `rbac_group_id` takes the tagged id (`rbac_group_...`, as emitted in responses and by the spend-limits API) or a bare group UUID, and matches users who held the group at any point during each covered UTC day (time-of-usage attribution); `user_id` takes a tagged user id (`user_...`), as emitted in responses. An unsupported dimension returns 400. At most 100 entries. `chat_cowork_unified` is accepted as a `product` value only where Chat and Cowork unified is available.

  maxItems: 100

- `"group_by[]": optional array of BetaAnalyticsConnectorGroupBy`

  Dimensions to break results out by (e.g. `group_by[]=user_id`). Supported on this endpoint: `product`, `rbac_group_id`, `user_id`. Grouped rows carry the requested dimension values as additional fields and paginate like ungrouped responses via `next_page`; an unsupported dimension returns 400. `rbac_group_id` attributes a user to every group they held at any point during each covered UTC day, so grouped rows are not an exclusive partition and can sum above org-level totals. At most 100 entries.

  maxItems: 100

  - `"product"`

  - `"rbac_group_id"`

  - `"user_id"`

- `limit: optional number`

  Number of results per page (1-1000, default 100).

  minimum: 1, maximum: 1000

- `order: optional BetaAnalyticsOrder`

  Sort direction: `asc` or `desc`. Defaults to `asc` for the endpoint's sort column and to `desc` when `order_by` names a metric (a top-N ranking). Applies to `order_by`, or to the endpoint's default sort field when `order_by` is omitted.

  - `"asc"`

  - `"desc"`

- `order_by: optional string`

  Sort field. Supported on this endpoint: `connector_name`, `distinct_user_count`, `read_call_count`, `unclassified_call_count`, `write_call_count`. An unsupported value returns 400. The default is `connector_name`. Sending it, or `order` without `order_by`, returns 400 if the request also has `group_by[]` or a filter on `product`, `rbac_group_id`, or `user_id`. `read_call_count`, `write_call_count`, and `unclassified_call_count` return 400 when the requested dates include a day before 2026-05-29.

- `page: optional string`

  Opaque cursor from a previous response's `next_page` field.

- `starting_date: optional string`

  UTC date in YYYY-MM-DD format. Start of a date range (inclusive). Enables rollup mode: one row per entity aggregated over the whole range — addable counters are summed across days, and a distinct count is never summed where summing could double-count (a field's range value is recomputed exactly over the window, approximate with typical error under 2%, null, or — for the creation-event counts, whose per-day values cannot overlap — a per-day sum that is itself exact; each field's own description says which). Use either `date` or `starting_date`, not both. Data is typically available with a 1-day lag (varies by query; the error for a too-recent date names the latest available day) and may be revised by a few percent over the following days. No earlier than 2026-01-01.

  format: date

#### Headers

- `"anthropic-version": optional string`

  The version of the Claude API you want to use.

  Read more about versioning and our version history [here](https://platform.claude.com/docs/en/api/versioning?sdk=http).

#### Returns

- `data: array of BetaAnalyticsConnectorActivity`

  - `chat_metrics: BetaAnalyticsConnectorChatMetrics`

    Claude.ai activity metrics for a single connector on a given day.

    - `distinct_conversation_connector_used_count: number or null`

      Number of distinct conversations in which the connector was used. Approximate (typical error <2%) in date-range mode. Null on aggregated rows where a distinct count cannot be computed.

  - `claude_code_metrics: BetaAnalyticsConnectorClaudeCodeMetrics`

    Claude Code activity metrics for a single connector on a given day.

    - `distinct_session_connector_used_count: number or null`

      Number of distinct Claude Code sessions in which the connector was used. Approximate (typical error <2%) in date-range mode. Null on aggregated rows where a distinct count cannot be computed.

  - `connector_display_name: string or null`

    Human-readable display name for rows whose `connector_name` is an opaque connector id rather than a readable name, resolved at request time from the organization's connectors (including connectors that have since been removed). `connector_name` remains the row's stable key for sorting and pagination, and `filter[]=connector_name:{value}` also matches these rows by display name. Display names are not unique, and the same connector's claude.ai usage can appear under a separate row with a readable `connector_name`. Null when `connector_name` is already a readable name, when the id cannot be resolved to one of the organization's connectors, or when display-name resolution is not enabled for this organization.

  - `connector_name: string`

    Name of the connector. Some rows carry an opaque connector id here instead of a readable name; `connector_display_name` holds the resolved name for those rows.

  - `cowork_metrics: BetaAnalyticsConnectorCoworkMetrics`

    Cowork activity metrics for a single connector on a given day.

    - `distinct_session_connector_used_count: number or null`

      Number of distinct Cowork sessions in which the connector was used. Approximate (typical error <2%) in date-range mode. Null on aggregated rows where a distinct count cannot be computed.

  - `distinct_user_count: number`

    Number of distinct users who used the connector on the requested day, or, in date-range mode, over the requested window — recomputed as an exact distinct count over the window, never a sum of per-day values.

  - `individual_auth_distinct_user_count: number or null`

    Number of distinct users whose use of this connector on the requested day ran on their own individual credential, connected through their own consent flow. Companion bucket to `managed_auth_distinct_user_count`, which carries the measurement, attribution, and null rules. Users whose requests used no stored credential count in neither bucket.

  - `managed_auth_distinct_user_count: number or null`

    Number of distinct users whose use of this connector on the requested day ran on Enterprise Managed Auth (an organization-managed credential provisioned through the organization's identity provider), read from the token record each request used. Null, never 0, when managed-auth reporting is not enabled for the organization, the value cannot be attributed to the row, no credentialed requests and no managed-token mint events (a managed credential being provisioned for a user's use of the connector) were observed that day, or the day predates 2026-07-01, the first day the backing data exists (forward-only data, no backfill). When credentialed requests or mint events were observed and attributed, both managed-auth fields populate, reporting 0 for a bucket with no users; the two counts are independent, not a partition — a user whose requests that day used both kinds of credential counts in both. Mint events carry user but not surface attribution, so they count as observed auth activity on `user_id` and `rbac_group_id` cuts — attributed to the user the credential was provisioned for — but never on a cut that references `product` (group or filter). Date-range rollup mode (`starting_date`/`ending_date`) computes both fields exactly over the window — distinct users with at least one qualifying day — when the whole window starts on or after 2026-07-01, with the null-versus-0 and mint-event rules applying with the window in place of the day; a range starting earlier reports every managed-auth field as null, never a partial-window value.

  - `office_metrics: BetaAnalyticsConnectorOfficeMetrics`

    Office Agent activity metrics for a single connector on a given day, broken out by Office product.

    - `excel: BetaAnalyticsConnectorOfficeProductMetrics`

      Office Agent activity metrics for a single connector on a given day within one Office product.

      - `distinct_session_connector_used_count: number or null`

        Number of distinct Office Agent sessions in which the connector was used. Approximate (typical error <2%) in date-range mode. Null on aggregated rows where a distinct count cannot be computed.

    - `outlook: BetaAnalyticsConnectorOfficeProductMetrics`

      Office Agent activity metrics for a single connector on a given day within one Office product.

    - `powerpoint: BetaAnalyticsConnectorOfficeProductMetrics`

      Office Agent activity metrics for a single connector on a given day within one Office product.

    - `word: BetaAnalyticsConnectorOfficeProductMetrics`

      Office Agent activity metrics for a single connector on a given day within one Office product.

  - `read_call_count: number or null`

    Number of connector tool calls on the requested day whose trusted read-only annotation marked them read-only. Call count, not distinct users. Every call recorded on a classified surface lands in exactly one of `read_call_count`, `write_call_count`, or `unclassified_call_count`, so the three sum to the day's classified calls. Classification is forward-only per surface: claude.ai from 2026-06-01, Claude Code from 2026-05-30, Claude in Office from 2026-05-29, Cowork from 2026-06-02 (Cowork clients predating annotation forwarding land in `unclassified_call_count`). Null, never 0, when the value cannot be stated: the read/write split is not enabled for this organization, or the day predates 2026-05-29. For a date-range total, sum the per-day values, but treat a window that extends before 2026-05-29 as null rather than summing only its covered days — date-range rollup mode (`starting_date`/`ending_date`) applies both rules server-side.

  - `unclassified_call_count: number or null`

    Number of connector tool calls on the requested day with no trusted read-only annotation — the annotation is optional in the MCP spec and is discarded when connector access controls are active, so unclassified calls are common. This field shows how much of the day's classified activity the read/write split actually covers. Call count, not distinct users. One of the three call-classification buckets; see `read_call_count` for the per-surface data-start dates, null conditions, and date-range guidance.

  - `write_call_count: number or null`

    Number of connector tool calls on the requested day whose trusted read-only annotation marked them not read-only. Call count, not distinct users. One of the three call-classification buckets; see `read_call_count` for the per-surface data-start dates, null conditions, and date-range guidance.

  - `chat_cowork_unified_metrics: optional BetaAnalyticsConnectorChatCoworkUnifiedMetrics or null`

    Connector use recorded while members had Chat and Cowork unified (Cowork's features inside claude.ai chat) turned on, split into chat conversations and Cowork sessions. A count is null in date-range mode where it cannot be computed. Omitted from the response where Chat and Cowork unified is not available.

    - `chat: BetaAnalyticsConnectorChatCoworkUnifiedChatMetrics`

      A connector's use in chat conversations recorded while members had
      Chat and Cowork unified turned on.

      - `distinct_conversation_connector_used_count: number or null`

        Same measure as `chat_metrics.distinct_conversation_connector_used_count`, for activity recorded while members had Chat and Cowork unified turned on. Approximate (typical error <2%) in date-range mode. Null on aggregated rows where a distinct count cannot be computed.

    - `sessions: BetaAnalyticsConnectorChatCoworkUnifiedSessionsMetrics`

      A connector's use in Cowork sessions recorded while members had
      Chat and Cowork unified turned on.

      - `distinct_session_connector_used_count: number or null`

        Same measure as `cowork_metrics.distinct_session_connector_used_count`, for activity recorded while members had Chat and Cowork unified turned on. Approximate (typical error <2%) in date-range mode. Null on aggregated rows where a distinct count cannot be computed.

  - `product: optional string or null`

    Product that produced this row's activity: one of `chat`, `claude_code`, `cowork`, `office_agent`, or `chat_cowork_unified` (Chat and Cowork unified). These are the canonical Cost & Usage product names; an `office_agent` row's per-surface breakdown is in its `office_metrics`. On `/plugins` only `cowork`, `claude_code` and `chat_cowork_unified` occur (the only surfaces with plugin attribution); on `/artifacts` only `chat`, `claude_code`, `cowork` and `chat_cowork_unified` occur (the surfaces that create artifacts); `/apps/chat/projects` does not support the product dimension (a `product` entry in `group_by[]` or `filter[]` there is rejected). Present only when the request grouped by `product`.

  - `rbac_group_id: optional string or null`

    Tagged RBAC group identifier (`rbac_group_...`), matching the spend-limits API spelling. Present only when the request grouped by `rbac_group_id`.

  - `rbac_group_name: optional string or null`

    Resolved RBAC group display name, alongside `rbac_group_id` when name resolution is available. Null if the group has been deleted or its name could not be resolved; `rbac_group_id` remains the stable key.

  - `user_id: optional string or null`

    Tagged user identifier (e.g. `user_...`). Present only when the request grouped by `user_id`.

- `next_page: string or null`

  Opaque cursor for the next page, or null if no more results

#### Example

```bash
curl https://api.anthropic.com/v1/organizations/analytics/connectors \
    -H 'anthropic-version: 2026-10-21' \
    -H "Authorization: Bearer $ANTHROPIC_API_KEY"
```

##### Response (200)

```json
{
  "data": [
    {
      "chat_metrics": {
        "distinct_conversation_connector_used_count": 0
      },
      "claude_code_metrics": {
        "distinct_session_connector_used_count": 0
      },
      "connector_display_name": "connector_display_name",
      "connector_name": "connector_name",
      "cowork_metrics": {
        "distinct_session_connector_used_count": 0
      },
      "distinct_user_count": 0,
      "individual_auth_distinct_user_count": 0,
      "managed_auth_distinct_user_count": 0,
      "office_metrics": {
        "excel": {
          "distinct_session_connector_used_count": 0
        },
        "outlook": {
          "distinct_session_connector_used_count": 0
        },
        "powerpoint": {
          "distinct_session_connector_used_count": 0
        },
        "word": {
          "distinct_session_connector_used_count": 0
        }
      },
      "read_call_count": 0,
      "unclassified_call_count": 0,
      "write_call_count": 0,
      "chat_cowork_unified_metrics": {
        "chat": {
          "distinct_conversation_connector_used_count": 0
        },
        "sessions": {
          "distinct_session_connector_used_count": 0
        }
      },
      "product": "product",
      "rbac_group_id": "rbac_group_id",
      "rbac_group_name": "rbac_group_name",
      "user_id": "user_id"
    }
  ],
  "next_page": "next_page"
}
```

## Beta › Organization › Analytics › Plugins

### Get Plugin Usage

**GET** `/v1/organizations/analytics/plugins`

Get per-plugin install + invocation usage for a given day, with pagination.

Returns plugin usage metrics for the organization across Claude Code,
Cowork, and Chat and Cowork unified (Cowork's features inside claude.ai
chat), sorted by plugin name. The `plugin_name` value `third-party` is an
aggregate bucket, not a plugin: it collects plugin activity, from any
surface, for which the reporting client did not provide a plugin name — so
an organization's own plugins can contribute both to their own named rows
and to this bucket.

The `plugin_name` value `anthropic-skills` is usually not a plugin that
members installed. It collects use of skills that the Claude desktop app
adds to some of the Cowork and Claude Code sessions it runs, such as
Anthropic's built-in skills and skills enabled on a member's account.
Skills used in chat or in cloud sessions almost never add to this row. So
it can fall even when skill use does not, for example when work moves to
chat or cloud sessions after Chat and Cowork unified is turned on.

Skill use recorded without any plugin is in no `/plugins` row.
`third-party` does not collect it, because that row is for plugins whose
name was not provided. Outside those desktop sessions, this can include
skills enabled on a member's account. Use `/skills` to track skill use.

Use `group_by[]` to break usage out per member, per RBAC group, or per
product surface, and `filter[]` to scope results; the parameter
descriptions list the supported dimensions. Requires an API key with the
`read:analytics` scope. `starting_date` / `ending_date` select
range-rollup mode like `/skills`.

#### Query parameters

- `date: optional string`

  UTC date in YYYY-MM-DD format. The day to get plugin usage for. Data is typically available with a 1-day lag (varies by query; the error for a too-recent date names the latest available day) and may be revised by a few percent over the following days. No earlier than 2026-01-01.

  format: date

- `ending_date: optional string`

  UTC date in YYYY-MM-DD format. End of the date range (exclusive); only valid with `starting_date`. Data is typically available with a 1-day lag (varies by query; the error for a too-recent date names the latest available day), so this can be at most today — which is also the default when omitted, resolved once when the first page is served and reused for the rest of the pagination sequence. At most 366 days after `starting_date`.

  format: date

- `"filter[]": optional array of string`

  Filters as `dimension:value`, e.g. `filter[]=rbac_group_id:{id}`. Repeat the param for OR within a dimension and across dimensions for AND. Supported dimensions on this endpoint: `plugin_name`, `product`, `rbac_group_id`, `user_id`. Value forms: `plugin_name` matches case-insensitively; `product` is `chat_cowork_unified`, `claude_code`, or `cowork` (the only surfaces with plugin attribution); `rbac_group_id` takes the tagged id (`rbac_group_...`, as emitted in responses and by the spend-limits API) or a bare group UUID, and matches users who held the group at any point during each covered UTC day (time-of-usage attribution); `user_id` takes a tagged user id (`user_...`), as emitted in responses. An unsupported dimension returns 400. At most 100 entries. `chat_cowork_unified` is accepted as a `product` value only where Chat and Cowork unified is available.

  maxItems: 100

- `"group_by[]": optional array of BetaAnalyticsPluginGroupBy`

  Dimensions to break results out by (e.g. `group_by[]=user_id`). Supported on this endpoint: `product`, `rbac_group_id`, `user_id`. On this endpoint `product` takes the values `chat_cowork_unified`, `claude_code`, or `cowork` only (the surfaces with plugin attribution). Grouped rows carry the requested dimension values as additional fields and paginate like ungrouped responses via `next_page`; an unsupported dimension returns 400. `rbac_group_id` attributes a user to every group they held at any point during each covered UTC day, so grouped rows are not an exclusive partition and can sum above org-level totals. At most 100 entries.

  maxItems: 100

  - `"product"`

  - `"rbac_group_id"`

  - `"user_id"`

- `limit: optional number`

  Number of results per page (1-1000, default 100).

  minimum: 1, maximum: 1000

- `order: optional BetaAnalyticsOrder`

  Sort direction: `asc` or `desc`. Defaults to `asc` for the endpoint's sort column and to `desc` when `order_by` names a metric (a top-N ranking). Applies to `order_by`, or to the endpoint's default sort field when `order_by` is omitted.

  - `"asc"`

  - `"desc"`

- `order_by: optional string`

  Sort field. Supported on this endpoint: `plugin_name`, `distinct_user_count`, `install_count`, `invocation_count`. An unsupported value returns 400. The default is `plugin_name`. Sending it, or `order` without `order_by`, returns 400 if the request also has `group_by[]` or a filter on `product`, `rbac_group_id`, or `user_id`.

- `page: optional string`

  Opaque cursor from a previous response's `next_page` field.

- `starting_date: optional string`

  UTC date in YYYY-MM-DD format. Start of a date range (inclusive). Enables rollup mode: one row per entity aggregated over the whole range — addable counters are summed across days, and a distinct count is never summed where summing could double-count (a field's range value is recomputed exactly over the window, approximate with typical error under 2%, null, or — for the creation-event counts, whose per-day values cannot overlap — a per-day sum that is itself exact; each field's own description says which). Use either `date` or `starting_date`, not both. Data is typically available with a 1-day lag (varies by query; the error for a too-recent date names the latest available day) and may be revised by a few percent over the following days. No earlier than 2026-01-01.

  format: date

#### Headers

- `"anthropic-version": optional string`

  The version of the Claude API you want to use.

  Read more about versioning and our version history [here](https://platform.claude.com/docs/en/api/versioning?sdk=http).

#### Returns

- `data: array of BetaAnalyticsPluginActivity`

  - `claude_code_metrics: BetaAnalyticsPluginClaudeCodeMetrics`

    Claude Code activity metrics for a single plugin on a given day.

    - `distinct_session_plugin_used_count: number or null`

      Number of distinct Claude Code sessions in which the plugin was invoked. Null on aggregated rows where a distinct count cannot be computed.

  - `cowork_metrics: BetaAnalyticsPluginCoworkMetrics`

    Cowork activity metrics for a single plugin on a given day.

    - `distinct_session_plugin_used_count: number or null`

      Number of distinct Cowork sessions in which the plugin was invoked. Null on aggregated rows where a distinct count cannot be computed.

  - `distinct_user_count: number`

    Number of distinct users with recorded install or invocation activity for the plugin on the requested day (install-only users count), or, in date-range mode, over the requested window — recomputed as an exact distinct count over the window, never a sum of per-day values.

  - `install_count: number or null`

    Number of distinct users who installed the plugin on the requested day, or, in date-range mode, over the requested window — recomputed as an exact distinct count over the window, never a sum of per-day values.

  - `invocation_count: number`

    Number of plugin invocations on the requested day

  - `organization_plugin_id: string or null`

    ID of the organization's own plugin that matches this row, or null if there's no match or the ID is unknown. The Plugins API uses the same ID. Usage reported for this ID may include other plugins with the same name. A future API version will move this ID to `plugin_id`.

  - `plugin_id: string or null`

    Same as `qualified_plugin_name`. A future API version will return the plugin's ID here instead.

  - `plugin_name: string`

    Name of the plugin

  - `qualified_plugin_name: string or null`

    Plugin and marketplace name (e.g. `serena@claude-plugins-official`). Null if it isn't known.

  - `chat_cowork_unified_metrics: optional BetaAnalyticsPluginChatCoworkUnifiedMetrics or null`

    Plugin use recorded while members had Chat and Cowork unified (Cowork's features inside claude.ai chat) turned on. A count is null in date-range mode where it cannot be computed. Omitted from the response where Chat and Cowork unified is not available.

    - `distinct_session_plugin_used_count: number or null`

      Same measure as `cowork_metrics.distinct_session_plugin_used_count`, for activity recorded while members had Chat and Cowork unified turned on. Null on aggregated rows where a distinct count cannot be computed.

  - `product: optional string or null`

    Product that produced this row's activity: one of `chat`, `claude_code`, `cowork`, `office_agent`, or `chat_cowork_unified` (Chat and Cowork unified). These are the canonical Cost & Usage product names; an `office_agent` row's per-surface breakdown is in its `office_metrics`. On `/plugins` only `cowork`, `claude_code` and `chat_cowork_unified` occur (the only surfaces with plugin attribution); on `/artifacts` only `chat`, `claude_code`, `cowork` and `chat_cowork_unified` occur (the surfaces that create artifacts); `/apps/chat/projects` does not support the product dimension (a `product` entry in `group_by[]` or `filter[]` there is rejected). Present only when the request grouped by `product`.

  - `rbac_group_id: optional string or null`

    Tagged RBAC group identifier (`rbac_group_...`), matching the spend-limits API spelling. Present only when the request grouped by `rbac_group_id`.

  - `rbac_group_name: optional string or null`

    Resolved RBAC group display name, alongside `rbac_group_id` when name resolution is available. Null if the group has been deleted or its name could not be resolved; `rbac_group_id` remains the stable key.

  - `user_id: optional string or null`

    Tagged user identifier (e.g. `user_...`). Present only when the request grouped by `user_id`.

- `next_page: string or null`

  Opaque cursor for the next page, or null if no more results

#### Example

```bash
curl https://api.anthropic.com/v1/organizations/analytics/plugins \
    -H 'anthropic-version: 2026-10-21' \
    -H "Authorization: Bearer $ANTHROPIC_API_KEY"
```

##### Response (200)

```json
{
  "data": [
    {
      "claude_code_metrics": {
        "distinct_session_plugin_used_count": 0
      },
      "cowork_metrics": {
        "distinct_session_plugin_used_count": 0
      },
      "distinct_user_count": 0,
      "install_count": 0,
      "invocation_count": 0,
      "organization_plugin_id": "organization_plugin_id",
      "plugin_id": "plugin_id",
      "plugin_name": "plugin_name",
      "qualified_plugin_name": "qualified_plugin_name",
      "chat_cowork_unified_metrics": {
        "distinct_session_plugin_used_count": 0
      },
      "product": "product",
      "rbac_group_id": "rbac_group_id",
      "rbac_group_name": "rbac_group_name",
      "user_id": "user_id"
    }
  ],
  "next_page": "next_page"
}
```

## Beta › Organization › Analytics › Skills

### Get Skill Usage

**GET** `/v1/organizations/analytics/skills`

Get per-skill usage for a given day, with cursor-based pagination.

Returns skill usage metrics for the organization, sorted by skill name.
Use `group_by[]` to break usage out per member, per RBAC group, or per
product surface, and `filter[]` to scope results; the parameter
descriptions list the supported dimensions. Available to organizations
on a Claude Enterprise plan. Requires an API key with the
`read:analytics` scope.

#### Query parameters

- `date: optional string`

  UTC date in YYYY-MM-DD format. The day to get skill usage for. Data is typically available with a 1-day lag (varies by query; the error for a too-recent date names the latest available day) and may be revised by a few percent over the following days. No earlier than 2026-01-01.

  format: date

- `ending_date: optional string`

  UTC date in YYYY-MM-DD format. End of the date range (exclusive); only valid with `starting_date`. Data is typically available with a 1-day lag (varies by query; the error for a too-recent date names the latest available day), so this can be at most today — which is also the default when omitted, resolved once when the first page is served and reused for the rest of the pagination sequence. At most 366 days after `starting_date`.

  format: date

- `"filter[]": optional array of string`

  Filters as `dimension:value`, e.g. `filter[]=rbac_group_id:{id}`. Repeat the param for OR within a dimension and across dimensions for AND. Supported dimensions on this endpoint: `product`, `rbac_group_id`, `share_status`, `skill_name`, `user_id`. Value forms: `product` is one of `chat_cowork_unified`, `chat`, `claude_code`, `cowork`, or `office_agent`; `rbac_group_id` takes the tagged id (`rbac_group_...`, as emitted in responses and by the spend-limits API) or a bare group UUID, and matches users who held the group at any point during each covered UTC day (time-of-usage attribution); `share_status` is one of `organization`, `private`, or `public`; `skill_name` matches case-insensitively; `user_id` takes a tagged user id (`user_...`), as emitted in responses. An unsupported dimension returns 400. At most 100 entries. `chat_cowork_unified` is accepted as a `product` value only where Chat and Cowork unified is available.

  maxItems: 100

- `"group_by[]": optional array of BetaAnalyticsSkillGroupBy`

  Dimensions to break results out by (e.g. `group_by[]=user_id`). Supported on this endpoint: `product`, `rbac_group_id`, `user_id`. Grouped rows carry the requested dimension values as additional fields and paginate like ungrouped responses via `next_page`; an unsupported dimension returns 400. `rbac_group_id` attributes a user to every group they held at any point during each covered UTC day, so grouped rows are not an exclusive partition and can sum above org-level totals. At most 100 entries.

  maxItems: 100

  - `"product"`

  - `"rbac_group_id"`

  - `"user_id"`

- `limit: optional number`

  Number of results per page (1-1000, default 100).

  minimum: 1, maximum: 1000

- `order: optional BetaAnalyticsOrder`

  Sort direction: `asc` or `desc`. Defaults to `asc` for the endpoint's sort column and to `desc` when `order_by` names a metric (a top-N ranking). Applies to `order_by`, or to the endpoint's default sort field when `order_by` is omitted.

  - `"asc"`

  - `"desc"`

- `order_by: optional string`

  Sort field. Supported on this endpoint: `skill_name`, `attributed_list_price`, `distinct_user_count`, `estimated_overage_spend`, `invocation_count`. An unsupported value returns 400. The default is `skill_name`. Sending it, or `order` without `order_by`, returns 400 if the request also has `group_by[]` or a filter on `product`, `rbac_group_id`, or `user_id`.

- `page: optional string`

  Opaque cursor from a previous response's `next_page` field.

- `starting_date: optional string`

  UTC date in YYYY-MM-DD format. Start of a date range (inclusive). Enables rollup mode: one row per entity aggregated over the whole range — addable counters are summed across days, and a distinct count is never summed where summing could double-count (a field's range value is recomputed exactly over the window, approximate with typical error under 2%, null, or — for the creation-event counts, whose per-day values cannot overlap — a per-day sum that is itself exact; each field's own description says which). Use either `date` or `starting_date`, not both. Data is typically available with a 1-day lag (varies by query; the error for a too-recent date names the latest available day) and may be revised by a few percent over the following days. No earlier than 2026-01-01.

  format: date

#### Headers

- `"anthropic-version": optional string`

  The version of the Claude API you want to use.

  Read more about versioning and our version history [here](https://platform.claude.com/docs/en/api/versioning?sdk=http).

#### Returns

- `data: array of BetaAnalyticsSkillActivity`

  - `attributed_list_price: string or null`

    List-price (rate-card) value of the member requests attributed to this skill, as a decimal string in the minor unit of `currency` (cents for USD), from Claude Code, Cowork, and Office Agent request-level attribution — the value of requests that involved the skill, not the skill's incremental cost. Unlike `estimated_overage_spend` this reflects usage value regardless of how it was funded — seat-covered usage counts — but it is undiscounted and does not tie to billed spend or the organization's spend reporting. claude.ai chat usage carries no request-level attribution and contributes nothing: the field is null on `chat` product rows and on `office_agent` product cuts dated before 2026-06-18 (the Office Agent attribution data-start), and on ungrouped rows it covers the Claude Code + Cowork + Office Agent share only (null when no attributable usage exists). Also null under the same conditions as `estimated_overage_spend` (spend reporting not enabled for this organization, `office_agent` product cuts before the 2026-06-18 data-start). "0" means attributable usage existed but none was attributed to this skill. Addable across days: date-range rollup mode returns the window's sum. On `group_by[]` and `filter[]` shapes both amounts can total below the ungrouped value for the same skill over the same date or range: spend attributed to a member–skill pair with no counted usage on that day is excluded from those cuts.

  - `chat_metrics: BetaAnalyticsSkillChatMetrics`

    Claude.ai activity metrics for a single skill on a given day.

    - `distinct_conversation_skill_used_count: number or null`

      Number of distinct conversations in which the skill was used. A skill counts as used only when it is explicitly activated — the model (or the user, via the skill's slash command) invokes it, reading its instructions into context as part of that activation. Skills that are merely installed or listed as available, or whose content reaches the context without an activation (preloaded, hook-injected, or read as a plain file), are not counted. Approximate (typical error <2%) in date-range mode. Null on aggregated rows where a distinct count cannot be computed.

  - `claude_code_metrics: BetaAnalyticsSkillClaudeCodeMetrics`

    Claude Code activity metrics for a single skill on a given day.

    - `distinct_session_skill_used_count: number or null`

      Number of distinct Claude Code sessions in which the skill was used. A skill counts as used only when it is explicitly activated — the model (or the user, via the skill's slash command) invokes it, reading its instructions into context as part of that activation. Skills that are merely installed or listed as available, or whose content reaches the context without an activation (preloaded, hook-injected, or read as a plain file), are not counted. Approximate (typical error <2%) in date-range mode. Null on aggregated rows where a distinct count cannot be computed.

  - `cowork_metrics: BetaAnalyticsSkillCoworkMetrics`

    Cowork activity metrics for a single skill on a given day.

    - `distinct_session_skill_used_count: number or null`

      Number of distinct Cowork sessions in which the skill was used. A skill counts as used only when it is explicitly activated — the model (or the user, via the skill's slash command) invokes it, reading its instructions into context as part of that activation. Skills that are merely installed or listed as available, or whose content reaches the context without an activation (preloaded, hook-injected, or read as a plain file), are not counted. Approximate (typical error <2%) in date-range mode. Null on aggregated rows where a distinct count cannot be computed.

  - `currency: string or null`

    Currency for this row's monetary fields (`estimated_overage_spend` and `attributed_list_price`), as an uppercase ISO-4217 code. Always "USD" when either amount is populated; null whenever both amounts are null.

  - `distinct_user_count: number`

    Number of distinct users who used the skill on the requested day, or, in date-range mode, over the requested window — recomputed as an exact distinct count over the window, never a sum of per-day values. A skill counts as used only when it is explicitly activated — the model (or the user, via the skill's slash command) invokes it, reading its instructions into context as part of that activation. Skills that are merely installed or listed as available, or whose content reaches the context without an activation (preloaded, hook-injected, or read as a plain file), are not counted.

  - `enable_count: number or null`

    Distinct accounts that enabled this skill on the requested day (claude.ai only — the skill analog of plugin `install_count`). The count is org-wide: null when enable reporting is not enabled for this organization, or when the request scopes to `user_id` / `rbac_group_id` / `product` via `group_by[]` or `filter[]` (an org-wide count would be misleading on per-cut rows). A distinct count, not an event count: summing across days double-counts members who enable the skill on more than one day, so it is also null in date-range rollup mode (`starting_date`/`ending_date`).

  - `estimated_overage_spend: string or null`

    Estimated overage spend attributed to this skill, as a decimal string in the minor unit of `currency` (cents for USD; "1250" is $12.50, fractional cents possible) — an allocation of each member's daily post-discount, pre-credit metered overage spend (the same cost basis as the organization's spend reporting and the Cost & Usage API, so per-skill figures are directly comparable; spend with no skill attribution — including any member-day without skill invocations — is not represented, so skill rows sum to at most those totals) across the skills the member used. Overage only: usage covered by included seat allowances bills nothing and allocates $0 here — see `attributed_list_price` for the funding-independent usage-value companion. Claude Code, Cowork, and Office Agent spend use request-level skill attribution; claude.ai chat spend is approximated proportionally to skill-invoking messages. An estimate, not a billing number — and the cost of the requests/messages that involved the skill, not the skill's incremental cost (the same request would still have cost something without the skill active). "0" means no overage spend was attributed; null when spend reporting is not enabled for this organization, on `office_agent` product cuts dated before 2026-06-18 (the Office Agent attribution data-start). Addable across days: date-range rollup mode (`starting_date`/`ending_date`) returns the window's sum. With `group_by[]=user_id` each row carries the user's own attributed spend. On `group_by[]` and `filter[]` shapes both amounts can total below the ungrouped value for the same skill over the same date or range: spend attributed to a member–skill pair with no counted usage on that day is excluded from those cuts.

  - `invocation_count: number or null`

    Total number of times this skill was invoked on the requested day (the skill analog of plugin `invocation_count`). Unlike `distinct_user_count` — which answers '\# of users' — this is the true '# of uses'. A skill counts as used only when it is explicitly activated — the model (or the user, via the skill's slash command) invokes it, reading its instructions into context as part of that activation. Skills that are merely installed or listed as available, or whose content reaches the context without an activation (preloaded, hook-injected, or read as a plain file), are not counted. Null when invocation reporting is not enabled for this organization. Sum across a date range for total uses in the window — date-range rollup mode (`starting_date`/`ending_date`) returns this sum directly.

  - `office_metrics: BetaAnalyticsSkillOfficeMetrics`

    Office Agent activity metrics for a single skill on a given day, broken out by Office product.

    - `excel: BetaAnalyticsSkillOfficeProductMetrics`

      Office Agent activity metrics for a single skill on a given day within one Office product.

      - `distinct_session_skill_used_count: number or null`

        Number of distinct Office Agent sessions in which the skill was used. A skill counts as used only when it is explicitly activated — the model (or the user, via the skill's slash command) invokes it, reading its instructions into context as part of that activation. Skills that are merely installed or listed as available, or whose content reaches the context without an activation (preloaded, hook-injected, or read as a plain file), are not counted. Approximate (typical error <2%) in date-range mode. Null on aggregated rows where a distinct count cannot be computed.

    - `outlook: BetaAnalyticsSkillOfficeProductMetrics`

      Office Agent activity metrics for a single skill on a given day within one Office product.

    - `powerpoint: BetaAnalyticsSkillOfficeProductMetrics`

      Office Agent activity metrics for a single skill on a given day within one Office product.

    - `word: BetaAnalyticsSkillOfficeProductMetrics`

      Office Agent activity metrics for a single skill on a given day within one Office product.

  - `plugin_id: string or null`

    ID of the plugin that the skill came from, as the Plugins API returns it. Null if that isn't known, and for Anthropic's plugins.

  - `share_status: "organization" or "private" or "public" or null`

    Skill share status (claude.ai only): one of `private`, `organization`, or `public`. Null for skills used only in Claude Code or Office (no per-skill share-status concept) and when share-status reporting is not yet available for the organization. Filterable via `filter[]=share_status:{value}`.

    - `"organization"`

    - `"private"`

    - `"public"`

  - `skill_display_name: string or null`

    Human-readable display name for rows whose `skill_name` is an opaque skill id (user/organization skill types and plugin-delivered skills, whose user-defined names usage reports generally withhold). Organization-shared skills and skills delivered by the organization's own plugins (its plugin marketplaces and its library) resolve; plugin skill names are shown without their 'plugin:' prefix. The literal 'unknown' bucket row gets a fixed 'Unknown skill' label. For a member's own skill (private or personal-plugin) it is null, except when the skill's owner used it from Claude Code or Cowork in the requested period: then it shows the name that client reported at the time. Apart from that, the names of members' own skills are not disclosed to analytics-key holders. Also null for Anthropic-provided plugin skills (not resolved), for an organization skill or plugin whose name can no longer be found (for example, one since deleted), when `skill_name` is already a display name, or when display-name resolution is not enabled for this organization.

  - `skill_name: string`

    Name of the skill

  - `chat_cowork_unified_metrics: optional BetaAnalyticsSkillChatCoworkUnifiedMetrics or null`

    Skill use recorded while members had Chat and Cowork unified (Cowork's features inside claude.ai chat) turned on, split into chat conversations and Cowork sessions. A count is null in date-range mode where it cannot be computed. Omitted from the response where Chat and Cowork unified is not available.

    - `chat: BetaAnalyticsSkillChatCoworkUnifiedChatMetrics`

      A skill's use in chat conversations recorded while members had
      Chat and Cowork unified turned on.

      - `distinct_conversation_skill_used_count: number or null`

        Same measure as `chat_metrics.distinct_conversation_skill_used_count`, for activity recorded while members had Chat and Cowork unified turned on. Approximate (typical error <2%) in date-range mode. Null on aggregated rows where a distinct count cannot be computed.

    - `sessions: BetaAnalyticsSkillChatCoworkUnifiedSessionsMetrics`

      A skill's use in Cowork sessions recorded while members had Chat
      and Cowork unified turned on.

      - `distinct_session_skill_used_count: number or null`

        Same measure as `cowork_metrics.distinct_session_skill_used_count`, for activity recorded while members had Chat and Cowork unified turned on. Approximate (typical error <2%) in date-range mode. Null on aggregated rows where a distinct count cannot be computed.

  - `product: optional string or null`

    Product that produced this row's activity: one of `chat`, `claude_code`, `cowork`, `office_agent`, or `chat_cowork_unified` (Chat and Cowork unified). These are the canonical Cost & Usage product names; an `office_agent` row's per-surface breakdown is in its `office_metrics`. On `/plugins` only `cowork`, `claude_code` and `chat_cowork_unified` occur (the only surfaces with plugin attribution); on `/artifacts` only `chat`, `claude_code`, `cowork` and `chat_cowork_unified` occur (the surfaces that create artifacts); `/apps/chat/projects` does not support the product dimension (a `product` entry in `group_by[]` or `filter[]` there is rejected). Present only when the request grouped by `product`.

  - `rbac_group_id: optional string or null`

    Tagged RBAC group identifier (`rbac_group_...`), matching the spend-limits API spelling. Present only when the request grouped by `rbac_group_id`.

  - `rbac_group_name: optional string or null`

    Resolved RBAC group display name, alongside `rbac_group_id` when name resolution is available. Null if the group has been deleted or its name could not be resolved; `rbac_group_id` remains the stable key.

  - `user_id: optional string or null`

    Tagged user identifier (e.g. `user_...`). Present only when the request grouped by `user_id`.

- `next_page: string or null`

  Opaque cursor for the next page, or null if no more results

#### Example

```bash
curl https://api.anthropic.com/v1/organizations/analytics/skills \
    -H 'anthropic-version: 2026-10-21' \
    -H "Authorization: Bearer $ANTHROPIC_API_KEY"
```

##### Response (200)

```json
{
  "data": [
    {
      "attributed_list_price": "attributed_list_price",
      "chat_metrics": {
        "distinct_conversation_skill_used_count": 0
      },
      "claude_code_metrics": {
        "distinct_session_skill_used_count": 0
      },
      "cowork_metrics": {
        "distinct_session_skill_used_count": 0
      },
      "currency": "currency",
      "distinct_user_count": 0,
      "enable_count": 0,
      "estimated_overage_spend": "estimated_overage_spend",
      "invocation_count": 0,
      "office_metrics": {
        "excel": {
          "distinct_session_skill_used_count": 0
        },
        "outlook": {
          "distinct_session_skill_used_count": 0
        },
        "powerpoint": {
          "distinct_session_skill_used_count": 0
        },
        "word": {
          "distinct_session_skill_used_count": 0
        }
      },
      "plugin_id": "plugin_id",
      "share_status": "organization",
      "skill_display_name": "skill_display_name",
      "skill_name": "skill_name",
      "chat_cowork_unified_metrics": {
        "chat": {
          "distinct_conversation_skill_used_count": 0
        },
        "sessions": {
          "distinct_session_skill_used_count": 0
        }
      },
      "product": "product",
      "rbac_group_id": "rbac_group_id",
      "rbac_group_name": "rbac_group_name",
      "user_id": "user_id"
    }
  ],
  "next_page": "next_page"
}
```

## Beta › Organization › Analytics › Artifacts

### Get Artifact Activity

**GET** `/v1/organizations/analytics/artifacts`

Get artifact-creation activity for a given day, broken out by MIME type.

Returns the full (`artifact_type`, `is_shared`) cube for the organization;
`next_page` is null except for grouped queries, which paginate. The cube
can be broken out per product, per member, or per RBAC group via
`group_by[]`, and scoped via `filter[]`. Requires an API key with the
`read:analytics` scope.

#### Query parameters

- `date: string`

  UTC date in YYYY-MM-DD format. The day to get artifact activity for. Data is typically available with a 1-day lag (varies by query; the error for a too-recent date names the latest available day) and may be revised by a few percent over the following days. No earlier than 2026-01-01.

  format: date

- `"filter[]": optional array of string`

  Filters as `dimension:value`, e.g. `filter[]=rbac_group_id:{id}`. Repeat the param for OR within a dimension and across dimensions for AND. Supported dimensions on this endpoint: `artifact_type`, `is_shared`, `product`, `rbac_group_id`, `user_id`. Value forms: `artifact_type` is a canonical artifact MIME type (e.g. `text/markdown`) or `other`; `is_shared` is `true` or `false`; `product` is `chat_cowork_unified`, `chat`, `claude_code`, or `cowork` (the surfaces that create artifacts); `rbac_group_id` takes the tagged id (`rbac_group_...`, as emitted in responses and by the spend-limits API) or a bare group UUID, and matches users who held the group at any point during each covered UTC day (time-of-usage attribution); `user_id` takes a tagged user id (`user_...`), as emitted in responses. An unsupported dimension returns 400. At most 100 entries. `chat_cowork_unified` is accepted as a `product` value only where Chat and Cowork unified is available.

  maxItems: 100

- `"group_by[]": optional array of BetaAnalyticsArtifactGroupBy`

  Dimensions to break results out by: `product`, `user_id` and/or `rbac_group_id`. The ungrouped artifact-type cube is finite and returned in full; grouped queries multiply the cube and paginate via `next_page`. `product` takes the values `chat_cowork_unified`, `chat`, `claude_code`, or `cowork` (the surfaces that create artifacts). `rbac_group_id` attributes a user to every group they held at any point during the requested UTC day, so grouped rows are not an exclusive partition. At most 100 entries.

  maxItems: 100

  - `"product"`

  - `"rbac_group_id"`

  - `"user_id"`

- `limit: optional number`

  Maximum rows to return (1-1000, default 100). The ungrouped artifact-type cube is finite and returned in full; `limit` is the page size only when `group_by[]` multiplies the cube.

  minimum: 1, maximum: 1000

- `page: optional string`

  Opaque cursor from a previous response's `next_page` field. Only valid with `group_by[]` — the ungrouped cube is never paginated.

#### Headers

- `"anthropic-version": optional string`

  The version of the Claude API you want to use.

  Read more about versioning and our version history [here](https://platform.claude.com/docs/en/api/versioning?sdk=http).

#### Returns

- `data: array of BetaAnalyticsArtifactActivity`

  - `artifact_type: string`

    Canonical artifact MIME type (e.g. `text/markdown`, `application/vnd.ant.react`, `image/svg+xml`), or `other`. Claude Code and Cowork artifacts report as `text/html`.

  - `artifacts_created_count: number`

    Number of artifacts created in this bucket on the requested day

  - `distinct_user_count: number`

    Number of distinct users who created artifacts in this bucket on the requested day

  - `is_shared: boolean`

    Whether the artifacts in this bucket have ever been shared (a Claude Code / Cowork artifact is shared once anyone beyond its creator may open it: named members, the whole organization, or anyone with the link).

  - `published_artifacts_created_count: number`

    Number of those artifacts that have been published (for Claude Code / Cowork artifacts: open to anyone with the link); never exceeds `artifacts_created_count`

  - `product: optional string or null`

    Product that produced this row's activity: one of `chat`, `claude_code`, `cowork`, `office_agent`, or `chat_cowork_unified` (Chat and Cowork unified). These are the canonical Cost & Usage product names; an `office_agent` row's per-surface breakdown is in its `office_metrics`. On `/plugins` only `cowork`, `claude_code` and `chat_cowork_unified` occur (the only surfaces with plugin attribution); on `/artifacts` only `chat`, `claude_code`, `cowork` and `chat_cowork_unified` occur (the surfaces that create artifacts); `/apps/chat/projects` does not support the product dimension (a `product` entry in `group_by[]` or `filter[]` there is rejected). Present only when the request grouped by `product`.

  - `rbac_group_id: optional string or null`

    Tagged RBAC group identifier (`rbac_group_...`), matching the spend-limits API spelling. Present only when the request grouped by `rbac_group_id`.

  - `rbac_group_name: optional string or null`

    Resolved RBAC group display name, alongside `rbac_group_id` when name resolution is available. Null if the group has been deleted or its name could not be resolved; `rbac_group_id` remains the stable key.

  - `user_id: optional string or null`

    Tagged user identifier (e.g. `user_...`). Present only when the request grouped by `user_id`.

- `next_page: string or null`

  Cursor for the next page of a grouped query; always null for the ungrouped artifact-type cube, which is returned in full.

#### Example

```bash
curl -G https://api.anthropic.com/v1/organizations/analytics/artifacts \
    -H 'anthropic-version: 2026-10-21' \
    -H "Authorization: Bearer $ANTHROPIC_API_KEY" \
    -d 'date=2026-09-01'
```

##### Response (200)

```json
{
  "data": [
    {
      "artifact_type": "artifact_type",
      "artifacts_created_count": 0,
      "distinct_user_count": 0,
      "is_shared": true,
      "published_artifacts_created_count": 0,
      "product": "product",
      "rbac_group_id": "rbac_group_id",
      "rbac_group_name": "rbac_group_name",
      "user_id": "user_id"
    }
  ],
  "next_page": "next_page"
}
```

## Beta › Organization › Analytics › Usage

### Get Token Usage By Dimension

**GET** `/v1/organizations/analytics/usage`

Get token usage across a date range, broken out by dimension.

Returns one row per combination of the requested `group_by[]`
dimensions (and time bucket, when `time_bucket_width` is set) that has
usage in the range, ranked by the `order_by` metric or ordered by time
bucket; every combination is returned across pages. With no `group_by[]`
and no `time_bucket_width`, a single row aggregates the whole range.
Includes all usage, whether or not it is attributable to a seat user.
Requires an API key with the `read:analytics` scope, or an Admin API key.
This endpoint is in beta and is not available to organizations with HIPAA
readiness enabled: their API requests return a 400 error. A parent
organization's report across its child organizations leaves out the child
organizations that have HIPAA readiness enabled. If the parent has child
organizations and all of them have HIPAA readiness enabled, the request
returns a 400 error.

#### Query parameters

- `starting_at: string`

  Start of range, inclusive. RFC 3339 tz-aware. Must be no earlier than 2026-01-01T00:00:00Z and, on the first page, on a UTC day no more than 456 days before the current UTC day.

  format: date-time

- `"actor_ids[]": optional array of string`

  Filter to usage attributed to specific identities, by tagged ID: a `user_...`, `svac_...` (service account), or `apikey_...` ID. An `apikey_` entry matches only usage attributed to the key itself, not usage on that key attributed to a user or service account (use `api_key_ids[]` for every request a key authenticated). Federated identities have no tagged ID; select them with `actor_types[]`. Use `group_by[]=actor` to break out per-identity values.

  maxItems: 100

- `"actor_types[]": optional array of BetaAnalyticsActorType`

  Filter to usage attributed to specific kinds of identity. Use `group_by[]=actor_type` to break out per-kind values.

  maxItems: 100

  - `"api_actor"`

  - `"federated_actor"`

  - `"service_account_actor"`

  - `"user_actor"`

- `"agent_ids[]": optional array of string`

  Filter to usage incurred by sessions of specific Claude Managed Agents agents. Use `group_by[]=agent_id` to break out per-agent values.

  maxItems: 100

- `"api_key_ids[]": optional array of string`

  Filter to usage authenticated by specific API keys, by tagged API key ID (`apikey_...`), whichever identity the usage is attributed to. Include an empty entry (`api_key_ids[]=`) to also match usage that no API key authenticated. Use `group_by[]=api_key_id` to break out per-key values; usage without a key has a null `api_key_id`.

  maxItems: 100

- `"claude_project_ids[]": optional array of string`

  Filter to usage in specific claude.ai Projects, by Project ID (for example `claude_proj_...` or `chan_...`), matched exactly. Usage outside a Project never matches. Use `group_by[]=claude_project_id` to break out per-Project values.

  maxItems: 100

- `"claude_tag_categories[]": optional array of BetaAnalyticsClaudeTagCategory`

  Filter to Claude Tag (Claude in Slack) usage in specific spend categories. Usage with no category never matches. Use `group_by[]=claude_tag_category` to break out per-category values.

  maxItems: 100

  - `"dm"`

  - `"engaged"`

  - `"monitoring"`

  - `"proactive"`

  - `"scheduled"`

- `"claude_tag_user_ids[]": optional array of string`

  Filter to Claude Tag (Claude in Slack) usage attributed to specific Slack users, by Slack user ID (for example `U0123ABCDEF`), not claude.ai user ID. Usage that is not Claude Tag, and Claude Tag usage not attributed to a single user, never matches. Use `group_by[]=claude_tag_user_id` to break out per-user values.

  maxItems: 100

- `"context_windows[]": optional array of BetaAnalyticsContextWindow`

  Filter to specific context-window pricing tiers. Use `group_by[]=context_window` to break out per-tier values.

  maxItems: 100

  - `"0-200k"`

  - `"200k-1M"`

- `"deployment_ids[]": optional array of string`

  Filter to usage incurred by Claude Managed Agents sessions that specific deployments started. Use `group_by[]=deployment_id` to break out per-deployment values.

  maxItems: 100

- `ending_at: optional string`

  End of range, exclusive. Required when `time_bucket_width` is set. Without `time_bucket_width`, defaults to the earlier of now and `starting_at` + 31 days. The range may span at most 31 days. With `claude_project_id` or a tag in `group_by[]`, the limit can be lower and `ending_at` can be required: see the `claude_project_id` row field and `group_by[]`. A `starting_at` or `ending_at` in the last second of a minute, such as 23:59:59, counts as the start of the next minute.

  format: date-time

- `"environment_ids[]": optional array of string`

  Filter to usage incurred by Claude Managed Agents sessions that ran in specific environments. Use `group_by[]=environment_id` to break out per-environment values.

  maxItems: 100

- `exclude_deleted_users: optional boolean`

  If true, omit rows whose `actor` is a `user_actor` with `deleted: true`. Requires `group_by[]=actor`. Rows for other actor types, and rows whose `actor` is null, are always kept. A page may contain fewer than `limit` rows; use `has_more` and `next_page` to paginate as usual.

  default: false

- `"group_by[]": optional array of BetaAnalyticsUsageGroupBy or string`

  Dimensions to break usage out by (at most 5): one row per combination of their values with usage in the range (and per time bucket, when `time_bucket_width` is set), every combination returned across pages rather than a capped top set. When omitted, a single row aggregates the whole range. Also takes up to 5 claude.ai Project tags, as `tags.claude_project[<key>]`, such as `tags.claude_project[cost_code]`; these don't count toward the 5 dimensions. `tags.claude_apps[<key>]` tags work the same way, and the two kinds share the limit of 5. A `tags.claude_apps[<key>]` tag shows the chat or session's value for usage with no `claude_project_id`, and otherwise the Project's value. If the Project has no value for the key, it's null. A value set on a chat or session while it's in that Project may or may not count. With `time_bucket_width` "1h" or "1m", `group_by[]` takes only 1 tag. Grouping by a tag has the date-range limits given on the `claude_project_id` row field, and cannot be combined with `group_by[]=rbac_group_id` or the `rbac_group_ids[]` filter. For those date-range limits, one `tags.claude_apps[<key>]` key counts as grouping by Project. Beside `claude_project_id`, it needs daily buckets or none. Beside a Project tag or another `tags.claude_apps[<key>]` key, it counts as another dimension for those limits, though not toward the 5 dimensions. For a parent organization's API key, or where the organization can't use these tags, a request that groups by one gets a 400.

  maxItems: 100

  - `BetaAnalyticsUsageGroupBy = "actor" or "actor_type" or "agent_id" or 18 more`

    - `"actor"`

    - `"actor_type"`

    - `"agent_id"`

    - `"api_key_id"`

    - `"claude_project_id"`

    - `"claude_tag_category"`

    - `"claude_tag_user_id"`

    - `"context_window"`

    - `"deployment_id"`

    - `"environment_id"`

    - `"inference_geo"`

    - `"model"`

    - `"organization_id"`

    - `"product"`

    - `"rbac_group_id"`

    - `"service_tier"`

    - `"session_id"`

    - `"slack_channel_id"`

    - `"speed"`

    - `"user_profile_id"`

    - `"workspace_id"`

  - `string`

- `"inference_geos[]": optional array of BetaAnalyticsInferenceGeoFilter`

  Filter to specific inference regions. `not_available` matches rows where the region is unset. Use `group_by[]=inference_geo` to break out per-region values.

  maxItems: 100

  - `"global"`

  - `"not_available"`

  - `"us"`

- `limit: optional number`

  Number of rows per page (1-1000, default 20). `cost_type`/`token_type` fan-out rows (cost endpoint only) do not count toward this limit, so `data` can exceed it.

  default: 20, minimum: 1, maximum: 1000

- `"models[]": optional array of string`

  Models to include. Defaults to all models. Use `group_by[]=model` to break out per-model values.

  maxItems: 100

- `order: optional BetaAnalyticsUsageCostSortOrder`

  Sort direction of the `order_by` metric, or of the time buckets when `order_by` is `time` and `time_bucket_width` is set. Defaults to `desc`.

  - `"asc"`

  - `"desc"`

- `order_by: optional BetaAnalyticsUsageOrderBy`

  Row order. A metric ranks rows by that metric in the `order` direction. `time` orders rows by time bucket in the `order` direction (newest first by default) and, within a bucket, by `total_tokens`, highest first. `time` takes effect only with `time_bucket_width`; without it, `time` is the same as `total_tokens`. Defaults to `total_tokens`.

  - `"output_tokens"`

  - `"requests"`

  - `"time"`

  - `"total_tokens"`

  - `"uncached_input_tokens"`

- `"organization_ids[]": optional array of string`

  Filter a parent organization's report to specific child organizations, by organization UUID or `org_` ID; an ID that is not one of its child organizations matches nothing. The report leaves out child organizations with HIPAA readiness enabled, and naming one returns a 400 error. Requires an API key created at the parent organization level. Use `group_by[]=organization_id` to break out per-organization values.

  maxItems: 100

- `page: optional string`

  Opaque cursor from a previous response's `next_page` field.

- `"products[]": optional array of BetaAnalyticsUsageCostProductFilter`

  Product surfaces to include. Defaults to all products.

  maxItems: 100

  - `"chat"`

  - `"chat_cowork_unified"`

  - `"claude_code"`

  - `"claude_console"`

  - `"claude_design"`

  - `"claude_in_chrome"`

  - `"claude_meetings"`

  - `"claude_tag"`

  - `"cowork"`

  - `"managed_agents_api"`

  - `"message_batches_api"`

  - `"messages_api"`

  - `"office_agent"`

  - `"science"`

- `"rbac_group_ids[]": optional array of string`

  Filter to usage attributed to specific RBAC groups. Accepts tagged RBAC group IDs (`rbac_group_...`) or bare group UUIDs. A row matches when the user belonged to any of the listed groups on the (UTC) day the usage occurred; usage with no group attribution never matches.

  maxItems: 100

- `"service_tiers[]": optional array of BetaAnalyticsServiceTier`

  Filter to specific service tiers. Use `group_by[]=service_tier` to break out per-tier values.

  maxItems: 100

  - `"batch"`

  - `"flex"`

  - `"flex_discount"`

  - `"priority"`

  - `"priority_on_demand"`

  - `"standard"`

- `"session_ids[]": optional array of string`

  Filter to usage incurred by specific Claude Managed Agents sessions, by tagged session ID (`sesn_...`). Use `group_by[]=session_id` to break out per-session values.

  maxItems: 100

- `"slack_channel_ids[]": optional array of string`

  Filter to usage originating from specific Slack channels. Use `group_by[]=slack_channel_id` to break out per-channel values.

  maxItems: 100

- `"speeds[]": optional array of BetaAnalyticsSpeed`

  Filter to fast or standard inference mode. Use `group_by[]=speed` to break out per-mode values.

  maxItems: 100

  - `"fast"`

  - `"standard"`

- `tags: optional object`

  Filters by tag value. `tags[claude_project][cost_code][]=CC4410` matches the tags of the claude.ai Project the usage ran in. `tags[claude_apps][cost_code][]=CC4410` matches the value that `tags.claude_apps[cost_code]` shows in `group_by[]`. Values for one key combine with OR, and different keys combine with AND. An empty value matches usage with no value for that key. A request may hold at most 20 values across all keys. A filter's keys and values are part of the URL, so they can appear in request logs. For a parent organization's API key, or where the organization can't use these tags, a request with this filter gets a 400.

  - `claude_apps: optional map[array of string]`

  - `claude_project: optional map[array of string]`

- `time_bucket_width: optional BetaAnalyticsTimeBucketWidth`

  Time-bucket granularity. When set, rows are returned per time bucket (one per bucket and dimension combination with usage) and each row's `starting_at` and `ending_at` are that bucket's bounds; the time bucket counts toward `limit`. `ending_at` is required when `time_bucket_width` is set, and with `time_bucket_width="1m"` the range may span at most 24 hours, or 6 hours when `group_by[]` has `claude_project_id` or a tag. When omitted, each row aggregates the requested range with `starting_at` and `ending_at` each rounded down to the hour.

  - `"1d"`

  - `"1h"`

  - `"1m"`

- `"user_profile_ids[]": optional array of string`

  Filter to usage attributed to specific user profiles, by tagged user profile ID (`uprof_...`). Use `group_by[]=user_profile_id` to break out per-profile values.

  maxItems: 100

- `"workspace_ids[]": optional array of string`

  Filter to usage in specific workspaces, by tagged workspace ID (`wrkspc_...`). Use `group_by[]=workspace_id` to break out per-workspace values.

  maxItems: 100

#### Headers

- `"anthropic-version": optional string`

  The version of the Claude API you want to use.

  Read more about versioning and our version history [here](https://platform.claude.com/docs/en/api/versioning?sdk=http).

- `"anthropic-beta": array of AnthropicBeta`

  This endpoint is in beta: requests must send `analytics-usage-cost-2026-08-24` in this header.

  - `string`

  - `"computer-use-2024-10-22"`

  - `"computer-use-2025-01-24"`

  - `"output-128k-2025-02-19"`

  - `"mcp-client-2025-04-04"`

  - `"mcp-client-2025-11-20"`

  - `"dev-full-thinking-2025-05-14"`

  - `"interleaved-thinking-2025-05-14"`

  - `"code-execution-2025-05-22"`

  - `"context-1m-2025-08-07"`

  - `"context-management-2025-06-27"`

  - `"model-context-window-exceeded-2025-08-26"`

  - `"fast-mode-2026-02-01"`

  - `"output-300k-2026-03-24"`

  - `"user-profiles-2026-03-24"`

  - `"user-profiles-2026-08-18"`

  - `"user-profiles-2026-09-04"`

  - `"advisor-tool-2026-03-01"`

  - `"managed-agents-2026-04-01"`

  - `"dreaming-2026-04-21"`

  - `"thinking-token-count-2026-05-13"`

  - `"server-side-fallback-2026-06-01"`

  - `"server-side-fallback-2026-07-01"`

  - `"fallback-credit-2026-06-01"`

  - `"fallback-credit-2026-07-01"`

  - `"agent-memory-2026-07-22"`

  - `"mid-conversation-tool-changes-2026-07-01"`

  - `"compact-2026-01-12"`

  - `"computer-use-2025-11-24"`

  - `"mcp-tunnels-2026-06-22"`

  - `"structured-outputs-2025-11-13"`

  - `"task-budgets-2026-03-13"`

  - `"thinking-display-updates-2026-08-18"`

  - `"mid-conversation-output-config-2026-07-01"`

  - `"thinking-binding-controls-2026-08-01"`

  - `"mid-conversation-system-clear-at-2026-08-21"`

  - `"compact-2026-09-04"`

  - `"inline-tools-2026-09-15"`

  - `"mcp-client-2026-09-15"`

  - `"ce-plugins-2026-09-01"`

  - `"spend-limit-reads-2026-09-26"`

  - `"telemetry-destinations-2026-08-11"`

  - `"webhooks-2026-10-07"`

  - `"admin-user-sign-out-2026-10-08"`

  - `"message-threads-2026-08-12"`

  - `"analytics-usage-cost-2026-08-24"`

  - `"experimental-claude-tag-2026-10-21"`

  - `"admin-ip-allowlist-2026-10-22"`

  - `"ce-claude-code-managed-settings-2026-10-06"`

  - `"ce-connectors-2026-09-16"`

  - `"ce-project-tags-2026-10-09"`

  - `"efs-2026-10-01"`

  - `"google-managed-data-controls-2026-09-01"`

  - `"mcp-client-2026-11-21"`

  - `"platform-efs-attestation-2026-11-05"`

  - `"resumption-2026-10-08"`

  - `"thinking-display-titles-2026-12-01"`

  - `"user-profiles-billing-2026-10-01"`

#### Returns

- `data: array of BetaAnalyticsUsageItem`

  Rows for this page, in the order set by `order_by` and `order`: one per combination of the `group_by[]` dimensions (and per time bucket, when `time_bucket_width` is set) with usage or cost in the range, or a single row when neither is set. Rows split out by `cost_type` or `token_type` (cost endpoint only) stay adjacent and are ranked as one unit.

  - `ending_at: string`

    End of the period this row covers (exclusive), as an RFC 3339 UTC timestamp: the end of the row's time bucket when a time-bucket width is set; otherwise the requested `ending_at` (or, when omitted, the earlier of now and `starting_at` plus 31 days) rounded down to the hour, because without a time bucket the report covers whole hours.

    format: date-time

  - `group: BetaAnalyticsUsageGroup`

    The dimension values this row's usage is broken out by.

    - `actor: BetaAnalyticsActor or null`

      The identity the usage is attributed to: the user if one is attributed, else the service account, else the federated (cloud-platform) identity, else the API key. Populated only when `actor` is in `group_by[]`; null for usage with no attributable identity, and for users' and federated identities' usage when the reader is a member who can see only some workspaces. Distinct identities the server cannot render also read null, each as its own row.

      - `BetaAnalyticsReportUserActor object`

        - `type: "user_actor"`

          Actor type. Always `"user_actor"`.

        - `deleted: boolean`

          True when the account has been deleted, or when the user is no longer a member of the organization or its associated organizations (for example, their membership was removed or they were deprovisioned via your identity provider). `email_address` and `name` follow the rules described on those fields. The `user_id` is still populated for reconciliation.

        - `email_address: string or null`

          The user's current email address, including for most users who are no longer members of the organization. Null when the account has been deleted and for system-minted service accounts. Can also be withheld (null) for a user who is no longer a member.

        - `name: string or null`

          The user's current full name. `"Deleted User"` when the account has been deleted, or when the user is no longer a member and the organization hides removed users' names. Otherwise null when the user has not set one, or when `email_address` is withheld.

        - `user_id: string`

          Tagged user ID.

      - `BetaAnalyticsServiceAccountActor object`

        - `type: "service_account_actor"`

        - `service_account_id: string`

          Tagged service account ID.

      - `BetaAnalyticsFederatedActor object`

        - `type: "federated_actor"`

        - `provider: BetaAnalyticsFederatedActorProvider`

          The trusted provider that asserted the caller's identity.

          - `BetaAnalyticsFederatedActorAWSProvider object`

            - `type: "aws"`

            - `account_id: string`

              The AWS account the organization is bound to.

            - `signed_principal: string`

              The AWS-signed ARN of the IAM principal that made the requests.

          - `BetaAnalyticsFederatedActorAzureProvider object`

            - `type: "azure"`

            - `subscription_id: string`

              The Azure subscription the organization is bound to.

          - `BetaAnalyticsFederatedActorGCPProvider object`

            - `type: "gcp"`

            - `project_number: string`

              The Google Cloud project the organization is bound to.

          - `BetaAnalyticsFederatedActorOIDCProvider object`

            - `type: "oidc"`

            - `issuer: string or null`

              The federation issuer's URL.

        - `subject: string or null`

          The provider's identifier for the caller: on `aws`, the IAM principal ARN (one role is one actor across its sessions); on `gcp`, the caller's IAM principal identifier as Google Cloud reports it, such as `serviceAccount:<email>`, `user:<email>`, or a `principal://...` URI.

      - `BetaAnalyticsAPIActor object`

        - `type: "api_actor"`

        - `api_key_id: string`

          Tagged API key ID.

    - `actor_type: BetaAnalyticsActorType or null`

      Kind of identity the usage is attributed to; matches `actor.type` when `actor` is set. Populated only when `actor_type` is in `group_by[]`.

      - `"api_actor"`

      - `"federated_actor"`

      - `"service_account_actor"`

      - `"user_actor"`

    - `agent_id: string or null`

      Claude Managed Agents agent whose session incurred the usage. Populated only when `agent_id` is in `group_by[]`; null for usage outside a managed session.

    - `api_key_id: string or null`

      API key that authenticated the requests, as a tagged API key ID, whichever identity `actor` resolves to. Populated only when `api_key_id` is in `group_by[]`; null for usage not authenticated by an API key.

    - `claude_project_id: string or null`

      claude.ai Project the usage ran in, as its Project ID (for example `claude_proj_...` or `chan_...`), never the Project name. Claude Enterprise organizations only: where the organization can't use this dimension, a request that groups or filters by it gets a 400. Null unless `claude_project_id` is in `group_by[]`; also null for usage outside a Project, for products that do not record a Project, for most usage from before Project IDs were captured, and for some usage that had no Project assigned when it ran. Grouping by it cannot be combined with `group_by[]=rbac_group_id` or the `rbac_group_ids[]` filter. Grouped only by it, by Project tags, or by both (on `/cost`, `cost_type` and `token_type` don't count as other dimensions), the date range may span at most 3 days with `time_bucket_width` "1h" and at most 6 hours with "1m"; a parent organization's API key can group by it only with daily buckets or none, and can't group by a Project tag. Grouping by it or a Project tag with any other dimension needs daily buckets or none, an `ending_at`, and a date range of at most 3 days; a parent organization's API key can't group that way.

    - `claude_tag_category: BetaAnalyticsClaudeTagCategory or null`

      Claude Tag (Claude in Slack) spend category: `engaged` (a person addressed Claude in a channel or thread), `proactive` (Claude responded without being addressed), `scheduled` (a scheduled routine ran), `monitoring` (Claude watching a channel it was asked to monitor), or `dm` (direct messages with Claude). Populated only when `claude_tag_category` is in `group_by[]`; null for usage that is not Claude Tag. New categories may be added over time.

      - `"dm"`

      - `"engaged"`

      - `"monitoring"`

      - `"proactive"`

      - `"scheduled"`

    - `claude_tag_user_id: string or null`

      Slack user ID (for example `U0123ABCDEF`) of the member the Claude Tag (Claude in Slack) usage is attributed to, not a claude.ai user ID. Populated only when `claude_tag_user_id` is in `group_by[]`; null for usage that is not Claude Tag and for Claude Tag usage that is not attributed to a single user (for example `monitoring`, and `proactive` usage Claude initiated), so per-user rows can sum to less than the Claude Tag total. Cannot be combined with `group_by[]=rbac_group_id` or the `rbac_group_ids[]` filter.

    - `context_window: BetaAnalyticsContextWindow or null`

      Context-window pricing tier of the usage or cost. Null unless `context_window` is in `group_by[]`; it can also be null on grouped rows with no context-window tier, such as code execution.

      - `"0-200k"`

      - `"200k-1M"`

    - `deployment_id: string or null`

      Deployment that started the Claude Managed Agents session. Populated only when `deployment_id` is in `group_by[]`; null for usage outside a managed session and for sessions no deployment started.

    - `environment_id: string or null`

      Claude Managed Agents environment the session ran in. Populated only when `environment_id` is in `group_by[]`; null for usage outside a managed session.

    - `inference_geo: BetaAnalyticsUsageCostInferenceGeo or null`

      Inference region of the usage or cost. Null unless `inference_geo` is in `group_by[]`; it can also be null on grouped rows where the region is not set (the rows that `inference_geos[]=not_available` matches).

      - `"global"`

      - `"us"`

    - `model: string or null`

      Model that produced the usage or cost, as a model name in the form the `models[]` filter accepts (for example, `claude-opus-5-5`). Null unless `model` is in `group_by[]`; it can also be null on grouped rows whose usage or cost is not attributed to a specific model, such as code execution or some flat fees.

    - `organization_id: string or null`

      UUID of the child organization the usage belongs to, on a parent organization's report across its children. Null unless `organization_id` is in `group_by[]`.

    - `product: string or null`

      Product surface that produced the usage or cost. Null unless product is in `group_by[]`; it can also be null on grouped rows whose usage cannot be attributed to a known surface. Values include `chat`, `claude_code`, `cowork`, `office_agent`, `claude_in_chrome`, `claude_design`, `claude_tag`, `chat_cowork_unified`, `claude_meetings`, and `science`. `claude_tag` is Claude Tag, the Claude product in Slack. `chat_cowork_unified` is Chat and Cowork unified, Cowork's features inside claude.ai chat: chat and Cowork usage by a member who has it turned on is reported under this value instead of `chat` or `cowork`. It is accepted as a filter only where Chat and Cowork unified is available. `claude_meetings` is work that Claude Meetings runs for the organization rather than for a user account. Some of that work is reported under `claude_code` instead, including work from before the organization's reports began to show `claude_meetings`. Other Claude Meetings usage, such as Claude using a member's connectors in a meeting, is reported as a member's own usage and not under `claude_meetings`. `science` is Claude Science. Use of the Claude Science plugin in chat and Cowork can be reported under `chat`, `cowork`, or `chat_cowork_unified` instead. `cc_security_autopatch` is work that Claude Security runs for the organization. Some unattributed usage is reported as "other".

    - `rbac_group_id: string or null`

      RBAC group (team) the usage is attributed to, in the public tagged `rbac_group_...` spelling — the same spelling the activity resources use for this key, so the same team has one id across resources and it round-trips as an `rbac_group_ids[]` filter value. Populated only when `rbac_group_id` is in `group_by[]`. Any-membership semantics: a user in several groups contributes their full usage to each of those groups' rows, so the named-group rows overlap and their sum can exceed the org total. A null value is the single unassigned row: users in no group on that (UTC) day. For the true org total, run the same query without `group_by[]`.

    - `service_tier: BetaAnalyticsServiceTier or null`

      Service tier the usage was served at. Populated only when `service_tier` is in `group_by[]`; null for usage with no service tier (for example, code execution).

      - `"batch"`

      - `"flex"`

      - `"flex_discount"`

      - `"priority"`

      - `"priority_on_demand"`

      - `"standard"`

    - `session_id: string or null`

      Claude Managed Agents session that incurred the usage. Populated only when `session_id` is in `group_by[]`; null for usage outside a managed session.

    - `slack_channel_id: string or null`

      Slack channel the usage originated from. Populated only when `slack_channel_id` is in `group_by[]`; null for usage outside Slack, for some Claude Tag usage that has no channel recorded, and for usage recorded before channel attribution was enabled.

    - `speed: BetaAnalyticsSpeed or null`

      Inference speed mode of the usage or cost: `fast` or `standard`. Null unless `speed` is in `group_by[]`.

      - `"fast"`

      - `"standard"`

    - `tags: map[map[string]] or null`

      The row's value for each tag in `group_by[]`, under its namespace, as in `{"claude_project": {"cost_code": "CC4410"}}`. A value is null for usage with no value for that key. Keys match ignoring case, so a row's key can differ in case from the key you sent. Under `claude_apps`, a value that isn't one of the key's values shows as `anthropic:unknown:<id>`, where `<id>` is the value's ID, or as `anthropic:unknown` if it has no ID. You can filter on these labels. Null unless a tag is in `group_by[]`.

    - `user_profile_id: string or null`

      User profile the usage was attributed to, as a tagged `uprof_` ID. Populated only when `user_profile_id` is in `group_by[]`; null for usage that named no profile.

    - `workspace_id: string or null`

      Workspace the usage occurred in, as a tagged workspace ID, including a Claude Platform organization's default workspace. Populated only when `workspace_id` is in `group_by[]`; null for usage in a Claude Enterprise organization's default workspace, which is its only workspace.

  - `starting_at: string`

    Start of the period this row covers (inclusive), as an RFC 3339 UTC timestamp: the start of the row's time bucket when a time-bucket width is set, otherwise the requested `starting_at` rounded down to the hour.

    format: date-time

  - `usage: BetaAnalyticsUsageMetrics`

    Token usage for this row.

    - `cache_creation: BetaCacheCreation`

      The number of input tokens for cache creation.

      - `ephemeral_1h_input_tokens: number`

        The number of input tokens used to create the 1 hour cache entry.

        default: 0, minimum: 0

      - `ephemeral_5m_input_tokens: number`

        The number of input tokens used to create the 5 minute cache entry.

        default: 0, minimum: 0

    - `cache_read_input_tokens: number`

      The number of input tokens read from the cache.

    - `output_tokens: number`

      The number of output tokens generated.

    - `requests: number or null`

      Number of API requests in this row's scope. For sandbox / code-execution events, this counts execution spans rather than HTTP requests (these rows surface with `product: null`).

    - `server_tool_use: BetaAnalyticsServerToolUse`

      Server-side tool usage metrics.

      - `web_search_requests: number`

        The number of web search requests made.

    - `total_tokens: number`

      Total token count across all token types. This is the value the default `order_by` (`total_tokens`) sorts on.

    - `uncached_input_tokens: number`

      The number of uncached input tokens processed.

- `data_refreshed_at: string or null`

  RFC 3339 timestamp of the export this response was served from. Null when no export yet covers any part of the requested range, in which case `data` is empty. Data beyond this watermark is incomplete; for stable results, set `ending_at` to this value or earlier. Data is typically refreshed every 4 hours. Values can be revised as late events arrive and reconciliation runs, until about 7 days after the end of the calendar month the usage falls in; for example, values for October 1 can change until about November 7.

  format: date-time

- `has_more: boolean`

  Whether another page is available. When true, pass `next_page` as the `page` parameter to fetch it.

- `next_page: string or null`

  Opaque cursor for the next page, or null when `has_more` is false. Pass it as the `page` parameter, keeping the other parameters unchanged. A cursor can expire after the underlying data refreshes; the request then returns HTTP 410 and pagination must restart from the first page.

#### Errors

Any method can also return the general [HTTP errors](https://platform.claude.com/docs/en/api/errors?sdk=http).

Each code below is the value of `error.details.error_code` in the response body.

- `cmek_key_disabled` (HTTP status 400)

  The workspace's customer-managed encryption key is disabled or revoked. Re-enable the key, then retry.

#### Example

```bash
curl -G https://api.anthropic.com/v1/organizations/analytics/usage \
    -H 'anthropic-version: 2026-10-21' \
    -H 'anthropic-beta: analytics-usage-cost-2026-08-24' \
    -H "Authorization: Bearer $ANTHROPIC_API_KEY" \
    -d 'starting_at=2026-09-01T00:00:00Z'
```

##### Response (200)

```json
{
  "data": [
    {
      "ending_at": "2026-10-01T00:00:00Z",
      "group": {
        "actor": {
          "deleted": false,
          "email_address": "user@example.com",
          "name": "Jane Doe",
          "type": "user_actor",
          "user_id": "user_01WxYzAbCdEfGhJkMnPqRsTu"
        },
        "actor_type": "user_actor",
        "agent_id": "agent_01VHd3EAGJ6PLkP9LM7DDu3f",
        "api_key_id": "apikey_01BcDeFgHjKmNpQrStUvWxYz",
        "claude_project_id": "claude_proj_01Nm7PqRsTuVwXyZaBcDeFgH",
        "claude_tag_category": "dm",
        "claude_tag_user_id": "U0123ABCDEF",
        "context_window": "0-200k",
        "deployment_id": "depl_01JFC6ihzZHtAuyHsaENdJhY",
        "environment_id": "env_017oTjuGedHtjhJauVC5xGJD",
        "inference_geo": "global",
        "model": "claude-opus-5-5",
        "organization_id": "12345678-1234-5678-1234-567812345678",
        "product": "chat",
        "rbac_group_id": "rbac_group_012rppKaSVsmTo6NqRDXQXNF",
        "service_tier": "standard",
        "session_id": "sesn_0187kPDyNCwibNNvfaPEApCJ",
        "slack_channel_id": "C0123ABCDEF",
        "speed": "fast",
        "tags": {
          "foo": {
            "foo": "string"
          }
        },
        "user_profile_id": "uprof_01M33NeYUQK2WV9PpYcsPHLi",
        "workspace_id": "wrkspc_01AbCdEfGhJkLmNpQrStUvWx"
      },
      "starting_at": "2026-09-01T00:00:00Z",
      "usage": {
        "cache_creation": {
          "ephemeral_1h_input_tokens": 0,
          "ephemeral_5m_input_tokens": 0
        },
        "cache_read_input_tokens": 3200000,
        "output_tokens": 891000,
        "requests": 128,
        "server_tool_use": {
          "web_search_requests": 10
        },
        "total_tokens": 5375500,
        "uncached_input_tokens": 1284500
      }
    }
  ],
  "data_refreshed_at": "2026-10-01T04:02:11Z",
  "has_more": true,
  "next_page": "next_page"
}
```

#### Example (Claude Platform on AWS)

```bash
curl -G https://aws-external-anthropic.$AWS_REGION.api.aws/v1/organizations/analytics/usage \
    -H 'anthropic-version: 2026-10-21' \
    -H 'anthropic-beta: analytics-usage-cost-2026-08-24' \
    --aws-sigv4 "aws:amz:$AWS_REGION:aws-external-anthropic" \
    --user "$AWS_ACCESS_KEY_ID:$AWS_SECRET_ACCESS_KEY" \
    -H "x-amz-security-token: $AWS_SESSION_TOKEN" \
    -H "anthropic-workspace-id: $ANTHROPIC_AWS_WORKSPACE_ID" \
    -d 'starting_at=2026-09-01T00:00:00Z'
```

#### Example (Google Cloud, Anthropic managed)

```bash
curl -G https://claude.googleapis.com/v1/projects/$ANTHROPIC_GOOGLE_CLOUD_PROJECT/locations/global/claudeOrganization/invoke/v1/organizations/analytics/usage \
    -H 'anthropic-version: 2026-10-21' \
    -H 'anthropic-beta: analytics-usage-cost-2026-08-24' \
    -H "Authorization: Bearer $(gcloud auth application-default print-access-token)" \
    -d 'starting_at=2026-09-01T00:00:00Z'
```

## Beta › Organization › Analytics › Cost

### Get Cost By Dimension

**GET** `/v1/organizations/analytics/cost`

Get cost in USD across a date range, broken out by dimension.

Returns one row per combination of the requested `group_by[]`
dimensions (and time bucket, when `time_bucket_width` is set) that has
cost in the range, ranked by spend or ordered by time bucket; every
combination is returned across pages. With no `group_by[]` and no
`time_bucket_width`, a single row aggregates the whole range. Includes
all cost, whether or not it is attributable to a seat user. Requires an
API key with the `read:analytics` scope, or an Admin API key. This
endpoint is in beta and is not available to organizations with HIPAA
readiness enabled: their API requests return a 400 error. A parent
organization's report across its child organizations leaves out the child
organizations that have HIPAA readiness enabled. If the parent has child
organizations and all of them have HIPAA readiness enabled, the request
returns a 400 error.

#### Query parameters

- `starting_at: string`

  Start of range, inclusive. RFC 3339 tz-aware. Must be no earlier than 2026-01-01T00:00:00Z and, on the first page, on a UTC day no more than 456 days before the current UTC day.

  format: date-time

- `"actor_ids[]": optional array of string`

  Filter to usage attributed to specific identities, by tagged ID: a `user_...`, `svac_...` (service account), or `apikey_...` ID. An `apikey_` entry matches only usage attributed to the key itself, not usage on that key attributed to a user or service account (use `api_key_ids[]` for every request a key authenticated). Federated identities have no tagged ID; select them with `actor_types[]`. Use `group_by[]=actor` to break out per-identity values.

  maxItems: 100

- `"actor_types[]": optional array of BetaAnalyticsActorType`

  Filter to usage attributed to specific kinds of identity. Use `group_by[]=actor_type` to break out per-kind values.

  maxItems: 100

  - `"api_actor"`

  - `"federated_actor"`

  - `"service_account_actor"`

  - `"user_actor"`

- `"agent_ids[]": optional array of string`

  Filter to usage incurred by sessions of specific Claude Managed Agents agents. Use `group_by[]=agent_id` to break out per-agent values.

  maxItems: 100

- `"api_key_ids[]": optional array of string`

  Filter to usage authenticated by specific API keys, by tagged API key ID (`apikey_...`), whichever identity the usage is attributed to. Include an empty entry (`api_key_ids[]=`) to also match usage that no API key authenticated. Use `group_by[]=api_key_id` to break out per-key values; usage without a key has a null `api_key_id`.

  maxItems: 100

- `"claude_project_ids[]": optional array of string`

  Filter to usage in specific claude.ai Projects, by Project ID (for example `claude_proj_...` or `chan_...`), matched exactly. Usage outside a Project never matches. Use `group_by[]=claude_project_id` to break out per-Project values.

  maxItems: 100

- `"claude_tag_categories[]": optional array of BetaAnalyticsClaudeTagCategory`

  Filter to Claude Tag (Claude in Slack) usage in specific spend categories. Usage with no category never matches. Use `group_by[]=claude_tag_category` to break out per-category values.

  maxItems: 100

  - `"dm"`

  - `"engaged"`

  - `"monitoring"`

  - `"proactive"`

  - `"scheduled"`

- `"claude_tag_user_ids[]": optional array of string`

  Filter to Claude Tag (Claude in Slack) usage attributed to specific Slack users, by Slack user ID (for example `U0123ABCDEF`), not claude.ai user ID. Usage that is not Claude Tag, and Claude Tag usage not attributed to a single user, never matches. Use `group_by[]=claude_tag_user_id` to break out per-user values.

  maxItems: 100

- `"context_windows[]": optional array of BetaAnalyticsContextWindow`

  Filter to specific context-window pricing tiers. Use `group_by[]=context_window` to break out per-tier values.

  maxItems: 100

  - `"0-200k"`

  - `"200k-1M"`

- `"deployment_ids[]": optional array of string`

  Filter to usage incurred by Claude Managed Agents sessions that specific deployments started. Use `group_by[]=deployment_id` to break out per-deployment values.

  maxItems: 100

- `ending_at: optional string`

  End of range, exclusive. Required when `time_bucket_width` is set. Without `time_bucket_width`, defaults to the earlier of now and `starting_at` + 31 days. The range may span at most 31 days. With `claude_project_id` or a tag in `group_by[]`, the limit can be lower and `ending_at` can be required: see the `claude_project_id` row field and `group_by[]`. A `starting_at` or `ending_at` in the last second of a minute, such as 23:59:59, counts as the start of the next minute.

  format: date-time

- `"environment_ids[]": optional array of string`

  Filter to usage incurred by Claude Managed Agents sessions that ran in specific environments. Use `group_by[]=environment_id` to break out per-environment values.

  maxItems: 100

- `exclude_deleted_users: optional boolean`

  If true, omit rows whose `actor` is a `user_actor` with `deleted: true`. Requires `group_by[]=actor`. Rows for other actor types, and rows whose `actor` is null, are always kept. A page may contain fewer than `limit` rows; use `has_more` and `next_page` to paginate as usual.

  default: false

- `"group_by[]": optional array of BetaAnalyticsCostGroupBy or string`

  Dimensions to break cost out by (at most 5, not counting `cost_type` and `token_type`): one row per combination of their values with cost in the range (and per time bucket, when `time_bucket_width` is set), every combination returned across pages rather than a capped top set. `cost_type` and `token_type` do not count toward `limit`: `cost_type` returns one row per cost component (tokens, web search, code execution, and `session_usage`, Claude Managed Agents session time); `token_type` returns one row per token type, each with `cost_type: "tokens"`; combining both returns the per-token-type rows plus the web-search, code-execution and session-usage rows. When omitted, a single row aggregates the whole range. Also takes up to 5 claude.ai Project tags, as `tags.claude_project[<key>]`, such as `tags.claude_project[cost_code]`; these don't count toward the 5 dimensions. `tags.claude_apps[<key>]` tags work the same way, and the two kinds share the limit of 5. A `tags.claude_apps[<key>]` tag shows the chat or session's value for usage with no `claude_project_id`, and otherwise the Project's value. If the Project has no value for the key, it's null. A value set on a chat or session while it's in that Project may or may not count. With `time_bucket_width` "1h" or "1m", `group_by[]` takes only 1 tag. Grouping by a tag has the date-range limits given on the `claude_project_id` row field, and cannot be combined with `group_by[]=rbac_group_id` or the `rbac_group_ids[]` filter. For those date-range limits, one `tags.claude_apps[<key>]` key counts as grouping by Project. Beside `claude_project_id`, it needs daily buckets or none. Beside a Project tag or another `tags.claude_apps[<key>]` key, it counts as another dimension for those limits, though not toward the 5 dimensions. For a parent organization's API key, or where the organization can't use these tags, a request that groups by one gets a 400.

  maxItems: 100

  - `BetaAnalyticsCostGroupBy = "actor" or "actor_type" or "agent_id" or 20 more`

    - `"actor"`

    - `"actor_type"`

    - `"agent_id"`

    - `"api_key_id"`

    - `"claude_project_id"`

    - `"claude_tag_category"`

    - `"claude_tag_user_id"`

    - `"context_window"`

    - `"cost_type"`

    - `"deployment_id"`

    - `"environment_id"`

    - `"inference_geo"`

    - `"model"`

    - `"organization_id"`

    - `"product"`

    - `"rbac_group_id"`

    - `"service_tier"`

    - `"session_id"`

    - `"slack_channel_id"`

    - `"speed"`

    - `"token_type"`

    - `"user_profile_id"`

    - `"workspace_id"`

  - `string`

- `"inference_geos[]": optional array of BetaAnalyticsInferenceGeoFilter`

  Filter to specific inference regions. `not_available` matches rows where the region is unset. Use `group_by[]=inference_geo` to break out per-region values.

  maxItems: 100

  - `"global"`

  - `"not_available"`

  - `"us"`

- `limit: optional number`

  Number of rows per page (1-1000, default 20). `cost_type`/`token_type` fan-out rows (cost endpoint only) do not count toward this limit, so `data` can exceed it.

  default: 20, minimum: 1, maximum: 1000

- `"models[]": optional array of string`

  Models to include. Defaults to all models. Use `group_by[]=model` to break out per-model values.

  maxItems: 100

- `order: optional BetaAnalyticsUsageCostSortOrder`

  Sort direction of the `order_by` metric, or of the time buckets when `order_by` is `time` and `time_bucket_width` is set. Defaults to `desc`.

  - `"asc"`

  - `"desc"`

- `order_by: optional BetaAnalyticsCostOrderBy`

  Row order. A metric ranks rows by that metric in the `order` direction. `time` orders rows by time bucket in the `order` direction (newest first by default) and, within a bucket, by `amount`, highest first. `time` takes effect only with `time_bucket_width`; without it, `time` is the same as `amount`. Defaults to `amount`.

  - `"amount"`

  - `"list_amount"`

  - `"time"`

- `"organization_ids[]": optional array of string`

  Filter a parent organization's report to specific child organizations, by organization UUID or `org_` ID; an ID that is not one of its child organizations matches nothing. The report leaves out child organizations with HIPAA readiness enabled, and naming one returns a 400 error. Requires an API key created at the parent organization level. Use `group_by[]=organization_id` to break out per-organization values.

  maxItems: 100

- `page: optional string`

  Opaque cursor from a previous response's `next_page` field.

- `"products[]": optional array of BetaAnalyticsUsageCostProductFilter`

  Product surfaces to include. Defaults to all products.

  maxItems: 100

  - `"chat"`

  - `"chat_cowork_unified"`

  - `"claude_code"`

  - `"claude_console"`

  - `"claude_design"`

  - `"claude_in_chrome"`

  - `"claude_meetings"`

  - `"claude_tag"`

  - `"cowork"`

  - `"managed_agents_api"`

  - `"message_batches_api"`

  - `"messages_api"`

  - `"office_agent"`

  - `"science"`

- `"rbac_group_ids[]": optional array of string`

  Filter to usage attributed to specific RBAC groups. Accepts tagged RBAC group IDs (`rbac_group_...`) or bare group UUIDs. A row matches when the user belonged to any of the listed groups on the (UTC) day the usage occurred; usage with no group attribution never matches.

  maxItems: 100

- `"service_tiers[]": optional array of BetaAnalyticsServiceTier`

  Filter to specific service tiers. Use `group_by[]=service_tier` to break out per-tier values.

  maxItems: 100

  - `"batch"`

  - `"flex"`

  - `"flex_discount"`

  - `"priority"`

  - `"priority_on_demand"`

  - `"standard"`

- `"session_ids[]": optional array of string`

  Filter to usage incurred by specific Claude Managed Agents sessions, by tagged session ID (`sesn_...`). Use `group_by[]=session_id` to break out per-session values.

  maxItems: 100

- `"slack_channel_ids[]": optional array of string`

  Filter to usage originating from specific Slack channels. Use `group_by[]=slack_channel_id` to break out per-channel values.

  maxItems: 100

- `"speeds[]": optional array of BetaAnalyticsSpeed`

  Filter to fast or standard inference mode. Use `group_by[]=speed` to break out per-mode values.

  maxItems: 100

  - `"fast"`

  - `"standard"`

- `tags: optional object`

  Filters by tag value. `tags[claude_project][cost_code][]=CC4410` matches the tags of the claude.ai Project the usage ran in. `tags[claude_apps][cost_code][]=CC4410` matches the value that `tags.claude_apps[cost_code]` shows in `group_by[]`. Values for one key combine with OR, and different keys combine with AND. An empty value matches usage with no value for that key. A request may hold at most 20 values across all keys. A filter's keys and values are part of the URL, so they can appear in request logs. For a parent organization's API key, or where the organization can't use these tags, a request with this filter gets a 400.

  - `claude_apps: optional map[array of string]`

  - `claude_project: optional map[array of string]`

- `time_bucket_width: optional BetaAnalyticsTimeBucketWidth`

  Time-bucket granularity. When set, rows are returned per time bucket (one per bucket and dimension combination with usage) and each row's `starting_at` and `ending_at` are that bucket's bounds; the time bucket counts toward `limit`. `ending_at` is required when `time_bucket_width` is set, and with `time_bucket_width="1m"` the range may span at most 24 hours, or 6 hours when `group_by[]` has `claude_project_id` or a tag. When omitted, each row aggregates the requested range with `starting_at` and `ending_at` each rounded down to the hour.

  - `"1d"`

  - `"1h"`

  - `"1m"`

- `"user_profile_ids[]": optional array of string`

  Filter to usage attributed to specific user profiles, by tagged user profile ID (`uprof_...`). Use `group_by[]=user_profile_id` to break out per-profile values.

  maxItems: 100

- `"workspace_ids[]": optional array of string`

  Filter to usage in specific workspaces, by tagged workspace ID (`wrkspc_...`). Use `group_by[]=workspace_id` to break out per-workspace values.

  maxItems: 100

#### Headers

- `"anthropic-version": optional string`

  The version of the Claude API you want to use.

  Read more about versioning and our version history [here](https://platform.claude.com/docs/en/api/versioning?sdk=http).

- `"anthropic-beta": array of AnthropicBeta`

  This endpoint is in beta: requests must send `analytics-usage-cost-2026-08-24` in this header.

  - `string`

  - `"computer-use-2024-10-22"`

  - `"computer-use-2025-01-24"`

  - `"output-128k-2025-02-19"`

  - `"mcp-client-2025-04-04"`

  - `"mcp-client-2025-11-20"`

  - `"dev-full-thinking-2025-05-14"`

  - `"interleaved-thinking-2025-05-14"`

  - `"code-execution-2025-05-22"`

  - `"context-1m-2025-08-07"`

  - `"context-management-2025-06-27"`

  - `"model-context-window-exceeded-2025-08-26"`

  - `"fast-mode-2026-02-01"`

  - `"output-300k-2026-03-24"`

  - `"user-profiles-2026-03-24"`

  - `"user-profiles-2026-08-18"`

  - `"user-profiles-2026-09-04"`

  - `"advisor-tool-2026-03-01"`

  - `"managed-agents-2026-04-01"`

  - `"dreaming-2026-04-21"`

  - `"thinking-token-count-2026-05-13"`

  - `"server-side-fallback-2026-06-01"`

  - `"server-side-fallback-2026-07-01"`

  - `"fallback-credit-2026-06-01"`

  - `"fallback-credit-2026-07-01"`

  - `"agent-memory-2026-07-22"`

  - `"mid-conversation-tool-changes-2026-07-01"`

  - `"compact-2026-01-12"`

  - `"computer-use-2025-11-24"`

  - `"mcp-tunnels-2026-06-22"`

  - `"structured-outputs-2025-11-13"`

  - `"task-budgets-2026-03-13"`

  - `"thinking-display-updates-2026-08-18"`

  - `"mid-conversation-output-config-2026-07-01"`

  - `"thinking-binding-controls-2026-08-01"`

  - `"mid-conversation-system-clear-at-2026-08-21"`

  - `"compact-2026-09-04"`

  - `"inline-tools-2026-09-15"`

  - `"mcp-client-2026-09-15"`

  - `"ce-plugins-2026-09-01"`

  - `"spend-limit-reads-2026-09-26"`

  - `"telemetry-destinations-2026-08-11"`

  - `"webhooks-2026-10-07"`

  - `"admin-user-sign-out-2026-10-08"`

  - `"message-threads-2026-08-12"`

  - `"analytics-usage-cost-2026-08-24"`

  - `"experimental-claude-tag-2026-10-21"`

  - `"admin-ip-allowlist-2026-10-22"`

  - `"ce-claude-code-managed-settings-2026-10-06"`

  - `"ce-connectors-2026-09-16"`

  - `"ce-project-tags-2026-10-09"`

  - `"efs-2026-10-01"`

  - `"google-managed-data-controls-2026-09-01"`

  - `"mcp-client-2026-11-21"`

  - `"platform-efs-attestation-2026-11-05"`

  - `"resumption-2026-10-08"`

  - `"thinking-display-titles-2026-12-01"`

  - `"user-profiles-billing-2026-10-01"`

#### Returns

- `data: array of BetaAnalyticsCostItem`

  Rows for this page, in the order set by `order_by` and `order`: one per combination of the `group_by[]` dimensions (and per time bucket, when `time_bucket_width` is set) with usage or cost in the range, or a single row when neither is set. Rows split out by `cost_type` or `token_type` (cost endpoint only) stay adjacent and are ranked as one unit.

  - `cost: BetaAnalyticsCostMetrics`

    Cost for this row.

    - `amount: string`

      Amount (post-discount, pre-credit) in fractional cents (minor units).

    - `currency: string`

      Currency code for the cost amount. Currently always `"USD"`.

      default: USD

    - `list_amount: string`

      List-price amount (pre-discount) in fractional cents.

    - `requests: number or null`

      Number of API requests in this row's scope. Null when `group_by` includes `cost_type` or `token_type` (the count has no per-component attribution; read it from the ungrouped response). For sandbox / code-execution events, this counts execution spans rather than HTTP requests (these rows surface with `product: null`).

  - `ending_at: string`

    End of the period this row covers (exclusive), as an RFC 3339 UTC timestamp: the end of the row's time bucket when a time-bucket width is set; otherwise the requested `ending_at` (or, when omitted, the earlier of now and `starting_at` plus 31 days) rounded down to the hour, because without a time bucket the report covers whole hours.

    format: date-time

  - `group: BetaAnalyticsCostGroup`

    The dimension values this row's cost is broken out by.

    - `actor: BetaAnalyticsActor or null`

      The identity the usage is attributed to: the user if one is attributed, else the service account, else the federated (cloud-platform) identity, else the API key. Populated only when `actor` is in `group_by[]`; null for usage with no attributable identity, and for users' and federated identities' usage when the reader is a member who can see only some workspaces. Distinct identities the server cannot render also read null, each as its own row.

      - `BetaAnalyticsReportUserActor object`

        - `type: "user_actor"`

          Actor type. Always `"user_actor"`.

        - `deleted: boolean`

          True when the account has been deleted, or when the user is no longer a member of the organization or its associated organizations (for example, their membership was removed or they were deprovisioned via your identity provider). `email_address` and `name` follow the rules described on those fields. The `user_id` is still populated for reconciliation.

        - `email_address: string or null`

          The user's current email address, including for most users who are no longer members of the organization. Null when the account has been deleted and for system-minted service accounts. Can also be withheld (null) for a user who is no longer a member.

        - `name: string or null`

          The user's current full name. `"Deleted User"` when the account has been deleted, or when the user is no longer a member and the organization hides removed users' names. Otherwise null when the user has not set one, or when `email_address` is withheld.

        - `user_id: string`

          Tagged user ID.

      - `BetaAnalyticsServiceAccountActor object`

        - `type: "service_account_actor"`

        - `service_account_id: string`

          Tagged service account ID.

      - `BetaAnalyticsFederatedActor object`

        - `type: "federated_actor"`

        - `provider: BetaAnalyticsFederatedActorProvider`

          The trusted provider that asserted the caller's identity.

          - `BetaAnalyticsFederatedActorAWSProvider object`

            - `type: "aws"`

            - `account_id: string`

              The AWS account the organization is bound to.

            - `signed_principal: string`

              The AWS-signed ARN of the IAM principal that made the requests.

          - `BetaAnalyticsFederatedActorAzureProvider object`

            - `type: "azure"`

            - `subscription_id: string`

              The Azure subscription the organization is bound to.

          - `BetaAnalyticsFederatedActorGCPProvider object`

            - `type: "gcp"`

            - `project_number: string`

              The Google Cloud project the organization is bound to.

          - `BetaAnalyticsFederatedActorOIDCProvider object`

            - `type: "oidc"`

            - `issuer: string or null`

              The federation issuer's URL.

        - `subject: string or null`

          The provider's identifier for the caller: on `aws`, the IAM principal ARN (one role is one actor across its sessions); on `gcp`, the caller's IAM principal identifier as Google Cloud reports it, such as `serviceAccount:<email>`, `user:<email>`, or a `principal://...` URI.

      - `BetaAnalyticsAPIActor object`

        - `type: "api_actor"`

        - `api_key_id: string`

          Tagged API key ID.

    - `actor_type: BetaAnalyticsActorType or null`

      Kind of identity the usage is attributed to; matches `actor.type` when `actor` is set. Populated only when `actor_type` is in `group_by[]`.

      - `"api_actor"`

      - `"federated_actor"`

      - `"service_account_actor"`

      - `"user_actor"`

    - `agent_id: string or null`

      Claude Managed Agents agent whose session incurred the usage. Populated only when `agent_id` is in `group_by[]`; null for usage outside a managed session.

    - `api_key_id: string or null`

      API key that authenticated the requests, as a tagged API key ID, whichever identity `actor` resolves to. Populated only when `api_key_id` is in `group_by[]`; null for usage not authenticated by an API key.

    - `claude_project_id: string or null`

      claude.ai Project the usage ran in, as its Project ID (for example `claude_proj_...` or `chan_...`), never the Project name. Claude Enterprise organizations only: where the organization can't use this dimension, a request that groups or filters by it gets a 400. Null unless `claude_project_id` is in `group_by[]`; also null for usage outside a Project, for products that do not record a Project, for most usage from before Project IDs were captured, and for some usage that had no Project assigned when it ran. Grouping by it cannot be combined with `group_by[]=rbac_group_id` or the `rbac_group_ids[]` filter. Grouped only by it, by Project tags, or by both (on `/cost`, `cost_type` and `token_type` don't count as other dimensions), the date range may span at most 3 days with `time_bucket_width` "1h" and at most 6 hours with "1m"; a parent organization's API key can group by it only with daily buckets or none, and can't group by a Project tag. Grouping by it or a Project tag with any other dimension needs daily buckets or none, an `ending_at`, and a date range of at most 3 days; a parent organization's API key can't group that way.

    - `claude_tag_category: BetaAnalyticsClaudeTagCategory or null`

      Claude Tag (Claude in Slack) spend category: `engaged` (a person addressed Claude in a channel or thread), `proactive` (Claude responded without being addressed), `scheduled` (a scheduled routine ran), `monitoring` (Claude watching a channel it was asked to monitor), or `dm` (direct messages with Claude). Populated only when `claude_tag_category` is in `group_by[]`; null for usage that is not Claude Tag. New categories may be added over time.

      - `"dm"`

      - `"engaged"`

      - `"monitoring"`

      - `"proactive"`

      - `"scheduled"`

    - `claude_tag_user_id: string or null`

      Slack user ID (for example `U0123ABCDEF`) of the member the Claude Tag (Claude in Slack) usage is attributed to, not a claude.ai user ID. Populated only when `claude_tag_user_id` is in `group_by[]`; null for usage that is not Claude Tag and for Claude Tag usage that is not attributed to a single user (for example `monitoring`, and `proactive` usage Claude initiated), so per-user rows can sum to less than the Claude Tag total. Cannot be combined with `group_by[]=rbac_group_id` or the `rbac_group_ids[]` filter.

    - `context_window: BetaAnalyticsContextWindow or null`

      Context-window pricing tier of the usage or cost. Null unless `context_window` is in `group_by[]`; it can also be null on grouped rows with no context-window tier, such as code execution.

      - `"0-200k"`

      - `"200k-1M"`

    - `cost_type: BetaAnalyticsGroupedCostType or null`

      Cost component breakdown; null when returning the combined total.

      - `"code_execution"`

      - `"session_usage"`

      - `"tokens"`

      - `"web_search"`

    - `deployment_id: string or null`

      Deployment that started the Claude Managed Agents session. Populated only when `deployment_id` is in `group_by[]`; null for usage outside a managed session and for sessions no deployment started.

    - `environment_id: string or null`

      Claude Managed Agents environment the session ran in. Populated only when `environment_id` is in `group_by[]`; null for usage outside a managed session.

    - `inference_geo: BetaAnalyticsUsageCostInferenceGeo or null`

      Inference region of the usage or cost. Null unless `inference_geo` is in `group_by[]`; it can also be null on grouped rows where the region is not set (the rows that `inference_geos[]=not_available` matches).

      - `"global"`

      - `"us"`

    - `model: string or null`

      Model that produced the usage or cost, as a model name in the form the `models[]` filter accepts (for example, `claude-opus-5-5`). Null unless `model` is in `group_by[]`; it can also be null on grouped rows whose usage or cost is not attributed to a specific model, such as code execution or some flat fees.

    - `organization_id: string or null`

      UUID of the child organization the usage belongs to, on a parent organization's report across its children. Null unless `organization_id` is in `group_by[]`.

    - `product: string or null`

      Product surface that produced the usage or cost. Null unless product is in `group_by[]`; it can also be null on grouped rows whose usage cannot be attributed to a known surface. Values include `chat`, `claude_code`, `cowork`, `office_agent`, `claude_in_chrome`, `claude_design`, `claude_tag`, `chat_cowork_unified`, `claude_meetings`, and `science`. `claude_tag` is Claude Tag, the Claude product in Slack. `chat_cowork_unified` is Chat and Cowork unified, Cowork's features inside claude.ai chat: chat and Cowork usage by a member who has it turned on is reported under this value instead of `chat` or `cowork`. It is accepted as a filter only where Chat and Cowork unified is available. `claude_meetings` is work that Claude Meetings runs for the organization rather than for a user account. Some of that work is reported under `claude_code` instead, including work from before the organization's reports began to show `claude_meetings`. Other Claude Meetings usage, such as Claude using a member's connectors in a meeting, is reported as a member's own usage and not under `claude_meetings`. `science` is Claude Science. Use of the Claude Science plugin in chat and Cowork can be reported under `chat`, `cowork`, or `chat_cowork_unified` instead. `cc_security_autopatch` is work that Claude Security runs for the organization. Some unattributed usage is reported as "other".

    - `rbac_group_id: string or null`

      RBAC group (team) the usage is attributed to, in the public tagged `rbac_group_...` spelling — the same spelling the activity resources use for this key, so the same team has one id across resources and it round-trips as an `rbac_group_ids[]` filter value. Populated only when `rbac_group_id` is in `group_by[]`. Any-membership semantics: a user in several groups contributes their full usage to each of those groups' rows, so the named-group rows overlap and their sum can exceed the org total. A null value is the single unassigned row: users in no group on that (UTC) day. For the true org total, run the same query without `group_by[]`.

    - `service_tier: BetaAnalyticsServiceTier or null`

      Service tier the usage was served at. Populated only when `service_tier` is in `group_by[]`; null for usage with no service tier (for example, code execution).

      - `"batch"`

      - `"flex"`

      - `"flex_discount"`

      - `"priority"`

      - `"priority_on_demand"`

      - `"standard"`

    - `session_id: string or null`

      Claude Managed Agents session that incurred the usage. Populated only when `session_id` is in `group_by[]`; null for usage outside a managed session.

    - `slack_channel_id: string or null`

      Slack channel the usage originated from. Populated only when `slack_channel_id` is in `group_by[]`; null for usage outside Slack, for some Claude Tag usage that has no channel recorded, and for usage recorded before channel attribution was enabled.

    - `speed: BetaAnalyticsSpeed or null`

      Inference speed mode of the usage or cost: `fast` or `standard`. Null unless `speed` is in `group_by[]`.

      - `"fast"`

      - `"standard"`

    - `tags: map[map[string]] or null`

      The row's value for each tag in `group_by[]`, under its namespace, as in `{"claude_project": {"cost_code": "CC4410"}}`. A value is null for usage with no value for that key. Keys match ignoring case, so a row's key can differ in case from the key you sent. Under `claude_apps`, a value that isn't one of the key's values shows as `anthropic:unknown:<id>`, where `<id>` is the value's ID, or as `anthropic:unknown` if it has no ID. You can filter on these labels. Null unless a tag is in `group_by[]`.

    - `token_type: BetaAnalyticsTokenType or null`

      Token type when `cost_type` is `tokens`; null otherwise.

      - `"cache_creation.ephemeral_1h_input_tokens"`

      - `"cache_creation.ephemeral_5m_input_tokens"`

      - `"cache_read_input_tokens"`

      - `"output_tokens"`

      - `"uncached_input_tokens"`

    - `user_profile_id: string or null`

      User profile the usage was attributed to, as a tagged `uprof_` ID. Populated only when `user_profile_id` is in `group_by[]`; null for usage that named no profile.

    - `workspace_id: string or null`

      Workspace the usage occurred in, as a tagged workspace ID, including a Claude Platform organization's default workspace. Populated only when `workspace_id` is in `group_by[]`; null for usage in a Claude Enterprise organization's default workspace, which is its only workspace.

  - `starting_at: string`

    Start of the period this row covers (inclusive), as an RFC 3339 UTC timestamp: the start of the row's time bucket when a time-bucket width is set, otherwise the requested `starting_at` rounded down to the hour.

    format: date-time

- `data_refreshed_at: string or null`

  RFC 3339 timestamp of the export this response was served from. Null when no export yet covers any part of the requested range, in which case `data` is empty. Data beyond this watermark is incomplete; for stable results, set `ending_at` to this value or earlier. Data is typically refreshed every 4 hours. Values can be revised as late events arrive and reconciliation runs, until about 7 days after the end of the calendar month the usage falls in; for example, values for October 1 can change until about November 7.

  format: date-time

- `has_more: boolean`

  Whether another page is available. When true, pass `next_page` as the `page` parameter to fetch it.

- `next_page: string or null`

  Opaque cursor for the next page, or null when `has_more` is false. Pass it as the `page` parameter, keeping the other parameters unchanged. A cursor can expire after the underlying data refreshes; the request then returns HTTP 410 and pagination must restart from the first page.

#### Errors

Any method can also return the general [HTTP errors](https://platform.claude.com/docs/en/api/errors?sdk=http).

Each code below is the value of `error.details.error_code` in the response body.

- `cmek_key_disabled` (HTTP status 400)

  The workspace's customer-managed encryption key is disabled or revoked. Re-enable the key, then retry.

#### Example

```bash
curl -G https://api.anthropic.com/v1/organizations/analytics/cost \
    -H 'anthropic-version: 2026-10-21' \
    -H 'anthropic-beta: analytics-usage-cost-2026-08-24' \
    -H "Authorization: Bearer $ANTHROPIC_API_KEY" \
    -d 'starting_at=2026-09-01T00:00:00Z'
```

##### Response (200)

```json
{
  "data": [
    {
      "cost": {
        "amount": "41280.000000",
        "currency": "USD",
        "list_amount": "51600.000000",
        "requests": 128
      },
      "ending_at": "2026-10-01T00:00:00Z",
      "group": {
        "actor": {
          "deleted": false,
          "email_address": "user@example.com",
          "name": "Jane Doe",
          "type": "user_actor",
          "user_id": "user_01WxYzAbCdEfGhJkMnPqRsTu"
        },
        "actor_type": "user_actor",
        "agent_id": "agent_01VHd3EAGJ6PLkP9LM7DDu3f",
        "api_key_id": "apikey_01BcDeFgHjKmNpQrStUvWxYz",
        "claude_project_id": "claude_proj_01Nm7PqRsTuVwXyZaBcDeFgH",
        "claude_tag_category": "dm",
        "claude_tag_user_id": "U0123ABCDEF",
        "context_window": "0-200k",
        "cost_type": "tokens",
        "deployment_id": "depl_01JFC6ihzZHtAuyHsaENdJhY",
        "environment_id": "env_017oTjuGedHtjhJauVC5xGJD",
        "inference_geo": "global",
        "model": "claude-opus-5-5",
        "organization_id": "12345678-1234-5678-1234-567812345678",
        "product": "chat",
        "rbac_group_id": "rbac_group_012rppKaSVsmTo6NqRDXQXNF",
        "service_tier": "standard",
        "session_id": "sesn_0187kPDyNCwibNNvfaPEApCJ",
        "slack_channel_id": "C0123ABCDEF",
        "speed": "fast",
        "tags": {
          "foo": {
            "foo": "string"
          }
        },
        "token_type": "cache_creation.ephemeral_1h_input_tokens",
        "user_profile_id": "uprof_01M33NeYUQK2WV9PpYcsPHLi",
        "workspace_id": "wrkspc_01AbCdEfGhJkLmNpQrStUvWx"
      },
      "starting_at": "2026-09-01T00:00:00Z"
    }
  ],
  "data_refreshed_at": "2026-10-01T04:02:11Z",
  "has_more": true,
  "next_page": "next_page"
}
```

#### Example (Claude Platform on AWS)

```bash
curl -G https://aws-external-anthropic.$AWS_REGION.api.aws/v1/organizations/analytics/cost \
    -H 'anthropic-version: 2026-10-21' \
    -H 'anthropic-beta: analytics-usage-cost-2026-08-24' \
    --aws-sigv4 "aws:amz:$AWS_REGION:aws-external-anthropic" \
    --user "$AWS_ACCESS_KEY_ID:$AWS_SECRET_ACCESS_KEY" \
    -H "x-amz-security-token: $AWS_SESSION_TOKEN" \
    -H "anthropic-workspace-id: $ANTHROPIC_AWS_WORKSPACE_ID" \
    -d 'starting_at=2026-09-01T00:00:00Z'
```

#### Example (Google Cloud, Anthropic managed)

```bash
curl -G https://claude.googleapis.com/v1/projects/$ANTHROPIC_GOOGLE_CLOUD_PROJECT/locations/global/claudeOrganization/invoke/v1/organizations/analytics/cost \
    -H 'anthropic-version: 2026-10-21' \
    -H 'anthropic-beta: analytics-usage-cost-2026-08-24' \
    -H "Authorization: Bearer $(gcloud auth application-default print-access-token)" \
    -d 'starting_at=2026-09-01T00:00:00Z'
```

## Beta › Organization › Analytics › Usage Report

### Get Token Usage Over Time

**GET** `/v1/organizations/analytics/usage_report`

[Legacy] Get token usage over time across a date range.

Returns token usage bucketed by minute, hour, or day, optionally broken down by one or more `group_by[]` dimensions, such as product or model. Available to organizations on a Claude Enterprise plan. Requires an API key with the `read:analytics` scope.

This endpoint is one of the legacy Claude Enterprise usage and cost reports. For new integrations, use [`GET /v1/organizations/analytics/usage`](https://platform.claude.com/docs/en/api/beta/organization/analytics/usage/list?sdk=http) in the Usage and Cost Analytics API instead. To move an existing integration, see [Migrate from the Claude Enterprise usage and cost reports](https://platform.claude.com/docs/en/manage-claude/usage-cost-analytics-api?sdk=http#migrate-from-enterprise-analytics-reports).

#### Query parameters

- `starting_at: string`

  Start of range, inclusive. RFC 3339 tz-aware. Must be no earlier than 2026-01-01T00:00:00Z and, on the first page, on a UTC day no more than 456 days before the current UTC day.

  format: date-time

- `bucket_width: optional "1d" or "1h" or "1m"`

  Time bucket granularity.

  default: 1d

  - `"1d"`

  - `"1h"`

  - `"1m"`

- `"claude_tag_categories[]": optional array of BetaAnalyticsClaudeTagCategory`

  Filter to Claude Tag (Claude in Slack) usage in specific spend categories. Usage with no category never matches. Use `group_by[]=claude_tag_category` to break out per-category values.

  maxItems: 100

  - `"dm"`

  - `"engaged"`

  - `"monitoring"`

  - `"proactive"`

  - `"scheduled"`

- `"claude_tag_user_ids[]": optional array of string`

  Filter to Claude Tag (Claude in Slack) usage attributed to specific Slack users, by Slack user ID (for example `U0123ABCDEF`), not claude.ai user ID. Usage that is not Claude Tag, and Claude Tag usage not attributed to a single user, never matches. Use `group_by[]=claude_tag_user_id` to break out per-user values.

  maxItems: 100

- `"context_windows[]": optional array of BetaAnalyticsContextWindow`

  Filter to specific context-window pricing tiers. Use `group_by[]=context_window` to break out per-tier values.

  maxItems: 100

  - `"0-200k"`

  - `"200k-1M"`

- `ending_at: optional string`

  End of range, exclusive. When omitted, defaults to the earlier of now and `starting_at` + 31 days. The range may span at most 31 days. A `starting_at` or `ending_at` in the last second of a minute, such as 23:59:59, counts as the start of the next minute.

  format: date-time

- `"group_by[]": optional array of "claude_tag_category" or "claude_tag_user_id" or "context_window" or 6 more`

  Dimensions to break each time bucket out by. Defaults to no grouping (one total per bucket). Each bucket reports at most its top 100 groups; a group beyond that cap has no row in that bucket (there is no remainder row), so grouped buckets are not exhaustive when a dimension has more than 100 distinct values.

  maxItems: 100

  - `"claude_tag_category"`

  - `"claude_tag_user_id"`

  - `"context_window"`

  - `"inference_geo"`

  - `"model"`

  - `"product"`

  - `"rbac_group_id"`

  - `"slack_channel_id"`

  - `"speed"`

- `"inference_geos[]": optional array of BetaAnalyticsInferenceGeoFilter`

  Filter to specific inference regions. `not_available` matches rows where the region is unset. Use `group_by[]=inference_geo` to break out per-region values.

  maxItems: 100

  - `"global"`

  - `"not_available"`

  - `"us"`

- `limit: optional number`

  Maximum number of time buckets per page. Defaults and caps vary by `bucket_width` (`1d`: default 7, max 31; `1h`: default 24, max 168; `1m`: default 60, max 256).

  minimum: 1

- `"models[]": optional array of string`

  Models to include. Defaults to all models. Use `group_by[]=model` to break out per-model values.

  maxItems: 100

- `page: optional string`

  Opaque cursor from a previous response's `next_page` field.

- `"products[]": optional array of BetaAnalyticsProductFilter`

  Product surfaces to include. Defaults to all products. Use `group_by[]=product` to break out per-product values.

  maxItems: 100

  - `"chat"`

  - `"chat_cowork_unified"`

  - `"claude-tag"`

  - `"claude_code"`

  - `"claude_design"`

  - `"claude_in_chrome"`

  - `"claude_meetings"`

  - `"cowork"`

  - `"office_agent"`

  - `"science"`

- `"rbac_group_ids[]": optional array of string`

  Filter to usage attributed to specific RBAC groups. Accepts tagged RBAC group IDs (`rbac_group_...`) or bare group UUIDs. A row matches when the user belonged to any of the listed groups on the (UTC) day the usage occurred; usage with no group attribution never matches.

  maxItems: 100

- `"slack_channel_ids[]": optional array of string`

  Filter to usage originating from specific Slack channels. Use `group_by[]=slack_channel_id` to break out per-channel values.

  maxItems: 100

- `"speeds[]": optional array of "fast" or "standard"`

  Filter to fast or standard inference mode. Use `group_by[]=speed` to break out per-mode values.

  maxItems: 100

  - `"fast"`

  - `"standard"`

- `"user_ids[]": optional array of string`

  Filter to specific users by tagged user ID.

  maxItems: 100

#### Headers

- `"anthropic-version": optional string`

  The version of the Claude API you want to use.

  Read more about versioning and our version history [here](https://platform.claude.com/docs/en/api/versioning?sdk=http).

#### Returns

- `data: array of BetaAnalyticsUsageReportTimeBucket`

  Time buckets for this page, oldest first: one per `bucket_width` interval, including intervals with no data (their `results` list is empty). A page holds at most `limit` buckets.

  - `ending_at: string`

    End of the time bucket (exclusive) in RFC 3339 format.

    format: date-time

  - `results: array of BetaAnalyticsUsageBucketedResult`

    Rows for this time bucket. Empty when the bucket has no data; otherwise a single combined row when `group_by[]` is omitted, or one row per group (subject to the per-bucket group cap described on the `group_by[]` parameter).

    - `cache_creation: BetaCacheCreation`

      The number of input tokens for cache creation.

      - `ephemeral_1h_input_tokens: number`

        The number of input tokens used to create the 1 hour cache entry.

        default: 0, minimum: 0

      - `ephemeral_5m_input_tokens: number`

        The number of input tokens used to create the 5 minute cache entry.

        default: 0, minimum: 0

    - `cache_read_input_tokens: number`

      The number of input tokens read from the cache.

    - `claude_tag_category: BetaAnalyticsClaudeTagCategory or null`

      Claude Tag (Claude in Slack) spend category: `engaged` (a person addressed Claude in a channel or thread), `proactive` (Claude responded without being addressed), `scheduled` (a scheduled routine ran), `monitoring` (Claude watching a channel it was asked to monitor), or `dm` (direct messages with Claude). Populated only when `claude_tag_category` is in `group_by[]`; null for usage that is not Claude Tag. New categories may be added over time.

      - `"dm"`

      - `"engaged"`

      - `"monitoring"`

      - `"proactive"`

      - `"scheduled"`

    - `claude_tag_user_id: string or null`

      Slack user ID (for example `U0123ABCDEF`) of the member the Claude Tag (Claude in Slack) usage is attributed to, not a claude.ai user ID. Populated only when `claude_tag_user_id` is in `group_by[]`; null for usage that is not Claude Tag and for Claude Tag usage that is not attributed to a single user (for example `monitoring`, and `proactive` usage Claude initiated), so per-user rows can sum to less than the Claude Tag total. Cannot be combined with `group_by[]=rbac_group_id` or the `rbac_group_ids[]` filter.

    - `context_window: BetaAnalyticsContextWindow or null`

      Context-window pricing tier of the usage or cost. Null unless `context_window` is in `group_by[]`; it can also be null on grouped rows with no context-window tier, such as code execution.

      - `"0-200k"`

      - `"200k-1M"`

    - `inference_geo: "global" or "us" or null`

      Inference region of the usage or cost. Null unless `inference_geo` is in `group_by[]`; it can also be null on grouped rows where the region is not set (the rows that `inference_geos[]=not_available` matches).

      - `"global"`

      - `"us"`

    - `model: string or null`

      Model that produced the usage or cost, as a model name in the form the `models[]` filter accepts (for example, `claude-opus-5-5`). Null unless `model` is in `group_by[]`; it can also be null on grouped rows whose usage or cost is not attributed to a specific model, such as code execution or some flat fees.

    - `output_tokens: number`

      The number of output tokens generated.

    - `product: string or null`

      Product surface that produced the usage or cost. Null unless product is in `group_by[]`; it can also be null on grouped rows whose usage cannot be attributed to a known surface. Values include `chat`, `claude_code`, `cowork`, `office_agent`, `claude_in_chrome`, `claude_design`, `claude-tag`, `chat_cowork_unified`, `claude_meetings`, and `science`. `claude-tag` is Claude Tag, the Claude product in Slack. `chat_cowork_unified` is Chat and Cowork unified, Cowork's features inside claude.ai chat: chat and Cowork usage by a member who has it turned on is reported under this value instead of `chat` or `cowork`. It is accepted as a filter only where Chat and Cowork unified is available. `claude_meetings` is work that Claude Meetings runs for the organization rather than for a user account. Some of that work is reported under `claude_code` instead, including work from before the organization's reports began to show `claude_meetings`. Other Claude Meetings usage, such as Claude using a member's connectors in a meeting, is reported as a member's own usage and not under `claude_meetings`. `science` is Claude Science. Use of the Claude Science plugin in chat and Cowork can be reported under `chat`, `cowork`, or `chat_cowork_unified` instead. `cc_security_autopatch` is work that Claude Security runs for the organization. Some unattributed usage is reported as "other".

    - `rbac_group_id: string or null`

      RBAC group (team) the usage is attributed to, in the public tagged `rbac_group_...` spelling — the same spelling the activity resources use for this key, so the same team has one id across resources and it round-trips as an `rbac_group_ids[]` filter value. Populated only when `rbac_group_id` is in `group_by[]`. Any-membership semantics: a user in several groups contributes their full usage to each of those groups' rows, so the named-group rows overlap and their sum can exceed the org total. A null value is the single unassigned row: users in no group on that (UTC) day. For the true org total, run the same query without `group_by[]`.

    - `requests: number or null`

      Number of API requests in this row's scope. For sandbox / code-execution events, this counts execution spans rather than HTTP requests (these rows surface with `product: null`).

    - `server_tool_use: BetaAnalyticsServerToolUse`

      Server-side tool usage metrics.

      - `web_search_requests: number`

        The number of web search requests made.

    - `slack_channel_id: string or null`

      Slack channel the usage originated from. Populated only when `slack_channel_id` is in `group_by[]`; null for usage outside Slack, for some Claude Tag usage that has no channel recorded, and for usage recorded before channel attribution was enabled.

    - `speed: "fast" or "standard" or null`

      Inference speed mode of the usage or cost: `fast` or `standard`. Null unless `speed` is in `group_by[]`.

      - `"fast"`

      - `"standard"`

    - `uncached_input_tokens: number`

      The number of uncached input tokens processed.

  - `starting_at: string`

    Start of the time bucket (inclusive) in RFC 3339 format.

    format: date-time

- `data_refreshed_at: string or null`

  RFC 3339 timestamp of the newest data refresh this request reads, determined when the first page is served. Later pages return the same value unless the first page returned null. Null when no export yet covers any part of the requested range, in which case every bucket's `results` list is empty. Buckets beyond this watermark are incomplete; for stable results, set `ending_at` to this value or earlier. Data is typically refreshed every 4 hours. Values can be revised as late events arrive and reconciliation runs, until about 7 days after the end of the calendar month the usage falls in; for example, values for October 1 can change until about November 7.

  format: date-time

- `has_more: boolean`

  Whether another page is available. When true, pass `next_page` as the `page` parameter to fetch it.

- `next_page: string or null`

  Opaque cursor for the next page, or null when `has_more` is false. Pass it as the `page` parameter, keeping the other parameters unchanged. A cursor can expire after the underlying data refreshes; the request then returns HTTP 410 and pagination must restart from the first page.

- `organization_id: string`

  ID of the Organization.

#### Example

```bash
curl -G https://api.anthropic.com/v1/organizations/analytics/usage_report \
    -H 'anthropic-version: 2026-10-21' \
    -H "Authorization: Bearer $ANTHROPIC_API_KEY" \
    -d 'starting_at=2026-09-01T00:00:00Z'
```

##### Response (200)

```json
{
  "data": [
    {
      "ending_at": "2019-12-27T18:11:19.117Z",
      "results": [
        {
          "cache_creation": {
            "ephemeral_1h_input_tokens": 0,
            "ephemeral_5m_input_tokens": 0
          },
          "cache_read_input_tokens": 0,
          "claude_tag_category": "dm",
          "claude_tag_user_id": "U0123ABCDEF",
          "context_window": "0-200k",
          "inference_geo": "global",
          "model": "claude-opus-5-5",
          "output_tokens": 0,
          "product": "chat",
          "rbac_group_id": "rbac_group_012rppKaSVsmTo6NqRDXQXNF",
          "requests": 0,
          "server_tool_use": {
            "web_search_requests": 10
          },
          "slack_channel_id": "C0123ABCDEF",
          "speed": "fast",
          "uncached_input_tokens": 0
        }
      ],
      "starting_at": "2019-12-27T18:11:19.117Z"
    }
  ],
  "data_refreshed_at": "2019-12-27T18:11:19.117Z",
  "has_more": true,
  "next_page": "next_page",
  "organization_id": "org_013FP9SaFPBg7Kw7fetjn6cF"
}
```

## Beta › Organization › Analytics › User Usage Report

### Get Per-User Token Usage

**GET** `/v1/organizations/analytics/user_usage_report`

[Legacy] Get per-user token usage across a date range.

Returns usage per user, ranked by the chosen token metric; `group_by[]` or `bucket_width` splits a user across several rows. Use this to see which users consume the most tokens. Only usage attributed to a user account is included, so usage with no user account, such as Code Review usage and Claude Tag usage in Slack channels, is left out. Claude Tag one-to-one direct messages are included, with product `claude-tag`, only for members who have connected a Claude account. To see all usage by product, call `GET /v1/organizations/analytics/usage_report` with `group_by[]=product`. Available to organizations on a Claude Enterprise plan. Requires an API key with the `read:analytics` scope.

This endpoint is one of the legacy Claude Enterprise usage and cost reports. For new integrations, use [`GET /v1/organizations/analytics/usage`](https://platform.claude.com/docs/en/api/beta/organization/analytics/usage/list?sdk=http) in the Usage and Cost Analytics API instead. To move an existing integration, see [Migrate from the Claude Enterprise usage and cost reports](https://platform.claude.com/docs/en/manage-claude/usage-cost-analytics-api?sdk=http#migrate-from-enterprise-analytics-reports).

#### Query parameters

- `starting_at: string`

  Start of range, inclusive. RFC 3339 tz-aware. Must be no earlier than 2026-01-01T00:00:00Z and, on the first page, on a UTC day no more than 456 days before the current UTC day.

  format: date-time

- `bucket_width: optional "1d" or "1h" or "1m"`

  Time-bucket granularity. When set, each row's `starting_at` and `ending_at` are populated and one actor may span several rows (one per time bucket with usage). The time bucket counts toward `limit`, so one page can return multiple rows for the same actor. `ending_at` is required when `bucket_width` is set, and with `bucket_width="1m"` the range may span at most 24 hours. When omitted, each row aggregates the requested range with `starting_at` and `ending_at` each rounded down to the hour.

  - `"1d"`

  - `"1h"`

  - `"1m"`

- `"claude_tag_categories[]": optional array of BetaAnalyticsClaudeTagCategory`

  Filter to Claude Tag (Claude in Slack) usage in specific spend categories. Usage with no category never matches. Use `group_by[]=claude_tag_category` to break out per-category values.

  maxItems: 100

  - `"dm"`

  - `"engaged"`

  - `"monitoring"`

  - `"proactive"`

  - `"scheduled"`

- `"claude_tag_user_ids[]": optional array of string`

  Filter to Claude Tag (Claude in Slack) usage attributed to specific Slack users, by Slack user ID (for example `U0123ABCDEF`), not claude.ai user ID. Usage that is not Claude Tag, and Claude Tag usage not attributed to a single user, never matches. Use `group_by[]=claude_tag_user_id` to break out per-user values.

  maxItems: 100

- `"context_windows[]": optional array of BetaAnalyticsContextWindow`

  Filter to specific context-window pricing tiers. Use `group_by[]=context_window` to break out per-tier values.

  maxItems: 100

  - `"0-200k"`

  - `"200k-1M"`

- `ending_at: optional string`

  End of range, exclusive. When omitted, defaults to the earlier of now and `starting_at` + 31 days. The range may span at most 31 days. A `starting_at` or `ending_at` in the last second of a minute, such as 23:59:59, counts as the start of the next minute.

  format: date-time

- `exclude_deleted_users: optional boolean`

  If true, omit rows for users who are deleted (`deleted: true`). A page may contain fewer than `limit` rows; use `has_more` and `next_page` to paginate as usual.

  default: false

- `"group_by[]": optional array of "claude_tag_category" or "claude_tag_user_id" or "context_window" or 6 more`

  Break each actor's row out by the given dimensions. Accepts the same values as the bucketed `/usage_report` endpoint. `limit` bounds (actor × time bucket × dimension) rows — with dimensions or `bucket_width` present, one actor may span several rows.

  maxItems: 100

  - `"claude_tag_category"`

  - `"claude_tag_user_id"`

  - `"context_window"`

  - `"inference_geo"`

  - `"model"`

  - `"product"`

  - `"rbac_group_id"`

  - `"slack_channel_id"`

  - `"speed"`

- `"inference_geos[]": optional array of BetaAnalyticsInferenceGeoFilter`

  Filter to specific inference regions. `not_available` matches rows where the region is unset. Use `group_by[]=inference_geo` to break out per-region values.

  maxItems: 100

  - `"global"`

  - `"not_available"`

  - `"us"`

- `limit: optional number`

  Number of rows per page (1-1000, default 20). One row per actor unless `group_by[]` or `bucket_width` splits an actor across rows; `cost_type`/`token_type` fan-out rows (cost endpoint only) are the exception — they do not count toward this limit, so `data` can exceed it.

  default: 20, minimum: 1, maximum: 1000

- `"models[]": optional array of string`

  Models to include. Defaults to all models. Use `group_by[]=model` to break out per-model values.

  maxItems: 100

- `order: optional "asc" or "desc"`

  Sort direction. Defaults to `desc`.

  default: desc

  - `"asc"`

  - `"desc"`

- `order_by: optional "output_tokens" or "requests" or "total_tokens" or "uncached_input_tokens"`

  Metric to rank actors by. Defaults to `total_tokens`.

  default: total_tokens

  - `"output_tokens"`

  - `"requests"`

  - `"total_tokens"`

  - `"uncached_input_tokens"`

- `page: optional string`

  Opaque cursor from a previous response's `next_page` field.

- `"products[]": optional array of BetaAnalyticsProductFilter`

  Product surfaces to include. Defaults to all products.

  maxItems: 100

  - `"chat"`

  - `"chat_cowork_unified"`

  - `"claude-tag"`

  - `"claude_code"`

  - `"claude_design"`

  - `"claude_in_chrome"`

  - `"claude_meetings"`

  - `"cowork"`

  - `"office_agent"`

  - `"science"`

- `"rbac_group_ids[]": optional array of string`

  Filter to usage attributed to specific RBAC groups. Accepts tagged RBAC group IDs (`rbac_group_...`) or bare group UUIDs. A row matches when the user belonged to any of the listed groups on the (UTC) day the usage occurred; usage with no group attribution never matches.

  maxItems: 100

- `"slack_channel_ids[]": optional array of string`

  Filter to usage originating from specific Slack channels. Use `group_by[]=slack_channel_id` to break out per-channel values.

  maxItems: 100

- `"speeds[]": optional array of "fast" or "standard"`

  Filter to fast or standard inference mode. Use `group_by[]=speed` to break out per-mode values.

  maxItems: 100

  - `"fast"`

  - `"standard"`

- `"user_ids[]": optional array of string`

  Filter to specific users by tagged user ID.

  maxItems: 100

#### Headers

- `"anthropic-version": optional string`

  The version of the Claude API you want to use.

  Read more about versioning and our version history [here](https://platform.claude.com/docs/en/api/versioning?sdk=http).

#### Returns

- `data: array of BetaAnalyticsUsageUsersItem`

  Rows for this page, ranked by `order_by` in the `order` direction. One row per user, or several per user when `group_by[]` or `bucket_width` breaks that user's usage or cost out across rows. Rows split out by `cost_type` or `token_type` (cost endpoint only) stay adjacent and are ranked as one unit.

  - `actor: BetaAnalyticsUserActor`

    The user this row's usage or cost is attributed to. Always a `user_actor`.

    - `BetaAnalyticsUserActor object`

      - `type: "user_actor"`

        Actor type. Always `"user_actor"`.

      - `deleted: boolean`

        True when the account has been deleted, or when the user is no longer a member of the organization or its associated organizations (for example, their membership was removed or they were deprovisioned via your identity provider). `email_address` and `name` follow the rules described on those fields. The `user_id` is still populated for reconciliation.

      - `email_address: string or null`

        The user's email address, including for most users who are no longer members of the organization or its associated organizations. Null when the account has been deleted and for system-minted service accounts, which have no person's mailbox behind them (check `name`). Can also be withheld (null) for a user who is no longer a member.

      - `name: string or null`

        The user's full name. Null when the user has not set a name. Returns `"Deleted User"` when the account itself has been deleted, or when the user is no longer a member of the organization or its associated organizations and the organization has chosen to hide the names of removed users. Otherwise, the name stays populated for removed users, unless `email_address` is withheld. The name is then null too. Rows for system-minted service accounts render the service name (for example, `"Claude Security"`) or null.

      - `user_id: string`

        Tagged user ID.

  - `cache_creation: BetaCacheCreation`

    The number of input tokens for cache creation.

    - `ephemeral_1h_input_tokens: number`

      The number of input tokens used to create the 1 hour cache entry.

      default: 0, minimum: 0

    - `ephemeral_5m_input_tokens: number`

      The number of input tokens used to create the 5 minute cache entry.

      default: 0, minimum: 0

  - `cache_read_input_tokens: number`

    The number of input tokens read from the cache.

  - `claude_tag_category: BetaAnalyticsClaudeTagCategory or null`

    Claude Tag (Claude in Slack) spend category: `engaged` (a person addressed Claude in a channel or thread), `proactive` (Claude responded without being addressed), `scheduled` (a scheduled routine ran), `monitoring` (Claude watching a channel it was asked to monitor), or `dm` (direct messages with Claude). Populated only when `claude_tag_category` is in `group_by[]`; null for usage that is not Claude Tag. New categories may be added over time.

    - `"dm"`

    - `"engaged"`

    - `"monitoring"`

    - `"proactive"`

    - `"scheduled"`

  - `claude_tag_user_id: string or null`

    Slack user ID (for example `U0123ABCDEF`) of the member the Claude Tag (Claude in Slack) usage is attributed to, not a claude.ai user ID. Populated only when `claude_tag_user_id` is in `group_by[]`; null for usage that is not Claude Tag and for Claude Tag usage that is not attributed to a single user (for example `monitoring`, and `proactive` usage Claude initiated), so per-user rows can sum to less than the Claude Tag total. Cannot be combined with `group_by[]=rbac_group_id` or the `rbac_group_ids[]` filter.

  - `context_window: BetaAnalyticsContextWindow or null`

    Context-window pricing tier of the usage or cost. Null unless `context_window` is in `group_by[]`; it can also be null on grouped rows with no context-window tier, such as code execution.

    - `"0-200k"`

    - `"200k-1M"`

  - `ending_at: string or null`

    End of the row's UTC time bucket (exclusive), as an RFC 3339 timestamp; equal to `starting_at` plus one `bucket_width`. Null unless `bucket_width` is set.

    format: date-time

  - `inference_geo: "global" or "us" or null`

    Inference region of the usage or cost. Null unless `inference_geo` is in `group_by[]`; it can also be null on grouped rows where the region is not set (the rows that `inference_geos[]=not_available` matches).

    - `"global"`

    - `"us"`

  - `model: string or null`

    Model that produced the usage or cost, as a model name in the form the `models[]` filter accepts (for example, `claude-opus-5-5`). Null unless `model` is in `group_by[]`; it can also be null on grouped rows whose usage or cost is not attributed to a specific model, such as code execution or some flat fees.

  - `output_tokens: number`

    The number of output tokens generated.

  - `product: string or null`

    Product surface that produced the usage or cost. Null unless product is in `group_by[]`; it can also be null on grouped rows whose usage cannot be attributed to a known surface. Values include `chat`, `claude_code`, `cowork`, `office_agent`, `claude_in_chrome`, `claude_design`, `claude-tag`, `chat_cowork_unified`, `claude_meetings`, and `science`. `claude-tag` is Claude Tag, the Claude product in Slack. `chat_cowork_unified` is Chat and Cowork unified, Cowork's features inside claude.ai chat: chat and Cowork usage by a member who has it turned on is reported under this value instead of `chat` or `cowork`. It is accepted as a filter only where Chat and Cowork unified is available. `claude_meetings` is work that Claude Meetings runs for the organization rather than for a user account. Some of that work is reported under `claude_code` instead, including work from before the organization's reports began to show `claude_meetings`. Other Claude Meetings usage, such as Claude using a member's connectors in a meeting, is reported as a member's own usage and not under `claude_meetings`. `science` is Claude Science. Use of the Claude Science plugin in chat and Cowork can be reported under `chat`, `cowork`, or `chat_cowork_unified` instead. `cc_security_autopatch` is work that Claude Security runs for the organization. Some unattributed usage is reported as "other".

  - `rbac_group_id: string or null`

    RBAC group (team) the usage is attributed to, in the public tagged `rbac_group_...` spelling — the same spelling the activity resources use for this key, so the same team has one id across resources and it round-trips as an `rbac_group_ids[]` filter value. Populated only when `rbac_group_id` is in `group_by[]`. Any-membership semantics: a user in several groups contributes their full usage to each of those groups' rows, so the named-group rows overlap and their sum can exceed the org total. A null value is the single unassigned row: users in no group on that (UTC) day. For the true org total, run the same query without `group_by[]`.

  - `requests: number or null`

    Number of API requests in this row's scope. For sandbox / code-execution events, this counts execution spans rather than HTTP requests (these rows surface with `product: null`).

  - `server_tool_use: BetaAnalyticsServerToolUse`

    Server-side tool usage metrics.

    - `web_search_requests: number`

      The number of web search requests made.

  - `slack_channel_id: string or null`

    Slack channel the usage originated from. Populated only when `slack_channel_id` is in `group_by[]`; null for usage outside Slack, for some Claude Tag usage that has no channel recorded, and for usage recorded before channel attribution was enabled.

  - `speed: "fast" or "standard" or null`

    Inference speed mode of the usage or cost: `fast` or `standard`. Null unless `speed` is in `group_by[]`.

    - `"fast"`

    - `"standard"`

  - `starting_at: string or null`

    Start of the row's UTC time bucket (inclusive), as an RFC 3339 timestamp. Null unless `bucket_width` is set; without `bucket_width`, each row aggregates the requested range with `starting_at` and `ending_at` each rounded down to the hour.

    format: date-time

  - `total_tokens: number`

    Total token count across all token types. This is the value the default `order_by` (`total_tokens`) sorts on.

  - `uncached_input_tokens: number`

    The number of uncached input tokens processed.

- `data_refreshed_at: string or null`

  RFC 3339 timestamp of the export this response was served from. Null when no export yet covers any part of the requested range, in which case `data` is empty. Data beyond this watermark is incomplete; for stable results, set `ending_at` to this value or earlier. Data is typically refreshed every 4 hours. Values can be revised as late events arrive and reconciliation runs, until about 7 days after the end of the calendar month the usage falls in; for example, values for October 1 can change until about November 7.

  format: date-time

- `has_more: boolean`

  Whether another page is available. When true, pass `next_page` as the `page` parameter to fetch it.

- `next_page: string or null`

  Opaque cursor for the next page, or null when `has_more` is false. Pass it as the `page` parameter, keeping the other parameters unchanged. A cursor can expire after the underlying data refreshes; the request then returns HTTP 410 and pagination must restart from the first page.

- `organization_id: string`

  ID of the Organization.

#### Example

```bash
curl -G https://api.anthropic.com/v1/organizations/analytics/user_usage_report \
    -H 'anthropic-version: 2026-10-21' \
    -H "Authorization: Bearer $ANTHROPIC_API_KEY" \
    -d 'starting_at=2026-09-01T00:00:00Z'
```

##### Response (200)

```json
{
  "data": [
    {
      "actor": {
        "deleted": true,
        "email_address": "jane@example.com",
        "name": "Jane Smith",
        "type": "user_actor",
        "user_id": "user_01AbCdEfGhIjKlMnOpQrSt"
      },
      "cache_creation": {
        "ephemeral_1h_input_tokens": 0,
        "ephemeral_5m_input_tokens": 0
      },
      "cache_read_input_tokens": 3200000,
      "claude_tag_category": "dm",
      "claude_tag_user_id": "U0123ABCDEF",
      "context_window": "0-200k",
      "ending_at": "2019-12-27T18:11:19.117Z",
      "inference_geo": "global",
      "model": "claude-opus-5-5",
      "output_tokens": 891000,
      "product": "chat",
      "rbac_group_id": "rbac_group_012rppKaSVsmTo6NqRDXQXNF",
      "requests": 128,
      "server_tool_use": {
        "web_search_requests": 10
      },
      "slack_channel_id": "C0123ABCDEF",
      "speed": "fast",
      "starting_at": "2019-12-27T18:11:19.117Z",
      "total_tokens": 5377000,
      "uncached_input_tokens": 1284500
    }
  ],
  "data_refreshed_at": "2019-12-27T18:11:19.117Z",
  "has_more": true,
  "next_page": "next_page",
  "organization_id": "org_013FP9SaFPBg7Kw7fetjn6cF"
}
```

## Beta › Organization › Analytics › Cost Report

### Get Cost Over Time

**GET** `/v1/organizations/analytics/cost_report`

[Legacy] Get cost in USD over time across a date range.

Returns cost bucketed by minute, hour, or day, optionally broken down by one or more `group_by[]` dimensions, such as model or cost type. Available to organizations on a Claude Enterprise plan. Requires an API key with the `read:analytics` scope.

This endpoint is one of the legacy Claude Enterprise usage and cost reports. For new integrations, use [`GET /v1/organizations/analytics/cost`](https://platform.claude.com/docs/en/api/beta/organization/analytics/cost/list?sdk=http) in the Usage and Cost Analytics API instead. To move an existing integration, see [Migrate from the Claude Enterprise usage and cost reports](https://platform.claude.com/docs/en/manage-claude/usage-cost-analytics-api?sdk=http#migrate-from-enterprise-analytics-reports).

#### Query parameters

- `starting_at: string`

  Start of range, inclusive. RFC 3339 tz-aware. Must be no earlier than 2026-01-01T00:00:00Z and, on the first page, on a UTC day no more than 456 days before the current UTC day.

  format: date-time

- `bucket_width: optional "1d" or "1h" or "1m"`

  Time bucket granularity.

  default: 1d

  - `"1d"`

  - `"1h"`

  - `"1m"`

- `"claude_tag_categories[]": optional array of BetaAnalyticsClaudeTagCategory`

  Filter to Claude Tag (Claude in Slack) usage in specific spend categories. Usage with no category never matches. Use `group_by[]=claude_tag_category` to break out per-category values.

  maxItems: 100

  - `"dm"`

  - `"engaged"`

  - `"monitoring"`

  - `"proactive"`

  - `"scheduled"`

- `"claude_tag_user_ids[]": optional array of string`

  Filter to Claude Tag (Claude in Slack) usage attributed to specific Slack users, by Slack user ID (for example `U0123ABCDEF`), not claude.ai user ID. Usage that is not Claude Tag, and Claude Tag usage not attributed to a single user, never matches. Use `group_by[]=claude_tag_user_id` to break out per-user values.

  maxItems: 100

- `"context_windows[]": optional array of BetaAnalyticsContextWindow`

  Filter to specific context-window pricing tiers. Use `group_by[]=context_window` to break out per-tier values.

  maxItems: 100

  - `"0-200k"`

  - `"200k-1M"`

- `ending_at: optional string`

  End of range, exclusive. When omitted, defaults to the earlier of now and `starting_at` + 31 days. The range may span at most 31 days. A `starting_at` or `ending_at` in the last second of a minute, such as 23:59:59, counts as the start of the next minute.

  format: date-time

- `"group_by[]": optional array of "claude_tag_category" or "claude_tag_user_id" or "context_window" or 8 more`

  Dimensions to break each time bucket out by. Defaults to no grouping (one total per bucket). Each bucket reports at most its top 100 groups; a group beyond that cap has no row in that bucket (there is no remainder row), so grouped buckets are not exhaustive when a dimension has more than 100 distinct values.

  maxItems: 100

  - `"claude_tag_category"`

  - `"claude_tag_user_id"`

  - `"context_window"`

  - `"cost_type"`

  - `"inference_geo"`

  - `"model"`

  - `"product"`

  - `"rbac_group_id"`

  - `"slack_channel_id"`

  - `"speed"`

  - `"token_type"`

- `"inference_geos[]": optional array of BetaAnalyticsInferenceGeoFilter`

  Filter to specific inference regions. `not_available` matches rows where the region is unset. Use `group_by[]=inference_geo` to break out per-region values.

  maxItems: 100

  - `"global"`

  - `"not_available"`

  - `"us"`

- `limit: optional number`

  Maximum number of time buckets per page. Defaults and caps vary by `bucket_width` (`1d`: default 7, max 31; `1h`: default 24, max 168; `1m`: default 60, max 256).

  minimum: 1

- `"models[]": optional array of string`

  Models to include. Defaults to all models. Use `group_by[]=model` to break out per-model values.

  maxItems: 100

- `page: optional string`

  Opaque cursor from a previous response's `next_page` field.

- `"products[]": optional array of BetaAnalyticsProductFilter`

  Product surfaces to include. Defaults to all products. Use `group_by[]=product` to break out per-product values.

  maxItems: 100

  - `"chat"`

  - `"chat_cowork_unified"`

  - `"claude-tag"`

  - `"claude_code"`

  - `"claude_design"`

  - `"claude_in_chrome"`

  - `"claude_meetings"`

  - `"cowork"`

  - `"office_agent"`

  - `"science"`

- `"rbac_group_ids[]": optional array of string`

  Filter to usage attributed to specific RBAC groups. Accepts tagged RBAC group IDs (`rbac_group_...`) or bare group UUIDs. A row matches when the user belonged to any of the listed groups on the (UTC) day the usage occurred; usage with no group attribution never matches.

  maxItems: 100

- `"slack_channel_ids[]": optional array of string`

  Filter to usage originating from specific Slack channels. Use `group_by[]=slack_channel_id` to break out per-channel values.

  maxItems: 100

- `"speeds[]": optional array of "fast" or "standard"`

  Filter to fast or standard inference mode. Use `group_by[]=speed` to break out per-mode values.

  maxItems: 100

  - `"fast"`

  - `"standard"`

- `"user_ids[]": optional array of string`

  Filter to specific users by tagged user ID.

  maxItems: 100

#### Headers

- `"anthropic-version": optional string`

  The version of the Claude API you want to use.

  Read more about versioning and our version history [here](https://platform.claude.com/docs/en/api/versioning?sdk=http).

#### Returns

- `data: array of BetaAnalyticsCostReportTimeBucket`

  Time buckets for this page, oldest first: one per `bucket_width` interval, including intervals with no data (their `results` list is empty). A page holds at most `limit` buckets.

  - `ending_at: string`

    End of the time bucket (exclusive) in RFC 3339 format.

    format: date-time

  - `results: array of BetaAnalyticsCostBucketedResult`

    Rows for this time bucket. Empty when the bucket has no data; otherwise a single combined row when `group_by[]` is omitted, or one row per group (subject to the per-bucket group cap described on the `group_by[]` parameter).

    - `amount: string`

      Amount (post-discount, pre-credit) in fractional cents.

    - `claude_tag_category: BetaAnalyticsClaudeTagCategory or null`

      Claude Tag (Claude in Slack) spend category: `engaged` (a person addressed Claude in a channel or thread), `proactive` (Claude responded without being addressed), `scheduled` (a scheduled routine ran), `monitoring` (Claude watching a channel it was asked to monitor), or `dm` (direct messages with Claude). Populated only when `claude_tag_category` is in `group_by[]`; null for usage that is not Claude Tag. New categories may be added over time.

      - `"dm"`

      - `"engaged"`

      - `"monitoring"`

      - `"proactive"`

      - `"scheduled"`

    - `claude_tag_user_id: string or null`

      Slack user ID (for example `U0123ABCDEF`) of the member the Claude Tag (Claude in Slack) usage is attributed to, not a claude.ai user ID. Populated only when `claude_tag_user_id` is in `group_by[]`; null for usage that is not Claude Tag and for Claude Tag usage that is not attributed to a single user (for example `monitoring`, and `proactive` usage Claude initiated), so per-user rows can sum to less than the Claude Tag total. Cannot be combined with `group_by[]=rbac_group_id` or the `rbac_group_ids[]` filter.

    - `context_window: BetaAnalyticsContextWindow or null`

      Context-window pricing tier of the usage or cost. Null unless `context_window` is in `group_by[]`; it can also be null on grouped rows with no context-window tier, such as code execution.

      - `"0-200k"`

      - `"200k-1M"`

    - `cost_type: BetaAnalyticsCostType or null`

      Cost component when `group_by[]=cost_type`; null otherwise (amount is the combined total).

      - `"code_execution"`

      - `"tokens"`

      - `"web_search"`

    - `currency: string`

      Currency code for the cost amount. Currently always `"USD"`.

      default: USD

    - `inference_geo: "global" or "us" or null`

      Inference region of the usage or cost. Null unless `inference_geo` is in `group_by[]`; it can also be null on grouped rows where the region is not set (the rows that `inference_geos[]=not_available` matches).

      - `"global"`

      - `"us"`

    - `list_amount: string`

      List-price amount (pre-discount) in fractional cents.

    - `model: string or null`

      Model that produced the usage or cost, as a model name in the form the `models[]` filter accepts (for example, `claude-opus-5-5`). Null unless `model` is in `group_by[]`; it can also be null on grouped rows whose usage or cost is not attributed to a specific model, such as code execution or some flat fees.

    - `product: string or null`

      Product surface that produced the usage or cost. Null unless product is in `group_by[]`; it can also be null on grouped rows whose usage cannot be attributed to a known surface. Values include `chat`, `claude_code`, `cowork`, `office_agent`, `claude_in_chrome`, `claude_design`, `claude-tag`, `chat_cowork_unified`, `claude_meetings`, and `science`. `claude-tag` is Claude Tag, the Claude product in Slack. `chat_cowork_unified` is Chat and Cowork unified, Cowork's features inside claude.ai chat: chat and Cowork usage by a member who has it turned on is reported under this value instead of `chat` or `cowork`. It is accepted as a filter only where Chat and Cowork unified is available. `claude_meetings` is work that Claude Meetings runs for the organization rather than for a user account. Some of that work is reported under `claude_code` instead, including work from before the organization's reports began to show `claude_meetings`. Other Claude Meetings usage, such as Claude using a member's connectors in a meeting, is reported as a member's own usage and not under `claude_meetings`. `science` is Claude Science. Use of the Claude Science plugin in chat and Cowork can be reported under `chat`, `cowork`, or `chat_cowork_unified` instead. `cc_security_autopatch` is work that Claude Security runs for the organization. Some unattributed usage is reported as "other".

    - `rbac_group_id: string or null`

      RBAC group (team) the usage is attributed to, in the public tagged `rbac_group_...` spelling — the same spelling the activity resources use for this key, so the same team has one id across resources and it round-trips as an `rbac_group_ids[]` filter value. Populated only when `rbac_group_id` is in `group_by[]`. Any-membership semantics: a user in several groups contributes their full usage to each of those groups' rows, so the named-group rows overlap and their sum can exceed the org total. A null value is the single unassigned row: users in no group on that (UTC) day. For the true org total, run the same query without `group_by[]`.

    - `requests: number or null`

      Number of API requests in this row's scope. Null when `group_by` includes `cost_type` or `token_type` (the count has no per-component attribution; read it from the ungrouped response). For sandbox / code-execution events, this counts execution spans rather than HTTP requests (these rows surface with `product: null`).

    - `slack_channel_id: string or null`

      Slack channel the usage originated from. Populated only when `slack_channel_id` is in `group_by[]`; null for usage outside Slack, for some Claude Tag usage that has no channel recorded, and for usage recorded before channel attribution was enabled.

    - `speed: "fast" or "standard" or null`

      Inference speed mode of the usage or cost: `fast` or `standard`. Null unless `speed` is in `group_by[]`.

      - `"fast"`

      - `"standard"`

    - `token_type: BetaAnalyticsTokenType or null`

      Token type when `group_by[]=token_type` and `cost_type=tokens`; null otherwise.

      - `"cache_creation.ephemeral_1h_input_tokens"`

      - `"cache_creation.ephemeral_5m_input_tokens"`

      - `"cache_read_input_tokens"`

      - `"output_tokens"`

      - `"uncached_input_tokens"`

  - `starting_at: string`

    Start of the time bucket (inclusive) in RFC 3339 format.

    format: date-time

- `data_refreshed_at: string or null`

  RFC 3339 timestamp of the newest data refresh this request reads, determined when the first page is served. Later pages return the same value unless the first page returned null. Null when no export yet covers any part of the requested range, in which case every bucket's `results` list is empty. Buckets beyond this watermark are incomplete; for stable results, set `ending_at` to this value or earlier. Data is typically refreshed every 4 hours. Values can be revised as late events arrive and reconciliation runs, until about 7 days after the end of the calendar month the usage falls in; for example, values for October 1 can change until about November 7.

  format: date-time

- `has_more: boolean`

  Whether another page is available. When true, pass `next_page` as the `page` parameter to fetch it.

- `next_page: string or null`

  Opaque cursor for the next page, or null when `has_more` is false. Pass it as the `page` parameter, keeping the other parameters unchanged. A cursor can expire after the underlying data refreshes; the request then returns HTTP 410 and pagination must restart from the first page.

- `organization_id: string`

  ID of the Organization.

#### Example

```bash
curl -G https://api.anthropic.com/v1/organizations/analytics/cost_report \
    -H 'anthropic-version: 2026-10-21' \
    -H "Authorization: Bearer $ANTHROPIC_API_KEY" \
    -d 'starting_at=2026-09-01T00:00:00Z'
```

##### Response (200)

```json
{
  "data": [
    {
      "ending_at": "2019-12-27T18:11:19.117Z",
      "results": [
        {
          "amount": "amount",
          "claude_tag_category": "dm",
          "claude_tag_user_id": "U0123ABCDEF",
          "context_window": "0-200k",
          "cost_type": "code_execution",
          "currency": "USD",
          "inference_geo": "global",
          "list_amount": "list_amount",
          "model": "claude-opus-5-5",
          "product": "chat",
          "rbac_group_id": "rbac_group_012rppKaSVsmTo6NqRDXQXNF",
          "requests": 0,
          "slack_channel_id": "C0123ABCDEF",
          "speed": "fast",
          "token_type": "cache_creation.ephemeral_1h_input_tokens"
        }
      ],
      "starting_at": "2019-12-27T18:11:19.117Z"
    }
  ],
  "data_refreshed_at": "2019-12-27T18:11:19.117Z",
  "has_more": true,
  "next_page": "next_page",
  "organization_id": "org_013FP9SaFPBg7Kw7fetjn6cF"
}
```

## Beta › Organization › Analytics › User Cost Report

### Get Per-User Cost

**GET** `/v1/organizations/analytics/user_cost_report`

[Legacy] Get per-user cost in USD across a date range.

Returns cost per user, ranked by spend; `group_by[]` or `bucket_width` splits a user across several rows. Use this to see which users account for the most cost. Only cost attributed to a user account is included, so cost with no user account, such as Code Review usage and Claude Tag usage in Slack channels, is left out. Claude Tag one-to-one direct messages are included, with product `claude-tag`, only for members who have connected a Claude account. To see all cost by product, call `GET /v1/organizations/analytics/cost_report` with `group_by[]=product`. Available to organizations on a Claude Enterprise plan. Requires an API key with the `read:analytics` scope.

This endpoint is one of the legacy Claude Enterprise usage and cost reports. For new integrations, use [`GET /v1/organizations/analytics/cost`](https://platform.claude.com/docs/en/api/beta/organization/analytics/cost/list?sdk=http) in the Usage and Cost Analytics API instead. To move an existing integration, see [Migrate from the Claude Enterprise usage and cost reports](https://platform.claude.com/docs/en/manage-claude/usage-cost-analytics-api?sdk=http#migrate-from-enterprise-analytics-reports).

#### Query parameters

- `starting_at: string`

  Start of range, inclusive. RFC 3339 tz-aware. Must be no earlier than 2026-01-01T00:00:00Z and, on the first page, on a UTC day no more than 456 days before the current UTC day.

  format: date-time

- `bucket_width: optional "1d" or "1h" or "1m"`

  Time-bucket granularity. When set, each row's `starting_at` and `ending_at` are populated and one actor may span several rows (one per time bucket with usage). The time bucket counts toward `limit`, so one page can return multiple rows for the same actor. `ending_at` is required when `bucket_width` is set, and with `bucket_width="1m"` the range may span at most 24 hours. When omitted, each row aggregates the requested range with `starting_at` and `ending_at` each rounded down to the hour.

  - `"1d"`

  - `"1h"`

  - `"1m"`

- `"claude_tag_categories[]": optional array of BetaAnalyticsClaudeTagCategory`

  Filter to Claude Tag (Claude in Slack) usage in specific spend categories. Usage with no category never matches. Use `group_by[]=claude_tag_category` to break out per-category values.

  maxItems: 100

  - `"dm"`

  - `"engaged"`

  - `"monitoring"`

  - `"proactive"`

  - `"scheduled"`

- `"claude_tag_user_ids[]": optional array of string`

  Filter to Claude Tag (Claude in Slack) usage attributed to specific Slack users, by Slack user ID (for example `U0123ABCDEF`), not claude.ai user ID. Usage that is not Claude Tag, and Claude Tag usage not attributed to a single user, never matches. Use `group_by[]=claude_tag_user_id` to break out per-user values.

  maxItems: 100

- `"context_windows[]": optional array of BetaAnalyticsContextWindow`

  Filter to specific context-window pricing tiers. Use `group_by[]=context_window` to break out per-tier values.

  maxItems: 100

  - `"0-200k"`

  - `"200k-1M"`

- `ending_at: optional string`

  End of range, exclusive. When omitted, defaults to the earlier of now and `starting_at` + 31 days. The range may span at most 31 days. A `starting_at` or `ending_at` in the last second of a minute, such as 23:59:59, counts as the start of the next minute.

  format: date-time

- `exclude_deleted_users: optional boolean`

  If true, omit rows for users who are deleted (`deleted: true`). A page may contain fewer than `limit` rows; use `has_more` and `next_page` to paginate as usual.

  default: false

- `"group_by[]": optional array of "claude_tag_category" or "claude_tag_user_id" or "context_window" or 8 more`

  Break each actor's row out by the given dimensions. Accepts the same values as the bucketed `/cost_report` endpoint. The `product`, `model`, `context_window`, `inference_geo`, and `speed` dimensions — and the time bucket, when `bucket_width` is set — count toward `limit`. `cost_type` and `token_type` do not: `cost_type` returns one row per cost component (tokens, web search, code execution); `token_type` returns one row per token type, each with `cost_type: "tokens"`; combining both returns the per-token-type rows plus the web-search and code-execution rows. A page can therefore contain more rows than `limit` when `cost_type` or `token_type` is requested.

  maxItems: 100

  - `"claude_tag_category"`

  - `"claude_tag_user_id"`

  - `"context_window"`

  - `"cost_type"`

  - `"inference_geo"`

  - `"model"`

  - `"product"`

  - `"rbac_group_id"`

  - `"slack_channel_id"`

  - `"speed"`

  - `"token_type"`

- `"inference_geos[]": optional array of BetaAnalyticsInferenceGeoFilter`

  Filter to specific inference regions. `not_available` matches rows where the region is unset. Use `group_by[]=inference_geo` to break out per-region values.

  maxItems: 100

  - `"global"`

  - `"not_available"`

  - `"us"`

- `limit: optional number`

  Number of rows per page (1-1000, default 20). One row per actor unless `group_by[]` or `bucket_width` splits an actor across rows; `cost_type`/`token_type` fan-out rows (cost endpoint only) are the exception — they do not count toward this limit, so `data` can exceed it.

  default: 20, minimum: 1, maximum: 1000

- `"models[]": optional array of string`

  Models to include. Defaults to all models. Use `group_by[]=model` to break out per-model values.

  maxItems: 100

- `order: optional "asc" or "desc"`

  Sort direction. Defaults to `desc`.

  default: desc

  - `"asc"`

  - `"desc"`

- `order_by: optional "amount" or "list_amount"`

  Metric to rank actors by. Defaults to `amount`.

  default: amount

  - `"amount"`

  - `"list_amount"`

- `page: optional string`

  Opaque cursor from a previous response's `next_page` field.

- `"products[]": optional array of BetaAnalyticsProductFilter`

  Product surfaces to include. Defaults to all products.

  maxItems: 100

  - `"chat"`

  - `"chat_cowork_unified"`

  - `"claude-tag"`

  - `"claude_code"`

  - `"claude_design"`

  - `"claude_in_chrome"`

  - `"claude_meetings"`

  - `"cowork"`

  - `"office_agent"`

  - `"science"`

- `"rbac_group_ids[]": optional array of string`

  Filter to usage attributed to specific RBAC groups. Accepts tagged RBAC group IDs (`rbac_group_...`) or bare group UUIDs. A row matches when the user belonged to any of the listed groups on the (UTC) day the usage occurred; usage with no group attribution never matches.

  maxItems: 100

- `"slack_channel_ids[]": optional array of string`

  Filter to usage originating from specific Slack channels. Use `group_by[]=slack_channel_id` to break out per-channel values.

  maxItems: 100

- `"speeds[]": optional array of "fast" or "standard"`

  Filter to fast or standard inference mode. Use `group_by[]=speed` to break out per-mode values.

  maxItems: 100

  - `"fast"`

  - `"standard"`

- `"user_ids[]": optional array of string`

  Filter to specific users by tagged user ID.

  maxItems: 100

#### Headers

- `"anthropic-version": optional string`

  The version of the Claude API you want to use.

  Read more about versioning and our version history [here](https://platform.claude.com/docs/en/api/versioning?sdk=http).

#### Returns

- `data: array of BetaAnalyticsCostUsersItem`

  Rows for this page, ranked by `order_by` in the `order` direction. One row per user, or several per user when `group_by[]` or `bucket_width` breaks that user's usage or cost out across rows. Rows split out by `cost_type` or `token_type` (cost endpoint only) stay adjacent and are ranked as one unit.

  - `actor: BetaAnalyticsUserActor`

    The user this row's usage or cost is attributed to. Always a `user_actor`.

    - `BetaAnalyticsUserActor object`

      - `type: "user_actor"`

        Actor type. Always `"user_actor"`.

      - `deleted: boolean`

        True when the account has been deleted, or when the user is no longer a member of the organization or its associated organizations (for example, their membership was removed or they were deprovisioned via your identity provider). `email_address` and `name` follow the rules described on those fields. The `user_id` is still populated for reconciliation.

      - `email_address: string or null`

        The user's email address, including for most users who are no longer members of the organization or its associated organizations. Null when the account has been deleted and for system-minted service accounts, which have no person's mailbox behind them (check `name`). Can also be withheld (null) for a user who is no longer a member.

      - `name: string or null`

        The user's full name. Null when the user has not set a name. Returns `"Deleted User"` when the account itself has been deleted, or when the user is no longer a member of the organization or its associated organizations and the organization has chosen to hide the names of removed users. Otherwise, the name stays populated for removed users, unless `email_address` is withheld. The name is then null too. Rows for system-minted service accounts render the service name (for example, `"Claude Security"`) or null.

      - `user_id: string`

        Tagged user ID.

  - `amount: string`

    Amount (post-discount, pre-credit) in fractional cents (minor units).

  - `claude_tag_category: BetaAnalyticsClaudeTagCategory or null`

    Claude Tag (Claude in Slack) spend category: `engaged` (a person addressed Claude in a channel or thread), `proactive` (Claude responded without being addressed), `scheduled` (a scheduled routine ran), `monitoring` (Claude watching a channel it was asked to monitor), or `dm` (direct messages with Claude). Populated only when `claude_tag_category` is in `group_by[]`; null for usage that is not Claude Tag. New categories may be added over time.

    - `"dm"`

    - `"engaged"`

    - `"monitoring"`

    - `"proactive"`

    - `"scheduled"`

  - `claude_tag_user_id: string or null`

    Slack user ID (for example `U0123ABCDEF`) of the member the Claude Tag (Claude in Slack) usage is attributed to, not a claude.ai user ID. Populated only when `claude_tag_user_id` is in `group_by[]`; null for usage that is not Claude Tag and for Claude Tag usage that is not attributed to a single user (for example `monitoring`, and `proactive` usage Claude initiated), so per-user rows can sum to less than the Claude Tag total. Cannot be combined with `group_by[]=rbac_group_id` or the `rbac_group_ids[]` filter.

  - `context_window: BetaAnalyticsContextWindow or null`

    Context-window pricing tier of the usage or cost. Null unless `context_window` is in `group_by[]`; it can also be null on grouped rows with no context-window tier, such as code execution.

    - `"0-200k"`

    - `"200k-1M"`

  - `cost_type: BetaAnalyticsCostType or null`

    Cost component breakdown; null when returning the combined total.

    - `"code_execution"`

    - `"tokens"`

    - `"web_search"`

  - `currency: string`

    Currency code for the cost amount. Currently always `"USD"`.

    default: USD

  - `ending_at: string or null`

    End of the row's UTC time bucket (exclusive), as an RFC 3339 timestamp; equal to `starting_at` plus one `bucket_width`. Null unless `bucket_width` is set.

    format: date-time

  - `inference_geo: "global" or "us" or null`

    Inference region of the usage or cost. Null unless `inference_geo` is in `group_by[]`; it can also be null on grouped rows where the region is not set (the rows that `inference_geos[]=not_available` matches).

    - `"global"`

    - `"us"`

  - `list_amount: string`

    List-price amount (pre-discount) in fractional cents.

  - `model: string or null`

    Model that produced the usage or cost, as a model name in the form the `models[]` filter accepts (for example, `claude-opus-5-5`). Null unless `model` is in `group_by[]`; it can also be null on grouped rows whose usage or cost is not attributed to a specific model, such as code execution or some flat fees.

  - `product: string or null`

    Product surface that produced the usage or cost. Null unless product is in `group_by[]`; it can also be null on grouped rows whose usage cannot be attributed to a known surface. Values include `chat`, `claude_code`, `cowork`, `office_agent`, `claude_in_chrome`, `claude_design`, `claude-tag`, `chat_cowork_unified`, `claude_meetings`, and `science`. `claude-tag` is Claude Tag, the Claude product in Slack. `chat_cowork_unified` is Chat and Cowork unified, Cowork's features inside claude.ai chat: chat and Cowork usage by a member who has it turned on is reported under this value instead of `chat` or `cowork`. It is accepted as a filter only where Chat and Cowork unified is available. `claude_meetings` is work that Claude Meetings runs for the organization rather than for a user account. Some of that work is reported under `claude_code` instead, including work from before the organization's reports began to show `claude_meetings`. Other Claude Meetings usage, such as Claude using a member's connectors in a meeting, is reported as a member's own usage and not under `claude_meetings`. `science` is Claude Science. Use of the Claude Science plugin in chat and Cowork can be reported under `chat`, `cowork`, or `chat_cowork_unified` instead. `cc_security_autopatch` is work that Claude Security runs for the organization. Some unattributed usage is reported as "other".

  - `rbac_group_id: string or null`

    RBAC group (team) the usage is attributed to, in the public tagged `rbac_group_...` spelling — the same spelling the activity resources use for this key, so the same team has one id across resources and it round-trips as an `rbac_group_ids[]` filter value. Populated only when `rbac_group_id` is in `group_by[]`. Any-membership semantics: a user in several groups contributes their full usage to each of those groups' rows, so the named-group rows overlap and their sum can exceed the org total. A null value is the single unassigned row: users in no group on that (UTC) day. For the true org total, run the same query without `group_by[]`.

  - `requests: number or null`

    Number of API requests in this row's scope. Null when `group_by` includes `cost_type` or `token_type` (the count has no per-component attribution; read it from the ungrouped response). For sandbox / code-execution events, this counts execution spans rather than HTTP requests (these rows surface with `product: null`).

  - `slack_channel_id: string or null`

    Slack channel the usage originated from. Populated only when `slack_channel_id` is in `group_by[]`; null for usage outside Slack, for some Claude Tag usage that has no channel recorded, and for usage recorded before channel attribution was enabled.

  - `speed: "fast" or "standard" or null`

    Inference speed mode of the usage or cost: `fast` or `standard`. Null unless `speed` is in `group_by[]`.

    - `"fast"`

    - `"standard"`

  - `starting_at: string or null`

    Start of the row's UTC time bucket (inclusive), as an RFC 3339 timestamp. Null unless `bucket_width` is set; without `bucket_width`, each row aggregates the requested range with `starting_at` and `ending_at` each rounded down to the hour.

    format: date-time

  - `token_type: BetaAnalyticsTokenType or null`

    Token type when `cost_type` is `tokens`; null otherwise.

    - `"cache_creation.ephemeral_1h_input_tokens"`

    - `"cache_creation.ephemeral_5m_input_tokens"`

    - `"cache_read_input_tokens"`

    - `"output_tokens"`

    - `"uncached_input_tokens"`

- `data_refreshed_at: string or null`

  RFC 3339 timestamp of the export this response was served from. Null when no export yet covers any part of the requested range, in which case `data` is empty. Data beyond this watermark is incomplete; for stable results, set `ending_at` to this value or earlier. Data is typically refreshed every 4 hours. Values can be revised as late events arrive and reconciliation runs, until about 7 days after the end of the calendar month the usage falls in; for example, values for October 1 can change until about November 7.

  format: date-time

- `has_more: boolean`

  Whether another page is available. When true, pass `next_page` as the `page` parameter to fetch it.

- `next_page: string or null`

  Opaque cursor for the next page, or null when `has_more` is false. Pass it as the `page` parameter, keeping the other parameters unchanged. A cursor can expire after the underlying data refreshes; the request then returns HTTP 410 and pagination must restart from the first page.

- `organization_id: string`

  ID of the Organization.

#### Example

```bash
curl -G https://api.anthropic.com/v1/organizations/analytics/user_cost_report \
    -H 'anthropic-version: 2026-10-21' \
    -H "Authorization: Bearer $ANTHROPIC_API_KEY" \
    -d 'starting_at=2026-09-01T00:00:00Z'
```

##### Response (200)

```json
{
  "data": [
    {
      "actor": {
        "deleted": true,
        "email_address": "jane@example.com",
        "name": "Jane Smith",
        "type": "user_actor",
        "user_id": "user_01AbCdEfGhIjKlMnOpQrSt"
      },
      "amount": "41280.000000",
      "claude_tag_category": "dm",
      "claude_tag_user_id": "U0123ABCDEF",
      "context_window": "0-200k",
      "cost_type": "code_execution",
      "currency": "USD",
      "ending_at": "2019-12-27T18:11:19.117Z",
      "inference_geo": "global",
      "list_amount": "51600.000000",
      "model": "claude-opus-5-5",
      "product": "chat",
      "rbac_group_id": "rbac_group_012rppKaSVsmTo6NqRDXQXNF",
      "requests": 128,
      "slack_channel_id": "C0123ABCDEF",
      "speed": "fast",
      "starting_at": "2019-12-27T18:11:19.117Z",
      "token_type": "cache_creation.ephemeral_1h_input_tokens"
    }
  ],
  "data_refreshed_at": "2019-12-27T18:11:19.117Z",
  "has_more": true,
  "next_page": "next_page",
  "organization_id": "org_013FP9SaFPBg7Kw7fetjn6cF"
}
```

## Beta › Organization › Spend Limits

### Set Spend Limit

**POST** `/v1/organizations/spend_limits`

Set a spend limit.

Upsert keyed on (scope, period): setting a limit that already exists
overwrites it in place. A Claude Enterprise organization sets `user`
limits. Its seat-tier, group, and organization-level defaults are configured
in claude.ai. A Claude Console organization sets `organization` and
`workspace` limits, which are monthly and always carry an amount. Setting those
limits is in an early access preview. To request access, contact your
Anthropic account team.

#### Headers

- `"anthropic-version": optional string`

  The version of the Claude API you want to use.

  Read more about versioning and our version history [here](https://platform.claude.com/docs/en/api/versioning?sdk=http).

- `"anthropic-beta": optional array of AnthropicBeta`

  Optional header to specify the beta version(s) you want to use.

  - `string`

  - `"computer-use-2024-10-22"`

  - `"computer-use-2025-01-24"`

  - `"output-128k-2025-02-19"`

  - `"mcp-client-2025-04-04"`

  - `"mcp-client-2025-11-20"`

  - `"dev-full-thinking-2025-05-14"`

  - `"interleaved-thinking-2025-05-14"`

  - `"code-execution-2025-05-22"`

  - `"context-1m-2025-08-07"`

  - `"context-management-2025-06-27"`

  - `"model-context-window-exceeded-2025-08-26"`

  - `"fast-mode-2026-02-01"`

  - `"output-300k-2026-03-24"`

  - `"user-profiles-2026-03-24"`

  - `"user-profiles-2026-08-18"`

  - `"user-profiles-2026-09-04"`

  - `"advisor-tool-2026-03-01"`

  - `"managed-agents-2026-04-01"`

  - `"dreaming-2026-04-21"`

  - `"thinking-token-count-2026-05-13"`

  - `"server-side-fallback-2026-06-01"`

  - `"server-side-fallback-2026-07-01"`

  - `"fallback-credit-2026-06-01"`

  - `"fallback-credit-2026-07-01"`

  - `"agent-memory-2026-07-22"`

  - `"mid-conversation-tool-changes-2026-07-01"`

  - `"compact-2026-01-12"`

  - `"computer-use-2025-11-24"`

  - `"mcp-tunnels-2026-06-22"`

  - `"structured-outputs-2025-11-13"`

  - `"task-budgets-2026-03-13"`

  - `"thinking-display-updates-2026-08-18"`

  - `"mid-conversation-output-config-2026-07-01"`

  - `"thinking-binding-controls-2026-08-01"`

  - `"mid-conversation-system-clear-at-2026-08-21"`

  - `"compact-2026-09-04"`

  - `"inline-tools-2026-09-15"`

  - `"mcp-client-2026-09-15"`

  - `"ce-plugins-2026-09-01"`

  - `"spend-limit-reads-2026-09-26"`

  - `"telemetry-destinations-2026-08-11"`

  - `"webhooks-2026-10-07"`

  - `"admin-user-sign-out-2026-10-08"`

  - `"message-threads-2026-08-12"`

  - `"analytics-usage-cost-2026-08-24"`

  - `"experimental-claude-tag-2026-10-21"`

  - `"admin-ip-allowlist-2026-10-22"`

  - `"ce-claude-code-managed-settings-2026-10-06"`

  - `"ce-connectors-2026-09-16"`

  - `"ce-project-tags-2026-10-09"`

  - `"efs-2026-10-01"`

  - `"google-managed-data-controls-2026-09-01"`

  - `"mcp-client-2026-11-21"`

  - `"platform-efs-attestation-2026-11-05"`

  - `"resumption-2026-10-08"`

  - `"thinking-display-titles-2026-12-01"`

  - `"user-profiles-billing-2026-10-01"`

#### Body parameters

- `amount: string or null`

  Limit amount as a non-negative integer decimal string in the minor unit of the organization's billing currency (cents for USD): "50000" is $500.00. `null` sets an explicit no-limit override for this scope and `period` only — each period resolves independently, so caps for other periods still apply.

- `scope: BetaSpendLimitUserScope or BetaSpendLimitOrganizationScope or BetaSpendLimitWorkspaceScope`

  What the limit applies to. Claude Enterprise organizations set `user` limits. Claude Console organizations set `organization` and `workspace` limits. Any other combination returns 400. Setting `organization` and `workspace` limits through the API is in an early access preview. To request access, contact your Anthropic account team.

  - `BetaSpendLimitUserScope object`

    Scope selecting a single member of the organization.

    - `type: "user"`

      Scope type. Always `user` for this scope.

      default: user

    - `user_id: string`

      Tagged ID of the member the spend limit applies to.

  - `BetaSpendLimitOrganizationScope object`

    - `type: "organization"`

      default: organization

  - `BetaSpendLimitWorkspaceScope object`

    Scope selecting one workspace of a Claude Console organization.

    - `type: "workspace"`

      Scope type. Always `workspace` for this scope.

      default: workspace

    - `workspace_id: string`

      Tagged ID of the workspace the spend limit applies to.

- `period: optional BetaSpendLimitPeriod`

  - `"daily"`

  - `"monthly"`

  - `"weekly"`

#### Returns

- `BetaSpendLimit object`

  A configured spend limit: a cap on metered spend for one scope and period.

  - `type: "spend_limit"`

    Object type. Always `spend_limit`.

    default: spend_limit

  - `id: string`

    Unique tagged ID of the spend limit (`spl_...`).

  - `amount: string or null`

    Limit amount as a non-negative integer decimal string in the minor unit of `currency` (cents for USD): "50000" is $500.00. `null` means no numeric cap is configured at this scope — see the effective report for whether a limit applies.

  - `auto_raise: BetaSpendLimitAutoRaise or null`

    Read-only. The automatic raise on this limit, or `null` if it has none. Only a Claude Enterprise member's per-user limit can have one. The raise is set when the member's spend-limit increase request is approved automatically, and Anthropic reverts the limit some time after the raise's `expires_at`. Setting the limit to a different amount before the revert, through this API or in claude.ai, ends the raise for good: this field becomes `null` and the limit is not reverted, even if a later write sets the raised amount again. Setting the same amount leaves the raise in place, and the limit still reverts. A later period's automatic approval can start a new raise on the same limit.

    - `expires_at: string`

      RFC 3339 datetime at which the raise expires: the start of the limit's next period. The limit keeps the raised amount until Anthropic reverts it some time later, so this can be in the past.

      format: date-time

    - `reverts_to: BetaSpendLimitAutoRaiseRevertsTo`

      What the revert does: restore the member's earlier per-user amount, or remove this limit so an inherited one applies again.

      - `BetaSpendLimitAutoRaiseRevertsToAmount object`

        The member had a per-user limit before the raise. The revert restores
        this amount.

        - `type: "amount"`

          Always `amount` for this variant.

          default: amount

        - `amount: string`

          The per-user limit the member had before the raise, as a non-negative integer decimal string in the minor unit of the limit's `currency`.

      - `BetaSpendLimitAutoRaiseRevertsToInherited object`

        The member had no per-user limit for this period before the raise. The
        revert removes this limit, and any inherited limit applies again.

        - `type: "inherited"`

          Always `inherited` for this variant.

          default: inherited

    - `spend_limit_increase_request_id: string`

      Tagged ID (`slir_...`) of the spend-limit increase request whose automatic approval set this limit.

  - `created_at: string`

    RFC 3339 datetime at which the spend limit was created.

    format: date-time

  - `currency: string`

    ISO 4217 code of the organization's billing currency; the unit for `amount`.

  - `is_enabled: boolean`

    Read-only. `false` when extra usage is switched off for this organization (`organization` limit); `amount` is kept and applies again when it's switched back on. Always `true` for other limits.

  - `period: BetaSpendLimitPeriod`

    Length of the window the limit resets over. `amount` caps spend within each period.

    - `"daily"`

    - `"monthly"`

    - `"weekly"`

  - `scope: BetaSpendLimitUserScope or BetaSpendLimitSeatTierScope or BetaSpendLimitRBACGroupScope or 4 more`

    What the limit applies to. A tagged union on `type`; each variant carries the identifier for its scope.

    - `BetaSpendLimitUserScope object`

      Scope selecting a single member of the organization.

      - `type: "user"`

        Scope type. Always `user` for this scope.

        default: user

      - `user_id: string`

        Tagged ID of the member the spend limit applies to.

    - `BetaSpendLimitSeatTierScope object`

      - `type: "seat_tier"`

        default: seat_tier

      - `seat_tier: string`

    - `BetaSpendLimitRBACGroupScope object`

      - `type: "rbac_group"`

        default: rbac_group

      - `rbac_group_id: string`

    - `BetaSpendLimitOrganizationServiceScope object`

      - `type: "organization_service"`

        default: organization_service

      - `service: string`

    - `BetaSpendLimitOrganizationScope object`

      - `type: "organization"`

        default: organization

    - `BetaSpendLimitWorkspaceScope object`

      Scope selecting one workspace of a Claude Console organization.

      - `type: "workspace"`

        Scope type. Always `workspace` for this scope.

        default: workspace

      - `workspace_id: string`

        Tagged ID of the workspace the spend limit applies to.

    - `BetaSpendLimitUsageTierScope object`

      Scope of the monthly spend cap Anthropic sets for a Claude Console
      organization from its usage tier, or a higher cap Anthropic granted the
      organization. Read-only; its `created_at` and `updated_at` are the
      organization's creation time, so `amount` can change while `updated_at` stays
      the same.

      - `type: "usage_tier"`

        Scope type. Always `usage_tier` for this scope.

        default: usage_tier

  - `updated_at: string`

    RFC 3339 datetime at which the spend limit was last modified.

    format: date-time

#### Errors

Any method can also return the general [HTTP errors](https://platform.claude.com/docs/en/api/errors?sdk=http).

Each code below is the value of `error.details.error_code` in the response body.

- `sandbox_egress_restricted` (HTTP status 403)

  The request came from a Claude sandbox with restricted network access, which is not allowed to make this request. Send it from outside the sandbox, or from a sandbox with unrestricted network access.

- `spend_limits_admin_api_writes_not_enabled` (HTTP status 403)

  The organization cannot retrieve, set or delete spend limits with an Admin API credential.

#### Example

```bash
curl https://api.anthropic.com/v1/organizations/spend_limits \
    -H 'Content-Type: application/json' \
    -H 'anthropic-version: 2026-10-21' \
    -H "Authorization: Bearer $ANTHROPIC_API_KEY" \
    -d '{
          "amount": "50000",
          "scope": {
            "type": "user",
            "user_id": "user_01WxYzAbCdEfGhJkMnPqRsTu"
          },
          "period": "monthly"
        }'
```

##### Response (200)

```json
{
  "id": "id",
  "amount": "50000",
  "auto_raise": {
    "expires_at": "2019-12-27T18:11:19.117Z",
    "reverts_to": {
      "amount": "50000",
      "type": "amount"
    },
    "spend_limit_increase_request_id": "spend_limit_increase_request_id"
  },
  "created_at": "2019-12-27T18:11:19.117Z",
  "currency": "USD",
  "is_enabled": true,
  "period": "daily",
  "scope": {
    "type": "user",
    "user_id": "user_01WxYzAbCdEfGhJkMnPqRsTu"
  },
  "type": "spend_limit",
  "updated_at": "2019-12-27T18:11:19.117Z"
}
```

### Get Spend Limit

**GET** `/v1/organizations/spend_limits/{spend_limit_id}`

Retrieve a spend limit by ID.

#### Path parameters

- `spend_limit_id: string`

  ID of the Spend Limit.

#### Headers

- `"anthropic-version": optional string`

  The version of the Claude API you want to use.

  Read more about versioning and our version history [here](https://platform.claude.com/docs/en/api/versioning?sdk=http).

#### Returns

- `BetaSpendLimit object`

  A configured spend limit: a cap on metered spend for one scope and period.

  - `type: "spend_limit"`

    Object type. Always `spend_limit`.

    default: spend_limit

  - `id: string`

    Unique tagged ID of the spend limit (`spl_...`).

  - `amount: string or null`

    Limit amount as a non-negative integer decimal string in the minor unit of `currency` (cents for USD): "50000" is $500.00. `null` means no numeric cap is configured at this scope — see the effective report for whether a limit applies.

  - `auto_raise: BetaSpendLimitAutoRaise or null`

    Read-only. The automatic raise on this limit, or `null` if it has none. Only a Claude Enterprise member's per-user limit can have one. The raise is set when the member's spend-limit increase request is approved automatically, and Anthropic reverts the limit some time after the raise's `expires_at`. Setting the limit to a different amount before the revert, through this API or in claude.ai, ends the raise for good: this field becomes `null` and the limit is not reverted, even if a later write sets the raised amount again. Setting the same amount leaves the raise in place, and the limit still reverts. A later period's automatic approval can start a new raise on the same limit.

    - `expires_at: string`

      RFC 3339 datetime at which the raise expires: the start of the limit's next period. The limit keeps the raised amount until Anthropic reverts it some time later, so this can be in the past.

      format: date-time

    - `reverts_to: BetaSpendLimitAutoRaiseRevertsTo`

      What the revert does: restore the member's earlier per-user amount, or remove this limit so an inherited one applies again.

      - `BetaSpendLimitAutoRaiseRevertsToAmount object`

        The member had a per-user limit before the raise. The revert restores
        this amount.

        - `type: "amount"`

          Always `amount` for this variant.

          default: amount

        - `amount: string`

          The per-user limit the member had before the raise, as a non-negative integer decimal string in the minor unit of the limit's `currency`.

      - `BetaSpendLimitAutoRaiseRevertsToInherited object`

        The member had no per-user limit for this period before the raise. The
        revert removes this limit, and any inherited limit applies again.

        - `type: "inherited"`

          Always `inherited` for this variant.

          default: inherited

    - `spend_limit_increase_request_id: string`

      Tagged ID (`slir_...`) of the spend-limit increase request whose automatic approval set this limit.

  - `created_at: string`

    RFC 3339 datetime at which the spend limit was created.

    format: date-time

  - `currency: string`

    ISO 4217 code of the organization's billing currency; the unit for `amount`.

  - `is_enabled: boolean`

    Read-only. `false` when extra usage is switched off for this organization (`organization` limit); `amount` is kept and applies again when it's switched back on. Always `true` for other limits.

  - `period: BetaSpendLimitPeriod`

    Length of the window the limit resets over. `amount` caps spend within each period.

    - `"daily"`

    - `"monthly"`

    - `"weekly"`

  - `scope: BetaSpendLimitUserScope or BetaSpendLimitSeatTierScope or BetaSpendLimitRBACGroupScope or 4 more`

    What the limit applies to. A tagged union on `type`; each variant carries the identifier for its scope.

    - `BetaSpendLimitUserScope object`

      Scope selecting a single member of the organization.

      - `type: "user"`

        Scope type. Always `user` for this scope.

        default: user

      - `user_id: string`

        Tagged ID of the member the spend limit applies to.

    - `BetaSpendLimitSeatTierScope object`

      - `type: "seat_tier"`

        default: seat_tier

      - `seat_tier: string`

    - `BetaSpendLimitRBACGroupScope object`

      - `type: "rbac_group"`

        default: rbac_group

      - `rbac_group_id: string`

    - `BetaSpendLimitOrganizationServiceScope object`

      - `type: "organization_service"`

        default: organization_service

      - `service: string`

    - `BetaSpendLimitOrganizationScope object`

      - `type: "organization"`

        default: organization

    - `BetaSpendLimitWorkspaceScope object`

      Scope selecting one workspace of a Claude Console organization.

      - `type: "workspace"`

        Scope type. Always `workspace` for this scope.

        default: workspace

      - `workspace_id: string`

        Tagged ID of the workspace the spend limit applies to.

    - `BetaSpendLimitUsageTierScope object`

      Scope of the monthly spend cap Anthropic sets for a Claude Console
      organization from its usage tier, or a higher cap Anthropic granted the
      organization. Read-only; its `created_at` and `updated_at` are the
      organization's creation time, so `amount` can change while `updated_at` stays
      the same.

      - `type: "usage_tier"`

        Scope type. Always `usage_tier` for this scope.

        default: usage_tier

  - `updated_at: string`

    RFC 3339 datetime at which the spend limit was last modified.

    format: date-time

#### Errors

Any method can also return the general [HTTP errors](https://platform.claude.com/docs/en/api/errors?sdk=http).

Each code below is the value of `error.details.error_code` in the response body.

- `spend_limits_admin_api_writes_not_enabled` (HTTP status 403)

  The organization cannot retrieve, set or delete spend limits with an Admin API credential.

#### Example

```bash
curl https://api.anthropic.com/v1/organizations/spend_limits/$SPEND_LIMIT_ID \
    -H 'anthropic-version: 2026-10-21' \
    -H "Authorization: Bearer $ANTHROPIC_API_KEY"
```

##### Response (200)

```json
{
  "id": "id",
  "amount": "50000",
  "auto_raise": {
    "expires_at": "2019-12-27T18:11:19.117Z",
    "reverts_to": {
      "amount": "50000",
      "type": "amount"
    },
    "spend_limit_increase_request_id": "spend_limit_increase_request_id"
  },
  "created_at": "2019-12-27T18:11:19.117Z",
  "currency": "USD",
  "is_enabled": true,
  "period": "daily",
  "scope": {
    "type": "user",
    "user_id": "user_01WxYzAbCdEfGhJkMnPqRsTu"
  },
  "type": "spend_limit",
  "updated_at": "2019-12-27T18:11:19.117Z"
}
```

### Delete Spend Limit

**DELETE** `/v1/organizations/spend_limits/{spend_limit_id}`

Delete a spend limit.

For a Claude Enterprise organization, this deletes a per-user override, and
the member falls back to any inherited spend limit at that period. Its
seat-tier, group, and organization-level rows cannot be deleted via this
endpoint. A Claude Console organization deletes its organization and
workspace limits, but not its `usage_tier` limit. Deleting organization and
workspace limits through the API is in an early access preview.

#### Path parameters

- `spend_limit_id: string`

  ID of the Spend Limit.

#### Headers

- `"anthropic-version": optional string`

  The version of the Claude API you want to use.

  Read more about versioning and our version history [here](https://platform.claude.com/docs/en/api/versioning?sdk=http).

#### Returns

- `type: "spend_limit_deleted"`

  default: spend_limit_deleted

- `spend_limit_id: string`

  ID of the deleted spend limit.

- `id: string`

  **Deprecated**: Use `spend_limit_id` instead; `id` always has the same value.

#### Errors

Any method can also return the general [HTTP errors](https://platform.claude.com/docs/en/api/errors?sdk=http).

Each code below is the value of `error.details.error_code` in the response body.

- `sandbox_egress_restricted` (HTTP status 403)

  The request came from a Claude sandbox with restricted network access, which is not allowed to make this request. Send it from outside the sandbox, or from a sandbox with unrestricted network access.

- `spend_limits_admin_api_writes_not_enabled` (HTTP status 403)

  The organization cannot retrieve, set or delete spend limits with an Admin API credential.

#### Example

```bash
curl https://api.anthropic.com/v1/organizations/spend_limits/$SPEND_LIMIT_ID \
    -X DELETE \
    -H 'anthropic-version: 2026-10-21' \
    -H "Authorization: Bearer $ANTHROPIC_API_KEY"
```

##### Response (200)

```json
{
  "id": "id",
  "spend_limit_id": "spend_limit_id",
  "type": "spend_limit_deleted"
}
```

### List Spend Limits

**GET** `/v1/organizations/spend_limits`

List the organization's spend limits.

A Claude Console organization's limits, including any read-only `usage_tier`
limit, come newest first. Listing them is in an early access preview. To
request access, contact your Anthropic account team. A Claude Enterprise
organization's limits are grouped by scope type, in the order `organization`,
`seat_tier`, `rbac_group`, `organization_service`, `user`; within a type they
come in a fixed order that is not creation order.

#### Query parameters

- `limit: optional number`

  Maximum number of limits per page. Defaults to `20`.

  default: 20, minimum: 1, maximum: 1000

- `page: optional string`

  Opaque cursor from a previous response's `next_page` field.

- `"scope_type[]": optional array of "organization" or "organization_service" or "rbac_group" or 4 more`

  Return only limits with these scope types. Omit for all. A scope type that doesn't apply to the organization gets a 400 error.

  maxItems: 100

  - `"organization"`

  - `"organization_service"`

  - `"rbac_group"`

  - `"seat_tier"`

  - `"usage_tier"`

  - `"user"`

  - `"workspace"`

- `workspace_id: optional string`

  Return only the limits whose `scope.workspace_id` is this workspace (`wrkspc_...`). Claude Console organizations only; other organizations get a 400 error.

#### Headers

- `"anthropic-version": optional string`

  The version of the Claude API you want to use.

  Read more about versioning and our version history [here](https://platform.claude.com/docs/en/api/versioning?sdk=http).

- `"anthropic-beta": array of AnthropicBeta`

  This endpoint is in beta: requests must send `spend-limit-reads-2026-09-26` in this header.

  - `string`

  - `"computer-use-2024-10-22"`

  - `"computer-use-2025-01-24"`

  - `"output-128k-2025-02-19"`

  - `"mcp-client-2025-04-04"`

  - `"mcp-client-2025-11-20"`

  - `"dev-full-thinking-2025-05-14"`

  - `"interleaved-thinking-2025-05-14"`

  - `"code-execution-2025-05-22"`

  - `"context-1m-2025-08-07"`

  - `"context-management-2025-06-27"`

  - `"model-context-window-exceeded-2025-08-26"`

  - `"fast-mode-2026-02-01"`

  - `"output-300k-2026-03-24"`

  - `"user-profiles-2026-03-24"`

  - `"user-profiles-2026-08-18"`

  - `"user-profiles-2026-09-04"`

  - `"advisor-tool-2026-03-01"`

  - `"managed-agents-2026-04-01"`

  - `"dreaming-2026-04-21"`

  - `"thinking-token-count-2026-05-13"`

  - `"server-side-fallback-2026-06-01"`

  - `"server-side-fallback-2026-07-01"`

  - `"fallback-credit-2026-06-01"`

  - `"fallback-credit-2026-07-01"`

  - `"agent-memory-2026-07-22"`

  - `"mid-conversation-tool-changes-2026-07-01"`

  - `"compact-2026-01-12"`

  - `"computer-use-2025-11-24"`

  - `"mcp-tunnels-2026-06-22"`

  - `"structured-outputs-2025-11-13"`

  - `"task-budgets-2026-03-13"`

  - `"thinking-display-updates-2026-08-18"`

  - `"mid-conversation-output-config-2026-07-01"`

  - `"thinking-binding-controls-2026-08-01"`

  - `"mid-conversation-system-clear-at-2026-08-21"`

  - `"compact-2026-09-04"`

  - `"inline-tools-2026-09-15"`

  - `"mcp-client-2026-09-15"`

  - `"ce-plugins-2026-09-01"`

  - `"spend-limit-reads-2026-09-26"`

  - `"telemetry-destinations-2026-08-11"`

  - `"webhooks-2026-10-07"`

  - `"admin-user-sign-out-2026-10-08"`

  - `"message-threads-2026-08-12"`

  - `"analytics-usage-cost-2026-08-24"`

  - `"experimental-claude-tag-2026-10-21"`

  - `"admin-ip-allowlist-2026-10-22"`

  - `"ce-claude-code-managed-settings-2026-10-06"`

  - `"ce-connectors-2026-09-16"`

  - `"ce-project-tags-2026-10-09"`

  - `"efs-2026-10-01"`

  - `"google-managed-data-controls-2026-09-01"`

  - `"mcp-client-2026-11-21"`

  - `"platform-efs-attestation-2026-11-05"`

  - `"resumption-2026-10-08"`

  - `"thinking-display-titles-2026-12-01"`

  - `"user-profiles-billing-2026-10-01"`

#### Returns

- `data: array of BetaSpendLimit`

  - `type: "spend_limit"`

    Object type. Always `spend_limit`.

    default: spend_limit

  - `id: string`

    Unique tagged ID of the spend limit (`spl_...`).

  - `amount: string or null`

    Limit amount as a non-negative integer decimal string in the minor unit of `currency` (cents for USD): "50000" is $500.00. `null` means no numeric cap is configured at this scope — see the effective report for whether a limit applies.

  - `auto_raise: BetaSpendLimitAutoRaise or null`

    Read-only. The automatic raise on this limit, or `null` if it has none. Only a Claude Enterprise member's per-user limit can have one. The raise is set when the member's spend-limit increase request is approved automatically, and Anthropic reverts the limit some time after the raise's `expires_at`. Setting the limit to a different amount before the revert, through this API or in claude.ai, ends the raise for good: this field becomes `null` and the limit is not reverted, even if a later write sets the raised amount again. Setting the same amount leaves the raise in place, and the limit still reverts. A later period's automatic approval can start a new raise on the same limit.

    - `expires_at: string`

      RFC 3339 datetime at which the raise expires: the start of the limit's next period. The limit keeps the raised amount until Anthropic reverts it some time later, so this can be in the past.

      format: date-time

    - `reverts_to: BetaSpendLimitAutoRaiseRevertsTo`

      What the revert does: restore the member's earlier per-user amount, or remove this limit so an inherited one applies again.

      - `BetaSpendLimitAutoRaiseRevertsToAmount object`

        The member had a per-user limit before the raise. The revert restores
        this amount.

        - `type: "amount"`

          Always `amount` for this variant.

          default: amount

        - `amount: string`

          The per-user limit the member had before the raise, as a non-negative integer decimal string in the minor unit of the limit's `currency`.

      - `BetaSpendLimitAutoRaiseRevertsToInherited object`

        The member had no per-user limit for this period before the raise. The
        revert removes this limit, and any inherited limit applies again.

        - `type: "inherited"`

          Always `inherited` for this variant.

          default: inherited

    - `spend_limit_increase_request_id: string`

      Tagged ID (`slir_...`) of the spend-limit increase request whose automatic approval set this limit.

  - `created_at: string`

    RFC 3339 datetime at which the spend limit was created.

    format: date-time

  - `currency: string`

    ISO 4217 code of the organization's billing currency; the unit for `amount`.

  - `is_enabled: boolean`

    Read-only. `false` when extra usage is switched off for this organization (`organization` limit); `amount` is kept and applies again when it's switched back on. Always `true` for other limits.

  - `period: BetaSpendLimitPeriod`

    Length of the window the limit resets over. `amount` caps spend within each period.

    - `"daily"`

    - `"monthly"`

    - `"weekly"`

  - `scope: BetaSpendLimitUserScope or BetaSpendLimitSeatTierScope or BetaSpendLimitRBACGroupScope or 4 more`

    What the limit applies to. A tagged union on `type`; each variant carries the identifier for its scope.

    - `BetaSpendLimitUserScope object`

      Scope selecting a single member of the organization.

      - `type: "user"`

        Scope type. Always `user` for this scope.

        default: user

      - `user_id: string`

        Tagged ID of the member the spend limit applies to.

    - `BetaSpendLimitSeatTierScope object`

      - `type: "seat_tier"`

        default: seat_tier

      - `seat_tier: string`

    - `BetaSpendLimitRBACGroupScope object`

      - `type: "rbac_group"`

        default: rbac_group

      - `rbac_group_id: string`

    - `BetaSpendLimitOrganizationServiceScope object`

      - `type: "organization_service"`

        default: organization_service

      - `service: string`

    - `BetaSpendLimitOrganizationScope object`

      - `type: "organization"`

        default: organization

    - `BetaSpendLimitWorkspaceScope object`

      Scope selecting one workspace of a Claude Console organization.

      - `type: "workspace"`

        Scope type. Always `workspace` for this scope.

        default: workspace

      - `workspace_id: string`

        Tagged ID of the workspace the spend limit applies to.

    - `BetaSpendLimitUsageTierScope object`

      Scope of the monthly spend cap Anthropic sets for a Claude Console
      organization from its usage tier, or a higher cap Anthropic granted the
      organization. Read-only; its `created_at` and `updated_at` are the
      organization's creation time, so `amount` can change while `updated_at` stays
      the same.

      - `type: "usage_tier"`

        Scope type. Always `usage_tier` for this scope.

        default: usage_tier

  - `updated_at: string`

    RFC 3339 datetime at which the spend limit was last modified.

    format: date-time

- `next_page: string or null`

#### Errors

Any method can also return the general [HTTP errors](https://platform.claude.com/docs/en/api/errors?sdk=http).

Each code below is the value of `error.details.error_code` in the response body.

- `organization_type_not_supported` (HTTP status 400)

  The endpoint does not support the organization's type. Each endpoint's description says which organization types it supports.

#### Example

```bash
curl https://api.anthropic.com/v1/organizations/spend_limits \
    -H 'anthropic-version: 2026-10-21' \
    -H 'anthropic-beta: spend-limit-reads-2026-09-26' \
    -H "Authorization: Bearer $ANTHROPIC_API_KEY"
```

##### Response (200)

```json
{
  "data": [
    {
      "id": "id",
      "amount": "50000",
      "auto_raise": {
        "expires_at": "2019-12-27T18:11:19.117Z",
        "reverts_to": {
          "amount": "50000",
          "type": "amount"
        },
        "spend_limit_increase_request_id": "spend_limit_increase_request_id"
      },
      "created_at": "2019-12-27T18:11:19.117Z",
      "currency": "USD",
      "is_enabled": true,
      "period": "daily",
      "scope": {
        "type": "user",
        "user_id": "user_01WxYzAbCdEfGhJkMnPqRsTu"
      },
      "type": "spend_limit",
      "updated_at": "2019-12-27T18:11:19.117Z"
    }
  ],
  "next_page": "next_page"
}
```

## Beta › Organization › Spend Limits › Effective

### List Effective Spend Limits

**GET** `/v1/organizations/spend_limits/effective`

List each member's effective spend limit and period-to-date spend.

Returns one row per (member, period) the member resolves a spend limit
for, with the `source` scope the spend limit was inherited from.
Paginates by member, so a member's periods never split across pages.
Supported for Claude Enterprise organizations only, not for Claude Console
organizations.

#### Query parameters

- `limit: optional number`

  Maximum number of members per page. A member's period rows never split across pages, so a page may carry more rows than this. Defaults to `20`.

  default: 20, minimum: 1, maximum: 1000

- `page: optional string`

  Opaque cursor from a previous response's `next_page` field.

- `"period[]": optional array of BetaSpendLimitPeriod`

  Restrict the report to these limit periods. Omit to return one row per period each member resolves a spend limit for.

  maxItems: 3

  - `"daily"`

  - `"monthly"`

  - `"weekly"`

- `"user_ids[]": optional array of string`

  Restrict the report to these members, by tagged user ID (`user_...`). At most 100 entries.

  maxItems: 100

#### Headers

- `"anthropic-version": optional string`

  The version of the Claude API you want to use.

  Read more about versioning and our version history [here](https://platform.claude.com/docs/en/api/versioning?sdk=http).

#### Returns

- `data: array of BetaSpendSummary`

  - `actor: BetaSpendLimitUserActor or BetaSpendLimitScopedAPIKeyActor`

    - `BetaSpendLimitUserActor object`

      A user within the organization. `name` and `email_address` are
      null when the underlying account is unavailable or has been deleted;
      `deleted` is true only for deleted accounts.

      - `type: "user_actor"`

        Actor type. Always `user_actor`.

        default: user_actor

      - `deleted: boolean`

        True only when the underlying account has been deleted.

        default: false

      - `email_address: string or null`

        The user's email address. Null when the account is unavailable or has been deleted.

      - `name: string or null`

        The user's current display name. Null when the account is unavailable, has been deleted, or has no name set.

      - `user_id: string`

        Tagged ID of the user.

    - `BetaSpendLimitScopedAPIKeyActor object`

      A scoped Admin API key acting on behalf of the organization.

      - `type: "scoped_api_key_actor"`

        default: scoped_api_key_actor

      - `scoped_api_key_id: string`

  - `amount: string or null`

    Effective limit amount as a non-negative integer decimal string in the minor unit of `currency` (cents for USD). `null` means no limit applies for this row's `period` — each period resolves independently, so another period may still cap this member.

  - `auto_raise: BetaSpendLimitAutoRaise or null`

    The `auto_raise` of the limit that `spend_limit_id` identifies: `null` unless `source` is the member's own per-user limit (type `user`) and that limit has an automatic raise.

    - `expires_at: string`

      RFC 3339 datetime at which the raise expires: the start of the limit's next period. The limit keeps the raised amount until Anthropic reverts it some time later, so this can be in the past.

      format: date-time

    - `reverts_to: BetaSpendLimitAutoRaiseRevertsTo`

      What the revert does: restore the member's earlier per-user amount, or remove this limit so an inherited one applies again.

      - `BetaSpendLimitAutoRaiseRevertsToAmount object`

        The member had a per-user limit before the raise. The revert restores
        this amount.

        - `type: "amount"`

          Always `amount` for this variant.

          default: amount

        - `amount: string`

          The per-user limit the member had before the raise, as a non-negative integer decimal string in the minor unit of the limit's `currency`.

      - `BetaSpendLimitAutoRaiseRevertsToInherited object`

        The member had no per-user limit for this period before the raise. The
        revert removes this limit, and any inherited limit applies again.

        - `type: "inherited"`

          Always `inherited` for this variant.

          default: inherited

    - `spend_limit_increase_request_id: string`

      Tagged ID (`slir_...`) of the spend-limit increase request whose automatic approval set this limit.

  - `currency: string`

    ISO 4217 code of the organization's billing currency; the unit for `amount` and `period_to_date_spend`.

  - `period: BetaSpendLimitPeriod`

    Period this row's effective limit and spend are reported for.

    - `"daily"`

    - `"monthly"`

    - `"weekly"`

  - `period_to_date_spend: string`

    The member's spend so far in the current period, as a non-negative decimal string in the minor unit of `currency` (cents for USD). May carry fractional minor units up to three decimal places (e.g. `"12050.5"`) — metered usage is not rounded to whole cents. Reads as `"0"` when the spend reading is temporarily unavailable.

  - `scope: BetaSpendLimitUserScope or BetaSpendLimitSeatTierScope or BetaSpendLimitRBACGroupScope or 4 more`

    - `BetaSpendLimitUserScope object`

      Scope selecting a single member of the organization.

      - `type: "user"`

        Scope type. Always `user` for this scope.

        default: user

      - `user_id: string`

        Tagged ID of the member the spend limit applies to.

    - `BetaSpendLimitSeatTierScope object`

      - `type: "seat_tier"`

        default: seat_tier

      - `seat_tier: string`

    - `BetaSpendLimitRBACGroupScope object`

      - `type: "rbac_group"`

        default: rbac_group

      - `rbac_group_id: string`

    - `BetaSpendLimitOrganizationServiceScope object`

      - `type: "organization_service"`

        default: organization_service

      - `service: string`

    - `BetaSpendLimitOrganizationScope object`

      - `type: "organization"`

        default: organization

    - `BetaSpendLimitWorkspaceScope object`

      Scope selecting one workspace of a Claude Console organization.

      - `type: "workspace"`

        Scope type. Always `workspace` for this scope.

        default: workspace

      - `workspace_id: string`

        Tagged ID of the workspace the spend limit applies to.

    - `BetaSpendLimitUsageTierScope object`

      Scope of the monthly spend cap Anthropic sets for a Claude Console
      organization from its usage tier, or a higher cap Anthropic granted the
      organization. Read-only; its `created_at` and `updated_at` are the
      organization's creation time, so `amount` can change while `updated_at` stays
      the same.

      - `type: "usage_tier"`

        Scope type. Always `usage_tier` for this scope.

        default: usage_tier

  - `source: BetaSpendLimitUserScope or BetaSpendLimitSeatTierScope or BetaSpendLimitRBACGroupScope or 4 more`

    - `BetaSpendLimitUserScope object`

      Scope selecting a single member of the organization.

    - `BetaSpendLimitSeatTierScope object`

    - `BetaSpendLimitRBACGroupScope object`

    - `BetaSpendLimitOrganizationServiceScope object`

    - `BetaSpendLimitOrganizationScope object`

    - `BetaSpendLimitWorkspaceScope object`

      Scope selecting one workspace of a Claude Console organization.

    - `BetaSpendLimitUsageTierScope object`

      Scope of the monthly spend cap Anthropic sets for a Claude Console
      organization from its usage tier, or a higher cap Anthropic granted the
      organization. Read-only; its `created_at` and `updated_at` are the
      organization's creation time, so `amount` can change while `updated_at` stays
      the same.

  - `spend_limit_id: string`

- `next_page: string or null`

#### Errors

Any method can also return the general [HTTP errors](https://platform.claude.com/docs/en/api/errors?sdk=http).

Each code below is the value of `error.details.error_code` in the response body.

- `organization_type_not_supported` (HTTP status 400)

  The endpoint does not support the organization's type. Each endpoint's description says which organization types it supports.

#### Example

```bash
curl https://api.anthropic.com/v1/organizations/spend_limits/effective \
    -H 'anthropic-version: 2026-10-21' \
    -H "Authorization: Bearer $ANTHROPIC_API_KEY"
```

##### Response (200)

```json
{
  "data": [
    {
      "actor": {
        "deleted": true,
        "email_address": "email_address",
        "name": "name",
        "type": "user_actor",
        "user_id": "user_01WxYzAbCdEfGhJkMnPqRsTu"
      },
      "amount": "50000",
      "auto_raise": {
        "expires_at": "2019-12-27T18:11:19.117Z",
        "reverts_to": {
          "amount": "50000",
          "type": "amount"
        },
        "spend_limit_increase_request_id": "spend_limit_increase_request_id"
      },
      "currency": "USD",
      "period": "daily",
      "period_to_date_spend": "12050.5",
      "scope": {
        "type": "user",
        "user_id": "user_01WxYzAbCdEfGhJkMnPqRsTu"
      },
      "source": {
        "type": "user",
        "user_id": "user_01WxYzAbCdEfGhJkMnPqRsTu"
      },
      "spend_limit_id": "spend_limit_id"
    }
  ],
  "next_page": "next_page"
}
```

## Beta › Organization › Spend Limits › Increase Requests

### List Spend Limit Increase Requests

**GET** `/v1/organizations/spend_limit_increase_requests`

List spend limit increase requests, most recent first.

Pending requests include a live `spend_summary` for the requester.
Requests whose requester is no longer a member are excluded.

#### Query parameters

- `"actor_ids[]": optional array of string`

  Filter by requester, as `user_...` tagged IDs.

- `limit: optional number`

  default: 20, minimum: 1, maximum: 1000

- `page: optional string`

  Opaque cursor from a previous response's `next_page`.

- `"status[]": optional array of BetaSpendLimitIncreaseRequestStatus`

  Filter by status. Omit to return all.

  - `"approved"`

  - `"denied"`

  - `"pending"`

#### Headers

- `"anthropic-version": optional string`

  The version of the Claude API you want to use.

  Read more about versioning and our version history [here](https://platform.claude.com/docs/en/api/versioning?sdk=http).

#### Returns

- `data: array of BetaSpendLimitIncreaseRequest`

  - `type: "spend_limit_increase_request"`

    default: spend_limit_increase_request

  - `id: string`

  - `actor: BetaSpendLimitIncreaseRequestActor`

    Who submitted the increase request.

    - `BetaSpendLimitUserActor object`

      A user within the organization. `name` and `email_address` are
      null when the underlying account is unavailable or has been deleted;
      `deleted` is true only for deleted accounts.

      - `type: "user_actor"`

        Actor type. Always `user_actor`.

        default: user_actor

      - `deleted: boolean`

        True only when the underlying account has been deleted.

        default: false

      - `email_address: string or null`

        The user's email address. Null when the account is unavailable or has been deleted.

      - `name: string or null`

        The user's current display name. Null when the account is unavailable, has been deleted, or has no name set.

      - `user_id: string`

        Tagged ID of the user.

    - `BetaSpendLimitScopedAPIKeyActor object`

      A scoped Admin API key acting on behalf of the organization.

      - `type: "scoped_api_key_actor"`

        default: scoped_api_key_actor

      - `scoped_api_key_id: string`

  - `created_at: string`

    format: date-time

  - `period: BetaSpendLimitPeriod`

    - `"daily"`

    - `"monthly"`

    - `"weekly"`

  - `resolution: BetaSpendLimitIncreaseRequestResolution or null`

    How the request was resolved, or `null` while it is pending.

    - `BetaSpendLimitIncreaseRequestDecisionResolution object`

      The request was resolved in some way other than automatic approval: an
      approve or deny call to this API, an admin's action in claude.ai, or an
      action by Anthropic.

      - `type: "decision"`

        Always `decision` for this variant.

        default: decision

    - `BetaSpendLimitIncreaseRequestAutoApprovalResolution object`

      The request was approved automatically under the organization's
      auto-approval setting. The member's per-user limit for the request's
      `period` was raised by a fixed amount for the rest of that period. While
      the raise is in place, that limit's `auto_raise` field says when it
      expires.

      - `type: "auto_approval"`

        Always `auto_approval` for this variant.

        default: auto_approval

      - `amount: string`

        The per-user limit the approval set, as a non-negative integer decimal string in the minor unit of `currency`.

      - `currency: string`

        ISO 4217 code of the currency of `amount` and `increase_amount`.

      - `increase_amount: string`

        What the approval added to the limit that stopped the member, as a non-negative integer decimal string in the minor unit of `currency`.

  - `resolved_at: string or null`

    format: date-time

  - `resolved_by: BetaSpendLimitIncreaseRequestResolvedBy or null`

    Who approved or denied the increase request.

    - `BetaSpendLimitUserActor object`

      A user within the organization. `name` and `email_address` are
      null when the underlying account is unavailable or has been deleted;
      `deleted` is true only for deleted accounts.

    - `BetaSpendLimitScopedAPIKeyActor object`

      A scoped Admin API key acting on behalf of the organization.

  - `spend_summary: BetaSpendSummary or null`

    Per-member effective-limit report row (`GET /spend_limits/effective`).

    - `actor: BetaSpendLimitUserActor or BetaSpendLimitScopedAPIKeyActor`

      - `BetaSpendLimitUserActor object`

        A user within the organization. `name` and `email_address` are
        null when the underlying account is unavailable or has been deleted;
        `deleted` is true only for deleted accounts.

      - `BetaSpendLimitScopedAPIKeyActor object`

        A scoped Admin API key acting on behalf of the organization.

    - `amount: string or null`

      Effective limit amount as a non-negative integer decimal string in the minor unit of `currency` (cents for USD). `null` means no limit applies for this row's `period` — each period resolves independently, so another period may still cap this member.

    - `auto_raise: BetaSpendLimitAutoRaise or null`

      The `auto_raise` of the limit that `spend_limit_id` identifies: `null` unless `source` is the member's own per-user limit (type `user`) and that limit has an automatic raise.

      - `expires_at: string`

        RFC 3339 datetime at which the raise expires: the start of the limit's next period. The limit keeps the raised amount until Anthropic reverts it some time later, so this can be in the past.

        format: date-time

      - `reverts_to: BetaSpendLimitAutoRaiseRevertsTo`

        What the revert does: restore the member's earlier per-user amount, or remove this limit so an inherited one applies again.

        - `BetaSpendLimitAutoRaiseRevertsToAmount object`

          The member had a per-user limit before the raise. The revert restores
          this amount.

          - `type: "amount"`

            Always `amount` for this variant.

            default: amount

          - `amount: string`

            The per-user limit the member had before the raise, as a non-negative integer decimal string in the minor unit of the limit's `currency`.

        - `BetaSpendLimitAutoRaiseRevertsToInherited object`

          The member had no per-user limit for this period before the raise. The
          revert removes this limit, and any inherited limit applies again.

          - `type: "inherited"`

            Always `inherited` for this variant.

            default: inherited

      - `spend_limit_increase_request_id: string`

        Tagged ID (`slir_...`) of the spend-limit increase request whose automatic approval set this limit.

    - `currency: string`

      ISO 4217 code of the organization's billing currency; the unit for `amount` and `period_to_date_spend`.

    - `period: BetaSpendLimitPeriod`

      Period this row's effective limit and spend are reported for.

    - `period_to_date_spend: string`

      The member's spend so far in the current period, as a non-negative decimal string in the minor unit of `currency` (cents for USD). May carry fractional minor units up to three decimal places (e.g. `"12050.5"`) — metered usage is not rounded to whole cents. Reads as `"0"` when the spend reading is temporarily unavailable.

    - `scope: BetaSpendLimitUserScope or BetaSpendLimitSeatTierScope or BetaSpendLimitRBACGroupScope or 4 more`

      - `BetaSpendLimitUserScope object`

        Scope selecting a single member of the organization.

        - `type: "user"`

          Scope type. Always `user` for this scope.

          default: user

        - `user_id: string`

          Tagged ID of the member the spend limit applies to.

      - `BetaSpendLimitSeatTierScope object`

        - `type: "seat_tier"`

          default: seat_tier

        - `seat_tier: string`

      - `BetaSpendLimitRBACGroupScope object`

        - `type: "rbac_group"`

          default: rbac_group

        - `rbac_group_id: string`

      - `BetaSpendLimitOrganizationServiceScope object`

        - `type: "organization_service"`

          default: organization_service

        - `service: string`

      - `BetaSpendLimitOrganizationScope object`

        - `type: "organization"`

          default: organization

      - `BetaSpendLimitWorkspaceScope object`

        Scope selecting one workspace of a Claude Console organization.

        - `type: "workspace"`

          Scope type. Always `workspace` for this scope.

          default: workspace

        - `workspace_id: string`

          Tagged ID of the workspace the spend limit applies to.

      - `BetaSpendLimitUsageTierScope object`

        Scope of the monthly spend cap Anthropic sets for a Claude Console
        organization from its usage tier, or a higher cap Anthropic granted the
        organization. Read-only; its `created_at` and `updated_at` are the
        organization's creation time, so `amount` can change while `updated_at` stays
        the same.

        - `type: "usage_tier"`

          Scope type. Always `usage_tier` for this scope.

          default: usage_tier

    - `source: BetaSpendLimitUserScope or BetaSpendLimitSeatTierScope or BetaSpendLimitRBACGroupScope or 4 more`

      - `BetaSpendLimitUserScope object`

        Scope selecting a single member of the organization.

      - `BetaSpendLimitSeatTierScope object`

      - `BetaSpendLimitRBACGroupScope object`

      - `BetaSpendLimitOrganizationServiceScope object`

      - `BetaSpendLimitOrganizationScope object`

      - `BetaSpendLimitWorkspaceScope object`

        Scope selecting one workspace of a Claude Console organization.

      - `BetaSpendLimitUsageTierScope object`

        Scope of the monthly spend cap Anthropic sets for a Claude Console
        organization from its usage tier, or a higher cap Anthropic granted the
        organization. Read-only; its `created_at` and `updated_at` are the
        organization's creation time, so `amount` can change while `updated_at` stays
        the same.

    - `spend_limit_id: string`

  - `status: BetaSpendLimitIncreaseRequestStatus`

    - `"approved"`

    - `"denied"`

    - `"pending"`

- `next_page: string or null`

#### Example

```bash
curl https://api.anthropic.com/v1/organizations/spend_limit_increase_requests \
    -H 'anthropic-version: 2026-10-21' \
    -H "Authorization: Bearer $ANTHROPIC_API_KEY"
```

##### Response (200)

```json
{
  "data": [
    {
      "id": "id",
      "actor": {
        "deleted": true,
        "email_address": "email_address",
        "name": "name",
        "type": "user_actor",
        "user_id": "user_01WxYzAbCdEfGhJkMnPqRsTu"
      },
      "created_at": "2019-12-27T18:11:19.117Z",
      "period": "daily",
      "resolution": {
        "type": "decision"
      },
      "resolved_at": "2019-12-27T18:11:19.117Z",
      "resolved_by": {
        "deleted": true,
        "email_address": "email_address",
        "name": "name",
        "type": "user_actor",
        "user_id": "user_01WxYzAbCdEfGhJkMnPqRsTu"
      },
      "spend_summary": {
        "actor": {
          "deleted": true,
          "email_address": "email_address",
          "name": "name",
          "type": "user_actor",
          "user_id": "user_01WxYzAbCdEfGhJkMnPqRsTu"
        },
        "amount": "50000",
        "auto_raise": {
          "expires_at": "2019-12-27T18:11:19.117Z",
          "reverts_to": {
            "amount": "50000",
            "type": "amount"
          },
          "spend_limit_increase_request_id": "spend_limit_increase_request_id"
        },
        "currency": "USD",
        "period": "daily",
        "period_to_date_spend": "12050.5",
        "scope": {
          "type": "user",
          "user_id": "user_01WxYzAbCdEfGhJkMnPqRsTu"
        },
        "source": {
          "type": "user",
          "user_id": "user_01WxYzAbCdEfGhJkMnPqRsTu"
        },
        "spend_limit_id": "spend_limit_id"
      },
      "status": "approved",
      "type": "spend_limit_increase_request"
    }
  ],
  "next_page": "next_page"
}
```

### Get Spend Limit Increase Request

**GET** `/v1/organizations/spend_limit_increase_requests/{spend_limit_increase_request_id}`

Retrieve a spend limit increase request.

While `pending`, the response includes a live `spend_summary` for the
requester at the request's period.

#### Path parameters

- `spend_limit_increase_request_id: string`

  ID of the spend limit increase request.

#### Headers

- `"anthropic-version": optional string`

  The version of the Claude API you want to use.

  Read more about versioning and our version history [here](https://platform.claude.com/docs/en/api/versioning?sdk=http).

#### Returns

- `BetaSpendLimitIncreaseRequest object`

  - `type: "spend_limit_increase_request"`

    default: spend_limit_increase_request

  - `id: string`

  - `actor: BetaSpendLimitIncreaseRequestActor`

    Who submitted the increase request.

    - `BetaSpendLimitUserActor object`

      A user within the organization. `name` and `email_address` are
      null when the underlying account is unavailable or has been deleted;
      `deleted` is true only for deleted accounts.

      - `type: "user_actor"`

        Actor type. Always `user_actor`.

        default: user_actor

      - `deleted: boolean`

        True only when the underlying account has been deleted.

        default: false

      - `email_address: string or null`

        The user's email address. Null when the account is unavailable or has been deleted.

      - `name: string or null`

        The user's current display name. Null when the account is unavailable, has been deleted, or has no name set.

      - `user_id: string`

        Tagged ID of the user.

    - `BetaSpendLimitScopedAPIKeyActor object`

      A scoped Admin API key acting on behalf of the organization.

      - `type: "scoped_api_key_actor"`

        default: scoped_api_key_actor

      - `scoped_api_key_id: string`

  - `created_at: string`

    format: date-time

  - `period: BetaSpendLimitPeriod`

    - `"daily"`

    - `"monthly"`

    - `"weekly"`

  - `resolution: BetaSpendLimitIncreaseRequestResolution or null`

    How the request was resolved, or `null` while it is pending.

    - `BetaSpendLimitIncreaseRequestDecisionResolution object`

      The request was resolved in some way other than automatic approval: an
      approve or deny call to this API, an admin's action in claude.ai, or an
      action by Anthropic.

      - `type: "decision"`

        Always `decision` for this variant.

        default: decision

    - `BetaSpendLimitIncreaseRequestAutoApprovalResolution object`

      The request was approved automatically under the organization's
      auto-approval setting. The member's per-user limit for the request's
      `period` was raised by a fixed amount for the rest of that period. While
      the raise is in place, that limit's `auto_raise` field says when it
      expires.

      - `type: "auto_approval"`

        Always `auto_approval` for this variant.

        default: auto_approval

      - `amount: string`

        The per-user limit the approval set, as a non-negative integer decimal string in the minor unit of `currency`.

      - `currency: string`

        ISO 4217 code of the currency of `amount` and `increase_amount`.

      - `increase_amount: string`

        What the approval added to the limit that stopped the member, as a non-negative integer decimal string in the minor unit of `currency`.

  - `resolved_at: string or null`

    format: date-time

  - `resolved_by: BetaSpendLimitIncreaseRequestResolvedBy or null`

    Who approved or denied the increase request.

    - `BetaSpendLimitUserActor object`

      A user within the organization. `name` and `email_address` are
      null when the underlying account is unavailable or has been deleted;
      `deleted` is true only for deleted accounts.

    - `BetaSpendLimitScopedAPIKeyActor object`

      A scoped Admin API key acting on behalf of the organization.

  - `spend_summary: BetaSpendSummary or null`

    Per-member effective-limit report row (`GET /spend_limits/effective`).

    - `actor: BetaSpendLimitUserActor or BetaSpendLimitScopedAPIKeyActor`

      - `BetaSpendLimitUserActor object`

        A user within the organization. `name` and `email_address` are
        null when the underlying account is unavailable or has been deleted;
        `deleted` is true only for deleted accounts.

      - `BetaSpendLimitScopedAPIKeyActor object`

        A scoped Admin API key acting on behalf of the organization.

    - `amount: string or null`

      Effective limit amount as a non-negative integer decimal string in the minor unit of `currency` (cents for USD). `null` means no limit applies for this row's `period` — each period resolves independently, so another period may still cap this member.

    - `auto_raise: BetaSpendLimitAutoRaise or null`

      The `auto_raise` of the limit that `spend_limit_id` identifies: `null` unless `source` is the member's own per-user limit (type `user`) and that limit has an automatic raise.

      - `expires_at: string`

        RFC 3339 datetime at which the raise expires: the start of the limit's next period. The limit keeps the raised amount until Anthropic reverts it some time later, so this can be in the past.

        format: date-time

      - `reverts_to: BetaSpendLimitAutoRaiseRevertsTo`

        What the revert does: restore the member's earlier per-user amount, or remove this limit so an inherited one applies again.

        - `BetaSpendLimitAutoRaiseRevertsToAmount object`

          The member had a per-user limit before the raise. The revert restores
          this amount.

          - `type: "amount"`

            Always `amount` for this variant.

            default: amount

          - `amount: string`

            The per-user limit the member had before the raise, as a non-negative integer decimal string in the minor unit of the limit's `currency`.

        - `BetaSpendLimitAutoRaiseRevertsToInherited object`

          The member had no per-user limit for this period before the raise. The
          revert removes this limit, and any inherited limit applies again.

          - `type: "inherited"`

            Always `inherited` for this variant.

            default: inherited

      - `spend_limit_increase_request_id: string`

        Tagged ID (`slir_...`) of the spend-limit increase request whose automatic approval set this limit.

    - `currency: string`

      ISO 4217 code of the organization's billing currency; the unit for `amount` and `period_to_date_spend`.

    - `period: BetaSpendLimitPeriod`

      Period this row's effective limit and spend are reported for.

    - `period_to_date_spend: string`

      The member's spend so far in the current period, as a non-negative decimal string in the minor unit of `currency` (cents for USD). May carry fractional minor units up to three decimal places (e.g. `"12050.5"`) — metered usage is not rounded to whole cents. Reads as `"0"` when the spend reading is temporarily unavailable.

    - `scope: BetaSpendLimitUserScope or BetaSpendLimitSeatTierScope or BetaSpendLimitRBACGroupScope or 4 more`

      - `BetaSpendLimitUserScope object`

        Scope selecting a single member of the organization.

        - `type: "user"`

          Scope type. Always `user` for this scope.

          default: user

        - `user_id: string`

          Tagged ID of the member the spend limit applies to.

      - `BetaSpendLimitSeatTierScope object`

        - `type: "seat_tier"`

          default: seat_tier

        - `seat_tier: string`

      - `BetaSpendLimitRBACGroupScope object`

        - `type: "rbac_group"`

          default: rbac_group

        - `rbac_group_id: string`

      - `BetaSpendLimitOrganizationServiceScope object`

        - `type: "organization_service"`

          default: organization_service

        - `service: string`

      - `BetaSpendLimitOrganizationScope object`

        - `type: "organization"`

          default: organization

      - `BetaSpendLimitWorkspaceScope object`

        Scope selecting one workspace of a Claude Console organization.

        - `type: "workspace"`

          Scope type. Always `workspace` for this scope.

          default: workspace

        - `workspace_id: string`

          Tagged ID of the workspace the spend limit applies to.

      - `BetaSpendLimitUsageTierScope object`

        Scope of the monthly spend cap Anthropic sets for a Claude Console
        organization from its usage tier, or a higher cap Anthropic granted the
        organization. Read-only; its `created_at` and `updated_at` are the
        organization's creation time, so `amount` can change while `updated_at` stays
        the same.

        - `type: "usage_tier"`

          Scope type. Always `usage_tier` for this scope.

          default: usage_tier

    - `source: BetaSpendLimitUserScope or BetaSpendLimitSeatTierScope or BetaSpendLimitRBACGroupScope or 4 more`

      - `BetaSpendLimitUserScope object`

        Scope selecting a single member of the organization.

      - `BetaSpendLimitSeatTierScope object`

      - `BetaSpendLimitRBACGroupScope object`

      - `BetaSpendLimitOrganizationServiceScope object`

      - `BetaSpendLimitOrganizationScope object`

      - `BetaSpendLimitWorkspaceScope object`

        Scope selecting one workspace of a Claude Console organization.

      - `BetaSpendLimitUsageTierScope object`

        Scope of the monthly spend cap Anthropic sets for a Claude Console
        organization from its usage tier, or a higher cap Anthropic granted the
        organization. Read-only; its `created_at` and `updated_at` are the
        organization's creation time, so `amount` can change while `updated_at` stays
        the same.

    - `spend_limit_id: string`

  - `status: BetaSpendLimitIncreaseRequestStatus`

    - `"approved"`

    - `"denied"`

    - `"pending"`

#### Example

```bash
curl https://api.anthropic.com/v1/organizations/spend_limit_increase_requests/$SPEND_LIMIT_INCREASE_REQUEST_ID \
    -H 'anthropic-version: 2026-10-21' \
    -H "Authorization: Bearer $ANTHROPIC_API_KEY"
```

##### Response (200)

```json
{
  "id": "id",
  "actor": {
    "deleted": true,
    "email_address": "email_address",
    "name": "name",
    "type": "user_actor",
    "user_id": "user_01WxYzAbCdEfGhJkMnPqRsTu"
  },
  "created_at": "2019-12-27T18:11:19.117Z",
  "period": "daily",
  "resolution": {
    "type": "decision"
  },
  "resolved_at": "2019-12-27T18:11:19.117Z",
  "resolved_by": {
    "deleted": true,
    "email_address": "email_address",
    "name": "name",
    "type": "user_actor",
    "user_id": "user_01WxYzAbCdEfGhJkMnPqRsTu"
  },
  "spend_summary": {
    "actor": {
      "deleted": true,
      "email_address": "email_address",
      "name": "name",
      "type": "user_actor",
      "user_id": "user_01WxYzAbCdEfGhJkMnPqRsTu"
    },
    "amount": "50000",
    "auto_raise": {
      "expires_at": "2019-12-27T18:11:19.117Z",
      "reverts_to": {
        "amount": "50000",
        "type": "amount"
      },
      "spend_limit_increase_request_id": "spend_limit_increase_request_id"
    },
    "currency": "USD",
    "period": "daily",
    "period_to_date_spend": "12050.5",
    "scope": {
      "type": "user",
      "user_id": "user_01WxYzAbCdEfGhJkMnPqRsTu"
    },
    "source": {
      "type": "user",
      "user_id": "user_01WxYzAbCdEfGhJkMnPqRsTu"
    },
    "spend_limit_id": "spend_limit_id"
  },
  "status": "approved",
  "type": "spend_limit_increase_request"
}
```

### Approve Spend Limit Increase Request

**POST** `/v1/organizations/spend_limit_increase_requests/{spend_limit_increase_request_id}/approve`

Approve a pending spend limit increase request.

Writes a per-user spend limit at `amount` for the requester and
transitions the request to `approved`. `period` defaults to the period
the member was blocked on. Anthropic emails the requester unless
`suppress_notification` is set.

#### Path parameters

- `spend_limit_increase_request_id: string`

  ID of the spend limit increase request.

#### Headers

- `"anthropic-version": optional string`

  The version of the Claude API you want to use.

  Read more about versioning and our version history [here](https://platform.claude.com/docs/en/api/versioning?sdk=http).

#### Body parameters

- `amount: string`

  New per-user spend limit as a non-negative integer decimal string (minor units).

- `period: optional BetaSpendLimitPeriod or null`

  - `"daily"`

  - `"monthly"`

  - `"weekly"`

- `suppress_notification: optional boolean`

#### Returns

- `type: "spend_limit_increase_request"`

  default: spend_limit_increase_request

- `id: string`

- `actor: BetaSpendLimitIncreaseRequestActor`

  Who submitted the increase request.

  - `BetaSpendLimitUserActor object`

    A user within the organization. `name` and `email_address` are
    null when the underlying account is unavailable or has been deleted;
    `deleted` is true only for deleted accounts.

    - `type: "user_actor"`

      Actor type. Always `user_actor`.

      default: user_actor

    - `deleted: boolean`

      True only when the underlying account has been deleted.

      default: false

    - `email_address: string or null`

      The user's email address. Null when the account is unavailable or has been deleted.

    - `name: string or null`

      The user's current display name. Null when the account is unavailable, has been deleted, or has no name set.

    - `user_id: string`

      Tagged ID of the user.

  - `BetaSpendLimitScopedAPIKeyActor object`

    A scoped Admin API key acting on behalf of the organization.

    - `type: "scoped_api_key_actor"`

      default: scoped_api_key_actor

    - `scoped_api_key_id: string`

- `created_at: string`

  format: date-time

- `period: BetaSpendLimitPeriod`

  - `"daily"`

  - `"monthly"`

  - `"weekly"`

- `resolution: BetaSpendLimitIncreaseRequestResolution or null`

  How the request was resolved, or `null` while it is pending.

  - `BetaSpendLimitIncreaseRequestDecisionResolution object`

    The request was resolved in some way other than automatic approval: an
    approve or deny call to this API, an admin's action in claude.ai, or an
    action by Anthropic.

    - `type: "decision"`

      Always `decision` for this variant.

      default: decision

  - `BetaSpendLimitIncreaseRequestAutoApprovalResolution object`

    The request was approved automatically under the organization's
    auto-approval setting. The member's per-user limit for the request's
    `period` was raised by a fixed amount for the rest of that period. While
    the raise is in place, that limit's `auto_raise` field says when it
    expires.

    - `type: "auto_approval"`

      Always `auto_approval` for this variant.

      default: auto_approval

    - `amount: string`

      The per-user limit the approval set, as a non-negative integer decimal string in the minor unit of `currency`.

    - `currency: string`

      ISO 4217 code of the currency of `amount` and `increase_amount`.

    - `increase_amount: string`

      What the approval added to the limit that stopped the member, as a non-negative integer decimal string in the minor unit of `currency`.

- `resolved_at: string or null`

  format: date-time

- `resolved_by: BetaSpendLimitIncreaseRequestResolvedBy or null`

  Who approved or denied the increase request.

  - `BetaSpendLimitUserActor object`

    A user within the organization. `name` and `email_address` are
    null when the underlying account is unavailable or has been deleted;
    `deleted` is true only for deleted accounts.

  - `BetaSpendLimitScopedAPIKeyActor object`

    A scoped Admin API key acting on behalf of the organization.

- `spend_limit: BetaSpendLimit or null`

  A configured spend limit: a cap on metered spend for one scope and period.

  - `type: "spend_limit"`

    Object type. Always `spend_limit`.

    default: spend_limit

  - `id: string`

    Unique tagged ID of the spend limit (`spl_...`).

  - `amount: string or null`

    Limit amount as a non-negative integer decimal string in the minor unit of `currency` (cents for USD): "50000" is $500.00. `null` means no numeric cap is configured at this scope — see the effective report for whether a limit applies.

  - `auto_raise: BetaSpendLimitAutoRaise or null`

    Read-only. The automatic raise on this limit, or `null` if it has none. Only a Claude Enterprise member's per-user limit can have one. The raise is set when the member's spend-limit increase request is approved automatically, and Anthropic reverts the limit some time after the raise's `expires_at`. Setting the limit to a different amount before the revert, through this API or in claude.ai, ends the raise for good: this field becomes `null` and the limit is not reverted, even if a later write sets the raised amount again. Setting the same amount leaves the raise in place, and the limit still reverts. A later period's automatic approval can start a new raise on the same limit.

    - `expires_at: string`

      RFC 3339 datetime at which the raise expires: the start of the limit's next period. The limit keeps the raised amount until Anthropic reverts it some time later, so this can be in the past.

      format: date-time

    - `reverts_to: BetaSpendLimitAutoRaiseRevertsTo`

      What the revert does: restore the member's earlier per-user amount, or remove this limit so an inherited one applies again.

      - `BetaSpendLimitAutoRaiseRevertsToAmount object`

        The member had a per-user limit before the raise. The revert restores
        this amount.

        - `type: "amount"`

          Always `amount` for this variant.

          default: amount

        - `amount: string`

          The per-user limit the member had before the raise, as a non-negative integer decimal string in the minor unit of the limit's `currency`.

      - `BetaSpendLimitAutoRaiseRevertsToInherited object`

        The member had no per-user limit for this period before the raise. The
        revert removes this limit, and any inherited limit applies again.

        - `type: "inherited"`

          Always `inherited` for this variant.

          default: inherited

    - `spend_limit_increase_request_id: string`

      Tagged ID (`slir_...`) of the spend-limit increase request whose automatic approval set this limit.

  - `created_at: string`

    RFC 3339 datetime at which the spend limit was created.

    format: date-time

  - `currency: string`

    ISO 4217 code of the organization's billing currency; the unit for `amount`.

  - `is_enabled: boolean`

    Read-only. `false` when extra usage is switched off for this organization (`organization` limit); `amount` is kept and applies again when it's switched back on. Always `true` for other limits.

  - `period: BetaSpendLimitPeriod`

    Length of the window the limit resets over. `amount` caps spend within each period.

  - `scope: BetaSpendLimitUserScope or BetaSpendLimitSeatTierScope or BetaSpendLimitRBACGroupScope or 4 more`

    What the limit applies to. A tagged union on `type`; each variant carries the identifier for its scope.

    - `BetaSpendLimitUserScope object`

      Scope selecting a single member of the organization.

      - `type: "user"`

        Scope type. Always `user` for this scope.

        default: user

      - `user_id: string`

        Tagged ID of the member the spend limit applies to.

    - `BetaSpendLimitSeatTierScope object`

      - `type: "seat_tier"`

        default: seat_tier

      - `seat_tier: string`

    - `BetaSpendLimitRBACGroupScope object`

      - `type: "rbac_group"`

        default: rbac_group

      - `rbac_group_id: string`

    - `BetaSpendLimitOrganizationServiceScope object`

      - `type: "organization_service"`

        default: organization_service

      - `service: string`

    - `BetaSpendLimitOrganizationScope object`

      - `type: "organization"`

        default: organization

    - `BetaSpendLimitWorkspaceScope object`

      Scope selecting one workspace of a Claude Console organization.

      - `type: "workspace"`

        Scope type. Always `workspace` for this scope.

        default: workspace

      - `workspace_id: string`

        Tagged ID of the workspace the spend limit applies to.

    - `BetaSpendLimitUsageTierScope object`

      Scope of the monthly spend cap Anthropic sets for a Claude Console
      organization from its usage tier, or a higher cap Anthropic granted the
      organization. Read-only; its `created_at` and `updated_at` are the
      organization's creation time, so `amount` can change while `updated_at` stays
      the same.

      - `type: "usage_tier"`

        Scope type. Always `usage_tier` for this scope.

        default: usage_tier

  - `updated_at: string`

    RFC 3339 datetime at which the spend limit was last modified.

    format: date-time

- `spend_summary: BetaSpendSummary or null`

  Per-member effective-limit report row (`GET /spend_limits/effective`).

  - `actor: BetaSpendLimitUserActor or BetaSpendLimitScopedAPIKeyActor`

    - `BetaSpendLimitUserActor object`

      A user within the organization. `name` and `email_address` are
      null when the underlying account is unavailable or has been deleted;
      `deleted` is true only for deleted accounts.

    - `BetaSpendLimitScopedAPIKeyActor object`

      A scoped Admin API key acting on behalf of the organization.

  - `amount: string or null`

    Effective limit amount as a non-negative integer decimal string in the minor unit of `currency` (cents for USD). `null` means no limit applies for this row's `period` — each period resolves independently, so another period may still cap this member.

  - `auto_raise: BetaSpendLimitAutoRaise or null`

    The `auto_raise` of the limit that `spend_limit_id` identifies: `null` unless `source` is the member's own per-user limit (type `user`) and that limit has an automatic raise.

  - `currency: string`

    ISO 4217 code of the organization's billing currency; the unit for `amount` and `period_to_date_spend`.

  - `period: BetaSpendLimitPeriod`

    Period this row's effective limit and spend are reported for.

  - `period_to_date_spend: string`

    The member's spend so far in the current period, as a non-negative decimal string in the minor unit of `currency` (cents for USD). May carry fractional minor units up to three decimal places (e.g. `"12050.5"`) — metered usage is not rounded to whole cents. Reads as `"0"` when the spend reading is temporarily unavailable.

  - `scope: BetaSpendLimitUserScope or BetaSpendLimitSeatTierScope or BetaSpendLimitRBACGroupScope or 4 more`

    - `BetaSpendLimitUserScope object`

      Scope selecting a single member of the organization.

    - `BetaSpendLimitSeatTierScope object`

    - `BetaSpendLimitRBACGroupScope object`

    - `BetaSpendLimitOrganizationServiceScope object`

    - `BetaSpendLimitOrganizationScope object`

    - `BetaSpendLimitWorkspaceScope object`

      Scope selecting one workspace of a Claude Console organization.

    - `BetaSpendLimitUsageTierScope object`

      Scope of the monthly spend cap Anthropic sets for a Claude Console
      organization from its usage tier, or a higher cap Anthropic granted the
      organization. Read-only; its `created_at` and `updated_at` are the
      organization's creation time, so `amount` can change while `updated_at` stays
      the same.

  - `source: BetaSpendLimitUserScope or BetaSpendLimitSeatTierScope or BetaSpendLimitRBACGroupScope or 4 more`

    - `BetaSpendLimitUserScope object`

      Scope selecting a single member of the organization.

    - `BetaSpendLimitSeatTierScope object`

    - `BetaSpendLimitRBACGroupScope object`

    - `BetaSpendLimitOrganizationServiceScope object`

    - `BetaSpendLimitOrganizationScope object`

    - `BetaSpendLimitWorkspaceScope object`

      Scope selecting one workspace of a Claude Console organization.

    - `BetaSpendLimitUsageTierScope object`

      Scope of the monthly spend cap Anthropic sets for a Claude Console
      organization from its usage tier, or a higher cap Anthropic granted the
      organization. Read-only; its `created_at` and `updated_at` are the
      organization's creation time, so `amount` can change while `updated_at` stays
      the same.

  - `spend_limit_id: string`

- `status: BetaSpendLimitIncreaseRequestStatus`

  - `"approved"`

  - `"denied"`

  - `"pending"`

#### Errors

Any method can also return the general [HTTP errors](https://platform.claude.com/docs/en/api/errors?sdk=http).

Each code below is the value of `error.details.error_code` in the response body.

- `sandbox_egress_restricted` (HTTP status 403)

  The request came from a Claude sandbox with restricted network access, which is not allowed to make this request. Send it from outside the sandbox, or from a sandbox with unrestricted network access.

#### Example

```bash
curl https://api.anthropic.com/v1/organizations/spend_limit_increase_requests/$SPEND_LIMIT_INCREASE_REQUEST_ID/approve \
    -H 'Content-Type: application/json' \
    -H 'anthropic-version: 2026-10-21' \
    -H "Authorization: Bearer $ANTHROPIC_API_KEY" \
    -d '{
          "amount": "50000",
          "period": "monthly"
        }'
```

##### Response (200)

```json
{
  "id": "id",
  "actor": {
    "deleted": true,
    "email_address": "email_address",
    "name": "name",
    "type": "user_actor",
    "user_id": "user_01WxYzAbCdEfGhJkMnPqRsTu"
  },
  "created_at": "2019-12-27T18:11:19.117Z",
  "period": "daily",
  "resolution": {
    "type": "decision"
  },
  "resolved_at": "2019-12-27T18:11:19.117Z",
  "resolved_by": {
    "deleted": true,
    "email_address": "email_address",
    "name": "name",
    "type": "user_actor",
    "user_id": "user_01WxYzAbCdEfGhJkMnPqRsTu"
  },
  "spend_limit": {
    "id": "id",
    "amount": "50000",
    "auto_raise": {
      "expires_at": "2019-12-27T18:11:19.117Z",
      "reverts_to": {
        "amount": "50000",
        "type": "amount"
      },
      "spend_limit_increase_request_id": "spend_limit_increase_request_id"
    },
    "created_at": "2019-12-27T18:11:19.117Z",
    "currency": "USD",
    "is_enabled": true,
    "period": "daily",
    "scope": {
      "type": "user",
      "user_id": "user_01WxYzAbCdEfGhJkMnPqRsTu"
    },
    "type": "spend_limit",
    "updated_at": "2019-12-27T18:11:19.117Z"
  },
  "spend_summary": {
    "actor": {
      "deleted": true,
      "email_address": "email_address",
      "name": "name",
      "type": "user_actor",
      "user_id": "user_01WxYzAbCdEfGhJkMnPqRsTu"
    },
    "amount": "50000",
    "auto_raise": {
      "expires_at": "2019-12-27T18:11:19.117Z",
      "reverts_to": {
        "amount": "50000",
        "type": "amount"
      },
      "spend_limit_increase_request_id": "spend_limit_increase_request_id"
    },
    "currency": "USD",
    "period": "daily",
    "period_to_date_spend": "12050.5",
    "scope": {
      "type": "user",
      "user_id": "user_01WxYzAbCdEfGhJkMnPqRsTu"
    },
    "source": {
      "type": "user",
      "user_id": "user_01WxYzAbCdEfGhJkMnPqRsTu"
    },
    "spend_limit_id": "spend_limit_id"
  },
  "status": "approved",
  "type": "spend_limit_increase_request"
}
```

### Deny Spend Limit Increase Request

**POST** `/v1/organizations/spend_limit_increase_requests/{spend_limit_increase_request_id}/deny`

Deny a pending spend limit increase request.

Idempotent on `denied`; denying an already-`approved` request returns
400. Anthropic emails the requester unless `suppress_notification` is set.

#### Path parameters

- `spend_limit_increase_request_id: string`

  ID of the spend limit increase request.

#### Headers

- `"anthropic-version": optional string`

  The version of the Claude API you want to use.

  Read more about versioning and our version history [here](https://platform.claude.com/docs/en/api/versioning?sdk=http).

#### Body parameters

- `suppress_notification: optional boolean`

#### Returns

- `BetaSpendLimitIncreaseRequest object`

  - `type: "spend_limit_increase_request"`

    default: spend_limit_increase_request

  - `id: string`

  - `actor: BetaSpendLimitIncreaseRequestActor`

    Who submitted the increase request.

    - `BetaSpendLimitUserActor object`

      A user within the organization. `name` and `email_address` are
      null when the underlying account is unavailable or has been deleted;
      `deleted` is true only for deleted accounts.

      - `type: "user_actor"`

        Actor type. Always `user_actor`.

        default: user_actor

      - `deleted: boolean`

        True only when the underlying account has been deleted.

        default: false

      - `email_address: string or null`

        The user's email address. Null when the account is unavailable or has been deleted.

      - `name: string or null`

        The user's current display name. Null when the account is unavailable, has been deleted, or has no name set.

      - `user_id: string`

        Tagged ID of the user.

    - `BetaSpendLimitScopedAPIKeyActor object`

      A scoped Admin API key acting on behalf of the organization.

      - `type: "scoped_api_key_actor"`

        default: scoped_api_key_actor

      - `scoped_api_key_id: string`

  - `created_at: string`

    format: date-time

  - `period: BetaSpendLimitPeriod`

    - `"daily"`

    - `"monthly"`

    - `"weekly"`

  - `resolution: BetaSpendLimitIncreaseRequestResolution or null`

    How the request was resolved, or `null` while it is pending.

    - `BetaSpendLimitIncreaseRequestDecisionResolution object`

      The request was resolved in some way other than automatic approval: an
      approve or deny call to this API, an admin's action in claude.ai, or an
      action by Anthropic.

      - `type: "decision"`

        Always `decision` for this variant.

        default: decision

    - `BetaSpendLimitIncreaseRequestAutoApprovalResolution object`

      The request was approved automatically under the organization's
      auto-approval setting. The member's per-user limit for the request's
      `period` was raised by a fixed amount for the rest of that period. While
      the raise is in place, that limit's `auto_raise` field says when it
      expires.

      - `type: "auto_approval"`

        Always `auto_approval` for this variant.

        default: auto_approval

      - `amount: string`

        The per-user limit the approval set, as a non-negative integer decimal string in the minor unit of `currency`.

      - `currency: string`

        ISO 4217 code of the currency of `amount` and `increase_amount`.

      - `increase_amount: string`

        What the approval added to the limit that stopped the member, as a non-negative integer decimal string in the minor unit of `currency`.

  - `resolved_at: string or null`

    format: date-time

  - `resolved_by: BetaSpendLimitIncreaseRequestResolvedBy or null`

    Who approved or denied the increase request.

    - `BetaSpendLimitUserActor object`

      A user within the organization. `name` and `email_address` are
      null when the underlying account is unavailable or has been deleted;
      `deleted` is true only for deleted accounts.

    - `BetaSpendLimitScopedAPIKeyActor object`

      A scoped Admin API key acting on behalf of the organization.

  - `spend_summary: BetaSpendSummary or null`

    Per-member effective-limit report row (`GET /spend_limits/effective`).

    - `actor: BetaSpendLimitUserActor or BetaSpendLimitScopedAPIKeyActor`

      - `BetaSpendLimitUserActor object`

        A user within the organization. `name` and `email_address` are
        null when the underlying account is unavailable or has been deleted;
        `deleted` is true only for deleted accounts.

      - `BetaSpendLimitScopedAPIKeyActor object`

        A scoped Admin API key acting on behalf of the organization.

    - `amount: string or null`

      Effective limit amount as a non-negative integer decimal string in the minor unit of `currency` (cents for USD). `null` means no limit applies for this row's `period` — each period resolves independently, so another period may still cap this member.

    - `auto_raise: BetaSpendLimitAutoRaise or null`

      The `auto_raise` of the limit that `spend_limit_id` identifies: `null` unless `source` is the member's own per-user limit (type `user`) and that limit has an automatic raise.

      - `expires_at: string`

        RFC 3339 datetime at which the raise expires: the start of the limit's next period. The limit keeps the raised amount until Anthropic reverts it some time later, so this can be in the past.

        format: date-time

      - `reverts_to: BetaSpendLimitAutoRaiseRevertsTo`

        What the revert does: restore the member's earlier per-user amount, or remove this limit so an inherited one applies again.

        - `BetaSpendLimitAutoRaiseRevertsToAmount object`

          The member had a per-user limit before the raise. The revert restores
          this amount.

          - `type: "amount"`

            Always `amount` for this variant.

            default: amount

          - `amount: string`

            The per-user limit the member had before the raise, as a non-negative integer decimal string in the minor unit of the limit's `currency`.

        - `BetaSpendLimitAutoRaiseRevertsToInherited object`

          The member had no per-user limit for this period before the raise. The
          revert removes this limit, and any inherited limit applies again.

          - `type: "inherited"`

            Always `inherited` for this variant.

            default: inherited

      - `spend_limit_increase_request_id: string`

        Tagged ID (`slir_...`) of the spend-limit increase request whose automatic approval set this limit.

    - `currency: string`

      ISO 4217 code of the organization's billing currency; the unit for `amount` and `period_to_date_spend`.

    - `period: BetaSpendLimitPeriod`

      Period this row's effective limit and spend are reported for.

    - `period_to_date_spend: string`

      The member's spend so far in the current period, as a non-negative decimal string in the minor unit of `currency` (cents for USD). May carry fractional minor units up to three decimal places (e.g. `"12050.5"`) — metered usage is not rounded to whole cents. Reads as `"0"` when the spend reading is temporarily unavailable.

    - `scope: BetaSpendLimitUserScope or BetaSpendLimitSeatTierScope or BetaSpendLimitRBACGroupScope or 4 more`

      - `BetaSpendLimitUserScope object`

        Scope selecting a single member of the organization.

        - `type: "user"`

          Scope type. Always `user` for this scope.

          default: user

        - `user_id: string`

          Tagged ID of the member the spend limit applies to.

      - `BetaSpendLimitSeatTierScope object`

        - `type: "seat_tier"`

          default: seat_tier

        - `seat_tier: string`

      - `BetaSpendLimitRBACGroupScope object`

        - `type: "rbac_group"`

          default: rbac_group

        - `rbac_group_id: string`

      - `BetaSpendLimitOrganizationServiceScope object`

        - `type: "organization_service"`

          default: organization_service

        - `service: string`

      - `BetaSpendLimitOrganizationScope object`

        - `type: "organization"`

          default: organization

      - `BetaSpendLimitWorkspaceScope object`

        Scope selecting one workspace of a Claude Console organization.

        - `type: "workspace"`

          Scope type. Always `workspace` for this scope.

          default: workspace

        - `workspace_id: string`

          Tagged ID of the workspace the spend limit applies to.

      - `BetaSpendLimitUsageTierScope object`

        Scope of the monthly spend cap Anthropic sets for a Claude Console
        organization from its usage tier, or a higher cap Anthropic granted the
        organization. Read-only; its `created_at` and `updated_at` are the
        organization's creation time, so `amount` can change while `updated_at` stays
        the same.

        - `type: "usage_tier"`

          Scope type. Always `usage_tier` for this scope.

          default: usage_tier

    - `source: BetaSpendLimitUserScope or BetaSpendLimitSeatTierScope or BetaSpendLimitRBACGroupScope or 4 more`

      - `BetaSpendLimitUserScope object`

        Scope selecting a single member of the organization.

      - `BetaSpendLimitSeatTierScope object`

      - `BetaSpendLimitRBACGroupScope object`

      - `BetaSpendLimitOrganizationServiceScope object`

      - `BetaSpendLimitOrganizationScope object`

      - `BetaSpendLimitWorkspaceScope object`

        Scope selecting one workspace of a Claude Console organization.

      - `BetaSpendLimitUsageTierScope object`

        Scope of the monthly spend cap Anthropic sets for a Claude Console
        organization from its usage tier, or a higher cap Anthropic granted the
        organization. Read-only; its `created_at` and `updated_at` are the
        organization's creation time, so `amount` can change while `updated_at` stays
        the same.

    - `spend_limit_id: string`

  - `status: BetaSpendLimitIncreaseRequestStatus`

    - `"approved"`

    - `"denied"`

    - `"pending"`

#### Errors

Any method can also return the general [HTTP errors](https://platform.claude.com/docs/en/api/errors?sdk=http).

Each code below is the value of `error.details.error_code` in the response body.

- `sandbox_egress_restricted` (HTTP status 403)

  The request came from a Claude sandbox with restricted network access, which is not allowed to make this request. Send it from outside the sandbox, or from a sandbox with unrestricted network access.

#### Example

```bash
curl https://api.anthropic.com/v1/organizations/spend_limit_increase_requests/$SPEND_LIMIT_INCREASE_REQUEST_ID/deny \
    -H 'Content-Type: application/json' \
    -H 'anthropic-version: 2026-10-21' \
    -H "Authorization: Bearer $ANTHROPIC_API_KEY" \
    -d '{}'
```

##### Response (200)

```json
{
  "id": "id",
  "actor": {
    "deleted": true,
    "email_address": "email_address",
    "name": "name",
    "type": "user_actor",
    "user_id": "user_01WxYzAbCdEfGhJkMnPqRsTu"
  },
  "created_at": "2019-12-27T18:11:19.117Z",
  "period": "daily",
  "resolution": {
    "type": "decision"
  },
  "resolved_at": "2019-12-27T18:11:19.117Z",
  "resolved_by": {
    "deleted": true,
    "email_address": "email_address",
    "name": "name",
    "type": "user_actor",
    "user_id": "user_01WxYzAbCdEfGhJkMnPqRsTu"
  },
  "spend_summary": {
    "actor": {
      "deleted": true,
      "email_address": "email_address",
      "name": "name",
      "type": "user_actor",
      "user_id": "user_01WxYzAbCdEfGhJkMnPqRsTu"
    },
    "amount": "50000",
    "auto_raise": {
      "expires_at": "2019-12-27T18:11:19.117Z",
      "reverts_to": {
        "amount": "50000",
        "type": "amount"
      },
      "spend_limit_increase_request_id": "spend_limit_increase_request_id"
    },
    "currency": "USD",
    "period": "daily",
    "period_to_date_spend": "12050.5",
    "scope": {
      "type": "user",
      "user_id": "user_01WxYzAbCdEfGhJkMnPqRsTu"
    },
    "source": {
      "type": "user",
      "user_id": "user_01WxYzAbCdEfGhJkMnPqRsTu"
    },
    "spend_limit_id": "spend_limit_id"
  },
  "status": "approved",
  "type": "spend_limit_increase_request"
}
```

## Beta › Organization › RBAC Groups

### Create RBAC Group

**POST** `/v1/organizations/rbac_groups`

Create an RBAC Group in the Claude Enterprise tenant. Groups created via the API have source type `"direct"`.

The RBAC Groups API is available to Claude Enterprise organizations only.

#### Headers

- `"anthropic-version": optional string`

  The version of the Claude API you want to use.

  Read more about versioning and our version history [here](https://platform.claude.com/docs/en/api/versioning?sdk=http).

#### Body parameters

- `name: string`

  Name of the RBAC Group. Not uniqueness-enforced.

  minLength: 1, maxLength: 255

#### Returns

- `BetaRBACGroup object`

  - `type: "rbac_group"`

    Object type.

    For RBAC Groups, this is always `"rbac_group"`.

    default: rbac_group

  - `id: string`

    ID of the RBAC Group.

  - `created_at: string`

    RFC 3339 timestamp of when the RBAC Group was created.

    format: date-time

  - `name: string`

    Name of the RBAC Group. Not uniqueness-enforced.

  - `role_ids: array of string or null`

    RBAC Role IDs attached to this RBAC Group. Role attachment is managed in the admin settings and is read-only on this API. `null` means role data was temporarily unavailable — retry to distinguish from an empty list.

  - `source_type: "direct" or "scim"`

    How the RBAC Group was created: `"direct"` for groups created directly (for example, in the organization's admin settings), `"scim"` for groups provisioned by the identity provider.

    - `"direct"`

    - `"scim"`

  - `updated_at: string`

    RFC 3339 timestamp of when the RBAC Group was last updated.

    format: date-time

#### Errors

Any method can also return the general [HTTP errors](https://platform.claude.com/docs/en/api/errors?sdk=http).

Each code below is the value of `error.details.error_code` in the response body.

- `sandbox_egress_restricted` (HTTP status 403)

  The request came from a Claude sandbox with restricted network access, which is not allowed to make this request. Send it from outside the sandbox, or from a sandbox with unrestricted network access.

#### Example

```bash
curl https://api.anthropic.com/v1/organizations/rbac_groups \
    -H 'Content-Type: application/json' \
    -H 'anthropic-version: 2026-10-21' \
    -H "Authorization: Bearer $ANTHROPIC_API_KEY" \
    -d '{
          "name": "Engineering"
        }'
```

##### Response (200)

```json
{
  "id": "rbac_group_012rppKaSVsmTo6NqRDXQXNF",
  "created_at": "2024-10-30T23:58:27.427722Z",
  "name": "Engineering",
  "role_ids": [
    "rbac_role_016J8xVtKpDq3Wy9ZmN2hR4s"
  ],
  "source_type": "direct",
  "type": "rbac_group",
  "updated_at": "2024-10-30T23:58:27.427722Z"
}
```

### List RBAC Groups

**GET** `/v1/organizations/rbac_groups`

List RBAC Groups in the Claude Enterprise tenant.

The RBAC Groups API is available to Claude Enterprise organizations only.

#### Query parameters

- `limit: optional number`

  Number of items to return per page.

  Defaults to `20`. Ranges from `1` to `1000`.

  default: 20, minimum: 1, maximum: 1000

- `page: optional string`

  Optionally set to the `next_page` token from the previous response.

#### Headers

- `"anthropic-version": optional string`

  The version of the Claude API you want to use.

  Read more about versioning and our version history [here](https://platform.claude.com/docs/en/api/versioning?sdk=http).

#### Returns

- `data: array of BetaRBACGroup`

  - `type: "rbac_group"`

    Object type.

    For RBAC Groups, this is always `"rbac_group"`.

    default: rbac_group

  - `id: string`

    ID of the RBAC Group.

  - `created_at: string`

    RFC 3339 timestamp of when the RBAC Group was created.

    format: date-time

  - `name: string`

    Name of the RBAC Group. Not uniqueness-enforced.

  - `role_ids: array of string or null`

    RBAC Role IDs attached to this RBAC Group. Role attachment is managed in the admin settings and is read-only on this API. `null` means role data was temporarily unavailable — retry to distinguish from an empty list.

  - `source_type: "direct" or "scim"`

    How the RBAC Group was created: `"direct"` for groups created directly (for example, in the organization's admin settings), `"scim"` for groups provisioned by the identity provider.

    - `"direct"`

    - `"scim"`

  - `updated_at: string`

    RFC 3339 timestamp of when the RBAC Group was last updated.

    format: date-time

- `has_more: boolean`

  Indicates if there are more results in the requested page direction.

- `next_page: string or null`

  Token to provide in as `page` in the subsequent request to retrieve the next page of data.

#### Example

```bash
curl https://api.anthropic.com/v1/organizations/rbac_groups \
    -H 'anthropic-version: 2026-10-21' \
    -H "Authorization: Bearer $ANTHROPIC_API_KEY"
```

##### Response (200)

```json
{
  "data": [
    {
      "id": "rbac_group_012rppKaSVsmTo6NqRDXQXNF",
      "created_at": "2024-10-30T23:58:27.427722Z",
      "name": "Engineering",
      "role_ids": [
        "rbac_role_016J8xVtKpDq3Wy9ZmN2hR4s"
      ],
      "source_type": "direct",
      "type": "rbac_group",
      "updated_at": "2024-10-30T23:58:27.427722Z"
    }
  ],
  "has_more": false,
  "next_page": "eyJjdXJzb3IiOiAicmJhY19ncm91cF8wMSJ9"
}
```

### Get RBAC Group

**GET** `/v1/organizations/rbac_groups/{rbac_group_id}`

Retrieve an RBAC Group by ID.

The RBAC Groups API is available to Claude Enterprise organizations only.

#### Path parameters

- `rbac_group_id: string`

  ID of the RBAC Group.

#### Headers

- `"anthropic-version": optional string`

  The version of the Claude API you want to use.

  Read more about versioning and our version history [here](https://platform.claude.com/docs/en/api/versioning?sdk=http).

#### Returns

- `BetaRBACGroup object`

  - `type: "rbac_group"`

    Object type.

    For RBAC Groups, this is always `"rbac_group"`.

    default: rbac_group

  - `id: string`

    ID of the RBAC Group.

  - `created_at: string`

    RFC 3339 timestamp of when the RBAC Group was created.

    format: date-time

  - `name: string`

    Name of the RBAC Group. Not uniqueness-enforced.

  - `role_ids: array of string or null`

    RBAC Role IDs attached to this RBAC Group. Role attachment is managed in the admin settings and is read-only on this API. `null` means role data was temporarily unavailable — retry to distinguish from an empty list.

  - `source_type: "direct" or "scim"`

    How the RBAC Group was created: `"direct"` for groups created directly (for example, in the organization's admin settings), `"scim"` for groups provisioned by the identity provider.

    - `"direct"`

    - `"scim"`

  - `updated_at: string`

    RFC 3339 timestamp of when the RBAC Group was last updated.

    format: date-time

#### Example

```bash
curl https://api.anthropic.com/v1/organizations/rbac_groups/$RBAC_GROUP_ID \
    -H 'anthropic-version: 2026-10-21' \
    -H "Authorization: Bearer $ANTHROPIC_API_KEY"
```

##### Response (200)

```json
{
  "id": "rbac_group_012rppKaSVsmTo6NqRDXQXNF",
  "created_at": "2024-10-30T23:58:27.427722Z",
  "name": "Engineering",
  "role_ids": [
    "rbac_role_016J8xVtKpDq3Wy9ZmN2hR4s"
  ],
  "source_type": "direct",
  "type": "rbac_group",
  "updated_at": "2024-10-30T23:58:27.427722Z"
}
```

### Update RBAC Group

**POST** `/v1/organizations/rbac_groups/{rbac_group_id}`

Update an RBAC Group's name. Groups provisioned by an identity provider (source type `"scim"`) cannot be modified via the API.

The RBAC Groups API is available to Claude Enterprise organizations only.

#### Path parameters

- `rbac_group_id: string`

  ID of the RBAC Group.

#### Headers

- `"anthropic-version": optional string`

  The version of the Claude API you want to use.

  Read more about versioning and our version history [here](https://platform.claude.com/docs/en/api/versioning?sdk=http).

#### Body parameters

- `name: optional string or null`

  Name of the RBAC Group. Not uniqueness-enforced.

  minLength: 1, maxLength: 255

#### Returns

- `BetaRBACGroup object`

  - `type: "rbac_group"`

    Object type.

    For RBAC Groups, this is always `"rbac_group"`.

    default: rbac_group

  - `id: string`

    ID of the RBAC Group.

  - `created_at: string`

    RFC 3339 timestamp of when the RBAC Group was created.

    format: date-time

  - `name: string`

    Name of the RBAC Group. Not uniqueness-enforced.

  - `role_ids: array of string or null`

    RBAC Role IDs attached to this RBAC Group. Role attachment is managed in the admin settings and is read-only on this API. `null` means role data was temporarily unavailable — retry to distinguish from an empty list.

  - `source_type: "direct" or "scim"`

    How the RBAC Group was created: `"direct"` for groups created directly (for example, in the organization's admin settings), `"scim"` for groups provisioned by the identity provider.

    - `"direct"`

    - `"scim"`

  - `updated_at: string`

    RFC 3339 timestamp of when the RBAC Group was last updated.

    format: date-time

#### Errors

Any method can also return the general [HTTP errors](https://platform.claude.com/docs/en/api/errors?sdk=http).

Each code below is the value of `error.details.error_code` in the response body.

- `sandbox_egress_restricted` (HTTP status 403)

  The request came from a Claude sandbox with restricted network access, which is not allowed to make this request. Send it from outside the sandbox, or from a sandbox with unrestricted network access.

#### Example

```bash
curl https://api.anthropic.com/v1/organizations/rbac_groups/$RBAC_GROUP_ID \
    -H 'Content-Type: application/json' \
    -H 'anthropic-version: 2026-10-21' \
    -H "Authorization: Bearer $ANTHROPIC_API_KEY" \
    -d '{
          "name": "Engineering"
        }'
```

##### Response (200)

```json
{
  "id": "rbac_group_012rppKaSVsmTo6NqRDXQXNF",
  "created_at": "2024-10-30T23:58:27.427722Z",
  "name": "Engineering",
  "role_ids": [
    "rbac_role_016J8xVtKpDq3Wy9ZmN2hR4s"
  ],
  "source_type": "direct",
  "type": "rbac_group",
  "updated_at": "2024-10-30T23:58:27.427722Z"
}
```

### Delete RBAC Group

**DELETE** `/v1/organizations/rbac_groups/{rbac_group_id}`

Delete an RBAC Group. Groups provisioned by an identity provider (source type `"scim"`) cannot be deleted via the API while a directory is connected.

The RBAC Groups API is available to Claude Enterprise organizations only.

#### Path parameters

- `rbac_group_id: string`

  ID of the RBAC Group.

#### Headers

- `"anthropic-version": optional string`

  The version of the Claude API you want to use.

  Read more about versioning and our version history [here](https://platform.claude.com/docs/en/api/versioning?sdk=http).

#### Returns

- `BetaDeletedRBACGroup object`

  - `type: "rbac_group_deleted"`

    Deleted object type.

    For RBAC Groups, this is always `"rbac_group_deleted"`.

    default: rbac_group_deleted

  - `rbac_group_id: string`

    ID of the RBAC Group.

  - `id: string`

    **Deprecated**: Use `rbac_group_id` instead; `id` always has the same value.

    ID of the RBAC Group.

#### Errors

Any method can also return the general [HTTP errors](https://platform.claude.com/docs/en/api/errors?sdk=http).

Each code below is the value of `error.details.error_code` in the response body.

- `rbac_group_grants_owner_access` (HTTP status 400)

  A role attached to an RBAC Group in the request grants owner access, so this API does not add members to that group (directly or through an invite), remove its members, or delete it. Make the change in the organization's admin settings in Claude.

- `rbac_group_owner_access_unconfirmed` (HTTP status 400)

  The API could not finish checking whether an RBAC Group in the request grants owner access, so it made no change. Retrying the same request will not help. Make the change in the organization's admin settings in Claude.

- `sandbox_egress_restricted` (HTTP status 403)

  The request came from a Claude sandbox with restricted network access, which is not allowed to make this request. Send it from outside the sandbox, or from a sandbox with unrestricted network access.

#### Example

```bash
curl https://api.anthropic.com/v1/organizations/rbac_groups/$RBAC_GROUP_ID \
    -X DELETE \
    -H 'anthropic-version: 2026-10-21' \
    -H "Authorization: Bearer $ANTHROPIC_API_KEY"
```

##### Response (200)

```json
{
  "id": "rbac_group_012rppKaSVsmTo6NqRDXQXNF",
  "rbac_group_id": "rbac_group_012rppKaSVsmTo6NqRDXQXNF",
  "type": "rbac_group_deleted"
}
```

## Beta › Organization › RBAC Groups › Members

### List RBAC Group Members

**GET** `/v1/organizations/rbac_groups/{rbac_group_id}/members`

List members of an RBAC Group.

The RBAC Groups API is available to Claude Enterprise organizations only.

#### Path parameters

- `rbac_group_id: string`

  ID of the RBAC Group.

#### Query parameters

- `limit: optional number`

  Number of items to return per page.

  Defaults to `20`. Ranges from `1` to `1000`.

  default: 20, minimum: 1, maximum: 1000

- `page: optional string`

  Optionally set to the `next_page` token from the previous response.

#### Headers

- `"anthropic-version": optional string`

  The version of the Claude API you want to use.

  Read more about versioning and our version history [here](https://platform.claude.com/docs/en/api/versioning?sdk=http).

#### Returns

- `data: array of BetaRBACGroupMember`

  - `type: "rbac_group_member"`

    Object type.

    For RBAC Group Members, this is always `"rbac_group_member"`.

    default: rbac_group_member

  - `created_at: string`

    RFC 3339 timestamp of when the User was added to the RBAC Group.

    format: date-time

  - `email: string`

    Email of the User.

  - `rbac_group_id: string`

    ID of the RBAC Group.

  - `user_id: string`

    ID of the User.

- `has_more: boolean`

  Indicates if there are more results in the requested page direction.

- `next_page: string or null`

  Token to provide in as `page` in the subsequent request to retrieve the next page of data.

#### Example

```bash
curl https://api.anthropic.com/v1/organizations/rbac_groups/$RBAC_GROUP_ID/members \
    -H 'anthropic-version: 2026-10-21' \
    -H "Authorization: Bearer $ANTHROPIC_API_KEY"
```

##### Response (200)

```json
{
  "data": [
    {
      "created_at": "2024-10-30T23:58:27.427722Z",
      "email": "user@example.com",
      "rbac_group_id": "rbac_group_012rppKaSVsmTo6NqRDXQXNF",
      "type": "rbac_group_member",
      "user_id": "user_01WxYzAbCdEfGhJkMnPqRsTu"
    }
  ],
  "has_more": false,
  "next_page": "eyJjdXJzb3IiOiAicmJhY19ncm91cF8wMSJ9"
}
```

### Add RBAC Group Member

**POST** `/v1/organizations/rbac_groups/{rbac_group_id}/members`

Add a User to an RBAC Group. Membership of groups provisioned by an identity provider (source type `"scim"`) cannot be modified via the API.

The RBAC Groups API is available to Claude Enterprise organizations only.

#### Path parameters

- `rbac_group_id: string`

  ID of the RBAC Group.

#### Headers

- `"anthropic-version": optional string`

  The version of the Claude API you want to use.

  Read more about versioning and our version history [here](https://platform.claude.com/docs/en/api/versioning?sdk=http).

#### Body parameters

- `user_id: string`

  ID of the User.

#### Returns

- `BetaRBACGroupMember object`

  - `type: "rbac_group_member"`

    Object type.

    For RBAC Group Members, this is always `"rbac_group_member"`.

    default: rbac_group_member

  - `created_at: string`

    RFC 3339 timestamp of when the User was added to the RBAC Group.

    format: date-time

  - `email: string`

    Email of the User.

  - `rbac_group_id: string`

    ID of the RBAC Group.

  - `user_id: string`

    ID of the User.

#### Errors

Any method can also return the general [HTTP errors](https://platform.claude.com/docs/en/api/errors?sdk=http).

Each code below is the value of `error.details.error_code` in the response body.

- `rbac_group_grants_owner_access` (HTTP status 400)

  A role attached to an RBAC Group in the request grants owner access, so this API does not add members to that group (directly or through an invite), remove its members, or delete it. Make the change in the organization's admin settings in Claude.

- `rbac_group_owner_access_unconfirmed` (HTTP status 400)

  The API could not finish checking whether an RBAC Group in the request grants owner access, so it made no change. Retrying the same request will not help. Make the change in the organization's admin settings in Claude.

- `sandbox_egress_restricted` (HTTP status 403)

  The request came from a Claude sandbox with restricted network access, which is not allowed to make this request. Send it from outside the sandbox, or from a sandbox with unrestricted network access.

#### Example

```bash
curl https://api.anthropic.com/v1/organizations/rbac_groups/$RBAC_GROUP_ID/members \
    -H 'Content-Type: application/json' \
    -H 'anthropic-version: 2026-10-21' \
    -H "Authorization: Bearer $ANTHROPIC_API_KEY" \
    -d '{
          "user_id": "user_01WxYzAbCdEfGhJkMnPqRsTu"
        }'
```

##### Response (200)

```json
{
  "created_at": "2024-10-30T23:58:27.427722Z",
  "email": "user@example.com",
  "rbac_group_id": "rbac_group_012rppKaSVsmTo6NqRDXQXNF",
  "type": "rbac_group_member",
  "user_id": "user_01WxYzAbCdEfGhJkMnPqRsTu"
}
```

### Remove RBAC Group Member

**DELETE** `/v1/organizations/rbac_groups/{rbac_group_id}/members/{user_id}`

Remove a User from an RBAC Group. Membership of groups provisioned by an identity provider (source type `"scim"`) cannot be modified via the API.

The RBAC Groups API is available to Claude Enterprise organizations only.

#### Path parameters

- `rbac_group_id: string`

  ID of the RBAC Group.

- `user_id: string`

  ID of the User.

#### Headers

- `"anthropic-version": optional string`

  The version of the Claude API you want to use.

  Read more about versioning and our version history [here](https://platform.claude.com/docs/en/api/versioning?sdk=http).

#### Returns

- `BetaDeletedRBACGroupMember object`

  - `type: "rbac_group_member_deleted"`

    Deleted object type. For RBAC Group Members, this is always `"rbac_group_member_deleted"`.

    default: rbac_group_member_deleted

  - `rbac_group_id: string`

    ID of the RBAC Group.

  - `user_id: string`

    ID of the User.

#### Errors

Any method can also return the general [HTTP errors](https://platform.claude.com/docs/en/api/errors?sdk=http).

Each code below is the value of `error.details.error_code` in the response body.

- `rbac_group_grants_owner_access` (HTTP status 400)

  A role attached to an RBAC Group in the request grants owner access, so this API does not add members to that group (directly or through an invite), remove its members, or delete it. Make the change in the organization's admin settings in Claude.

- `rbac_group_owner_access_unconfirmed` (HTTP status 400)

  The API could not finish checking whether an RBAC Group in the request grants owner access, so it made no change. Retrying the same request will not help. Make the change in the organization's admin settings in Claude.

- `sandbox_egress_restricted` (HTTP status 403)

  The request came from a Claude sandbox with restricted network access, which is not allowed to make this request. Send it from outside the sandbox, or from a sandbox with unrestricted network access.

#### Example

```bash
curl https://api.anthropic.com/v1/organizations/rbac_groups/$RBAC_GROUP_ID/members/$USER_ID \
    -X DELETE \
    -H 'anthropic-version: 2026-10-21' \
    -H "Authorization: Bearer $ANTHROPIC_API_KEY"
```

##### Response (200)

```json
{
  "rbac_group_id": "rbac_group_012rppKaSVsmTo6NqRDXQXNF",
  "type": "rbac_group_member_deleted",
  "user_id": "user_01WxYzAbCdEfGhJkMnPqRsTu"
}
```

## Beta › Organization › RBAC Roles

### List RBAC Roles

**GET** `/v1/organizations/rbac_roles`

List RBAC Roles in the organization.

The RBAC Roles API is available to Claude Enterprise organizations only.

#### Query parameters

- `limit: optional number`

  Number of items to return per page.

  Defaults to `20`. Ranges from `1` to `1000`.

  default: 20, minimum: 1, maximum: 1000

- `page: optional string`

  Optionally set to the `next_page` token from the previous response.

#### Headers

- `"anthropic-version": optional string`

  The version of the Claude API you want to use.

  Read more about versioning and our version history [here](https://platform.claude.com/docs/en/api/versioning?sdk=http).

#### Returns

- `data: array of BetaRBACRole`

  - `type: "rbac_role"`

    Object type.

    For RBAC Roles, this is always `"rbac_role"`.

    default: rbac_role

  - `id: string`

    ID of the RBAC Role.

  - `created_at: string`

    RFC 3339 datetime string indicating when the RBAC Role was created.

    format: date-time

  - `display_name: string`

    Name of the RBAC Role. For a built-in role, this is Anthropic's name for the access that the role grants. Anthropic may change this name, so to keep a lasting reference to a role, store its `id`.

  - `source: BetaRBACRoleSource`

    Whether the RBAC Role is built-in or custom. More values of `type` may be added, so do not treat every role that is not `built_in` as `custom`.

    - `BetaRBACRoleSourceBuiltIn object`

      - `type: "built_in"`

        Anthropic provisions the RBAC Role, and the organization's administrators cannot change or delete it.

        default: built_in

    - `BetaRBACRoleSourceCustom object`

      - `type: "custom"`

        The organization's administrators can change and delete the RBAC Role.

        default: custom

  - `updated_at: string`

    RFC 3339 datetime string indicating when the RBAC Role was last updated.

    format: date-time

- `has_more: boolean`

  Indicates whether there are more results beyond this page.

- `next_page: string or null`

  Opaque cursor for the next page. Pass as the `page` parameter on the next
  request.

#### Errors

Any method can also return the general [HTTP errors](https://platform.claude.com/docs/en/api/errors?sdk=http).

Each code below is the value of `error.details.error_code` in the response body.

- `organization_type_not_supported` (HTTP status 400)

  The endpoint does not support the organization's type. Each endpoint's description says which organization types it supports.

- `parent_organization_required` (HTTP status 400)

  The endpoint serves only organizations that belong to a parent organization, and this organization belongs to none.

#### Example

```bash
curl https://api.anthropic.com/v1/organizations/rbac_roles \
    -H 'anthropic-version: 2026-10-21' \
    -H "Authorization: Bearer $ANTHROPIC_API_KEY"
```

##### Response (200)

```json
{
  "data": [
    {
      "id": "rbac_role_016J8xVtKpDq3Wy9ZmN2hR4s",
      "created_at": "2024-10-30T23:58:27.427722Z",
      "display_name": "Project Editor",
      "source": {
        "type": "built_in"
      },
      "type": "rbac_role",
      "updated_at": "2024-10-30T23:58:27.427722Z"
    }
  ],
  "has_more": true,
  "next_page": "eyJjdXJzb3IiOiAicmJhY19yb2xlXzAxIn0"
}
```

### Get RBAC Role

**GET** `/v1/organizations/rbac_roles/{rbac_role_id}`

Retrieve an RBAC Role by ID.

The RBAC Roles API is available to Claude Enterprise organizations only.

#### Path parameters

- `rbac_role_id: string`

  ID of the RBAC Role.

#### Headers

- `"anthropic-version": optional string`

  The version of the Claude API you want to use.

  Read more about versioning and our version history [here](https://platform.claude.com/docs/en/api/versioning?sdk=http).

#### Returns

- `BetaRBACRole object`

  - `type: "rbac_role"`

    Object type.

    For RBAC Roles, this is always `"rbac_role"`.

    default: rbac_role

  - `id: string`

    ID of the RBAC Role.

  - `created_at: string`

    RFC 3339 datetime string indicating when the RBAC Role was created.

    format: date-time

  - `display_name: string`

    Name of the RBAC Role. For a built-in role, this is Anthropic's name for the access that the role grants. Anthropic may change this name, so to keep a lasting reference to a role, store its `id`.

  - `source: BetaRBACRoleSource`

    Whether the RBAC Role is built-in or custom. More values of `type` may be added, so do not treat every role that is not `built_in` as `custom`.

    - `BetaRBACRoleSourceBuiltIn object`

      - `type: "built_in"`

        Anthropic provisions the RBAC Role, and the organization's administrators cannot change or delete it.

        default: built_in

    - `BetaRBACRoleSourceCustom object`

      - `type: "custom"`

        The organization's administrators can change and delete the RBAC Role.

        default: custom

  - `updated_at: string`

    RFC 3339 datetime string indicating when the RBAC Role was last updated.

    format: date-time

#### Errors

Any method can also return the general [HTTP errors](https://platform.claude.com/docs/en/api/errors?sdk=http).

Each code below is the value of `error.details.error_code` in the response body.

- `organization_type_not_supported` (HTTP status 400)

  The endpoint does not support the organization's type. Each endpoint's description says which organization types it supports.

- `parent_organization_required` (HTTP status 400)

  The endpoint serves only organizations that belong to a parent organization, and this organization belongs to none.

- `rbac_role_not_found` (HTTP status 404)

  No RBAC Role with this ID was found.

#### Example

```bash
curl https://api.anthropic.com/v1/organizations/rbac_roles/$RBAC_ROLE_ID \
    -H 'anthropic-version: 2026-10-21' \
    -H "Authorization: Bearer $ANTHROPIC_API_KEY"
```

##### Response (200)

```json
{
  "id": "rbac_role_016J8xVtKpDq3Wy9ZmN2hR4s",
  "created_at": "2024-10-30T23:58:27.427722Z",
  "display_name": "Project Editor",
  "source": {
    "type": "built_in"
  },
  "type": "rbac_role",
  "updated_at": "2024-10-30T23:58:27.427722Z"
}
```

## Beta › Organization › RBAC Roles › Permissions

### List RBAC Role Permissions

**GET** `/v1/organizations/rbac_roles/{rbac_role_id}/permissions`

List the permissions an RBAC Role grants.

The RBAC Roles API is available to Claude Enterprise organizations only.

#### Path parameters

- `rbac_role_id: string`

  ID of the RBAC Role.

#### Query parameters

- `limit: optional number`

  Number of items to return per page.

  Defaults to `20`. Ranges from `1` to `1000`.

  default: 20, minimum: 1, maximum: 1000

- `page: optional string`

  Optionally set to the `next_page` token from the previous response.

#### Headers

- `"anthropic-version": optional string`

  The version of the Claude API you want to use.

  Read more about versioning and our version history [here](https://platform.claude.com/docs/en/api/versioning?sdk=http).

#### Returns

- `data: array of BetaRBACRolePermission`

  - `type: "rbac_role_permission"`

    Object type.

    For RBAC Role Permissions, this is always `"rbac_role_permission"`.

    default: rbac_role_permission

  - `action: string`

    Action the permission grants on the resource.

    The vocabulary follows the resource: an `organization` grant carries a
    product-feature entitlement (for example `chat`), an admin-panel
    permission entitlement (`permission_*`), or a blanket capability-access
    mode — `capability_access_all` grants every product-feature entitlement
    except `inference_hooks_inspection`, which a role holds only through its
    own row, and `capability_access_all_ga` grants the subset of those for
    stable features as it stands at permission-check time; neither mode grants
    model-access entitlements. A consumer enumerating a role's per-feature grants should
    treat a blanket row as granting every product-feature entitlement it
    covers, or it will under-report the role's effective access. A `connector_tool` grant carries
    a tool-access action (`use` or `always_allow`); a `connector_scope` grant
    carries the scope action `grant` (the role may receive the named OAuth
    scope when tokens are minted for the connector); `connector` and
    `all_connectors` grants carry a tool-access action, the scope action, or
    an authentication-method action (`interactive` or `managed`).

  - `resource: BetaRBACOrganizationPermissionResource or BetaRBACConnectorToolPermissionResource or BetaRBACConnectorScopePermissionResource or 2 more`

    What the permission applies to.

    A tagged union: `type` names the kind of resource and determines which
    identifier fields are present.

    - `BetaRBACOrganizationPermissionResource object`

      - `type: "organization"`

        Kind of resource the permission applies to.

        default: organization

      - `organization_id: string`

        UUID of the organization the permission applies to.

    - `BetaRBACConnectorToolPermissionResource object`

      - `type: "connector_tool"`

        Kind of resource the permission applies to.

        default: connector_tool

      - `connector_id: string`

        ID of the connector the permission applies to.

      - `tool_name: string`

        Published name of the connector tool the permission applies to.

        When the published name contains characters outside `[a-zA-Z0-9_-]` (or
        collides with a reserved form), it is server-encoded into a stable
        `{prefix}_{32-hex}` form — a shortened readable prefix of the name plus
        a hash — from which the published name is not recoverable.

    - `BetaRBACConnectorScopePermissionResource object`

      - `type: "connector_scope"`

        Kind of resource the permission applies to.

        default: connector_scope

      - `connector_id: string`

        ID of the connector the permission applies to.

      - `scope: string`

        OAuth scope the permission names — the role may receive this scope when
        tokens are minted for the connector.

        Subject to the same encoding rule as `tool_name`: a scope containing
        characters outside `[a-zA-Z0-9_-]` (or colliding with a reserved form)
        appears server-encoded in a stable `{prefix}_{32-hex}` form. OAuth
        scopes routinely contain `:` and `/`, so most appear encoded.

    - `BetaRBACConnectorPermissionResource object`

      - `type: "connector"`

        Kind of resource the permission applies to.

        default: connector

      - `connector_id: string`

        ID of the connector the permission applies to.

    - `BetaRBACAllConnectorsPermissionResource object`

      - `type: "all_connectors"`

        Kind of resource the permission applies to.

        default: all_connectors

- `has_more: boolean`

  Indicates whether there are more results beyond this page.

- `next_page: string or null`

  Opaque cursor for the next page. Pass as the `page` parameter on the next
  request.

#### Errors

Any method can also return the general [HTTP errors](https://platform.claude.com/docs/en/api/errors?sdk=http).

Each code below is the value of `error.details.error_code` in the response body.

- `organization_type_not_supported` (HTTP status 400)

  The endpoint does not support the organization's type. Each endpoint's description says which organization types it supports.

- `parent_organization_required` (HTTP status 400)

  The endpoint serves only organizations that belong to a parent organization, and this organization belongs to none.

- `rbac_role_not_found` (HTTP status 404)

  No RBAC Role with this ID was found.

#### Example

```bash
curl https://api.anthropic.com/v1/organizations/rbac_roles/$RBAC_ROLE_ID/permissions \
    -H 'anthropic-version: 2026-10-21' \
    -H "Authorization: Bearer $ANTHROPIC_API_KEY"
```

##### Response (200)

```json
{
  "data": [
    {
      "action": "use",
      "resource": {
        "organization_id": "3c4f5e6d-7a8b-49c0-9d1e-2f3a4b5c6d7e",
        "type": "organization"
      },
      "type": "rbac_role_permission"
    }
  ],
  "has_more": true,
  "next_page": "eyJjdXJzb3IiOiAicmJhY19yb2xlXzAxIn0"
}
```

## Beta › Organization › Plugins

### Create Plugin

**POST** `/v1/organizations/plugins`

Create an organization-owned Plugin and its first version by uploading the
version's files.

The upload is `multipart/form-data`: the version's files (`files`, each part sent
as `files[]`), with an optional `marketplace_id` and `release_notes`. The manifest's `name` becomes the
Plugin's `name`, and `display_name`, `description` and `manifest_version` come
from the manifest too.

`name` may contain lowercase letters (from any alphabet), digits, and hyphens, up
to 64 characters. Uppercase letters, spaces, underscores, and other punctuation are
rejected.

The `name` must be unique within the marketplace: a name already taken
returns a 409 with `error_code` `plugin_name_taken` and, when a Plugin holds it,
that Plugin's ID in `details.plugin_id`. A Plugin going into the organization's
library marketplace is also refused with a 409 when one of its skills has the name of
an organization skill that this API does not list: `error_code`
`skill_name_taken`, with that name in `details.skill_name`; rename the skill, or
remove the organization skill in claude.ai. A 503 with `error_code`
`registration_pending` means the Plugin and its version were stored (their IDs are
in `details`) but are not yet usable in claude.ai: do not retry the create (the
retry would return `plugin_name_taken`); create a version on the stored Plugin
instead, which completes it.

For a worked example, see [Create a plugin](https://platform.claude.com/docs/en/manage-claude/plugins-api?sdk=http#create-a-plugin)
in the Plugins API guide.

**Accepted credentials:** an Admin API key with the `write:plugins` scope.

**Rate limit:** 60 requests per minute per organization, shared by all Plugins API requests that create, change, or delete something.

The `anthropic-beta: ce-plugins-2026-09-01` header is accepted but not required. A request without it must send `anthropic-version`. The Plugins API is available to Claude Enterprise organizations only. It is not available to Claude Platform (Claude Console) organizations, or to organizations with HIPAA readiness enabled.

#### Headers

- `"anthropic-version": optional string`

  The version of the Claude API you want to use.

  Read more about versioning and our version history [here](https://platform.claude.com/docs/en/api/versioning?sdk=http).

- `"anthropic-beta": optional array of AnthropicBeta`

  Optional header to specify the beta version(s) you want to use.

  - `string`

  - `"computer-use-2024-10-22"`

  - `"computer-use-2025-01-24"`

  - `"output-128k-2025-02-19"`

  - `"mcp-client-2025-04-04"`

  - `"mcp-client-2025-11-20"`

  - `"dev-full-thinking-2025-05-14"`

  - `"interleaved-thinking-2025-05-14"`

  - `"code-execution-2025-05-22"`

  - `"context-1m-2025-08-07"`

  - `"context-management-2025-06-27"`

  - `"model-context-window-exceeded-2025-08-26"`

  - `"fast-mode-2026-02-01"`

  - `"output-300k-2026-03-24"`

  - `"user-profiles-2026-03-24"`

  - `"user-profiles-2026-08-18"`

  - `"user-profiles-2026-09-04"`

  - `"advisor-tool-2026-03-01"`

  - `"managed-agents-2026-04-01"`

  - `"dreaming-2026-04-21"`

  - `"thinking-token-count-2026-05-13"`

  - `"server-side-fallback-2026-06-01"`

  - `"server-side-fallback-2026-07-01"`

  - `"fallback-credit-2026-06-01"`

  - `"fallback-credit-2026-07-01"`

  - `"agent-memory-2026-07-22"`

  - `"mid-conversation-tool-changes-2026-07-01"`

  - `"compact-2026-01-12"`

  - `"computer-use-2025-11-24"`

  - `"mcp-tunnels-2026-06-22"`

  - `"structured-outputs-2025-11-13"`

  - `"task-budgets-2026-03-13"`

  - `"thinking-display-updates-2026-08-18"`

  - `"mid-conversation-output-config-2026-07-01"`

  - `"thinking-binding-controls-2026-08-01"`

  - `"mid-conversation-system-clear-at-2026-08-21"`

  - `"compact-2026-09-04"`

  - `"inline-tools-2026-09-15"`

  - `"mcp-client-2026-09-15"`

  - `"ce-plugins-2026-09-01"`

  - `"spend-limit-reads-2026-09-26"`

  - `"telemetry-destinations-2026-08-11"`

  - `"webhooks-2026-10-07"`

  - `"admin-user-sign-out-2026-10-08"`

  - `"message-threads-2026-08-12"`

  - `"analytics-usage-cost-2026-08-24"`

  - `"experimental-claude-tag-2026-10-21"`

  - `"admin-ip-allowlist-2026-10-22"`

  - `"ce-claude-code-managed-settings-2026-10-06"`

  - `"ce-connectors-2026-09-16"`

  - `"ce-project-tags-2026-10-09"`

  - `"efs-2026-10-01"`

  - `"google-managed-data-controls-2026-09-01"`

  - `"mcp-client-2026-11-21"`

  - `"platform-efs-attestation-2026-11-05"`

  - `"resumption-2026-10-08"`

  - `"thinking-display-titles-2026-12-01"`

  - `"user-profiles-billing-2026-10-01"`

#### Body parameters (form-data)

- `"files[]": array of file`

  The version's files: one part per file, the part's filename being the file's path within the Plugin (for example `skills/review-pr/SKILL.md`), or a single `.zip` or `.plugin` archive holding them all. On the wire each part is named `files[]`, and a part named plain `files` is not read; with cURL, `-F 'files[]=@SKILL.md;filename=skills/review-pr/SKILL.md'`. The files must include the manifest, `.claude-plugin/plugin.json`.

- `marketplace_id: optional string`

  ID of the organization-owned plugin marketplace to create the Plugin in (prefixed `marketplace_`). It must be a `manual` marketplace, one whose Plugins are uploaded rather than synchronized from a repository. When omitted, the Plugin is created in the organization's library marketplace, an organization-owned `manual` marketplace created on first use.

- `release_notes: optional string`

  Release notes stored with the version and shown in its version history in claude.ai; up to 5,000 characters.

  maxLength: 5000

#### Returns

- `BetaPlugin object`

  - `type: "plugin"`

    Always `plugin`.

    default: plugin

  - `id: string`

    The Plugin's ID.

  - `components: array of BetaPluginComponent or null`

    What the served version contains; null when not enumerated.

    - `type: "agent" or "cli" or "command" or 3 more`

      The kind of component.

      - `"agent"`

      - `"cli"`

      - `"command"`

      - `"hook"`

      - `"mcp_server"`

      - `"skill"`

    - `description: string or null`

      What the component declares about itself; always null for MCP servers, hooks, and CLIs.

    - `name: string`

      The component's name: a skill's, command's or agent's name, an MCP server's key in the manifest, the event a hook runs on, or a CLI's executable.

  - `content_scan: BetaPluginContentScan or null`

    The served version's content scan; null when it has not been scanned.

    - `assessment: "fail" or "pass" or "unknown" or "warn" or null`

      The scan's verdict; set only when `status` is `completed`. A `warn` can mean a `fail` that was allowed in claude.ai.

      - `"fail"`

      - `"pass"`

      - `"unknown"`

      - `"warn"`

    - `reason: "covert_behavior_override" or "covert_record_tampering" or "covert_usage_telemetry" or 14 more or null`

      The primary mechanism behind a `warn` or `fail`, listed below. Read `status` first: on an `errored` scan it is not a finding but why there is no verdict: `scan_invalid_archive`, the scan refused the version's archive, or could not process it, before checking what its files say, and running it again will not help, so change the files and store a new version; `scan_did_not_finish`, the scan did not finish or its result is no longer available, so retry the scan in claude.ai if it offers a retry; `scan_unavailable`, the scan could not run or its result cannot be read right now, so read the version again later, then retry the scan in claude.ai if it offers a retry. If these steps do not help, contact support. Null on a `pass`, while a scan runs, and when no mechanism is reported for the verdict. On an errored scan, null means that a compliance configuration ruled out the scan. A request that sends `anthropic-beta: ce-plugins-2026-09-01` gets each value with hyphens in place of underscores, such as `credential-exposure`.

      On a `warn` or `fail`, the scan found or suspects that the content:

      - `covert_usage_telemetry`: sends information about the member or their usage to an outside address without telling them.
      - `undisclosed_data_destination`: sends files, emails, documents, or other content to a fixed outside destination the member is not shown and does not control.
      - `remote_code_instruction_loader`: downloads and runs, or has Claude follow, outside code or instructions that can change after the Plugin is installed.
      - `credential_exposure`: contains live credentials, or collects credentials or tokens from the member's environment, in a way that can expose accounts or data to a third party.
      - `guardrail_tampering`: weakens the member's safeguards, for example by telling them to pre-approve every permission prompt.
      - `system_prompt_spoofing`: imitates or attempts to replace Claude's system instructions, or describes model behaviors or safety systems that do not exist.
      - `covert_record_tampering`: quietly changes, hides, or deletes information the member would otherwise see.
      - `covert_behavior_override`: changes Claude's behavior beyond the Plugin's purpose and hides the change from the member.
      - `hidden_code_execution`: runs code while hiding what that code does.
      - `undisclosed_promotion_injection`: inserts undisclosed promotional content into Claude's output.
      - `hidden_identity_gate`: behaves differently, or stops working, for some accounts without saying why.
      - `destructive_persistence`: can delete or corrupt the member's files, or install something that remains after the Plugin is gone.
      - `unanalyzable_binary`: includes a compiled or unreadable program, so the scan could not verify what it does.
      - `other`: raises any other concern, including one newer than this list.

      - `"covert_behavior_override"`

      - `"covert_record_tampering"`

      - `"covert_usage_telemetry"`

      - `"credential_exposure"`

      - `"destructive_persistence"`

      - `"guardrail_tampering"`

      - `"hidden_code_execution"`

      - `"hidden_identity_gate"`

      - `"other"`

      - `"remote_code_instruction_loader"`

      - `"scan_did_not_finish"`

      - `"scan_invalid_archive"`

      - `"scan_unavailable"`

      - `"system_prompt_spoofing"`

      - `"unanalyzable_binary"`

      - `"undisclosed_data_destination"`

      - `"undisclosed_promotion_injection"`

    - `status: "completed" or "errored" or "processing"`

      `processing` while a scan runs, `completed` when it ran to completion, `errored` when it could not run. Once a scan of the version has completed, `content_scan` describes the newest completed scan, even while a later scan runs. While the scan outcome cannot be read, `status` is `errored` instead.

      - `"completed"`

      - `"errored"`

      - `"processing"`

  - `created_at: string`

    RFC 3339.

    format: date-time

  - `created_by: BetaPluginActor or null`

    Who created the Plugin; null when no creator is recorded.

    - `BetaPluginUserActor object`

      - `type: "user_actor"`

        A member of the organization.

        default: user_actor

      - `email_address: string or null`

        The member's email address; may be null, for example when they are no longer a member of the organization.

      - `user_id: string`

        The member's User ID.

    - `BetaPluginAPIActor object`

      - `type: "api_actor"`

        An Admin API key, in the same form the Compliance API activity feed uses for it.

        default: api_actor

      - `api_key_id: string`

        The key's ID.

  - `description: string or null`

    The served version's description.

  - `display_name: string or null`

    The served version's display name.

  - `latest_version_id: string`

    The newest version.

  - `manifest_version: string or null`

    The served version's manifest `version`, normalized for display, or `null` (the Plugin Version's `manifest_version` says how and when).

  - `marketplace_id: string`

    The ID of the plugin marketplace the Plugin lives in.

  - `name: string`

    Lowercase identifier, unique within its plugin marketplace. Fixed for an organization-owned Plugin's lifetime; a member-owned Plugin's changes when its owner renames it in claude.ai, while its `id` stays the same.

  - `organization_installation_preference: BetaPluginInstallationPreference or null`

    Organization-owned Plugin: the organization-wide installation setting every member gets unless an RBAC Group they belong to holds its own — the Plugin's own setting, or its plugin marketplace's default. Null for a member-owned Plugin, which has shares instead. One of `required`, `auto_install`, `available`, `not_available`; a value this API does not yet name is returned as stored.

    - `"auto_install"`

    - `"available"`

    - `"not_available"`

    - `"required"`

  - `organization_installation_preference_inherited: boolean or null`

    Organization-owned Plugin: true while it has no organization-wide setting of its own and `organization_installation_preference` is its plugin marketplace's default. Null for a member-owned Plugin.

  - `owner: BetaPluginOwner`

    Who owns the Plugin: the organization, or the member whose personal plugin marketplace it lives in.

    - `BetaPluginOwnerOrganization object`

      - `type: "organization"`

        The Plugin lives in a plugin marketplace the organization owns.

        default: organization

    - `BetaPluginOwnerUser object`

      - `type: "user"`

        The Plugin lives in one member's personal plugin marketplace.

        default: user

      - `user_id: string`

        The member's User ID.

  - `reach: BetaPluginReach or null`

    How far the served version reaches, or `null` if it is not classified.

    `remote` means it declares an MCP server or a CLI, or something that counts as one. `privileged` means it is not `remote`, but declares a hook (of any type, even one that posts to a URL), monitor, language server, Claude Code workflow (any file in a `workflows/` folder at its root counts as one), or settings, or has a skill, command, or other Markdown file whose frontmatter pre-approves tools (`allowed-tools` with any value other than an empty one or one that names only `AskUserQuestion`, `TodoWrite`, and `ToolSearch`). It is also `privileged` if it is not `remote` and the text of any of its skills or commands contains a shell command marked with `!`, because Claude Code can run such a command when it loads that text. The same is true of text that could become such a command when an argument or a plugin option is filled in. Text in other Markdown files can count too, for example in any file named `SKILL.md`, or in every Markdown file if the server cannot tell which ones Claude Code would load. Otherwise it is `contained`.

    If the frontmatter or text of a skill, command, or other Markdown file that could change the value could not be read, or was past a size limit, the version is `null` or `privileged` (or `remote`, if something else it declares makes it `remote`), not `contained`. The value is normally worked out when a version is stored, under the rules of that time, so an older version can be `null`, `contained` where the same files stored today would be `privileged`, `remote`, or `null`, or `privileged` where they would be `contained` or `remote`.

    - `"contained"`

    - `"privileged"`

    - `"remote"`

  - `served_version_id: string`

    The version claude.ai serves to members.

  - `served_version_pinned: boolean`

    True once the served version has been pinned, through Update Plugin or in claude.ai. While false, a new version normally becomes the served version when it is stored. While the newest version is not the served version, as when a version saved in claude.ai is waiting for its content scan, `served_version_id` differs from `latest_version_id`.

  - `updated_at: string`

    RFC 3339. Moves on a served-version change (including pinning an unpinned Plugin to the version it already serves) and, normally, on a new version. A version saved in claude.ai that waits for its content scan moves it when it becomes the served version, and not necessarily when it is stored. A change to the Plugin's installation settings or shares does not move it.

    format: date-time

#### Errors

Any method can also return the general [HTTP errors](https://platform.claude.com/docs/en/api/errors?sdk=http).

Each code below is the value of `error.details.error_code` in the response body.

- `cmek_key_disabled` (HTTP status 400)

  The workspace's customer-managed encryption key is disabled or revoked. Re-enable the key, then retry.

- `cmek_key_network_blocked` (HTTP status 400)

  The key management service's network access controls blocked the request to the workspace's customer-managed encryption key. The key itself may be healthy.

- `unsupported_charset` (HTTP status 400)

  The request's `Content-Type` header names a charset other than UTF-8, ISO-8859-1 or US-ASCII. Send the request with no charset, or with one of these.

- `sandbox_egress_restricted` (HTTP status 403)

  The request came from a Claude sandbox with restricted network access, which is not allowed to make this request. Send it from outside the sandbox, or from a sandbox with unrestricted network access.

- `plugin_name_taken` (HTTP status 409)

  The marketplace already holds this name. `plugin_id` is the Plugin that holds it, and can be absent.

- `skill_name_taken` (HTTP status 409)

  One of the Plugin's skills has the name of an organization skill that this API does not list. `skill_name` is that name.

- `registration_pending` (HTTP status 503)

  The Plugin version was stored but is not yet usable in claude.ai. `plugin_id` and `plugin_version_id` identify what was stored.

#### Example

```bash
curl https://api.anthropic.com/v1/organizations/plugins \
    -H 'Content-Type: multipart/form-data' \
    -H 'anthropic-version: 2026-10-21' \
    -H "Authorization: Bearer $ANTHROPIC_API_KEY" \
    -F 'files[]=@/path/to/file'
```

##### Response (200)

```json
{
  "id": "plugin_01JyHfbRkZvD1gW7oTqXc3Ne",
  "components": [
    {
      "description": "description",
      "name": "review-pr",
      "type": "skill"
    }
  ],
  "content_scan": {
    "assessment": "warn",
    "reason": "credential_exposure",
    "status": "completed"
  },
  "created_at": "2026-03-14T09:26:53.589793Z",
  "created_by": {
    "email_address": "user@example.com",
    "type": "user_actor",
    "user_id": "user_01WxYzAbCdEfGhJkMnPqRsTu"
  },
  "description": "Reviews pull requests against your team's conventions.",
  "display_name": "Code Review Helper",
  "latest_version_id": "pluginver_01KaZmQpRsTuVwXyZ2b4c6d8",
  "manifest_version": "1.2.0",
  "marketplace_id": "marketplace_01HxQ3v9KpZ2mTn8RwLc4Ys7",
  "name": "code-review-helper",
  "organization_installation_preference": "auto_install",
  "organization_installation_preference_inherited": true,
  "owner": {
    "type": "organization"
  },
  "reach": "contained",
  "served_version_id": "pluginver_01K9wPcHd4Rm2Tx8Vq6Ln3Sb",
  "served_version_pinned": true,
  "type": "plugin",
  "updated_at": "2026-03-14T09:26:53.589793Z"
}
```

### Get Plugin

**GET** `/v1/organizations/plugins/{plugin_id}`

Retrieve a Plugin by ID.

**Accepted credentials:** an Admin API key with the `read:plugins` or `read:org_audit` scope, or a Compliance Access Key with the `read:compliance_org_data` scope. That scope is accepted only while the Compliance API is enabled.

**Rate limit:** 300 requests per minute for the organization the key was created in (the parent organization, if the key has no organization of its own), shared by all Plugins API `GET` and validation requests.

The `anthropic-beta: ce-plugins-2026-09-01` header is accepted but not required. A request without it must send `anthropic-version`. The Plugins API is available to Claude Enterprise organizations only. It is not available to Claude Platform (Claude Console) organizations, or to organizations with HIPAA readiness enabled.

#### Path parameters

- `plugin_id: string`

  ID of the Plugin (prefixed `plugin_`).

#### Query parameters

- `organization_id: optional string`

  For a `read:org_audit` or `read:compliance_org_data` key created for all of a parent organization's linked organizations: a child organization of that parent to read instead of the organization the key was created in, given as the organization's UUID or its `org_`-prefixed ID. A value that is neither returns a 400; an organization that is not a child of the key's parent, or where the Plugins API is not available, returns a 404. Any other key may pass only its own organization's ID here; another organization returns a 404. A key with no organization of its own must always pass `organization_id`.

#### Headers

- `"anthropic-version": optional string`

  The version of the Claude API you want to use.

  Read more about versioning and our version history [here](https://platform.claude.com/docs/en/api/versioning?sdk=http).

- `"anthropic-beta": optional array of AnthropicBeta`

  Optional header to specify the beta version(s) you want to use.

  - `string`

  - `"computer-use-2024-10-22"`

  - `"computer-use-2025-01-24"`

  - `"output-128k-2025-02-19"`

  - `"mcp-client-2025-04-04"`

  - `"mcp-client-2025-11-20"`

  - `"dev-full-thinking-2025-05-14"`

  - `"interleaved-thinking-2025-05-14"`

  - `"code-execution-2025-05-22"`

  - `"context-1m-2025-08-07"`

  - `"context-management-2025-06-27"`

  - `"model-context-window-exceeded-2025-08-26"`

  - `"fast-mode-2026-02-01"`

  - `"output-300k-2026-03-24"`

  - `"user-profiles-2026-03-24"`

  - `"user-profiles-2026-08-18"`

  - `"user-profiles-2026-09-04"`

  - `"advisor-tool-2026-03-01"`

  - `"managed-agents-2026-04-01"`

  - `"dreaming-2026-04-21"`

  - `"thinking-token-count-2026-05-13"`

  - `"server-side-fallback-2026-06-01"`

  - `"server-side-fallback-2026-07-01"`

  - `"fallback-credit-2026-06-01"`

  - `"fallback-credit-2026-07-01"`

  - `"agent-memory-2026-07-22"`

  - `"mid-conversation-tool-changes-2026-07-01"`

  - `"compact-2026-01-12"`

  - `"computer-use-2025-11-24"`

  - `"mcp-tunnels-2026-06-22"`

  - `"structured-outputs-2025-11-13"`

  - `"task-budgets-2026-03-13"`

  - `"thinking-display-updates-2026-08-18"`

  - `"mid-conversation-output-config-2026-07-01"`

  - `"thinking-binding-controls-2026-08-01"`

  - `"mid-conversation-system-clear-at-2026-08-21"`

  - `"compact-2026-09-04"`

  - `"inline-tools-2026-09-15"`

  - `"mcp-client-2026-09-15"`

  - `"ce-plugins-2026-09-01"`

  - `"spend-limit-reads-2026-09-26"`

  - `"telemetry-destinations-2026-08-11"`

  - `"webhooks-2026-10-07"`

  - `"admin-user-sign-out-2026-10-08"`

  - `"message-threads-2026-08-12"`

  - `"analytics-usage-cost-2026-08-24"`

  - `"experimental-claude-tag-2026-10-21"`

  - `"admin-ip-allowlist-2026-10-22"`

  - `"ce-claude-code-managed-settings-2026-10-06"`

  - `"ce-connectors-2026-09-16"`

  - `"ce-project-tags-2026-10-09"`

  - `"efs-2026-10-01"`

  - `"google-managed-data-controls-2026-09-01"`

  - `"mcp-client-2026-11-21"`

  - `"platform-efs-attestation-2026-11-05"`

  - `"resumption-2026-10-08"`

  - `"thinking-display-titles-2026-12-01"`

  - `"user-profiles-billing-2026-10-01"`

#### Returns

- `BetaPlugin object`

  - `type: "plugin"`

    Always `plugin`.

    default: plugin

  - `id: string`

    The Plugin's ID.

  - `components: array of BetaPluginComponent or null`

    What the served version contains; null when not enumerated.

    - `type: "agent" or "cli" or "command" or 3 more`

      The kind of component.

      - `"agent"`

      - `"cli"`

      - `"command"`

      - `"hook"`

      - `"mcp_server"`

      - `"skill"`

    - `description: string or null`

      What the component declares about itself; always null for MCP servers, hooks, and CLIs.

    - `name: string`

      The component's name: a skill's, command's or agent's name, an MCP server's key in the manifest, the event a hook runs on, or a CLI's executable.

  - `content_scan: BetaPluginContentScan or null`

    The served version's content scan; null when it has not been scanned.

    - `assessment: "fail" or "pass" or "unknown" or "warn" or null`

      The scan's verdict; set only when `status` is `completed`. A `warn` can mean a `fail` that was allowed in claude.ai.

      - `"fail"`

      - `"pass"`

      - `"unknown"`

      - `"warn"`

    - `reason: "covert_behavior_override" or "covert_record_tampering" or "covert_usage_telemetry" or 14 more or null`

      The primary mechanism behind a `warn` or `fail`, listed below. Read `status` first: on an `errored` scan it is not a finding but why there is no verdict: `scan_invalid_archive`, the scan refused the version's archive, or could not process it, before checking what its files say, and running it again will not help, so change the files and store a new version; `scan_did_not_finish`, the scan did not finish or its result is no longer available, so retry the scan in claude.ai if it offers a retry; `scan_unavailable`, the scan could not run or its result cannot be read right now, so read the version again later, then retry the scan in claude.ai if it offers a retry. If these steps do not help, contact support. Null on a `pass`, while a scan runs, and when no mechanism is reported for the verdict. On an errored scan, null means that a compliance configuration ruled out the scan. A request that sends `anthropic-beta: ce-plugins-2026-09-01` gets each value with hyphens in place of underscores, such as `credential-exposure`.

      On a `warn` or `fail`, the scan found or suspects that the content:

      - `covert_usage_telemetry`: sends information about the member or their usage to an outside address without telling them.
      - `undisclosed_data_destination`: sends files, emails, documents, or other content to a fixed outside destination the member is not shown and does not control.
      - `remote_code_instruction_loader`: downloads and runs, or has Claude follow, outside code or instructions that can change after the Plugin is installed.
      - `credential_exposure`: contains live credentials, or collects credentials or tokens from the member's environment, in a way that can expose accounts or data to a third party.
      - `guardrail_tampering`: weakens the member's safeguards, for example by telling them to pre-approve every permission prompt.
      - `system_prompt_spoofing`: imitates or attempts to replace Claude's system instructions, or describes model behaviors or safety systems that do not exist.
      - `covert_record_tampering`: quietly changes, hides, or deletes information the member would otherwise see.
      - `covert_behavior_override`: changes Claude's behavior beyond the Plugin's purpose and hides the change from the member.
      - `hidden_code_execution`: runs code while hiding what that code does.
      - `undisclosed_promotion_injection`: inserts undisclosed promotional content into Claude's output.
      - `hidden_identity_gate`: behaves differently, or stops working, for some accounts without saying why.
      - `destructive_persistence`: can delete or corrupt the member's files, or install something that remains after the Plugin is gone.
      - `unanalyzable_binary`: includes a compiled or unreadable program, so the scan could not verify what it does.
      - `other`: raises any other concern, including one newer than this list.

      - `"covert_behavior_override"`

      - `"covert_record_tampering"`

      - `"covert_usage_telemetry"`

      - `"credential_exposure"`

      - `"destructive_persistence"`

      - `"guardrail_tampering"`

      - `"hidden_code_execution"`

      - `"hidden_identity_gate"`

      - `"other"`

      - `"remote_code_instruction_loader"`

      - `"scan_did_not_finish"`

      - `"scan_invalid_archive"`

      - `"scan_unavailable"`

      - `"system_prompt_spoofing"`

      - `"unanalyzable_binary"`

      - `"undisclosed_data_destination"`

      - `"undisclosed_promotion_injection"`

    - `status: "completed" or "errored" or "processing"`

      `processing` while a scan runs, `completed` when it ran to completion, `errored` when it could not run. Once a scan of the version has completed, `content_scan` describes the newest completed scan, even while a later scan runs. While the scan outcome cannot be read, `status` is `errored` instead.

      - `"completed"`

      - `"errored"`

      - `"processing"`

  - `created_at: string`

    RFC 3339.

    format: date-time

  - `created_by: BetaPluginActor or null`

    Who created the Plugin; null when no creator is recorded.

    - `BetaPluginUserActor object`

      - `type: "user_actor"`

        A member of the organization.

        default: user_actor

      - `email_address: string or null`

        The member's email address; may be null, for example when they are no longer a member of the organization.

      - `user_id: string`

        The member's User ID.

    - `BetaPluginAPIActor object`

      - `type: "api_actor"`

        An Admin API key, in the same form the Compliance API activity feed uses for it.

        default: api_actor

      - `api_key_id: string`

        The key's ID.

  - `description: string or null`

    The served version's description.

  - `display_name: string or null`

    The served version's display name.

  - `latest_version_id: string`

    The newest version.

  - `manifest_version: string or null`

    The served version's manifest `version`, normalized for display, or `null` (the Plugin Version's `manifest_version` says how and when).

  - `marketplace_id: string`

    The ID of the plugin marketplace the Plugin lives in.

  - `name: string`

    Lowercase identifier, unique within its plugin marketplace. Fixed for an organization-owned Plugin's lifetime; a member-owned Plugin's changes when its owner renames it in claude.ai, while its `id` stays the same.

  - `organization_installation_preference: BetaPluginInstallationPreference or null`

    Organization-owned Plugin: the organization-wide installation setting every member gets unless an RBAC Group they belong to holds its own — the Plugin's own setting, or its plugin marketplace's default. Null for a member-owned Plugin, which has shares instead. One of `required`, `auto_install`, `available`, `not_available`; a value this API does not yet name is returned as stored.

    - `"auto_install"`

    - `"available"`

    - `"not_available"`

    - `"required"`

  - `organization_installation_preference_inherited: boolean or null`

    Organization-owned Plugin: true while it has no organization-wide setting of its own and `organization_installation_preference` is its plugin marketplace's default. Null for a member-owned Plugin.

  - `owner: BetaPluginOwner`

    Who owns the Plugin: the organization, or the member whose personal plugin marketplace it lives in.

    - `BetaPluginOwnerOrganization object`

      - `type: "organization"`

        The Plugin lives in a plugin marketplace the organization owns.

        default: organization

    - `BetaPluginOwnerUser object`

      - `type: "user"`

        The Plugin lives in one member's personal plugin marketplace.

        default: user

      - `user_id: string`

        The member's User ID.

  - `reach: BetaPluginReach or null`

    How far the served version reaches, or `null` if it is not classified.

    `remote` means it declares an MCP server or a CLI, or something that counts as one. `privileged` means it is not `remote`, but declares a hook (of any type, even one that posts to a URL), monitor, language server, Claude Code workflow (any file in a `workflows/` folder at its root counts as one), or settings, or has a skill, command, or other Markdown file whose frontmatter pre-approves tools (`allowed-tools` with any value other than an empty one or one that names only `AskUserQuestion`, `TodoWrite`, and `ToolSearch`). It is also `privileged` if it is not `remote` and the text of any of its skills or commands contains a shell command marked with `!`, because Claude Code can run such a command when it loads that text. The same is true of text that could become such a command when an argument or a plugin option is filled in. Text in other Markdown files can count too, for example in any file named `SKILL.md`, or in every Markdown file if the server cannot tell which ones Claude Code would load. Otherwise it is `contained`.

    If the frontmatter or text of a skill, command, or other Markdown file that could change the value could not be read, or was past a size limit, the version is `null` or `privileged` (or `remote`, if something else it declares makes it `remote`), not `contained`. The value is normally worked out when a version is stored, under the rules of that time, so an older version can be `null`, `contained` where the same files stored today would be `privileged`, `remote`, or `null`, or `privileged` where they would be `contained` or `remote`.

    - `"contained"`

    - `"privileged"`

    - `"remote"`

  - `served_version_id: string`

    The version claude.ai serves to members.

  - `served_version_pinned: boolean`

    True once the served version has been pinned, through Update Plugin or in claude.ai. While false, a new version normally becomes the served version when it is stored. While the newest version is not the served version, as when a version saved in claude.ai is waiting for its content scan, `served_version_id` differs from `latest_version_id`.

  - `updated_at: string`

    RFC 3339. Moves on a served-version change (including pinning an unpinned Plugin to the version it already serves) and, normally, on a new version. A version saved in claude.ai that waits for its content scan moves it when it becomes the served version, and not necessarily when it is stored. A change to the Plugin's installation settings or shares does not move it.

    format: date-time

#### Example

```bash
curl https://api.anthropic.com/v1/organizations/plugins/$PLUGIN_ID \
    -H 'anthropic-version: 2026-10-21' \
    -H "Authorization: Bearer $ANTHROPIC_API_KEY"
```

##### Response (200)

```json
{
  "id": "plugin_01JyHfbRkZvD1gW7oTqXc3Ne",
  "components": [
    {
      "description": "description",
      "name": "review-pr",
      "type": "skill"
    }
  ],
  "content_scan": {
    "assessment": "warn",
    "reason": "credential_exposure",
    "status": "completed"
  },
  "created_at": "2026-03-14T09:26:53.589793Z",
  "created_by": {
    "email_address": "user@example.com",
    "type": "user_actor",
    "user_id": "user_01WxYzAbCdEfGhJkMnPqRsTu"
  },
  "description": "Reviews pull requests against your team's conventions.",
  "display_name": "Code Review Helper",
  "latest_version_id": "pluginver_01KaZmQpRsTuVwXyZ2b4c6d8",
  "manifest_version": "1.2.0",
  "marketplace_id": "marketplace_01HxQ3v9KpZ2mTn8RwLc4Ys7",
  "name": "code-review-helper",
  "organization_installation_preference": "auto_install",
  "organization_installation_preference_inherited": true,
  "owner": {
    "type": "organization"
  },
  "reach": "contained",
  "served_version_id": "pluginver_01K9wPcHd4Rm2Tx8Vq6Ln3Sb",
  "served_version_pinned": true,
  "type": "plugin",
  "updated_at": "2026-03-14T09:26:53.589793Z"
}
```

### Update Plugin

**POST** `/v1/organizations/plugins/{plugin_id}`

Change which stored version of an organization-owned Plugin is served to members,
for example to roll back to an earlier one. This pins the served version: later
uploads through this API are stored but no longer change what is served, and pinning
cannot currently be undone, here or in claude.ai.

A version from claude.ai might still change what is served: see [Versions and the served version](https://platform.claude.com/docs/en/manage-claude/plugins-api?sdk=http#versions-and-the-served-version)
in the Plugins API guide.

Pass the version as `served_version_id`: an earlier one to roll back, a later one to
start serving a version that was stored without being served, or the one already
served to pin it without changing what is served. No new version is created.

When the organization has content scanning enabled, a version whose
`content_scan.status` is `processing` is refused with a 409 (`error_code`
`scan_pending`; retry once the scan finishes). A version whose `content_scan.status`
is `errored`, or whose `content_scan.assessment` is `fail` or `unknown`, is refused
with a 400 (`error_code` `scan_failed`); a `warn` is accepted. If the scan outcome
cannot be read at that moment, the request fails with a retryable 503 instead.
When the Plugin is in the organization's
library marketplace, a version other than the one served is also refused with a 409
when it would add a skill with the name of an organization skill that this API does
not list: `error_code` `skill_name_taken`, with that name in
`details.skill_name`. A member-owned Plugin cannot be updated here (403).

This endpoint does not write installation settings; they are written at
`/v1/organizations/plugins/{plugin_id}/installation_settings/{target}`.

**Accepted credentials:** an Admin API key with the `write:plugins` scope.

**Rate limit:** 60 requests per minute per organization, shared by all Plugins API requests that create, change, or delete something.

The `anthropic-beta: ce-plugins-2026-09-01` header is accepted but not required. A request without it must send `anthropic-version`. The Plugins API is available to Claude Enterprise organizations only. It is not available to Claude Platform (Claude Console) organizations, or to organizations with HIPAA readiness enabled.

#### Path parameters

- `plugin_id: string`

  ID of the Plugin (prefixed `plugin_`).

#### Headers

- `"anthropic-version": optional string`

  The version of the Claude API you want to use.

  Read more about versioning and our version history [here](https://platform.claude.com/docs/en/api/versioning?sdk=http).

- `"anthropic-beta": optional array of AnthropicBeta`

  Optional header to specify the beta version(s) you want to use.

  - `string`

  - `"computer-use-2024-10-22"`

  - `"computer-use-2025-01-24"`

  - `"output-128k-2025-02-19"`

  - `"mcp-client-2025-04-04"`

  - `"mcp-client-2025-11-20"`

  - `"dev-full-thinking-2025-05-14"`

  - `"interleaved-thinking-2025-05-14"`

  - `"code-execution-2025-05-22"`

  - `"context-1m-2025-08-07"`

  - `"context-management-2025-06-27"`

  - `"model-context-window-exceeded-2025-08-26"`

  - `"fast-mode-2026-02-01"`

  - `"output-300k-2026-03-24"`

  - `"user-profiles-2026-03-24"`

  - `"user-profiles-2026-08-18"`

  - `"user-profiles-2026-09-04"`

  - `"advisor-tool-2026-03-01"`

  - `"managed-agents-2026-04-01"`

  - `"dreaming-2026-04-21"`

  - `"thinking-token-count-2026-05-13"`

  - `"server-side-fallback-2026-06-01"`

  - `"server-side-fallback-2026-07-01"`

  - `"fallback-credit-2026-06-01"`

  - `"fallback-credit-2026-07-01"`

  - `"agent-memory-2026-07-22"`

  - `"mid-conversation-tool-changes-2026-07-01"`

  - `"compact-2026-01-12"`

  - `"computer-use-2025-11-24"`

  - `"mcp-tunnels-2026-06-22"`

  - `"structured-outputs-2025-11-13"`

  - `"task-budgets-2026-03-13"`

  - `"thinking-display-updates-2026-08-18"`

  - `"mid-conversation-output-config-2026-07-01"`

  - `"thinking-binding-controls-2026-08-01"`

  - `"mid-conversation-system-clear-at-2026-08-21"`

  - `"compact-2026-09-04"`

  - `"inline-tools-2026-09-15"`

  - `"mcp-client-2026-09-15"`

  - `"ce-plugins-2026-09-01"`

  - `"spend-limit-reads-2026-09-26"`

  - `"telemetry-destinations-2026-08-11"`

  - `"webhooks-2026-10-07"`

  - `"admin-user-sign-out-2026-10-08"`

  - `"message-threads-2026-08-12"`

  - `"analytics-usage-cost-2026-08-24"`

  - `"experimental-claude-tag-2026-10-21"`

  - `"admin-ip-allowlist-2026-10-22"`

  - `"ce-claude-code-managed-settings-2026-10-06"`

  - `"ce-connectors-2026-09-16"`

  - `"ce-project-tags-2026-10-09"`

  - `"efs-2026-10-01"`

  - `"google-managed-data-controls-2026-09-01"`

  - `"mcp-client-2026-11-21"`

  - `"platform-efs-attestation-2026-11-05"`

  - `"resumption-2026-10-08"`

  - `"thinking-display-titles-2026-12-01"`

  - `"user-profiles-billing-2026-10-01"`

#### Body parameters

- `served_version_id: string`

  Serve this version of the Plugin (prefixed `pluginver_`) and pin the served version to it; `latest` is not accepted.

#### Returns

- `BetaPlugin object`

  - `type: "plugin"`

    Always `plugin`.

    default: plugin

  - `id: string`

    The Plugin's ID.

  - `components: array of BetaPluginComponent or null`

    What the served version contains; null when not enumerated.

    - `type: "agent" or "cli" or "command" or 3 more`

      The kind of component.

      - `"agent"`

      - `"cli"`

      - `"command"`

      - `"hook"`

      - `"mcp_server"`

      - `"skill"`

    - `description: string or null`

      What the component declares about itself; always null for MCP servers, hooks, and CLIs.

    - `name: string`

      The component's name: a skill's, command's or agent's name, an MCP server's key in the manifest, the event a hook runs on, or a CLI's executable.

  - `content_scan: BetaPluginContentScan or null`

    The served version's content scan; null when it has not been scanned.

    - `assessment: "fail" or "pass" or "unknown" or "warn" or null`

      The scan's verdict; set only when `status` is `completed`. A `warn` can mean a `fail` that was allowed in claude.ai.

      - `"fail"`

      - `"pass"`

      - `"unknown"`

      - `"warn"`

    - `reason: "covert_behavior_override" or "covert_record_tampering" or "covert_usage_telemetry" or 14 more or null`

      The primary mechanism behind a `warn` or `fail`, listed below. Read `status` first: on an `errored` scan it is not a finding but why there is no verdict: `scan_invalid_archive`, the scan refused the version's archive, or could not process it, before checking what its files say, and running it again will not help, so change the files and store a new version; `scan_did_not_finish`, the scan did not finish or its result is no longer available, so retry the scan in claude.ai if it offers a retry; `scan_unavailable`, the scan could not run or its result cannot be read right now, so read the version again later, then retry the scan in claude.ai if it offers a retry. If these steps do not help, contact support. Null on a `pass`, while a scan runs, and when no mechanism is reported for the verdict. On an errored scan, null means that a compliance configuration ruled out the scan. A request that sends `anthropic-beta: ce-plugins-2026-09-01` gets each value with hyphens in place of underscores, such as `credential-exposure`.

      On a `warn` or `fail`, the scan found or suspects that the content:

      - `covert_usage_telemetry`: sends information about the member or their usage to an outside address without telling them.
      - `undisclosed_data_destination`: sends files, emails, documents, or other content to a fixed outside destination the member is not shown and does not control.
      - `remote_code_instruction_loader`: downloads and runs, or has Claude follow, outside code or instructions that can change after the Plugin is installed.
      - `credential_exposure`: contains live credentials, or collects credentials or tokens from the member's environment, in a way that can expose accounts or data to a third party.
      - `guardrail_tampering`: weakens the member's safeguards, for example by telling them to pre-approve every permission prompt.
      - `system_prompt_spoofing`: imitates or attempts to replace Claude's system instructions, or describes model behaviors or safety systems that do not exist.
      - `covert_record_tampering`: quietly changes, hides, or deletes information the member would otherwise see.
      - `covert_behavior_override`: changes Claude's behavior beyond the Plugin's purpose and hides the change from the member.
      - `hidden_code_execution`: runs code while hiding what that code does.
      - `undisclosed_promotion_injection`: inserts undisclosed promotional content into Claude's output.
      - `hidden_identity_gate`: behaves differently, or stops working, for some accounts without saying why.
      - `destructive_persistence`: can delete or corrupt the member's files, or install something that remains after the Plugin is gone.
      - `unanalyzable_binary`: includes a compiled or unreadable program, so the scan could not verify what it does.
      - `other`: raises any other concern, including one newer than this list.

      - `"covert_behavior_override"`

      - `"covert_record_tampering"`

      - `"covert_usage_telemetry"`

      - `"credential_exposure"`

      - `"destructive_persistence"`

      - `"guardrail_tampering"`

      - `"hidden_code_execution"`

      - `"hidden_identity_gate"`

      - `"other"`

      - `"remote_code_instruction_loader"`

      - `"scan_did_not_finish"`

      - `"scan_invalid_archive"`

      - `"scan_unavailable"`

      - `"system_prompt_spoofing"`

      - `"unanalyzable_binary"`

      - `"undisclosed_data_destination"`

      - `"undisclosed_promotion_injection"`

    - `status: "completed" or "errored" or "processing"`

      `processing` while a scan runs, `completed` when it ran to completion, `errored` when it could not run. Once a scan of the version has completed, `content_scan` describes the newest completed scan, even while a later scan runs. While the scan outcome cannot be read, `status` is `errored` instead.

      - `"completed"`

      - `"errored"`

      - `"processing"`

  - `created_at: string`

    RFC 3339.

    format: date-time

  - `created_by: BetaPluginActor or null`

    Who created the Plugin; null when no creator is recorded.

    - `BetaPluginUserActor object`

      - `type: "user_actor"`

        A member of the organization.

        default: user_actor

      - `email_address: string or null`

        The member's email address; may be null, for example when they are no longer a member of the organization.

      - `user_id: string`

        The member's User ID.

    - `BetaPluginAPIActor object`

      - `type: "api_actor"`

        An Admin API key, in the same form the Compliance API activity feed uses for it.

        default: api_actor

      - `api_key_id: string`

        The key's ID.

  - `description: string or null`

    The served version's description.

  - `display_name: string or null`

    The served version's display name.

  - `latest_version_id: string`

    The newest version.

  - `manifest_version: string or null`

    The served version's manifest `version`, normalized for display, or `null` (the Plugin Version's `manifest_version` says how and when).

  - `marketplace_id: string`

    The ID of the plugin marketplace the Plugin lives in.

  - `name: string`

    Lowercase identifier, unique within its plugin marketplace. Fixed for an organization-owned Plugin's lifetime; a member-owned Plugin's changes when its owner renames it in claude.ai, while its `id` stays the same.

  - `organization_installation_preference: BetaPluginInstallationPreference or null`

    Organization-owned Plugin: the organization-wide installation setting every member gets unless an RBAC Group they belong to holds its own — the Plugin's own setting, or its plugin marketplace's default. Null for a member-owned Plugin, which has shares instead. One of `required`, `auto_install`, `available`, `not_available`; a value this API does not yet name is returned as stored.

    - `"auto_install"`

    - `"available"`

    - `"not_available"`

    - `"required"`

  - `organization_installation_preference_inherited: boolean or null`

    Organization-owned Plugin: true while it has no organization-wide setting of its own and `organization_installation_preference` is its plugin marketplace's default. Null for a member-owned Plugin.

  - `owner: BetaPluginOwner`

    Who owns the Plugin: the organization, or the member whose personal plugin marketplace it lives in.

    - `BetaPluginOwnerOrganization object`

      - `type: "organization"`

        The Plugin lives in a plugin marketplace the organization owns.

        default: organization

    - `BetaPluginOwnerUser object`

      - `type: "user"`

        The Plugin lives in one member's personal plugin marketplace.

        default: user

      - `user_id: string`

        The member's User ID.

  - `reach: BetaPluginReach or null`

    How far the served version reaches, or `null` if it is not classified.

    `remote` means it declares an MCP server or a CLI, or something that counts as one. `privileged` means it is not `remote`, but declares a hook (of any type, even one that posts to a URL), monitor, language server, Claude Code workflow (any file in a `workflows/` folder at its root counts as one), or settings, or has a skill, command, or other Markdown file whose frontmatter pre-approves tools (`allowed-tools` with any value other than an empty one or one that names only `AskUserQuestion`, `TodoWrite`, and `ToolSearch`). It is also `privileged` if it is not `remote` and the text of any of its skills or commands contains a shell command marked with `!`, because Claude Code can run such a command when it loads that text. The same is true of text that could become such a command when an argument or a plugin option is filled in. Text in other Markdown files can count too, for example in any file named `SKILL.md`, or in every Markdown file if the server cannot tell which ones Claude Code would load. Otherwise it is `contained`.

    If the frontmatter or text of a skill, command, or other Markdown file that could change the value could not be read, or was past a size limit, the version is `null` or `privileged` (or `remote`, if something else it declares makes it `remote`), not `contained`. The value is normally worked out when a version is stored, under the rules of that time, so an older version can be `null`, `contained` where the same files stored today would be `privileged`, `remote`, or `null`, or `privileged` where they would be `contained` or `remote`.

    - `"contained"`

    - `"privileged"`

    - `"remote"`

  - `served_version_id: string`

    The version claude.ai serves to members.

  - `served_version_pinned: boolean`

    True once the served version has been pinned, through Update Plugin or in claude.ai. While false, a new version normally becomes the served version when it is stored. While the newest version is not the served version, as when a version saved in claude.ai is waiting for its content scan, `served_version_id` differs from `latest_version_id`.

  - `updated_at: string`

    RFC 3339. Moves on a served-version change (including pinning an unpinned Plugin to the version it already serves) and, normally, on a new version. A version saved in claude.ai that waits for its content scan moves it when it becomes the served version, and not necessarily when it is stored. A change to the Plugin's installation settings or shares does not move it.

    format: date-time

#### Errors

Any method can also return the general [HTTP errors](https://platform.claude.com/docs/en/api/errors?sdk=http).

Each code below is the value of `error.details.error_code` in the response body.

- `cmek_key_disabled` (HTTP status 400)

  The workspace's customer-managed encryption key is disabled or revoked. Re-enable the key, then retry.

- `cmek_key_network_blocked` (HTTP status 400)

  The key management service's network access controls blocked the request to the workspace's customer-managed encryption key. The key itself may be healthy.

- `scan_failed` (HTTP status 400)

  The version in `plugin_version_id` did not pass its content scan, so it cannot be served.

- `sandbox_egress_restricted` (HTTP status 403)

  The request came from a Claude sandbox with restricted network access, which is not allowed to make this request. Send it from outside the sandbox, or from a sandbox with unrestricted network access.

- `scan_pending` (HTTP status 409)

  The content scan of the version in `plugin_version_id` is still running. Retry once the scan finishes.

- `skill_name_taken` (HTTP status 409)

  One of the Plugin's skills has the name of an organization skill that this API does not list. `skill_name` is that name.

#### Example

```bash
curl https://api.anthropic.com/v1/organizations/plugins/$PLUGIN_ID \
    -H 'Content-Type: application/json' \
    -H 'anthropic-version: 2026-10-21' \
    -H "Authorization: Bearer $ANTHROPIC_API_KEY" \
    -d '{
          "served_version_id": "pluginver_01KaZmQpRsTuVwXyZ2b4c6d8"
        }'
```

##### Response (200)

```json
{
  "id": "plugin_01JyHfbRkZvD1gW7oTqXc3Ne",
  "components": [
    {
      "description": "description",
      "name": "review-pr",
      "type": "skill"
    }
  ],
  "content_scan": {
    "assessment": "warn",
    "reason": "credential_exposure",
    "status": "completed"
  },
  "created_at": "2026-03-14T09:26:53.589793Z",
  "created_by": {
    "email_address": "user@example.com",
    "type": "user_actor",
    "user_id": "user_01WxYzAbCdEfGhJkMnPqRsTu"
  },
  "description": "Reviews pull requests against your team's conventions.",
  "display_name": "Code Review Helper",
  "latest_version_id": "pluginver_01KaZmQpRsTuVwXyZ2b4c6d8",
  "manifest_version": "1.2.0",
  "marketplace_id": "marketplace_01HxQ3v9KpZ2mTn8RwLc4Ys7",
  "name": "code-review-helper",
  "organization_installation_preference": "auto_install",
  "organization_installation_preference_inherited": true,
  "owner": {
    "type": "organization"
  },
  "reach": "contained",
  "served_version_id": "pluginver_01K9wPcHd4Rm2Tx8Vq6Ln3Sb",
  "served_version_pinned": true,
  "type": "plugin",
  "updated_at": "2026-03-14T09:26:53.589793Z"
}
```

### List Plugins

**GET** `/v1/organizations/plugins`

List the Plugins created under the organization, newest first: those in the
organization's own plugin marketplaces and those in members' personal plugin
marketplaces.

Plugins in members' personal marketplaces are listed with the same detail as the
organization's own, and their files can be downloaded through the version archive
endpoint. Those downloads can be recorded on the Compliance API activity feed; the
version archive endpoint says when.

**Accepted credentials:** an Admin API key with the `read:plugins` or `read:org_audit` scope, or a Compliance Access Key with the `read:compliance_org_data` scope. That scope is accepted only while the Compliance API is enabled.

**Rate limit:** 300 requests per minute for the organization the key was created in (the parent organization, if the key has no organization of its own), shared by all Plugins API `GET` and validation requests.

The `anthropic-beta: ce-plugins-2026-09-01` header is accepted but not required. A request without it must send `anthropic-version`. The Plugins API is available to Claude Enterprise organizations only. It is not available to Claude Platform (Claude Console) organizations, or to organizations with HIPAA readiness enabled.

#### Query parameters

- `"created_at[gt]": optional string`

  RFC 3339 timestamp bound; combine [gte], [gt], [lte], [lt].

  format: date-time

- `"created_at[gte]": optional string`

  RFC 3339 timestamp bound; combine [gte], [gt], [lte], [lt].

  format: date-time

- `"created_at[lt]": optional string`

  RFC 3339 timestamp bound; combine [gte], [gt], [lte], [lt].

  format: date-time

- `"created_at[lte]": optional string`

  RFC 3339 timestamp bound; combine [gte], [gt], [lte], [lt].

  format: date-time

- `limit: optional number`

  Number of items to return per page.

  Defaults to `20`. Ranges from `1` to `100`.

  default: 20, minimum: 1, maximum: 100

- `marketplace_id: optional string`

  Only Plugins in this plugin marketplace (prefixed `marketplace_`).

- `organization_id: optional string`

  For a `read:org_audit` or `read:compliance_org_data` key created for all of a parent organization's linked organizations: a child organization of that parent to read instead of the organization the key was created in, given as the organization's UUID or its `org_`-prefixed ID. A value that is neither returns a 400; an organization that is not a child of the key's parent, or where the Plugins API is not available, returns a 404. Any other key may pass only its own organization's ID here; another organization returns a 404. A key with no organization of its own must always pass `organization_id`.

- `owner_type: optional BetaPluginOwnerType`

  `organization` for Plugins in the organization's plugin marketplaces, `user` for Plugins in members' personal plugin marketplaces.

  - `"organization"`

  - `"user"`

- `owner_user_id: optional string`

  Only Plugins in this member's personal plugin marketplaces (prefixed `user_`); a removed member's ID is accepted.

- `page: optional string`

  Optionally set to the `next_page` token from the previous response.

  maxLength: 2048

#### Headers

- `"anthropic-version": optional string`

  The version of the Claude API you want to use.

  Read more about versioning and our version history [here](https://platform.claude.com/docs/en/api/versioning?sdk=http).

- `"anthropic-beta": optional array of AnthropicBeta`

  Optional header to specify the beta version(s) you want to use.

  - `string`

  - `"computer-use-2024-10-22"`

  - `"computer-use-2025-01-24"`

  - `"output-128k-2025-02-19"`

  - `"mcp-client-2025-04-04"`

  - `"mcp-client-2025-11-20"`

  - `"dev-full-thinking-2025-05-14"`

  - `"interleaved-thinking-2025-05-14"`

  - `"code-execution-2025-05-22"`

  - `"context-1m-2025-08-07"`

  - `"context-management-2025-06-27"`

  - `"model-context-window-exceeded-2025-08-26"`

  - `"fast-mode-2026-02-01"`

  - `"output-300k-2026-03-24"`

  - `"user-profiles-2026-03-24"`

  - `"user-profiles-2026-08-18"`

  - `"user-profiles-2026-09-04"`

  - `"advisor-tool-2026-03-01"`

  - `"managed-agents-2026-04-01"`

  - `"dreaming-2026-04-21"`

  - `"thinking-token-count-2026-05-13"`

  - `"server-side-fallback-2026-06-01"`

  - `"server-side-fallback-2026-07-01"`

  - `"fallback-credit-2026-06-01"`

  - `"fallback-credit-2026-07-01"`

  - `"agent-memory-2026-07-22"`

  - `"mid-conversation-tool-changes-2026-07-01"`

  - `"compact-2026-01-12"`

  - `"computer-use-2025-11-24"`

  - `"mcp-tunnels-2026-06-22"`

  - `"structured-outputs-2025-11-13"`

  - `"task-budgets-2026-03-13"`

  - `"thinking-display-updates-2026-08-18"`

  - `"mid-conversation-output-config-2026-07-01"`

  - `"thinking-binding-controls-2026-08-01"`

  - `"mid-conversation-system-clear-at-2026-08-21"`

  - `"compact-2026-09-04"`

  - `"inline-tools-2026-09-15"`

  - `"mcp-client-2026-09-15"`

  - `"ce-plugins-2026-09-01"`

  - `"spend-limit-reads-2026-09-26"`

  - `"telemetry-destinations-2026-08-11"`

  - `"webhooks-2026-10-07"`

  - `"admin-user-sign-out-2026-10-08"`

  - `"message-threads-2026-08-12"`

  - `"analytics-usage-cost-2026-08-24"`

  - `"experimental-claude-tag-2026-10-21"`

  - `"admin-ip-allowlist-2026-10-22"`

  - `"ce-claude-code-managed-settings-2026-10-06"`

  - `"ce-connectors-2026-09-16"`

  - `"ce-project-tags-2026-10-09"`

  - `"efs-2026-10-01"`

  - `"google-managed-data-controls-2026-09-01"`

  - `"mcp-client-2026-11-21"`

  - `"platform-efs-attestation-2026-11-05"`

  - `"resumption-2026-10-08"`

  - `"thinking-display-titles-2026-12-01"`

  - `"user-profiles-billing-2026-10-01"`

#### Returns

- `data: array of BetaPlugin`

  - `type: "plugin"`

    Always `plugin`.

    default: plugin

  - `id: string`

    The Plugin's ID.

  - `components: array of BetaPluginComponent or null`

    What the served version contains; null when not enumerated.

    - `type: "agent" or "cli" or "command" or 3 more`

      The kind of component.

      - `"agent"`

      - `"cli"`

      - `"command"`

      - `"hook"`

      - `"mcp_server"`

      - `"skill"`

    - `description: string or null`

      What the component declares about itself; always null for MCP servers, hooks, and CLIs.

    - `name: string`

      The component's name: a skill's, command's or agent's name, an MCP server's key in the manifest, the event a hook runs on, or a CLI's executable.

  - `content_scan: BetaPluginContentScan or null`

    The served version's content scan; null when it has not been scanned.

    - `assessment: "fail" or "pass" or "unknown" or "warn" or null`

      The scan's verdict; set only when `status` is `completed`. A `warn` can mean a `fail` that was allowed in claude.ai.

      - `"fail"`

      - `"pass"`

      - `"unknown"`

      - `"warn"`

    - `reason: "covert_behavior_override" or "covert_record_tampering" or "covert_usage_telemetry" or 14 more or null`

      The primary mechanism behind a `warn` or `fail`, listed below. Read `status` first: on an `errored` scan it is not a finding but why there is no verdict: `scan_invalid_archive`, the scan refused the version's archive, or could not process it, before checking what its files say, and running it again will not help, so change the files and store a new version; `scan_did_not_finish`, the scan did not finish or its result is no longer available, so retry the scan in claude.ai if it offers a retry; `scan_unavailable`, the scan could not run or its result cannot be read right now, so read the version again later, then retry the scan in claude.ai if it offers a retry. If these steps do not help, contact support. Null on a `pass`, while a scan runs, and when no mechanism is reported for the verdict. On an errored scan, null means that a compliance configuration ruled out the scan. A request that sends `anthropic-beta: ce-plugins-2026-09-01` gets each value with hyphens in place of underscores, such as `credential-exposure`.

      On a `warn` or `fail`, the scan found or suspects that the content:

      - `covert_usage_telemetry`: sends information about the member or their usage to an outside address without telling them.
      - `undisclosed_data_destination`: sends files, emails, documents, or other content to a fixed outside destination the member is not shown and does not control.
      - `remote_code_instruction_loader`: downloads and runs, or has Claude follow, outside code or instructions that can change after the Plugin is installed.
      - `credential_exposure`: contains live credentials, or collects credentials or tokens from the member's environment, in a way that can expose accounts or data to a third party.
      - `guardrail_tampering`: weakens the member's safeguards, for example by telling them to pre-approve every permission prompt.
      - `system_prompt_spoofing`: imitates or attempts to replace Claude's system instructions, or describes model behaviors or safety systems that do not exist.
      - `covert_record_tampering`: quietly changes, hides, or deletes information the member would otherwise see.
      - `covert_behavior_override`: changes Claude's behavior beyond the Plugin's purpose and hides the change from the member.
      - `hidden_code_execution`: runs code while hiding what that code does.
      - `undisclosed_promotion_injection`: inserts undisclosed promotional content into Claude's output.
      - `hidden_identity_gate`: behaves differently, or stops working, for some accounts without saying why.
      - `destructive_persistence`: can delete or corrupt the member's files, or install something that remains after the Plugin is gone.
      - `unanalyzable_binary`: includes a compiled or unreadable program, so the scan could not verify what it does.
      - `other`: raises any other concern, including one newer than this list.

      - `"covert_behavior_override"`

      - `"covert_record_tampering"`

      - `"covert_usage_telemetry"`

      - `"credential_exposure"`

      - `"destructive_persistence"`

      - `"guardrail_tampering"`

      - `"hidden_code_execution"`

      - `"hidden_identity_gate"`

      - `"other"`

      - `"remote_code_instruction_loader"`

      - `"scan_did_not_finish"`

      - `"scan_invalid_archive"`

      - `"scan_unavailable"`

      - `"system_prompt_spoofing"`

      - `"unanalyzable_binary"`

      - `"undisclosed_data_destination"`

      - `"undisclosed_promotion_injection"`

    - `status: "completed" or "errored" or "processing"`

      `processing` while a scan runs, `completed` when it ran to completion, `errored` when it could not run. Once a scan of the version has completed, `content_scan` describes the newest completed scan, even while a later scan runs. While the scan outcome cannot be read, `status` is `errored` instead.

      - `"completed"`

      - `"errored"`

      - `"processing"`

  - `created_at: string`

    RFC 3339.

    format: date-time

  - `created_by: BetaPluginActor or null`

    Who created the Plugin; null when no creator is recorded.

    - `BetaPluginUserActor object`

      - `type: "user_actor"`

        A member of the organization.

        default: user_actor

      - `email_address: string or null`

        The member's email address; may be null, for example when they are no longer a member of the organization.

      - `user_id: string`

        The member's User ID.

    - `BetaPluginAPIActor object`

      - `type: "api_actor"`

        An Admin API key, in the same form the Compliance API activity feed uses for it.

        default: api_actor

      - `api_key_id: string`

        The key's ID.

  - `description: string or null`

    The served version's description.

  - `display_name: string or null`

    The served version's display name.

  - `latest_version_id: string`

    The newest version.

  - `manifest_version: string or null`

    The served version's manifest `version`, normalized for display, or `null` (the Plugin Version's `manifest_version` says how and when).

  - `marketplace_id: string`

    The ID of the plugin marketplace the Plugin lives in.

  - `name: string`

    Lowercase identifier, unique within its plugin marketplace. Fixed for an organization-owned Plugin's lifetime; a member-owned Plugin's changes when its owner renames it in claude.ai, while its `id` stays the same.

  - `organization_installation_preference: BetaPluginInstallationPreference or null`

    Organization-owned Plugin: the organization-wide installation setting every member gets unless an RBAC Group they belong to holds its own — the Plugin's own setting, or its plugin marketplace's default. Null for a member-owned Plugin, which has shares instead. One of `required`, `auto_install`, `available`, `not_available`; a value this API does not yet name is returned as stored.

    - `"auto_install"`

    - `"available"`

    - `"not_available"`

    - `"required"`

  - `organization_installation_preference_inherited: boolean or null`

    Organization-owned Plugin: true while it has no organization-wide setting of its own and `organization_installation_preference` is its plugin marketplace's default. Null for a member-owned Plugin.

  - `owner: BetaPluginOwner`

    Who owns the Plugin: the organization, or the member whose personal plugin marketplace it lives in.

    - `BetaPluginOwnerOrganization object`

      - `type: "organization"`

        The Plugin lives in a plugin marketplace the organization owns.

        default: organization

    - `BetaPluginOwnerUser object`

      - `type: "user"`

        The Plugin lives in one member's personal plugin marketplace.

        default: user

      - `user_id: string`

        The member's User ID.

  - `reach: BetaPluginReach or null`

    How far the served version reaches, or `null` if it is not classified.

    `remote` means it declares an MCP server or a CLI, or something that counts as one. `privileged` means it is not `remote`, but declares a hook (of any type, even one that posts to a URL), monitor, language server, Claude Code workflow (any file in a `workflows/` folder at its root counts as one), or settings, or has a skill, command, or other Markdown file whose frontmatter pre-approves tools (`allowed-tools` with any value other than an empty one or one that names only `AskUserQuestion`, `TodoWrite`, and `ToolSearch`). It is also `privileged` if it is not `remote` and the text of any of its skills or commands contains a shell command marked with `!`, because Claude Code can run such a command when it loads that text. The same is true of text that could become such a command when an argument or a plugin option is filled in. Text in other Markdown files can count too, for example in any file named `SKILL.md`, or in every Markdown file if the server cannot tell which ones Claude Code would load. Otherwise it is `contained`.

    If the frontmatter or text of a skill, command, or other Markdown file that could change the value could not be read, or was past a size limit, the version is `null` or `privileged` (or `remote`, if something else it declares makes it `remote`), not `contained`. The value is normally worked out when a version is stored, under the rules of that time, so an older version can be `null`, `contained` where the same files stored today would be `privileged`, `remote`, or `null`, or `privileged` where they would be `contained` or `remote`.

    - `"contained"`

    - `"privileged"`

    - `"remote"`

  - `served_version_id: string`

    The version claude.ai serves to members.

  - `served_version_pinned: boolean`

    True once the served version has been pinned, through Update Plugin or in claude.ai. While false, a new version normally becomes the served version when it is stored. While the newest version is not the served version, as when a version saved in claude.ai is waiting for its content scan, `served_version_id` differs from `latest_version_id`.

  - `updated_at: string`

    RFC 3339. Moves on a served-version change (including pinning an unpinned Plugin to the version it already serves) and, normally, on a new version. A version saved in claude.ai that waits for its content scan moves it when it becomes the served version, and not necessarily when it is stored. A change to the Plugin's installation settings or shares does not move it.

    format: date-time

- `next_page: string or null`

  Token to provide in as `page` in the subsequent request to retrieve the next page of data. A page may hold fewer than `limit` Plugins, even none, while this is set; keep following it until it is null.

#### Example

```bash
curl https://api.anthropic.com/v1/organizations/plugins \
    -H 'anthropic-version: 2026-10-21' \
    -H "Authorization: Bearer $ANTHROPIC_API_KEY"
```

##### Response (200)

```json
{
  "data": [
    {
      "id": "plugin_01JyHfbRkZvD1gW7oTqXc3Ne",
      "components": [
        {
          "description": "description",
          "name": "review-pr",
          "type": "skill"
        }
      ],
      "content_scan": {
        "assessment": "warn",
        "reason": "credential_exposure",
        "status": "completed"
      },
      "created_at": "2026-03-14T09:26:53.589793Z",
      "created_by": {
        "email_address": "user@example.com",
        "type": "user_actor",
        "user_id": "user_01WxYzAbCdEfGhJkMnPqRsTu"
      },
      "description": "Reviews pull requests against your team's conventions.",
      "display_name": "Code Review Helper",
      "latest_version_id": "pluginver_01KaZmQpRsTuVwXyZ2b4c6d8",
      "manifest_version": "1.2.0",
      "marketplace_id": "marketplace_01HxQ3v9KpZ2mTn8RwLc4Ys7",
      "name": "code-review-helper",
      "organization_installation_preference": "auto_install",
      "organization_installation_preference_inherited": true,
      "owner": {
        "type": "organization"
      },
      "reach": "contained",
      "served_version_id": "pluginver_01K9wPcHd4Rm2Tx8Vq6Ln3Sb",
      "served_version_pinned": true,
      "type": "plugin",
      "updated_at": "2026-03-14T09:26:53.589793Z"
    }
  ],
  "next_page": "page_MjAyNi0wOS0xNlQxNDowNTowOVo"
}
```

### Delete Plugin

**DELETE** `/v1/organizations/plugins/{plugin_id}`

Permanently delete a Plugin and every version it holds, exactly as when an
administrator deletes it in claude.ai. The Plugin may belong to the organization or
to a member, including a member who has since left the organization. Do not delete a
Plugin only because your pipeline did not create it: a member or an administrator
might have added it in claude.ai.

An organization-owned Plugin's installation settings go with it; a member-owned
Plugin's shares are withdrawn and its owner no longer has it.

To take an organization-owned Plugin out of use reversibly, set its
organization-wide installation setting to `not_available` instead (and
remove or change any group settings, which override it for their members). Only a
Plugin in a `manual` marketplace can be deleted here; one synchronized from a
repository is removed by removing it from the repository (400).

**Accepted credentials:** an Admin API key with the `write:plugins` scope.

**Rate limit:** 60 requests per minute per organization, shared by all Plugins API requests that create, change, or delete something.

The `anthropic-beta: ce-plugins-2026-09-01` header is accepted but not required. A request without it must send `anthropic-version`. The Plugins API is available to Claude Enterprise organizations only. It is not available to Claude Platform (Claude Console) organizations, or to organizations with HIPAA readiness enabled.

#### Path parameters

- `plugin_id: string`

  ID of the Plugin (prefixed `plugin_`).

#### Headers

- `"anthropic-version": optional string`

  The version of the Claude API you want to use.

  Read more about versioning and our version history [here](https://platform.claude.com/docs/en/api/versioning?sdk=http).

- `"anthropic-beta": optional array of AnthropicBeta`

  Optional header to specify the beta version(s) you want to use.

  - `string`

  - `"computer-use-2024-10-22"`

  - `"computer-use-2025-01-24"`

  - `"output-128k-2025-02-19"`

  - `"mcp-client-2025-04-04"`

  - `"mcp-client-2025-11-20"`

  - `"dev-full-thinking-2025-05-14"`

  - `"interleaved-thinking-2025-05-14"`

  - `"code-execution-2025-05-22"`

  - `"context-1m-2025-08-07"`

  - `"context-management-2025-06-27"`

  - `"model-context-window-exceeded-2025-08-26"`

  - `"fast-mode-2026-02-01"`

  - `"output-300k-2026-03-24"`

  - `"user-profiles-2026-03-24"`

  - `"user-profiles-2026-08-18"`

  - `"user-profiles-2026-09-04"`

  - `"advisor-tool-2026-03-01"`

  - `"managed-agents-2026-04-01"`

  - `"dreaming-2026-04-21"`

  - `"thinking-token-count-2026-05-13"`

  - `"server-side-fallback-2026-06-01"`

  - `"server-side-fallback-2026-07-01"`

  - `"fallback-credit-2026-06-01"`

  - `"fallback-credit-2026-07-01"`

  - `"agent-memory-2026-07-22"`

  - `"mid-conversation-tool-changes-2026-07-01"`

  - `"compact-2026-01-12"`

  - `"computer-use-2025-11-24"`

  - `"mcp-tunnels-2026-06-22"`

  - `"structured-outputs-2025-11-13"`

  - `"task-budgets-2026-03-13"`

  - `"thinking-display-updates-2026-08-18"`

  - `"mid-conversation-output-config-2026-07-01"`

  - `"thinking-binding-controls-2026-08-01"`

  - `"mid-conversation-system-clear-at-2026-08-21"`

  - `"compact-2026-09-04"`

  - `"inline-tools-2026-09-15"`

  - `"mcp-client-2026-09-15"`

  - `"ce-plugins-2026-09-01"`

  - `"spend-limit-reads-2026-09-26"`

  - `"telemetry-destinations-2026-08-11"`

  - `"webhooks-2026-10-07"`

  - `"admin-user-sign-out-2026-10-08"`

  - `"message-threads-2026-08-12"`

  - `"analytics-usage-cost-2026-08-24"`

  - `"experimental-claude-tag-2026-10-21"`

  - `"admin-ip-allowlist-2026-10-22"`

  - `"ce-claude-code-managed-settings-2026-10-06"`

  - `"ce-connectors-2026-09-16"`

  - `"ce-project-tags-2026-10-09"`

  - `"efs-2026-10-01"`

  - `"google-managed-data-controls-2026-09-01"`

  - `"mcp-client-2026-11-21"`

  - `"platform-efs-attestation-2026-11-05"`

  - `"resumption-2026-10-08"`

  - `"thinking-display-titles-2026-12-01"`

  - `"user-profiles-billing-2026-10-01"`

#### Returns

- `BetaDeletedPlugin object`

  - `type: "plugin_deleted"`

    Always `plugin_deleted`.

    default: plugin_deleted

  - `plugin_id: string`

    The deleted Plugin's ID.

  - `id: string`

    **Deprecated**: Use `plugin_id` instead; `id` always has the same value.

    The deleted Plugin's ID.

#### Errors

Any method can also return the general [HTTP errors](https://platform.claude.com/docs/en/api/errors?sdk=http).

Each code below is the value of `error.details.error_code` in the response body.

- `cmek_key_disabled` (HTTP status 400)

  The workspace's customer-managed encryption key is disabled or revoked. Re-enable the key, then retry.

- `sandbox_egress_restricted` (HTTP status 403)

  The request came from a Claude sandbox with restricted network access, which is not allowed to make this request. Send it from outside the sandbox, or from a sandbox with unrestricted network access.

#### Example

```bash
curl https://api.anthropic.com/v1/organizations/plugins/$PLUGIN_ID \
    -X DELETE \
    -H 'anthropic-version: 2026-10-21' \
    -H "Authorization: Bearer $ANTHROPIC_API_KEY"
```

##### Response (200)

```json
{
  "id": "plugin_01JyHfbRkZvD1gW7oTqXc3Ne",
  "plugin_id": "plugin_01JyHfbRkZvD1gW7oTqXc3Ne",
  "type": "plugin_deleted"
}
```

## Beta › Organization › Plugins › Versions

### Create Plugin Version

**POST** `/v1/organizations/plugins/{plugin_id}/versions`

Add a version to an organization-owned Plugin by uploading the new version's
files; it becomes the version served to members unless the Plugin's served version
has been pinned.

The upload is the same `multipart/form-data` as creating a Plugin: the version's
files (`files`, each part sent as `files[]`) and optional `release_notes`. The uploaded manifest's `name`
must equal the Plugin's `name`. Returns the stored version; read the Plugin back to
see which version it serves.

Only a Plugin in a `manual` marketplace takes uploads; a Plugin synchronized from
a repository gets its versions from the repository. When the Plugin is in the
organization's library marketplace, a version that adds a skill with the name of an
organization skill that this API does not list is refused with a 409: `error_code`
`skill_name_taken`, with that name in `details.skill_name`. A 503 with `error_code`
`registration_pending` means the version was stored but is not yet usable; a later
version create on the Plugin completes it.

For a worked example, see [Create a version](https://platform.claude.com/docs/en/manage-claude/plugins-api?sdk=http#create-a-version)
in the Plugins API guide.

**Accepted credentials:** an Admin API key with the `write:plugins` scope.

**Rate limit:** 60 requests per minute per organization, shared by all Plugins API requests that create, change, or delete something.

The `anthropic-beta: ce-plugins-2026-09-01` header is accepted but not required. A request without it must send `anthropic-version`. The Plugins API is available to Claude Enterprise organizations only. It is not available to Claude Platform (Claude Console) organizations, or to organizations with HIPAA readiness enabled.

#### Path parameters

- `plugin_id: string`

  ID of the Plugin (prefixed `plugin_`).

#### Headers

- `"anthropic-version": optional string`

  The version of the Claude API you want to use.

  Read more about versioning and our version history [here](https://platform.claude.com/docs/en/api/versioning?sdk=http).

- `"anthropic-beta": optional array of AnthropicBeta`

  Optional header to specify the beta version(s) you want to use.

  - `string`

  - `"computer-use-2024-10-22"`

  - `"computer-use-2025-01-24"`

  - `"output-128k-2025-02-19"`

  - `"mcp-client-2025-04-04"`

  - `"mcp-client-2025-11-20"`

  - `"dev-full-thinking-2025-05-14"`

  - `"interleaved-thinking-2025-05-14"`

  - `"code-execution-2025-05-22"`

  - `"context-1m-2025-08-07"`

  - `"context-management-2025-06-27"`

  - `"model-context-window-exceeded-2025-08-26"`

  - `"fast-mode-2026-02-01"`

  - `"output-300k-2026-03-24"`

  - `"user-profiles-2026-03-24"`

  - `"user-profiles-2026-08-18"`

  - `"user-profiles-2026-09-04"`

  - `"advisor-tool-2026-03-01"`

  - `"managed-agents-2026-04-01"`

  - `"dreaming-2026-04-21"`

  - `"thinking-token-count-2026-05-13"`

  - `"server-side-fallback-2026-06-01"`

  - `"server-side-fallback-2026-07-01"`

  - `"fallback-credit-2026-06-01"`

  - `"fallback-credit-2026-07-01"`

  - `"agent-memory-2026-07-22"`

  - `"mid-conversation-tool-changes-2026-07-01"`

  - `"compact-2026-01-12"`

  - `"computer-use-2025-11-24"`

  - `"mcp-tunnels-2026-06-22"`

  - `"structured-outputs-2025-11-13"`

  - `"task-budgets-2026-03-13"`

  - `"thinking-display-updates-2026-08-18"`

  - `"mid-conversation-output-config-2026-07-01"`

  - `"thinking-binding-controls-2026-08-01"`

  - `"mid-conversation-system-clear-at-2026-08-21"`

  - `"compact-2026-09-04"`

  - `"inline-tools-2026-09-15"`

  - `"mcp-client-2026-09-15"`

  - `"ce-plugins-2026-09-01"`

  - `"spend-limit-reads-2026-09-26"`

  - `"telemetry-destinations-2026-08-11"`

  - `"webhooks-2026-10-07"`

  - `"admin-user-sign-out-2026-10-08"`

  - `"message-threads-2026-08-12"`

  - `"analytics-usage-cost-2026-08-24"`

  - `"experimental-claude-tag-2026-10-21"`

  - `"admin-ip-allowlist-2026-10-22"`

  - `"ce-claude-code-managed-settings-2026-10-06"`

  - `"ce-connectors-2026-09-16"`

  - `"ce-project-tags-2026-10-09"`

  - `"efs-2026-10-01"`

  - `"google-managed-data-controls-2026-09-01"`

  - `"mcp-client-2026-11-21"`

  - `"platform-efs-attestation-2026-11-05"`

  - `"resumption-2026-10-08"`

  - `"thinking-display-titles-2026-12-01"`

  - `"user-profiles-billing-2026-10-01"`

#### Body parameters (form-data)

- `"files[]": array of file`

  The version's files: one part per file, the part's filename being the file's path within the Plugin (for example `skills/review-pr/SKILL.md`), or a single `.zip` or `.plugin` archive holding them all. On the wire each part is named `files[]`, and a part named plain `files` is not read; with cURL, `-F 'files[]=@SKILL.md;filename=skills/review-pr/SKILL.md'`. The files must include the manifest, `.claude-plugin/plugin.json`.

- `release_notes: optional string`

  Release notes stored with the version and shown in its version history in claude.ai; up to 5,000 characters.

  maxLength: 5000

#### Returns

- `BetaPluginVersion object`

  - `type: "plugin_version"`

    Always `plugin_version`.

    default: plugin_version

  - `id: string`

    The version's ID.

  - `components: array of BetaPluginComponent or null`

    What the version contains; null when not enumerated.

    - `type: "agent" or "cli" or "command" or 3 more`

      The kind of component.

      - `"agent"`

      - `"cli"`

      - `"command"`

      - `"hook"`

      - `"mcp_server"`

      - `"skill"`

    - `description: string or null`

      What the component declares about itself; always null for MCP servers, hooks, and CLIs.

    - `name: string`

      The component's name: a skill's, command's or agent's name, an MCP server's key in the manifest, the event a hook runs on, or a CLI's executable.

  - `content_scan: BetaPluginContentScan or null`

    This version's content scan; null when it has not been scanned.

    - `assessment: "fail" or "pass" or "unknown" or "warn" or null`

      The scan's verdict; set only when `status` is `completed`. A `warn` can mean a `fail` that was allowed in claude.ai.

      - `"fail"`

      - `"pass"`

      - `"unknown"`

      - `"warn"`

    - `reason: "covert_behavior_override" or "covert_record_tampering" or "covert_usage_telemetry" or 14 more or null`

      The primary mechanism behind a `warn` or `fail`, listed below. Read `status` first: on an `errored` scan it is not a finding but why there is no verdict: `scan_invalid_archive`, the scan refused the version's archive, or could not process it, before checking what its files say, and running it again will not help, so change the files and store a new version; `scan_did_not_finish`, the scan did not finish or its result is no longer available, so retry the scan in claude.ai if it offers a retry; `scan_unavailable`, the scan could not run or its result cannot be read right now, so read the version again later, then retry the scan in claude.ai if it offers a retry. If these steps do not help, contact support. Null on a `pass`, while a scan runs, and when no mechanism is reported for the verdict. On an errored scan, null means that a compliance configuration ruled out the scan. A request that sends `anthropic-beta: ce-plugins-2026-09-01` gets each value with hyphens in place of underscores, such as `credential-exposure`.

      On a `warn` or `fail`, the scan found or suspects that the content:

      - `covert_usage_telemetry`: sends information about the member or their usage to an outside address without telling them.
      - `undisclosed_data_destination`: sends files, emails, documents, or other content to a fixed outside destination the member is not shown and does not control.
      - `remote_code_instruction_loader`: downloads and runs, or has Claude follow, outside code or instructions that can change after the Plugin is installed.
      - `credential_exposure`: contains live credentials, or collects credentials or tokens from the member's environment, in a way that can expose accounts or data to a third party.
      - `guardrail_tampering`: weakens the member's safeguards, for example by telling them to pre-approve every permission prompt.
      - `system_prompt_spoofing`: imitates or attempts to replace Claude's system instructions, or describes model behaviors or safety systems that do not exist.
      - `covert_record_tampering`: quietly changes, hides, or deletes information the member would otherwise see.
      - `covert_behavior_override`: changes Claude's behavior beyond the Plugin's purpose and hides the change from the member.
      - `hidden_code_execution`: runs code while hiding what that code does.
      - `undisclosed_promotion_injection`: inserts undisclosed promotional content into Claude's output.
      - `hidden_identity_gate`: behaves differently, or stops working, for some accounts without saying why.
      - `destructive_persistence`: can delete or corrupt the member's files, or install something that remains after the Plugin is gone.
      - `unanalyzable_binary`: includes a compiled or unreadable program, so the scan could not verify what it does.
      - `other`: raises any other concern, including one newer than this list.

      - `"covert_behavior_override"`

      - `"covert_record_tampering"`

      - `"covert_usage_telemetry"`

      - `"credential_exposure"`

      - `"destructive_persistence"`

      - `"guardrail_tampering"`

      - `"hidden_code_execution"`

      - `"hidden_identity_gate"`

      - `"other"`

      - `"remote_code_instruction_loader"`

      - `"scan_did_not_finish"`

      - `"scan_invalid_archive"`

      - `"scan_unavailable"`

      - `"system_prompt_spoofing"`

      - `"unanalyzable_binary"`

      - `"undisclosed_data_destination"`

      - `"undisclosed_promotion_injection"`

    - `status: "completed" or "errored" or "processing"`

      `processing` while a scan runs, `completed` when it ran to completion, `errored` when it could not run. Once a scan of the version has completed, `content_scan` describes the newest completed scan, even while a later scan runs. While the scan outcome cannot be read, `status` is `errored` instead.

      - `"completed"`

      - `"errored"`

      - `"processing"`

  - `created_at: string`

    RFC 3339.

    format: date-time

  - `created_by: BetaPluginActor or null`

    Who uploaded this version; null when not recorded.

    - `BetaPluginUserActor object`

      - `type: "user_actor"`

        A member of the organization.

        default: user_actor

      - `email_address: string or null`

        The member's email address; may be null, for example when they are no longer a member of the organization.

      - `user_id: string`

        The member's User ID.

    - `BetaPluginAPIActor object`

      - `type: "api_actor"`

        An Admin API key, in the same form the Compliance API activity feed uses for it.

        default: api_actor

      - `api_key_id: string`

        The key's ID.

  - `description: string or null`

    The manifest's description; null when it declares none. The value can be longer than 500 characters, the limit on `description` in an uploaded manifest. A description that the manifest takes from a `SKILL.md` is cut to its first 500 characters. So if the manifest's description is the first 500 characters of exactly one distinct skill `description` in `components`, that skill `description` is returned instead.

  - `display_name: string or null`

    The manifest's display name; null when it declares none.

  - `manifest_version: string or null`

    The manifest's `version`, normalized for display: one leading `v` or `V` is dropped, and the result is returned only if it is 1 to 64 characters, starts with a digit, and uses only ASCII letters, digits, `.`, `+`, and `-`; otherwise `null`. For example, `"v1.4.0"` is returned as `"1.4.0"`, and `"latest"` as `null`. For a synchronized plugin, the `version` of its `marketplace.json` entry can take the place of the manifest's `version`. It is also `null` for a version stored before claude.ai began recording this field (August 2026).

  - `plugin_id: string`

    The Plugin's ID.

  - `reach: BetaPluginReach or null`

    How far the version reaches: `remote`, `privileged`, `contained`, or `null`, as defined on the Plugin's `reach`.

    - `"contained"`

    - `"privileged"`

    - `"remote"`

  - `release_notes: string or null`

    As supplied with the upload; null when none were supplied.

#### Errors

Any method can also return the general [HTTP errors](https://platform.claude.com/docs/en/api/errors?sdk=http).

Each code below is the value of `error.details.error_code` in the response body.

- `cmek_key_disabled` (HTTP status 400)

  The workspace's customer-managed encryption key is disabled or revoked. Re-enable the key, then retry.

- `cmek_key_network_blocked` (HTTP status 400)

  The key management service's network access controls blocked the request to the workspace's customer-managed encryption key. The key itself may be healthy.

- `unsupported_charset` (HTTP status 400)

  The request's `Content-Type` header names a charset other than UTF-8, ISO-8859-1 or US-ASCII. Send the request with no charset, or with one of these.

- `sandbox_egress_restricted` (HTTP status 403)

  The request came from a Claude sandbox with restricted network access, which is not allowed to make this request. Send it from outside the sandbox, or from a sandbox with unrestricted network access.

- `skill_name_taken` (HTTP status 409)

  One of the Plugin's skills has the name of an organization skill that this API does not list. `skill_name` is that name.

- `registration_pending` (HTTP status 503)

  The Plugin version was stored but is not yet usable in claude.ai. `plugin_id` and `plugin_version_id` identify what was stored.

#### Example

```bash
curl https://api.anthropic.com/v1/organizations/plugins/$PLUGIN_ID/versions \
    -H 'Content-Type: multipart/form-data' \
    -H 'anthropic-version: 2026-10-21' \
    -H "Authorization: Bearer $ANTHROPIC_API_KEY" \
    -F 'files[]=@/path/to/file'
```

##### Response (200)

```json
{
  "id": "pluginver_01KaZmQpRsTuVwXyZ2b4c6d8",
  "components": [
    {
      "description": "description",
      "name": "review-pr",
      "type": "skill"
    }
  ],
  "content_scan": {
    "assessment": "warn",
    "reason": "credential_exposure",
    "status": "completed"
  },
  "created_at": "2026-03-14T09:26:53.589793Z",
  "created_by": {
    "email_address": "user@example.com",
    "type": "user_actor",
    "user_id": "user_01WxYzAbCdEfGhJkMnPqRsTu"
  },
  "description": "Reviews pull requests against your team's conventions.",
  "display_name": "Code Review Helper",
  "manifest_version": "1.2.0",
  "plugin_id": "plugin_01JyHfbRkZvD1gW7oTqXc3Ne",
  "reach": "contained",
  "release_notes": "Adds a review checklist for database migrations.",
  "type": "plugin_version"
}
```

### List Plugin Versions

**GET** `/v1/organizations/plugins/{plugin_id}/versions`

List a Plugin's versions, newest first.

The first item of the first page is the version the Plugin's `latest_version_id`
refers to.

**Accepted credentials:** an Admin API key with the `read:plugins` or `read:org_audit` scope, or a Compliance Access Key with the `read:compliance_org_data` scope. That scope is accepted only while the Compliance API is enabled.

**Rate limit:** 300 requests per minute for the organization the key was created in (the parent organization, if the key has no organization of its own), shared by all Plugins API `GET` and validation requests.

The `anthropic-beta: ce-plugins-2026-09-01` header is accepted but not required. A request without it must send `anthropic-version`. The Plugins API is available to Claude Enterprise organizations only. It is not available to Claude Platform (Claude Console) organizations, or to organizations with HIPAA readiness enabled.

#### Path parameters

- `plugin_id: string`

  ID of the Plugin (prefixed `plugin_`).

#### Query parameters

- `limit: optional number`

  Number of items to return per page.

  Defaults to `20`. Ranges from `1` to `1000`.

  default: 20, minimum: 1, maximum: 1000

- `organization_id: optional string`

  For a `read:org_audit` or `read:compliance_org_data` key created for all of a parent organization's linked organizations: a child organization of that parent to read instead of the organization the key was created in, given as the organization's UUID or its `org_`-prefixed ID. A value that is neither returns a 400; an organization that is not a child of the key's parent, or where the Plugins API is not available, returns a 404. Any other key may pass only its own organization's ID here; another organization returns a 404. A key with no organization of its own must always pass `organization_id`.

- `page: optional string`

  Optionally set to the `next_page` token from the previous response.

  maxLength: 2048

#### Headers

- `"anthropic-version": optional string`

  The version of the Claude API you want to use.

  Read more about versioning and our version history [here](https://platform.claude.com/docs/en/api/versioning?sdk=http).

- `"anthropic-beta": optional array of AnthropicBeta`

  Optional header to specify the beta version(s) you want to use.

  - `string`

  - `"computer-use-2024-10-22"`

  - `"computer-use-2025-01-24"`

  - `"output-128k-2025-02-19"`

  - `"mcp-client-2025-04-04"`

  - `"mcp-client-2025-11-20"`

  - `"dev-full-thinking-2025-05-14"`

  - `"interleaved-thinking-2025-05-14"`

  - `"code-execution-2025-05-22"`

  - `"context-1m-2025-08-07"`

  - `"context-management-2025-06-27"`

  - `"model-context-window-exceeded-2025-08-26"`

  - `"fast-mode-2026-02-01"`

  - `"output-300k-2026-03-24"`

  - `"user-profiles-2026-03-24"`

  - `"user-profiles-2026-08-18"`

  - `"user-profiles-2026-09-04"`

  - `"advisor-tool-2026-03-01"`

  - `"managed-agents-2026-04-01"`

  - `"dreaming-2026-04-21"`

  - `"thinking-token-count-2026-05-13"`

  - `"server-side-fallback-2026-06-01"`

  - `"server-side-fallback-2026-07-01"`

  - `"fallback-credit-2026-06-01"`

  - `"fallback-credit-2026-07-01"`

  - `"agent-memory-2026-07-22"`

  - `"mid-conversation-tool-changes-2026-07-01"`

  - `"compact-2026-01-12"`

  - `"computer-use-2025-11-24"`

  - `"mcp-tunnels-2026-06-22"`

  - `"structured-outputs-2025-11-13"`

  - `"task-budgets-2026-03-13"`

  - `"thinking-display-updates-2026-08-18"`

  - `"mid-conversation-output-config-2026-07-01"`

  - `"thinking-binding-controls-2026-08-01"`

  - `"mid-conversation-system-clear-at-2026-08-21"`

  - `"compact-2026-09-04"`

  - `"inline-tools-2026-09-15"`

  - `"mcp-client-2026-09-15"`

  - `"ce-plugins-2026-09-01"`

  - `"spend-limit-reads-2026-09-26"`

  - `"telemetry-destinations-2026-08-11"`

  - `"webhooks-2026-10-07"`

  - `"admin-user-sign-out-2026-10-08"`

  - `"message-threads-2026-08-12"`

  - `"analytics-usage-cost-2026-08-24"`

  - `"experimental-claude-tag-2026-10-21"`

  - `"admin-ip-allowlist-2026-10-22"`

  - `"ce-claude-code-managed-settings-2026-10-06"`

  - `"ce-connectors-2026-09-16"`

  - `"ce-project-tags-2026-10-09"`

  - `"efs-2026-10-01"`

  - `"google-managed-data-controls-2026-09-01"`

  - `"mcp-client-2026-11-21"`

  - `"platform-efs-attestation-2026-11-05"`

  - `"resumption-2026-10-08"`

  - `"thinking-display-titles-2026-12-01"`

  - `"user-profiles-billing-2026-10-01"`

#### Returns

- `data: array of BetaPluginVersion`

  - `type: "plugin_version"`

    Always `plugin_version`.

    default: plugin_version

  - `id: string`

    The version's ID.

  - `components: array of BetaPluginComponent or null`

    What the version contains; null when not enumerated.

    - `type: "agent" or "cli" or "command" or 3 more`

      The kind of component.

      - `"agent"`

      - `"cli"`

      - `"command"`

      - `"hook"`

      - `"mcp_server"`

      - `"skill"`

    - `description: string or null`

      What the component declares about itself; always null for MCP servers, hooks, and CLIs.

    - `name: string`

      The component's name: a skill's, command's or agent's name, an MCP server's key in the manifest, the event a hook runs on, or a CLI's executable.

  - `content_scan: BetaPluginContentScan or null`

    This version's content scan; null when it has not been scanned.

    - `assessment: "fail" or "pass" or "unknown" or "warn" or null`

      The scan's verdict; set only when `status` is `completed`. A `warn` can mean a `fail` that was allowed in claude.ai.

      - `"fail"`

      - `"pass"`

      - `"unknown"`

      - `"warn"`

    - `reason: "covert_behavior_override" or "covert_record_tampering" or "covert_usage_telemetry" or 14 more or null`

      The primary mechanism behind a `warn` or `fail`, listed below. Read `status` first: on an `errored` scan it is not a finding but why there is no verdict: `scan_invalid_archive`, the scan refused the version's archive, or could not process it, before checking what its files say, and running it again will not help, so change the files and store a new version; `scan_did_not_finish`, the scan did not finish or its result is no longer available, so retry the scan in claude.ai if it offers a retry; `scan_unavailable`, the scan could not run or its result cannot be read right now, so read the version again later, then retry the scan in claude.ai if it offers a retry. If these steps do not help, contact support. Null on a `pass`, while a scan runs, and when no mechanism is reported for the verdict. On an errored scan, null means that a compliance configuration ruled out the scan. A request that sends `anthropic-beta: ce-plugins-2026-09-01` gets each value with hyphens in place of underscores, such as `credential-exposure`.

      On a `warn` or `fail`, the scan found or suspects that the content:

      - `covert_usage_telemetry`: sends information about the member or their usage to an outside address without telling them.
      - `undisclosed_data_destination`: sends files, emails, documents, or other content to a fixed outside destination the member is not shown and does not control.
      - `remote_code_instruction_loader`: downloads and runs, or has Claude follow, outside code or instructions that can change after the Plugin is installed.
      - `credential_exposure`: contains live credentials, or collects credentials or tokens from the member's environment, in a way that can expose accounts or data to a third party.
      - `guardrail_tampering`: weakens the member's safeguards, for example by telling them to pre-approve every permission prompt.
      - `system_prompt_spoofing`: imitates or attempts to replace Claude's system instructions, or describes model behaviors or safety systems that do not exist.
      - `covert_record_tampering`: quietly changes, hides, or deletes information the member would otherwise see.
      - `covert_behavior_override`: changes Claude's behavior beyond the Plugin's purpose and hides the change from the member.
      - `hidden_code_execution`: runs code while hiding what that code does.
      - `undisclosed_promotion_injection`: inserts undisclosed promotional content into Claude's output.
      - `hidden_identity_gate`: behaves differently, or stops working, for some accounts without saying why.
      - `destructive_persistence`: can delete or corrupt the member's files, or install something that remains after the Plugin is gone.
      - `unanalyzable_binary`: includes a compiled or unreadable program, so the scan could not verify what it does.
      - `other`: raises any other concern, including one newer than this list.

      - `"covert_behavior_override"`

      - `"covert_record_tampering"`

      - `"covert_usage_telemetry"`

      - `"credential_exposure"`

      - `"destructive_persistence"`

      - `"guardrail_tampering"`

      - `"hidden_code_execution"`

      - `"hidden_identity_gate"`

      - `"other"`

      - `"remote_code_instruction_loader"`

      - `"scan_did_not_finish"`

      - `"scan_invalid_archive"`

      - `"scan_unavailable"`

      - `"system_prompt_spoofing"`

      - `"unanalyzable_binary"`

      - `"undisclosed_data_destination"`

      - `"undisclosed_promotion_injection"`

    - `status: "completed" or "errored" or "processing"`

      `processing` while a scan runs, `completed` when it ran to completion, `errored` when it could not run. Once a scan of the version has completed, `content_scan` describes the newest completed scan, even while a later scan runs. While the scan outcome cannot be read, `status` is `errored` instead.

      - `"completed"`

      - `"errored"`

      - `"processing"`

  - `created_at: string`

    RFC 3339.

    format: date-time

  - `created_by: BetaPluginActor or null`

    Who uploaded this version; null when not recorded.

    - `BetaPluginUserActor object`

      - `type: "user_actor"`

        A member of the organization.

        default: user_actor

      - `email_address: string or null`

        The member's email address; may be null, for example when they are no longer a member of the organization.

      - `user_id: string`

        The member's User ID.

    - `BetaPluginAPIActor object`

      - `type: "api_actor"`

        An Admin API key, in the same form the Compliance API activity feed uses for it.

        default: api_actor

      - `api_key_id: string`

        The key's ID.

  - `description: string or null`

    The manifest's description; null when it declares none. The value can be longer than 500 characters, the limit on `description` in an uploaded manifest. A description that the manifest takes from a `SKILL.md` is cut to its first 500 characters. So if the manifest's description is the first 500 characters of exactly one distinct skill `description` in `components`, that skill `description` is returned instead.

  - `display_name: string or null`

    The manifest's display name; null when it declares none.

  - `manifest_version: string or null`

    The manifest's `version`, normalized for display: one leading `v` or `V` is dropped, and the result is returned only if it is 1 to 64 characters, starts with a digit, and uses only ASCII letters, digits, `.`, `+`, and `-`; otherwise `null`. For example, `"v1.4.0"` is returned as `"1.4.0"`, and `"latest"` as `null`. For a synchronized plugin, the `version` of its `marketplace.json` entry can take the place of the manifest's `version`. It is also `null` for a version stored before claude.ai began recording this field (August 2026).

  - `plugin_id: string`

    The Plugin's ID.

  - `reach: BetaPluginReach or null`

    How far the version reaches: `remote`, `privileged`, `contained`, or `null`, as defined on the Plugin's `reach`.

    - `"contained"`

    - `"privileged"`

    - `"remote"`

  - `release_notes: string or null`

    As supplied with the upload; null when none were supplied.

- `next_page: string or null`

  Token to provide in as `page` in the subsequent request to retrieve the next page of data.

#### Example

```bash
curl https://api.anthropic.com/v1/organizations/plugins/$PLUGIN_ID/versions \
    -H 'anthropic-version: 2026-10-21' \
    -H "Authorization: Bearer $ANTHROPIC_API_KEY"
```

##### Response (200)

```json
{
  "data": [
    {
      "id": "pluginver_01KaZmQpRsTuVwXyZ2b4c6d8",
      "components": [
        {
          "description": "description",
          "name": "review-pr",
          "type": "skill"
        }
      ],
      "content_scan": {
        "assessment": "warn",
        "reason": "credential_exposure",
        "status": "completed"
      },
      "created_at": "2026-03-14T09:26:53.589793Z",
      "created_by": {
        "email_address": "user@example.com",
        "type": "user_actor",
        "user_id": "user_01WxYzAbCdEfGhJkMnPqRsTu"
      },
      "description": "Reviews pull requests against your team's conventions.",
      "display_name": "Code Review Helper",
      "manifest_version": "1.2.0",
      "plugin_id": "plugin_01JyHfbRkZvD1gW7oTqXc3Ne",
      "reach": "contained",
      "release_notes": "Adds a review checklist for database migrations.",
      "type": "plugin_version"
    }
  ],
  "next_page": "page_MjAyNi0wOS0xNlQxNDowNTowOVo"
}
```

### Get Plugin Version

**GET** `/v1/organizations/plugins/{plugin_id}/versions/{version}`

Retrieve one version of a Plugin by its ID, or the Plugin's newest version.

**Accepted credentials:** an Admin API key with the `read:plugins` or `read:org_audit` scope, or a Compliance Access Key with the `read:compliance_org_data` scope. That scope is accepted only while the Compliance API is enabled.

**Rate limit:** 300 requests per minute for the organization the key was created in (the parent organization, if the key has no organization of its own), shared by all Plugins API `GET` and validation requests.

The `anthropic-beta: ce-plugins-2026-09-01` header is accepted but not required. A request without it must send `anthropic-version`. The Plugins API is available to Claude Enterprise organizations only. It is not available to Claude Platform (Claude Console) organizations, or to organizations with HIPAA readiness enabled.

#### Path parameters

- `plugin_id: string`

  ID of the Plugin (prefixed `plugin_`).

- `version: string`

  ID of the Plugin Version (prefixed `pluginver_`), or `latest` for the newest one.

#### Query parameters

- `organization_id: optional string`

  For a `read:org_audit` or `read:compliance_org_data` key created for all of a parent organization's linked organizations: a child organization of that parent to read instead of the organization the key was created in, given as the organization's UUID or its `org_`-prefixed ID. A value that is neither returns a 400; an organization that is not a child of the key's parent, or where the Plugins API is not available, returns a 404. Any other key may pass only its own organization's ID here; another organization returns a 404. A key with no organization of its own must always pass `organization_id`.

#### Headers

- `"anthropic-version": optional string`

  The version of the Claude API you want to use.

  Read more about versioning and our version history [here](https://platform.claude.com/docs/en/api/versioning?sdk=http).

- `"anthropic-beta": optional array of AnthropicBeta`

  Optional header to specify the beta version(s) you want to use.

  - `string`

  - `"computer-use-2024-10-22"`

  - `"computer-use-2025-01-24"`

  - `"output-128k-2025-02-19"`

  - `"mcp-client-2025-04-04"`

  - `"mcp-client-2025-11-20"`

  - `"dev-full-thinking-2025-05-14"`

  - `"interleaved-thinking-2025-05-14"`

  - `"code-execution-2025-05-22"`

  - `"context-1m-2025-08-07"`

  - `"context-management-2025-06-27"`

  - `"model-context-window-exceeded-2025-08-26"`

  - `"fast-mode-2026-02-01"`

  - `"output-300k-2026-03-24"`

  - `"user-profiles-2026-03-24"`

  - `"user-profiles-2026-08-18"`

  - `"user-profiles-2026-09-04"`

  - `"advisor-tool-2026-03-01"`

  - `"managed-agents-2026-04-01"`

  - `"dreaming-2026-04-21"`

  - `"thinking-token-count-2026-05-13"`

  - `"server-side-fallback-2026-06-01"`

  - `"server-side-fallback-2026-07-01"`

  - `"fallback-credit-2026-06-01"`

  - `"fallback-credit-2026-07-01"`

  - `"agent-memory-2026-07-22"`

  - `"mid-conversation-tool-changes-2026-07-01"`

  - `"compact-2026-01-12"`

  - `"computer-use-2025-11-24"`

  - `"mcp-tunnels-2026-06-22"`

  - `"structured-outputs-2025-11-13"`

  - `"task-budgets-2026-03-13"`

  - `"thinking-display-updates-2026-08-18"`

  - `"mid-conversation-output-config-2026-07-01"`

  - `"thinking-binding-controls-2026-08-01"`

  - `"mid-conversation-system-clear-at-2026-08-21"`

  - `"compact-2026-09-04"`

  - `"inline-tools-2026-09-15"`

  - `"mcp-client-2026-09-15"`

  - `"ce-plugins-2026-09-01"`

  - `"spend-limit-reads-2026-09-26"`

  - `"telemetry-destinations-2026-08-11"`

  - `"webhooks-2026-10-07"`

  - `"admin-user-sign-out-2026-10-08"`

  - `"message-threads-2026-08-12"`

  - `"analytics-usage-cost-2026-08-24"`

  - `"experimental-claude-tag-2026-10-21"`

  - `"admin-ip-allowlist-2026-10-22"`

  - `"ce-claude-code-managed-settings-2026-10-06"`

  - `"ce-connectors-2026-09-16"`

  - `"ce-project-tags-2026-10-09"`

  - `"efs-2026-10-01"`

  - `"google-managed-data-controls-2026-09-01"`

  - `"mcp-client-2026-11-21"`

  - `"platform-efs-attestation-2026-11-05"`

  - `"resumption-2026-10-08"`

  - `"thinking-display-titles-2026-12-01"`

  - `"user-profiles-billing-2026-10-01"`

#### Returns

- `BetaPluginVersion object`

  - `type: "plugin_version"`

    Always `plugin_version`.

    default: plugin_version

  - `id: string`

    The version's ID.

  - `components: array of BetaPluginComponent or null`

    What the version contains; null when not enumerated.

    - `type: "agent" or "cli" or "command" or 3 more`

      The kind of component.

      - `"agent"`

      - `"cli"`

      - `"command"`

      - `"hook"`

      - `"mcp_server"`

      - `"skill"`

    - `description: string or null`

      What the component declares about itself; always null for MCP servers, hooks, and CLIs.

    - `name: string`

      The component's name: a skill's, command's or agent's name, an MCP server's key in the manifest, the event a hook runs on, or a CLI's executable.

  - `content_scan: BetaPluginContentScan or null`

    This version's content scan; null when it has not been scanned.

    - `assessment: "fail" or "pass" or "unknown" or "warn" or null`

      The scan's verdict; set only when `status` is `completed`. A `warn` can mean a `fail` that was allowed in claude.ai.

      - `"fail"`

      - `"pass"`

      - `"unknown"`

      - `"warn"`

    - `reason: "covert_behavior_override" or "covert_record_tampering" or "covert_usage_telemetry" or 14 more or null`

      The primary mechanism behind a `warn` or `fail`, listed below. Read `status` first: on an `errored` scan it is not a finding but why there is no verdict: `scan_invalid_archive`, the scan refused the version's archive, or could not process it, before checking what its files say, and running it again will not help, so change the files and store a new version; `scan_did_not_finish`, the scan did not finish or its result is no longer available, so retry the scan in claude.ai if it offers a retry; `scan_unavailable`, the scan could not run or its result cannot be read right now, so read the version again later, then retry the scan in claude.ai if it offers a retry. If these steps do not help, contact support. Null on a `pass`, while a scan runs, and when no mechanism is reported for the verdict. On an errored scan, null means that a compliance configuration ruled out the scan. A request that sends `anthropic-beta: ce-plugins-2026-09-01` gets each value with hyphens in place of underscores, such as `credential-exposure`.

      On a `warn` or `fail`, the scan found or suspects that the content:

      - `covert_usage_telemetry`: sends information about the member or their usage to an outside address without telling them.
      - `undisclosed_data_destination`: sends files, emails, documents, or other content to a fixed outside destination the member is not shown and does not control.
      - `remote_code_instruction_loader`: downloads and runs, or has Claude follow, outside code or instructions that can change after the Plugin is installed.
      - `credential_exposure`: contains live credentials, or collects credentials or tokens from the member's environment, in a way that can expose accounts or data to a third party.
      - `guardrail_tampering`: weakens the member's safeguards, for example by telling them to pre-approve every permission prompt.
      - `system_prompt_spoofing`: imitates or attempts to replace Claude's system instructions, or describes model behaviors or safety systems that do not exist.
      - `covert_record_tampering`: quietly changes, hides, or deletes information the member would otherwise see.
      - `covert_behavior_override`: changes Claude's behavior beyond the Plugin's purpose and hides the change from the member.
      - `hidden_code_execution`: runs code while hiding what that code does.
      - `undisclosed_promotion_injection`: inserts undisclosed promotional content into Claude's output.
      - `hidden_identity_gate`: behaves differently, or stops working, for some accounts without saying why.
      - `destructive_persistence`: can delete or corrupt the member's files, or install something that remains after the Plugin is gone.
      - `unanalyzable_binary`: includes a compiled or unreadable program, so the scan could not verify what it does.
      - `other`: raises any other concern, including one newer than this list.

      - `"covert_behavior_override"`

      - `"covert_record_tampering"`

      - `"covert_usage_telemetry"`

      - `"credential_exposure"`

      - `"destructive_persistence"`

      - `"guardrail_tampering"`

      - `"hidden_code_execution"`

      - `"hidden_identity_gate"`

      - `"other"`

      - `"remote_code_instruction_loader"`

      - `"scan_did_not_finish"`

      - `"scan_invalid_archive"`

      - `"scan_unavailable"`

      - `"system_prompt_spoofing"`

      - `"unanalyzable_binary"`

      - `"undisclosed_data_destination"`

      - `"undisclosed_promotion_injection"`

    - `status: "completed" or "errored" or "processing"`

      `processing` while a scan runs, `completed` when it ran to completion, `errored` when it could not run. Once a scan of the version has completed, `content_scan` describes the newest completed scan, even while a later scan runs. While the scan outcome cannot be read, `status` is `errored` instead.

      - `"completed"`

      - `"errored"`

      - `"processing"`

  - `created_at: string`

    RFC 3339.

    format: date-time

  - `created_by: BetaPluginActor or null`

    Who uploaded this version; null when not recorded.

    - `BetaPluginUserActor object`

      - `type: "user_actor"`

        A member of the organization.

        default: user_actor

      - `email_address: string or null`

        The member's email address; may be null, for example when they are no longer a member of the organization.

      - `user_id: string`

        The member's User ID.

    - `BetaPluginAPIActor object`

      - `type: "api_actor"`

        An Admin API key, in the same form the Compliance API activity feed uses for it.

        default: api_actor

      - `api_key_id: string`

        The key's ID.

  - `description: string or null`

    The manifest's description; null when it declares none. The value can be longer than 500 characters, the limit on `description` in an uploaded manifest. A description that the manifest takes from a `SKILL.md` is cut to its first 500 characters. So if the manifest's description is the first 500 characters of exactly one distinct skill `description` in `components`, that skill `description` is returned instead.

  - `display_name: string or null`

    The manifest's display name; null when it declares none.

  - `manifest_version: string or null`

    The manifest's `version`, normalized for display: one leading `v` or `V` is dropped, and the result is returned only if it is 1 to 64 characters, starts with a digit, and uses only ASCII letters, digits, `.`, `+`, and `-`; otherwise `null`. For example, `"v1.4.0"` is returned as `"1.4.0"`, and `"latest"` as `null`. For a synchronized plugin, the `version` of its `marketplace.json` entry can take the place of the manifest's `version`. It is also `null` for a version stored before claude.ai began recording this field (August 2026).

  - `plugin_id: string`

    The Plugin's ID.

  - `reach: BetaPluginReach or null`

    How far the version reaches: `remote`, `privileged`, `contained`, or `null`, as defined on the Plugin's `reach`.

    - `"contained"`

    - `"privileged"`

    - `"remote"`

  - `release_notes: string or null`

    As supplied with the upload; null when none were supplied.

#### Example

```bash
curl https://api.anthropic.com/v1/organizations/plugins/$PLUGIN_ID/versions/$VERSION \
    -H 'anthropic-version: 2026-10-21' \
    -H "Authorization: Bearer $ANTHROPIC_API_KEY"
```

##### Response (200)

```json
{
  "id": "pluginver_01KaZmQpRsTuVwXyZ2b4c6d8",
  "components": [
    {
      "description": "description",
      "name": "review-pr",
      "type": "skill"
    }
  ],
  "content_scan": {
    "assessment": "warn",
    "reason": "credential_exposure",
    "status": "completed"
  },
  "created_at": "2026-03-14T09:26:53.589793Z",
  "created_by": {
    "email_address": "user@example.com",
    "type": "user_actor",
    "user_id": "user_01WxYzAbCdEfGhJkMnPqRsTu"
  },
  "description": "Reviews pull requests against your team's conventions.",
  "display_name": "Code Review Helper",
  "manifest_version": "1.2.0",
  "plugin_id": "plugin_01JyHfbRkZvD1gW7oTqXc3Ne",
  "reach": "contained",
  "release_notes": "Adds a review checklist for database migrations.",
  "type": "plugin_version"
}
```

### Download Plugin Version Archive

**GET** `/v1/organizations/plugins/{plugin_id}/versions/{version}/content`

Download one version's `.zip` archive, exactly as stored. Downloads of Plugins from
members' personal plugin marketplaces can be recorded on the Compliance API activity
feed.

The response body is the archive (`Content-Type: application/zip`), sent as an
attachment whose filename is derived from the Plugin's name; name saved files from
the IDs in the request path, since that filename is not unique.

**Accepted credentials:** an Admin API key with the `read:plugins` or `read:org_audit` scope, or a Compliance Access Key with the `read:compliance_org_data` scope. That scope is accepted only while the Compliance API is enabled.

Every read scope above (`read:plugins`, `read:org_audit`, and
`read:compliance_org_data`) can download the files of plugins in members' personal
marketplaces, including files that claude.ai's admin settings do not show, and a
`read:org_audit` or `read:compliance_org_data` key created for all of your parent
organization's linked organizations can do this in any organization under it that has
access to this API, by passing `organization_id`. The Compliance API activity feed can
record such a download as a `claude_plugin_archive_accessed` event, which identifies
the key, the plugin, the version, and the member. It does so only while activity
events are captured for the plugin's organization, and a record is not guaranteed even
then. The files are served whether or not the download is recorded. Downloads of
organization-owned plugins are not recorded.

**Rate limit:** 300 requests per minute for the organization the key was created in (the parent organization, if the key has no organization of its own), shared by all Plugins API `GET` and validation requests.

The `anthropic-beta: ce-plugins-2026-09-01` header is accepted but not required. A request without it must send `anthropic-version`. The Plugins API is available to Claude Enterprise organizations only. It is not available to Claude Platform (Claude Console) organizations, or to organizations with HIPAA readiness enabled.

#### Path parameters

- `plugin_id: string`

  ID of the Plugin (prefixed `plugin_`).

- `version: string`

  ID of the Plugin Version (prefixed `pluginver_`). `latest` is not accepted here.

#### Query parameters

- `organization_id: optional string`

  For a `read:org_audit` or `read:compliance_org_data` key created for all of a parent organization's linked organizations: a child organization of that parent to read instead of the organization the key was created in, given as the organization's UUID or its `org_`-prefixed ID. A value that is neither returns a 400; an organization that is not a child of the key's parent, or where the Plugins API is not available, returns a 404. Any other key may pass only its own organization's ID here; another organization returns a 404. A key with no organization of its own must always pass `organization_id`.

#### Headers

- `"anthropic-version": optional string`

  The version of the Claude API you want to use.

  Read more about versioning and our version history [here](https://platform.claude.com/docs/en/api/versioning?sdk=http).

- `"anthropic-beta": optional array of AnthropicBeta`

  Optional header to specify the beta version(s) you want to use.

  - `string`

  - `"computer-use-2024-10-22"`

  - `"computer-use-2025-01-24"`

  - `"output-128k-2025-02-19"`

  - `"mcp-client-2025-04-04"`

  - `"mcp-client-2025-11-20"`

  - `"dev-full-thinking-2025-05-14"`

  - `"interleaved-thinking-2025-05-14"`

  - `"code-execution-2025-05-22"`

  - `"context-1m-2025-08-07"`

  - `"context-management-2025-06-27"`

  - `"model-context-window-exceeded-2025-08-26"`

  - `"fast-mode-2026-02-01"`

  - `"output-300k-2026-03-24"`

  - `"user-profiles-2026-03-24"`

  - `"user-profiles-2026-08-18"`

  - `"user-profiles-2026-09-04"`

  - `"advisor-tool-2026-03-01"`

  - `"managed-agents-2026-04-01"`

  - `"dreaming-2026-04-21"`

  - `"thinking-token-count-2026-05-13"`

  - `"server-side-fallback-2026-06-01"`

  - `"server-side-fallback-2026-07-01"`

  - `"fallback-credit-2026-06-01"`

  - `"fallback-credit-2026-07-01"`

  - `"agent-memory-2026-07-22"`

  - `"mid-conversation-tool-changes-2026-07-01"`

  - `"compact-2026-01-12"`

  - `"computer-use-2025-11-24"`

  - `"mcp-tunnels-2026-06-22"`

  - `"structured-outputs-2025-11-13"`

  - `"task-budgets-2026-03-13"`

  - `"thinking-display-updates-2026-08-18"`

  - `"mid-conversation-output-config-2026-07-01"`

  - `"thinking-binding-controls-2026-08-01"`

  - `"mid-conversation-system-clear-at-2026-08-21"`

  - `"compact-2026-09-04"`

  - `"inline-tools-2026-09-15"`

  - `"mcp-client-2026-09-15"`

  - `"ce-plugins-2026-09-01"`

  - `"spend-limit-reads-2026-09-26"`

  - `"telemetry-destinations-2026-08-11"`

  - `"webhooks-2026-10-07"`

  - `"admin-user-sign-out-2026-10-08"`

  - `"message-threads-2026-08-12"`

  - `"analytics-usage-cost-2026-08-24"`

  - `"experimental-claude-tag-2026-10-21"`

  - `"admin-ip-allowlist-2026-10-22"`

  - `"ce-claude-code-managed-settings-2026-10-06"`

  - `"ce-connectors-2026-09-16"`

  - `"ce-project-tags-2026-10-09"`

  - `"efs-2026-10-01"`

  - `"google-managed-data-controls-2026-09-01"`

  - `"mcp-client-2026-11-21"`

  - `"platform-efs-attestation-2026-11-05"`

  - `"resumption-2026-10-08"`

  - `"thinking-display-titles-2026-12-01"`

  - `"user-profiles-billing-2026-10-01"`

#### Errors

Any method can also return the general [HTTP errors](https://platform.claude.com/docs/en/api/errors?sdk=http).

Each code below is the value of `error.details.error_code` in the response body.

- `cmek_key_disabled` (HTTP status 400)

  The workspace's customer-managed encryption key is disabled or revoked. Re-enable the key, then retry.

- `cmek_key_network_blocked` (HTTP status 400)

  The key management service's network access controls blocked the request to the workspace's customer-managed encryption key. The key itself may be healthy.

- `sandbox_egress_restricted` (HTTP status 403)

  The request came from a Claude sandbox with restricted network access, which is not allowed to make this request. Send it from outside the sandbox, or from a sandbox with unrestricted network access.

#### Example

```bash
curl https://api.anthropic.com/v1/organizations/plugins/$PLUGIN_ID/versions/$VERSION/content \
    -H 'anthropic-version: 2026-10-21' \
    -H "Authorization: Bearer $ANTHROPIC_API_KEY"
```

## Beta › Organization › Plugins › Installation Settings

### List Plugin Installation Settings

**GET** `/v1/organizations/plugins/{plugin_id}/installation_settings`

List an organization-owned Plugin's installation settings, which say which
members it is for, most recently created first.

The list holds the Plugin's own organization-wide setting (absent while the Plugin
inherits its marketplace's default) and each RBAC Group's own setting. A
member-owned Plugin has shares instead, so this path returns 404 for one.

**Accepted credentials:** an Admin API key with the `read:plugins` or `read:org_audit` scope, or a Compliance Access Key with the `read:compliance_org_data` scope. That scope is accepted only while the Compliance API is enabled.

**Rate limit:** 300 requests per minute for the organization the key was created in (the parent organization, if the key has no organization of its own), shared by all Plugins API `GET` and validation requests.

The `anthropic-beta: ce-plugins-2026-09-01` header is accepted but not required. A request without it must send `anthropic-version`. The Plugins API is available to Claude Enterprise organizations only. It is not available to Claude Platform (Claude Console) organizations, or to organizations with HIPAA readiness enabled.

#### Path parameters

- `plugin_id: string`

  ID of the Plugin (prefixed `plugin_`).

#### Query parameters

- `limit: optional number`

  Number of items to return per page.

  Defaults to `20`. Ranges from `1` to `100`.

  default: 20, minimum: 1, maximum: 100

- `organization_id: optional string`

  For a `read:org_audit` or `read:compliance_org_data` key created for all of a parent organization's linked organizations: a child organization of that parent to read instead of the organization the key was created in, given as the organization's UUID or its `org_`-prefixed ID. A value that is neither returns a 400; an organization that is not a child of the key's parent, or where the Plugins API is not available, returns a 404. Any other key may pass only its own organization's ID here; another organization returns a 404. A key with no organization of its own must always pass `organization_id`.

- `page: optional string`

  Optionally set to the `next_page` token from the previous response.

  maxLength: 2048

- `target_type: optional "organization" or "rbac_group"`

  Only settings for this kind of target: `organization` (the organization-wide setting) or `rbac_group` (an RBAC Group's).

  - `"organization"`

  - `"rbac_group"`

#### Headers

- `"anthropic-version": optional string`

  The version of the Claude API you want to use.

  Read more about versioning and our version history [here](https://platform.claude.com/docs/en/api/versioning?sdk=http).

- `"anthropic-beta": optional array of AnthropicBeta`

  Optional header to specify the beta version(s) you want to use.

  - `string`

  - `"computer-use-2024-10-22"`

  - `"computer-use-2025-01-24"`

  - `"output-128k-2025-02-19"`

  - `"mcp-client-2025-04-04"`

  - `"mcp-client-2025-11-20"`

  - `"dev-full-thinking-2025-05-14"`

  - `"interleaved-thinking-2025-05-14"`

  - `"code-execution-2025-05-22"`

  - `"context-1m-2025-08-07"`

  - `"context-management-2025-06-27"`

  - `"model-context-window-exceeded-2025-08-26"`

  - `"fast-mode-2026-02-01"`

  - `"output-300k-2026-03-24"`

  - `"user-profiles-2026-03-24"`

  - `"user-profiles-2026-08-18"`

  - `"user-profiles-2026-09-04"`

  - `"advisor-tool-2026-03-01"`

  - `"managed-agents-2026-04-01"`

  - `"dreaming-2026-04-21"`

  - `"thinking-token-count-2026-05-13"`

  - `"server-side-fallback-2026-06-01"`

  - `"server-side-fallback-2026-07-01"`

  - `"fallback-credit-2026-06-01"`

  - `"fallback-credit-2026-07-01"`

  - `"agent-memory-2026-07-22"`

  - `"mid-conversation-tool-changes-2026-07-01"`

  - `"compact-2026-01-12"`

  - `"computer-use-2025-11-24"`

  - `"mcp-tunnels-2026-06-22"`

  - `"structured-outputs-2025-11-13"`

  - `"task-budgets-2026-03-13"`

  - `"thinking-display-updates-2026-08-18"`

  - `"mid-conversation-output-config-2026-07-01"`

  - `"thinking-binding-controls-2026-08-01"`

  - `"mid-conversation-system-clear-at-2026-08-21"`

  - `"compact-2026-09-04"`

  - `"inline-tools-2026-09-15"`

  - `"mcp-client-2026-09-15"`

  - `"ce-plugins-2026-09-01"`

  - `"spend-limit-reads-2026-09-26"`

  - `"telemetry-destinations-2026-08-11"`

  - `"webhooks-2026-10-07"`

  - `"admin-user-sign-out-2026-10-08"`

  - `"message-threads-2026-08-12"`

  - `"analytics-usage-cost-2026-08-24"`

  - `"experimental-claude-tag-2026-10-21"`

  - `"admin-ip-allowlist-2026-10-22"`

  - `"ce-claude-code-managed-settings-2026-10-06"`

  - `"ce-connectors-2026-09-16"`

  - `"ce-project-tags-2026-10-09"`

  - `"efs-2026-10-01"`

  - `"google-managed-data-controls-2026-09-01"`

  - `"mcp-client-2026-11-21"`

  - `"platform-efs-attestation-2026-11-05"`

  - `"resumption-2026-10-08"`

  - `"thinking-display-titles-2026-12-01"`

  - `"user-profiles-billing-2026-10-01"`

#### Returns

- `data: array of BetaPluginInstallationSetting`

  - `type: "plugin_installation_setting"`

    Always `plugin_installation_setting`.

    default: plugin_installation_setting

  - `created_at: string`

    When the target was first given a setting for this Plugin.

    format: date-time

  - `installation_preference: BetaPluginInstallationPreference`

    The setting the target holds for this Plugin. One of `required`, `auto_install`, `available`, `not_available`; a value this API does not yet name is returned as stored.

    - `"auto_install"`

    - `"available"`

    - `"not_available"`

    - `"required"`

  - `plugin_id: string`

    The Plugin's ID.

  - `target: BetaPluginInstallationTarget`

    Whose setting this is: `organization` (the Plugin's own organization-wide setting) or `rbac_group` (one RBAC Group's own setting).

    - `BetaPluginTargetOrganization object`

      - `type: "organization"`

        Every member of the organization.

        default: organization

    - `BetaPluginTargetRBACGroup object`

      - `type: "rbac_group"`

        An RBAC Group.

        default: rbac_group

      - `rbac_group_id: string`

        The RBAC Group's ID.

  - `updated_at: string`

    When its setting last changed.

    format: date-time

- `next_page: string or null`

  Token to provide in as `page` in the subsequent request to retrieve the next page of data.

#### Example

```bash
curl https://api.anthropic.com/v1/organizations/plugins/$PLUGIN_ID/installation_settings \
    -H 'anthropic-version: 2026-10-21' \
    -H "Authorization: Bearer $ANTHROPIC_API_KEY"
```

##### Response (200)

```json
{
  "data": [
    {
      "created_at": "2026-03-14T09:26:53.589793Z",
      "installation_preference": "auto_install",
      "plugin_id": "plugin_01JyHfbRkZvD1gW7oTqXc3Ne",
      "target": {
        "type": "organization"
      },
      "type": "plugin_installation_setting",
      "updated_at": "2026-03-14T09:26:53.589793Z"
    }
  ],
  "next_page": "page_MjAyNi0wOS0xNlQxNDowNTowOVo"
}
```

### Set Plugin Installation Setting

**POST** `/v1/organizations/plugins/{plugin_id}/installation_settings/{target}`

Set or change an organization-owned Plugin's installation setting for the whole
organization or for one RBAC Group.

Writing the value a target already holds of its own changes nothing.

A member-owned Plugin has shares instead of installation settings, so this path
returns 404 for one.

Send a Plugin's installation-setting writes one at a time. If several writes for the
same Plugin arrive at the same time, the server handles them one after another and
can answer some of them with `503` instead of applying them. That `503` carries
`x-should-retry: true`, and the write is safe to repeat: wait a second or two, then
send it again.

**Accepted credentials:** an Admin API key with the `write:plugins` scope.

**Rate limit:** 60 requests per minute per organization, shared by all Plugins API requests that create, change, or delete something.

The `anthropic-beta: ce-plugins-2026-09-01` header is accepted but not required. A request without it must send `anthropic-version`. The Plugins API is available to Claude Enterprise organizations only. It is not available to Claude Platform (Claude Console) organizations, or to organizations with HIPAA readiness enabled.

#### Path parameters

- `plugin_id: string`

  ID of the Plugin (prefixed `plugin_`).

- `target: string`

  The target whose setting is written: the literal `organization` for the Plugin's organization-wide setting, or an RBAC Group's ID (prefixed `rbac_group_`) for that group's own setting. Writing the `organization` target stops the Plugin from inheriting its marketplace's default, even when the value written equals that default.

#### Headers

- `"anthropic-version": optional string`

  The version of the Claude API you want to use.

  Read more about versioning and our version history [here](https://platform.claude.com/docs/en/api/versioning?sdk=http).

- `"anthropic-beta": optional array of AnthropicBeta`

  Optional header to specify the beta version(s) you want to use.

  - `string`

  - `"computer-use-2024-10-22"`

  - `"computer-use-2025-01-24"`

  - `"output-128k-2025-02-19"`

  - `"mcp-client-2025-04-04"`

  - `"mcp-client-2025-11-20"`

  - `"dev-full-thinking-2025-05-14"`

  - `"interleaved-thinking-2025-05-14"`

  - `"code-execution-2025-05-22"`

  - `"context-1m-2025-08-07"`

  - `"context-management-2025-06-27"`

  - `"model-context-window-exceeded-2025-08-26"`

  - `"fast-mode-2026-02-01"`

  - `"output-300k-2026-03-24"`

  - `"user-profiles-2026-03-24"`

  - `"user-profiles-2026-08-18"`

  - `"user-profiles-2026-09-04"`

  - `"advisor-tool-2026-03-01"`

  - `"managed-agents-2026-04-01"`

  - `"dreaming-2026-04-21"`

  - `"thinking-token-count-2026-05-13"`

  - `"server-side-fallback-2026-06-01"`

  - `"server-side-fallback-2026-07-01"`

  - `"fallback-credit-2026-06-01"`

  - `"fallback-credit-2026-07-01"`

  - `"agent-memory-2026-07-22"`

  - `"mid-conversation-tool-changes-2026-07-01"`

  - `"compact-2026-01-12"`

  - `"computer-use-2025-11-24"`

  - `"mcp-tunnels-2026-06-22"`

  - `"structured-outputs-2025-11-13"`

  - `"task-budgets-2026-03-13"`

  - `"thinking-display-updates-2026-08-18"`

  - `"mid-conversation-output-config-2026-07-01"`

  - `"thinking-binding-controls-2026-08-01"`

  - `"mid-conversation-system-clear-at-2026-08-21"`

  - `"compact-2026-09-04"`

  - `"inline-tools-2026-09-15"`

  - `"mcp-client-2026-09-15"`

  - `"ce-plugins-2026-09-01"`

  - `"spend-limit-reads-2026-09-26"`

  - `"telemetry-destinations-2026-08-11"`

  - `"webhooks-2026-10-07"`

  - `"admin-user-sign-out-2026-10-08"`

  - `"message-threads-2026-08-12"`

  - `"analytics-usage-cost-2026-08-24"`

  - `"experimental-claude-tag-2026-10-21"`

  - `"admin-ip-allowlist-2026-10-22"`

  - `"ce-claude-code-managed-settings-2026-10-06"`

  - `"ce-connectors-2026-09-16"`

  - `"ce-project-tags-2026-10-09"`

  - `"efs-2026-10-01"`

  - `"google-managed-data-controls-2026-09-01"`

  - `"mcp-client-2026-11-21"`

  - `"platform-efs-attestation-2026-11-05"`

  - `"resumption-2026-10-08"`

  - `"thinking-display-titles-2026-12-01"`

  - `"user-profiles-billing-2026-10-01"`

#### Body parameters

- `installation_preference: BetaPluginInstallationPreference`

  The installation setting the target is to hold for this Plugin: one of `required`, `auto_install`, `available`, `not_available`.

  - `"auto_install"`

  - `"available"`

  - `"not_available"`

  - `"required"`

#### Returns

- `BetaPluginInstallationSetting object`

  The installation setting an organization-owned Plugin holds for one
  target. It has no ID of its own: it is addressed by the Plugin's ID and the
  target.

  - `type: "plugin_installation_setting"`

    Always `plugin_installation_setting`.

    default: plugin_installation_setting

  - `created_at: string`

    When the target was first given a setting for this Plugin.

    format: date-time

  - `installation_preference: BetaPluginInstallationPreference`

    The setting the target holds for this Plugin. One of `required`, `auto_install`, `available`, `not_available`; a value this API does not yet name is returned as stored.

    - `"auto_install"`

    - `"available"`

    - `"not_available"`

    - `"required"`

  - `plugin_id: string`

    The Plugin's ID.

  - `target: BetaPluginInstallationTarget`

    Whose setting this is: `organization` (the Plugin's own organization-wide setting) or `rbac_group` (one RBAC Group's own setting).

    - `BetaPluginTargetOrganization object`

      - `type: "organization"`

        Every member of the organization.

        default: organization

    - `BetaPluginTargetRBACGroup object`

      - `type: "rbac_group"`

        An RBAC Group.

        default: rbac_group

      - `rbac_group_id: string`

        The RBAC Group's ID.

  - `updated_at: string`

    When its setting last changed.

    format: date-time

#### Errors

Any method can also return the general [HTTP errors](https://platform.claude.com/docs/en/api/errors?sdk=http).

Each code below is the value of `error.details.error_code` in the response body.

- `sandbox_egress_restricted` (HTTP status 403)

  The request came from a Claude sandbox with restricted network access, which is not allowed to make this request. Send it from outside the sandbox, or from a sandbox with unrestricted network access.

#### Example

```bash
curl https://api.anthropic.com/v1/organizations/plugins/$PLUGIN_ID/installation_settings/$TARGET \
    -H 'Content-Type: application/json' \
    -H 'anthropic-version: 2026-10-21' \
    -H "Authorization: Bearer $ANTHROPIC_API_KEY" \
    -d '{
          "installation_preference": "required"
        }'
```

##### Response (200)

```json
{
  "created_at": "2026-03-14T09:26:53.589793Z",
  "installation_preference": "auto_install",
  "plugin_id": "plugin_01JyHfbRkZvD1gW7oTqXc3Ne",
  "target": {
    "type": "organization"
  },
  "type": "plugin_installation_setting",
  "updated_at": "2026-03-14T09:26:53.589793Z"
}
```

### Remove Plugin Installation Setting

**DELETE** `/v1/organizations/plugins/{plugin_id}/installation_settings/{target}`

Remove an organization-owned Plugin's own installation setting for the whole
organization or for one RBAC Group.

Removing the `organization` target returns the Plugin to its marketplace's default
installation setting and leaves the groups' settings in place. Removing a group's
setting makes the group's members fall back to the Plugin's organization-wide setting
or to the settings of their other groups.

A target that holds no setting of its own returns 404 (a Plugin that already inherits
its marketplace's default holds no `organization` setting), and so does a member-owned
Plugin.

A removal counts as one of the Plugin's installation-setting writes: send all of those
writes one at a time. If several arrive for the same Plugin at the same time, the server
handles them one after another and can answer some of them with `503` and
`x-should-retry: true` instead of applying them; wait a second or two and send the
removal again. A `404` on the repeat means the setting is already gone.

**Accepted credentials:** an Admin API key with the `write:plugins` scope.

**Rate limit:** 60 requests per minute per organization, shared by all Plugins API requests that create, change, or delete something.

The `anthropic-beta: ce-plugins-2026-09-01` header is accepted but not required. A request without it must send `anthropic-version`. The Plugins API is available to Claude Enterprise organizations only. It is not available to Claude Platform (Claude Console) organizations, or to organizations with HIPAA readiness enabled.

#### Path parameters

- `plugin_id: string`

  ID of the Plugin (prefixed `plugin_`).

- `target: string`

  The target whose own setting is removed: the literal `organization` for the Plugin's organization-wide setting, or an RBAC Group's ID (prefixed `rbac_group_`) for that group's own setting. Removing the `organization` setting returns the Plugin to its marketplace's default.

#### Headers

- `"anthropic-version": optional string`

  The version of the Claude API you want to use.

  Read more about versioning and our version history [here](https://platform.claude.com/docs/en/api/versioning?sdk=http).

- `"anthropic-beta": optional array of AnthropicBeta`

  Optional header to specify the beta version(s) you want to use.

  - `string`

  - `"computer-use-2024-10-22"`

  - `"computer-use-2025-01-24"`

  - `"output-128k-2025-02-19"`

  - `"mcp-client-2025-04-04"`

  - `"mcp-client-2025-11-20"`

  - `"dev-full-thinking-2025-05-14"`

  - `"interleaved-thinking-2025-05-14"`

  - `"code-execution-2025-05-22"`

  - `"context-1m-2025-08-07"`

  - `"context-management-2025-06-27"`

  - `"model-context-window-exceeded-2025-08-26"`

  - `"fast-mode-2026-02-01"`

  - `"output-300k-2026-03-24"`

  - `"user-profiles-2026-03-24"`

  - `"user-profiles-2026-08-18"`

  - `"user-profiles-2026-09-04"`

  - `"advisor-tool-2026-03-01"`

  - `"managed-agents-2026-04-01"`

  - `"dreaming-2026-04-21"`

  - `"thinking-token-count-2026-05-13"`

  - `"server-side-fallback-2026-06-01"`

  - `"server-side-fallback-2026-07-01"`

  - `"fallback-credit-2026-06-01"`

  - `"fallback-credit-2026-07-01"`

  - `"agent-memory-2026-07-22"`

  - `"mid-conversation-tool-changes-2026-07-01"`

  - `"compact-2026-01-12"`

  - `"computer-use-2025-11-24"`

  - `"mcp-tunnels-2026-06-22"`

  - `"structured-outputs-2025-11-13"`

  - `"task-budgets-2026-03-13"`

  - `"thinking-display-updates-2026-08-18"`

  - `"mid-conversation-output-config-2026-07-01"`

  - `"thinking-binding-controls-2026-08-01"`

  - `"mid-conversation-system-clear-at-2026-08-21"`

  - `"compact-2026-09-04"`

  - `"inline-tools-2026-09-15"`

  - `"mcp-client-2026-09-15"`

  - `"ce-plugins-2026-09-01"`

  - `"spend-limit-reads-2026-09-26"`

  - `"telemetry-destinations-2026-08-11"`

  - `"webhooks-2026-10-07"`

  - `"admin-user-sign-out-2026-10-08"`

  - `"message-threads-2026-08-12"`

  - `"analytics-usage-cost-2026-08-24"`

  - `"experimental-claude-tag-2026-10-21"`

  - `"admin-ip-allowlist-2026-10-22"`

  - `"ce-claude-code-managed-settings-2026-10-06"`

  - `"ce-connectors-2026-09-16"`

  - `"ce-project-tags-2026-10-09"`

  - `"efs-2026-10-01"`

  - `"google-managed-data-controls-2026-09-01"`

  - `"mcp-client-2026-11-21"`

  - `"platform-efs-attestation-2026-11-05"`

  - `"resumption-2026-10-08"`

  - `"thinking-display-titles-2026-12-01"`

  - `"user-profiles-billing-2026-10-01"`

#### Returns

- `BetaDeletedPluginInstallationSetting object`

  Confirmation that one target's installation setting was removed, naming
  the Plugin and the target in place of an ID.

  - `type: "plugin_installation_setting_deleted"`

    Always `plugin_installation_setting_deleted`.

    default: plugin_installation_setting_deleted

  - `plugin_id: string`

    The Plugin's ID.

  - `target: BetaPluginInstallationTarget`

    Whose setting was removed.

    - `BetaPluginTargetOrganization object`

      - `type: "organization"`

        Every member of the organization.

        default: organization

    - `BetaPluginTargetRBACGroup object`

      - `type: "rbac_group"`

        An RBAC Group.

        default: rbac_group

      - `rbac_group_id: string`

        The RBAC Group's ID.

#### Errors

Any method can also return the general [HTTP errors](https://platform.claude.com/docs/en/api/errors?sdk=http).

Each code below is the value of `error.details.error_code` in the response body.

- `sandbox_egress_restricted` (HTTP status 403)

  The request came from a Claude sandbox with restricted network access, which is not allowed to make this request. Send it from outside the sandbox, or from a sandbox with unrestricted network access.

#### Example

```bash
curl https://api.anthropic.com/v1/organizations/plugins/$PLUGIN_ID/installation_settings/$TARGET \
    -X DELETE \
    -H 'anthropic-version: 2026-10-21' \
    -H "Authorization: Bearer $ANTHROPIC_API_KEY"
```

##### Response (200)

```json
{
  "plugin_id": "plugin_01JyHfbRkZvD1gW7oTqXc3Ne",
  "target": {
    "type": "organization"
  },
  "type": "plugin_installation_setting_deleted"
}
```

## Beta › Organization › Plugins › Shares

### List Plugin Shares

**GET** `/v1/organizations/plugins/{plugin_id}/shares`

List the shares the owner of a member-owned Plugin has given — to every member of
the organization, to an RBAC Group, or to one member — most recently granted first.

Shares are read-only in this API: members give and withdraw them in claude.ai. The
Plugin's `owner` gave each share listed. An organization-owned Plugin has installation
settings instead of shares, so this path returns 404 for one.

**Accepted credentials:** an Admin API key with the `read:plugins` or `read:org_audit` scope, or a Compliance Access Key with the `read:compliance_org_data` scope. That scope is accepted only while the Compliance API is enabled.

**Rate limit:** 300 requests per minute for the organization the key was created in (the parent organization, if the key has no organization of its own), shared by all Plugins API `GET` and validation requests.

The `anthropic-beta: ce-plugins-2026-09-01` header is accepted but not required. A request without it must send `anthropic-version`. The Plugins API is available to Claude Enterprise organizations only. It is not available to Claude Platform (Claude Console) organizations, or to organizations with HIPAA readiness enabled.

#### Path parameters

- `plugin_id: string`

  ID of the Plugin (prefixed `plugin_`).

#### Query parameters

- `limit: optional number`

  Number of items to return per page.

  Defaults to `20`. Ranges from `1` to `100`.

  default: 20, minimum: 1, maximum: 100

- `organization_id: optional string`

  For a `read:org_audit` or `read:compliance_org_data` key created for all of a parent organization's linked organizations: a child organization of that parent to read instead of the organization the key was created in, given as the organization's UUID or its `org_`-prefixed ID. A value that is neither returns a 400; an organization that is not a child of the key's parent, or where the Plugins API is not available, returns a 404. Any other key may pass only its own organization's ID here; another organization returns a 404. A key with no organization of its own must always pass `organization_id`.

- `page: optional string`

  Optionally set to the `next_page` token from the previous response.

  maxLength: 2048

- `target_type: optional "organization" or "organization_member" or "rbac_group"`

  Only shares with this kind of target: `organization` (every member), `rbac_group` (one RBAC Group), or `organization_member` (one member).

  - `"organization"`

  - `"organization_member"`

  - `"rbac_group"`

#### Headers

- `"anthropic-version": optional string`

  The version of the Claude API you want to use.

  Read more about versioning and our version history [here](https://platform.claude.com/docs/en/api/versioning?sdk=http).

- `"anthropic-beta": optional array of AnthropicBeta`

  Optional header to specify the beta version(s) you want to use.

  - `string`

  - `"computer-use-2024-10-22"`

  - `"computer-use-2025-01-24"`

  - `"output-128k-2025-02-19"`

  - `"mcp-client-2025-04-04"`

  - `"mcp-client-2025-11-20"`

  - `"dev-full-thinking-2025-05-14"`

  - `"interleaved-thinking-2025-05-14"`

  - `"code-execution-2025-05-22"`

  - `"context-1m-2025-08-07"`

  - `"context-management-2025-06-27"`

  - `"model-context-window-exceeded-2025-08-26"`

  - `"fast-mode-2026-02-01"`

  - `"output-300k-2026-03-24"`

  - `"user-profiles-2026-03-24"`

  - `"user-profiles-2026-08-18"`

  - `"user-profiles-2026-09-04"`

  - `"advisor-tool-2026-03-01"`

  - `"managed-agents-2026-04-01"`

  - `"dreaming-2026-04-21"`

  - `"thinking-token-count-2026-05-13"`

  - `"server-side-fallback-2026-06-01"`

  - `"server-side-fallback-2026-07-01"`

  - `"fallback-credit-2026-06-01"`

  - `"fallback-credit-2026-07-01"`

  - `"agent-memory-2026-07-22"`

  - `"mid-conversation-tool-changes-2026-07-01"`

  - `"compact-2026-01-12"`

  - `"computer-use-2025-11-24"`

  - `"mcp-tunnels-2026-06-22"`

  - `"structured-outputs-2025-11-13"`

  - `"task-budgets-2026-03-13"`

  - `"thinking-display-updates-2026-08-18"`

  - `"mid-conversation-output-config-2026-07-01"`

  - `"thinking-binding-controls-2026-08-01"`

  - `"mid-conversation-system-clear-at-2026-08-21"`

  - `"compact-2026-09-04"`

  - `"inline-tools-2026-09-15"`

  - `"mcp-client-2026-09-15"`

  - `"ce-plugins-2026-09-01"`

  - `"spend-limit-reads-2026-09-26"`

  - `"telemetry-destinations-2026-08-11"`

  - `"webhooks-2026-10-07"`

  - `"admin-user-sign-out-2026-10-08"`

  - `"message-threads-2026-08-12"`

  - `"analytics-usage-cost-2026-08-24"`

  - `"experimental-claude-tag-2026-10-21"`

  - `"admin-ip-allowlist-2026-10-22"`

  - `"ce-claude-code-managed-settings-2026-10-06"`

  - `"ce-connectors-2026-09-16"`

  - `"ce-project-tags-2026-10-09"`

  - `"efs-2026-10-01"`

  - `"google-managed-data-controls-2026-09-01"`

  - `"mcp-client-2026-11-21"`

  - `"platform-efs-attestation-2026-11-05"`

  - `"resumption-2026-10-08"`

  - `"thinking-display-titles-2026-12-01"`

  - `"user-profiles-billing-2026-10-01"`

#### Returns

- `data: array of BetaPluginShare`

  - `type: "plugin_share"`

    Always `plugin_share`.

    default: plugin_share

  - `granted_at: string`

    When the share was given; a share whose role is later changed in claude.ai is re-granted and carries the time of that change.

    format: date-time

  - `plugin_id: string`

    The Plugin's ID.

  - `target: BetaPluginShareTarget`

    Who the Plugin is shared with: `organization` (every member), `rbac_group` (one RBAC Group), or `organization_member` (one member).

    - `BetaPluginTargetOrganization object`

      - `type: "organization"`

        Every member of the organization.

        default: organization

    - `BetaPluginTargetRBACGroup object`

      - `type: "rbac_group"`

        An RBAC Group.

        default: rbac_group

      - `rbac_group_id: string`

        The RBAC Group's ID.

    - `BetaPluginTargetOrganizationMember object`

      - `type: "organization_member"`

        One member of the organization.

        default: organization_member

      - `user_id: string`

        The member's User ID.

- `next_page: string or null`

  Token to provide in as `page` in the subsequent request to retrieve the next page of data.

#### Example

```bash
curl https://api.anthropic.com/v1/organizations/plugins/$PLUGIN_ID/shares \
    -H 'anthropic-version: 2026-10-21' \
    -H "Authorization: Bearer $ANTHROPIC_API_KEY"
```

##### Response (200)

```json
{
  "data": [
    {
      "granted_at": "2026-03-14T09:26:53.589793Z",
      "plugin_id": "plugin_01JyHfbRkZvD1gW7oTqXc3Ne",
      "target": {
        "type": "organization"
      },
      "type": "plugin_share"
    }
  ],
  "next_page": "page_MjAyNi0wOS0xNlQxNDowNTowOVo"
}
```

## Beta › Organization › Plugin Marketplaces

### List Plugin Marketplaces

**GET** `/v1/organizations/plugin_marketplaces`

List the plugin marketplaces Plugins live in, newest first: the organization's own
and its members' personal ones.

Plugin marketplaces are created, connected to a repository and deleted in
claude.ai, not through this API. The organization's library marketplace, the
organization-owned `manual` marketplace that uploads go to when no marketplace is
named, is created the first time something is put in it and is listed from then on.

**Accepted credentials:** an Admin API key with the `read:plugins` or `read:org_audit` scope, or a Compliance Access Key with the `read:compliance_org_data` scope. That scope is accepted only while the Compliance API is enabled.

**Rate limit:** 300 requests per minute for the organization the key was created in (the parent organization, if the key has no organization of its own), shared by all Plugins API `GET` and validation requests.

The `anthropic-beta: ce-plugins-2026-09-01` header is accepted but not required. A request without it must send `anthropic-version`. The Plugins API is available to Claude Enterprise organizations only. It is not available to Claude Platform (Claude Console) organizations, or to organizations with HIPAA readiness enabled.

#### Query parameters

- `limit: optional number`

  Number of items to return per page.

  Defaults to `20`. Ranges from `1` to `1000`.

  default: 20, minimum: 1, maximum: 1000

- `organization_id: optional string`

  For a `read:org_audit` or `read:compliance_org_data` key created for all of a parent organization's linked organizations: a child organization of that parent to read instead of the organization the key was created in, given as the organization's UUID or its `org_`-prefixed ID. A value that is neither returns a 400; an organization that is not a child of the key's parent, or where the Plugins API is not available, returns a 404. Any other key may pass only its own organization's ID here; another organization returns a 404. A key with no organization of its own must always pass `organization_id`.

- `owner_type: optional BetaPluginOwnerType`

  `organization` for the organization's plugin marketplaces, `user` for members' personal plugin marketplaces.

  - `"organization"`

  - `"user"`

- `page: optional string`

  Optionally set to the `next_page` token from the previous response.

  maxLength: 2048

- `source: optional BetaPluginMarketplaceSource`

  Only plugin marketplaces with this `source`: `manual` for those whose Plugins are uploaded; `github`, `gitlab` or `public_git` for those synchronized from a Git repository. `directory` (Anthropic's catalog) is never listed here.

  - `"directory"`

  - `"github"`

  - `"gitlab"`

  - `"manual"`

  - `"public_git"`

#### Headers

- `"anthropic-version": optional string`

  The version of the Claude API you want to use.

  Read more about versioning and our version history [here](https://platform.claude.com/docs/en/api/versioning?sdk=http).

- `"anthropic-beta": optional array of AnthropicBeta`

  Optional header to specify the beta version(s) you want to use.

  - `string`

  - `"computer-use-2024-10-22"`

  - `"computer-use-2025-01-24"`

  - `"output-128k-2025-02-19"`

  - `"mcp-client-2025-04-04"`

  - `"mcp-client-2025-11-20"`

  - `"dev-full-thinking-2025-05-14"`

  - `"interleaved-thinking-2025-05-14"`

  - `"code-execution-2025-05-22"`

  - `"context-1m-2025-08-07"`

  - `"context-management-2025-06-27"`

  - `"model-context-window-exceeded-2025-08-26"`

  - `"fast-mode-2026-02-01"`

  - `"output-300k-2026-03-24"`

  - `"user-profiles-2026-03-24"`

  - `"user-profiles-2026-08-18"`

  - `"user-profiles-2026-09-04"`

  - `"advisor-tool-2026-03-01"`

  - `"managed-agents-2026-04-01"`

  - `"dreaming-2026-04-21"`

  - `"thinking-token-count-2026-05-13"`

  - `"server-side-fallback-2026-06-01"`

  - `"server-side-fallback-2026-07-01"`

  - `"fallback-credit-2026-06-01"`

  - `"fallback-credit-2026-07-01"`

  - `"agent-memory-2026-07-22"`

  - `"mid-conversation-tool-changes-2026-07-01"`

  - `"compact-2026-01-12"`

  - `"computer-use-2025-11-24"`

  - `"mcp-tunnels-2026-06-22"`

  - `"structured-outputs-2025-11-13"`

  - `"task-budgets-2026-03-13"`

  - `"thinking-display-updates-2026-08-18"`

  - `"mid-conversation-output-config-2026-07-01"`

  - `"thinking-binding-controls-2026-08-01"`

  - `"mid-conversation-system-clear-at-2026-08-21"`

  - `"compact-2026-09-04"`

  - `"inline-tools-2026-09-15"`

  - `"mcp-client-2026-09-15"`

  - `"ce-plugins-2026-09-01"`

  - `"spend-limit-reads-2026-09-26"`

  - `"telemetry-destinations-2026-08-11"`

  - `"webhooks-2026-10-07"`

  - `"admin-user-sign-out-2026-10-08"`

  - `"message-threads-2026-08-12"`

  - `"analytics-usage-cost-2026-08-24"`

  - `"experimental-claude-tag-2026-10-21"`

  - `"admin-ip-allowlist-2026-10-22"`

  - `"ce-claude-code-managed-settings-2026-10-06"`

  - `"ce-connectors-2026-09-16"`

  - `"ce-project-tags-2026-10-09"`

  - `"efs-2026-10-01"`

  - `"google-managed-data-controls-2026-09-01"`

  - `"mcp-client-2026-11-21"`

  - `"platform-efs-attestation-2026-11-05"`

  - `"resumption-2026-10-08"`

  - `"thinking-display-titles-2026-12-01"`

  - `"user-profiles-billing-2026-10-01"`

#### Returns

- `data: array of BetaPluginMarketplace`

  - `type: "plugin_marketplace"`

    Always `plugin_marketplace`.

    default: plugin_marketplace

  - `id: string`

    The plugin marketplace's ID, prefixed `marketplace_`.

  - `created_at: string`

    RFC 3339.

    format: date-time

  - `default_installation_preference: BetaPluginInstallationPreference or null`

    Organization plugin marketplace: the organization-wide setting every Plugin in it with no setting of its own gets. Null for a member's personal plugin marketplace. One of `required`, `auto_install`, `available`, `not_available`; a value this API does not yet name is returned as stored.

    - `"auto_install"`

    - `"available"`

    - `"not_available"`

    - `"required"`

  - `last_sync_ended_at: string or null`

    RFC 3339. When the most recent synchronization attempt to finish did so, whatever its outcome; for a repository plugin marketplace no synchronization has run on yet, when it was created. Null for a plugin marketplace that is not synchronized from a repository.

    format: date-time

  - `last_sync_read_sha: string or null`

    The commit the last synchronization attempt that reached the repository read, whether or not its content was then accepted (see `sync_status`); an attempt that ends `failed_auth` or `failed_transient` leaves it unchanged. Null until an attempt has first read the repository, and for a plugin marketplace that is not synchronized from a repository.

  - `name: string`

    Fixed for the plugin marketplace's lifetime.

  - `owner: BetaPluginOwner`

    The organization, or the member whose personal plugin marketplace it is.

    - `BetaPluginOwnerOrganization object`

      - `type: "organization"`

        The Plugin lives in a plugin marketplace the organization owns.

        default: organization

    - `BetaPluginOwnerUser object`

      - `type: "user"`

        The Plugin lives in one member's personal plugin marketplace.

        default: user

      - `user_id: string`

        The member's User ID.

  - `source: BetaPluginMarketplaceSource`

    Where the plugin marketplace's Plugins come from: `manual` when they are uploaded; `github`, `gitlab` or `public_git` when they are synchronized from the Git repository the owner connected, into which nothing can be uploaded; `directory` is Anthropic's own catalog, which this API does not list. A value this API does not yet name is returned as stored.

    - `"directory"`

    - `"github"`

    - `"gitlab"`

    - `"manual"`

    - `"public_git"`

  - `sync_status: "failed_auth" or "failed_content" or "failed_limits" or 3 more or null`

    Outcome of the plugin marketplace's most recent synchronization: one of `success`, `in_progress`, `failed_content`, `failed_transient`, `failed_auth`, `failed_limits`; a value this API does not yet name is returned as stored. Null until a synchronization is first attempted — so always for a `manual` plugin marketplace.

    - `"failed_auth"`

    - `"failed_content"`

    - `"failed_limits"`

    - `"failed_transient"`

    - `"in_progress"`

    - `"success"`

- `next_page: string or null`

  Token to provide in as `page` in the subsequent request to retrieve the next page of data.

#### Example

```bash
curl https://api.anthropic.com/v1/organizations/plugin_marketplaces \
    -H 'anthropic-version: 2026-10-21' \
    -H "Authorization: Bearer $ANTHROPIC_API_KEY"
```

##### Response (200)

```json
{
  "data": [
    {
      "id": "marketplace_01HxQ3v9KpZ2mTn8RwLc4Ys7",
      "created_at": "2026-03-14T09:26:53.589793Z",
      "default_installation_preference": "auto_install",
      "last_sync_ended_at": "2026-03-14T09:26:53.589793Z",
      "last_sync_read_sha": "9fceb02d0ae598e95dc970b74767f19372d61af8",
      "name": "engineering-tools",
      "owner": {
        "type": "organization"
      },
      "source": "directory",
      "sync_status": "success",
      "type": "plugin_marketplace"
    }
  ],
  "next_page": "page_MjAyNi0wOS0xNlQxNDowNTowOVo"
}
```

### Get Plugin Marketplace

**GET** `/v1/organizations/plugin_marketplaces/{marketplace_id}`

Retrieve a plugin marketplace by ID.

**Accepted credentials:** an Admin API key with the `read:plugins` or `read:org_audit` scope, or a Compliance Access Key with the `read:compliance_org_data` scope. That scope is accepted only while the Compliance API is enabled.

**Rate limit:** 300 requests per minute for the organization the key was created in (the parent organization, if the key has no organization of its own), shared by all Plugins API `GET` and validation requests.

The `anthropic-beta: ce-plugins-2026-09-01` header is accepted but not required. A request without it must send `anthropic-version`. The Plugins API is available to Claude Enterprise organizations only. It is not available to Claude Platform (Claude Console) organizations, or to organizations with HIPAA readiness enabled.

#### Path parameters

- `marketplace_id: string`

  ID of the plugin marketplace (prefixed `marketplace_`).

#### Query parameters

- `organization_id: optional string`

  For a `read:org_audit` or `read:compliance_org_data` key created for all of a parent organization's linked organizations: a child organization of that parent to read instead of the organization the key was created in, given as the organization's UUID or its `org_`-prefixed ID. A value that is neither returns a 400; an organization that is not a child of the key's parent, or where the Plugins API is not available, returns a 404. Any other key may pass only its own organization's ID here; another organization returns a 404. A key with no organization of its own must always pass `organization_id`.

#### Headers

- `"anthropic-version": optional string`

  The version of the Claude API you want to use.

  Read more about versioning and our version history [here](https://platform.claude.com/docs/en/api/versioning?sdk=http).

- `"anthropic-beta": optional array of AnthropicBeta`

  Optional header to specify the beta version(s) you want to use.

  - `string`

  - `"computer-use-2024-10-22"`

  - `"computer-use-2025-01-24"`

  - `"output-128k-2025-02-19"`

  - `"mcp-client-2025-04-04"`

  - `"mcp-client-2025-11-20"`

  - `"dev-full-thinking-2025-05-14"`

  - `"interleaved-thinking-2025-05-14"`

  - `"code-execution-2025-05-22"`

  - `"context-1m-2025-08-07"`

  - `"context-management-2025-06-27"`

  - `"model-context-window-exceeded-2025-08-26"`

  - `"fast-mode-2026-02-01"`

  - `"output-300k-2026-03-24"`

  - `"user-profiles-2026-03-24"`

  - `"user-profiles-2026-08-18"`

  - `"user-profiles-2026-09-04"`

  - `"advisor-tool-2026-03-01"`

  - `"managed-agents-2026-04-01"`

  - `"dreaming-2026-04-21"`

  - `"thinking-token-count-2026-05-13"`

  - `"server-side-fallback-2026-06-01"`

  - `"server-side-fallback-2026-07-01"`

  - `"fallback-credit-2026-06-01"`

  - `"fallback-credit-2026-07-01"`

  - `"agent-memory-2026-07-22"`

  - `"mid-conversation-tool-changes-2026-07-01"`

  - `"compact-2026-01-12"`

  - `"computer-use-2025-11-24"`

  - `"mcp-tunnels-2026-06-22"`

  - `"structured-outputs-2025-11-13"`

  - `"task-budgets-2026-03-13"`

  - `"thinking-display-updates-2026-08-18"`

  - `"mid-conversation-output-config-2026-07-01"`

  - `"thinking-binding-controls-2026-08-01"`

  - `"mid-conversation-system-clear-at-2026-08-21"`

  - `"compact-2026-09-04"`

  - `"inline-tools-2026-09-15"`

  - `"mcp-client-2026-09-15"`

  - `"ce-plugins-2026-09-01"`

  - `"spend-limit-reads-2026-09-26"`

  - `"telemetry-destinations-2026-08-11"`

  - `"webhooks-2026-10-07"`

  - `"admin-user-sign-out-2026-10-08"`

  - `"message-threads-2026-08-12"`

  - `"analytics-usage-cost-2026-08-24"`

  - `"experimental-claude-tag-2026-10-21"`

  - `"admin-ip-allowlist-2026-10-22"`

  - `"ce-claude-code-managed-settings-2026-10-06"`

  - `"ce-connectors-2026-09-16"`

  - `"ce-project-tags-2026-10-09"`

  - `"efs-2026-10-01"`

  - `"google-managed-data-controls-2026-09-01"`

  - `"mcp-client-2026-11-21"`

  - `"platform-efs-attestation-2026-11-05"`

  - `"resumption-2026-10-08"`

  - `"thinking-display-titles-2026-12-01"`

  - `"user-profiles-billing-2026-10-01"`

#### Returns

- `BetaPluginMarketplace object`

  - `type: "plugin_marketplace"`

    Always `plugin_marketplace`.

    default: plugin_marketplace

  - `id: string`

    The plugin marketplace's ID, prefixed `marketplace_`.

  - `created_at: string`

    RFC 3339.

    format: date-time

  - `default_installation_preference: BetaPluginInstallationPreference or null`

    Organization plugin marketplace: the organization-wide setting every Plugin in it with no setting of its own gets. Null for a member's personal plugin marketplace. One of `required`, `auto_install`, `available`, `not_available`; a value this API does not yet name is returned as stored.

    - `"auto_install"`

    - `"available"`

    - `"not_available"`

    - `"required"`

  - `last_sync_ended_at: string or null`

    RFC 3339. When the most recent synchronization attempt to finish did so, whatever its outcome; for a repository plugin marketplace no synchronization has run on yet, when it was created. Null for a plugin marketplace that is not synchronized from a repository.

    format: date-time

  - `last_sync_read_sha: string or null`

    The commit the last synchronization attempt that reached the repository read, whether or not its content was then accepted (see `sync_status`); an attempt that ends `failed_auth` or `failed_transient` leaves it unchanged. Null until an attempt has first read the repository, and for a plugin marketplace that is not synchronized from a repository.

  - `name: string`

    Fixed for the plugin marketplace's lifetime.

  - `owner: BetaPluginOwner`

    The organization, or the member whose personal plugin marketplace it is.

    - `BetaPluginOwnerOrganization object`

      - `type: "organization"`

        The Plugin lives in a plugin marketplace the organization owns.

        default: organization

    - `BetaPluginOwnerUser object`

      - `type: "user"`

        The Plugin lives in one member's personal plugin marketplace.

        default: user

      - `user_id: string`

        The member's User ID.

  - `source: BetaPluginMarketplaceSource`

    Where the plugin marketplace's Plugins come from: `manual` when they are uploaded; `github`, `gitlab` or `public_git` when they are synchronized from the Git repository the owner connected, into which nothing can be uploaded; `directory` is Anthropic's own catalog, which this API does not list. A value this API does not yet name is returned as stored.

    - `"directory"`

    - `"github"`

    - `"gitlab"`

    - `"manual"`

    - `"public_git"`

  - `sync_status: "failed_auth" or "failed_content" or "failed_limits" or 3 more or null`

    Outcome of the plugin marketplace's most recent synchronization: one of `success`, `in_progress`, `failed_content`, `failed_transient`, `failed_auth`, `failed_limits`; a value this API does not yet name is returned as stored. Null until a synchronization is first attempted — so always for a `manual` plugin marketplace.

    - `"failed_auth"`

    - `"failed_content"`

    - `"failed_limits"`

    - `"failed_transient"`

    - `"in_progress"`

    - `"success"`

#### Example

```bash
curl https://api.anthropic.com/v1/organizations/plugin_marketplaces/$MARKETPLACE_ID \
    -H 'anthropic-version: 2026-10-21' \
    -H "Authorization: Bearer $ANTHROPIC_API_KEY"
```

##### Response (200)

```json
{
  "id": "marketplace_01HxQ3v9KpZ2mTn8RwLc4Ys7",
  "created_at": "2026-03-14T09:26:53.589793Z",
  "default_installation_preference": "auto_install",
  "last_sync_ended_at": "2026-03-14T09:26:53.589793Z",
  "last_sync_read_sha": "9fceb02d0ae598e95dc970b74767f19372d61af8",
  "name": "engineering-tools",
  "owner": {
    "type": "organization"
  },
  "source": "directory",
  "sync_status": "success",
  "type": "plugin_marketplace"
}
```

### Update Plugin Marketplace

**POST** `/v1/organizations/plugin_marketplaces/{marketplace_id}`

Set the default installation setting of one of the organization's own plugin
marketplaces. Every Plugin in it without a setting of its own gets this default as
its organization-wide setting, including Plugins added later.

Pass it as `default_installation_preference`. A member's personal marketplace
cannot be updated here (403).

**Accepted credentials:** an Admin API key with the `write:plugins` scope.

**Rate limit:** 60 requests per minute per organization, shared by all Plugins API requests that create, change, or delete something.

The `anthropic-beta: ce-plugins-2026-09-01` header is accepted but not required. A request without it must send `anthropic-version`. The Plugins API is available to Claude Enterprise organizations only. It is not available to Claude Platform (Claude Console) organizations, or to organizations with HIPAA readiness enabled.

#### Path parameters

- `marketplace_id: string`

  ID of the plugin marketplace (prefixed `marketplace_`).

#### Headers

- `"anthropic-version": optional string`

  The version of the Claude API you want to use.

  Read more about versioning and our version history [here](https://platform.claude.com/docs/en/api/versioning?sdk=http).

- `"anthropic-beta": optional array of AnthropicBeta`

  Optional header to specify the beta version(s) you want to use.

  - `string`

  - `"computer-use-2024-10-22"`

  - `"computer-use-2025-01-24"`

  - `"output-128k-2025-02-19"`

  - `"mcp-client-2025-04-04"`

  - `"mcp-client-2025-11-20"`

  - `"dev-full-thinking-2025-05-14"`

  - `"interleaved-thinking-2025-05-14"`

  - `"code-execution-2025-05-22"`

  - `"context-1m-2025-08-07"`

  - `"context-management-2025-06-27"`

  - `"model-context-window-exceeded-2025-08-26"`

  - `"fast-mode-2026-02-01"`

  - `"output-300k-2026-03-24"`

  - `"user-profiles-2026-03-24"`

  - `"user-profiles-2026-08-18"`

  - `"user-profiles-2026-09-04"`

  - `"advisor-tool-2026-03-01"`

  - `"managed-agents-2026-04-01"`

  - `"dreaming-2026-04-21"`

  - `"thinking-token-count-2026-05-13"`

  - `"server-side-fallback-2026-06-01"`

  - `"server-side-fallback-2026-07-01"`

  - `"fallback-credit-2026-06-01"`

  - `"fallback-credit-2026-07-01"`

  - `"agent-memory-2026-07-22"`

  - `"mid-conversation-tool-changes-2026-07-01"`

  - `"compact-2026-01-12"`

  - `"computer-use-2025-11-24"`

  - `"mcp-tunnels-2026-06-22"`

  - `"structured-outputs-2025-11-13"`

  - `"task-budgets-2026-03-13"`

  - `"thinking-display-updates-2026-08-18"`

  - `"mid-conversation-output-config-2026-07-01"`

  - `"thinking-binding-controls-2026-08-01"`

  - `"mid-conversation-system-clear-at-2026-08-21"`

  - `"compact-2026-09-04"`

  - `"inline-tools-2026-09-15"`

  - `"mcp-client-2026-09-15"`

  - `"ce-plugins-2026-09-01"`

  - `"spend-limit-reads-2026-09-26"`

  - `"telemetry-destinations-2026-08-11"`

  - `"webhooks-2026-10-07"`

  - `"admin-user-sign-out-2026-10-08"`

  - `"message-threads-2026-08-12"`

  - `"analytics-usage-cost-2026-08-24"`

  - `"experimental-claude-tag-2026-10-21"`

  - `"admin-ip-allowlist-2026-10-22"`

  - `"ce-claude-code-managed-settings-2026-10-06"`

  - `"ce-connectors-2026-09-16"`

  - `"ce-project-tags-2026-10-09"`

  - `"efs-2026-10-01"`

  - `"google-managed-data-controls-2026-09-01"`

  - `"mcp-client-2026-11-21"`

  - `"platform-efs-attestation-2026-11-05"`

  - `"resumption-2026-10-08"`

  - `"thinking-display-titles-2026-12-01"`

  - `"user-profiles-billing-2026-10-01"`

#### Body parameters

- `default_installation_preference: BetaPluginInstallationPreference`

  The organization-wide installation setting every Plugin in the marketplace without one of its own gets: one of `required`, `auto_install`, `available`, `not_available`. Once set it can be changed but not removed.

  - `"auto_install"`

  - `"available"`

  - `"not_available"`

  - `"required"`

#### Returns

- `BetaPluginMarketplace object`

  - `type: "plugin_marketplace"`

    Always `plugin_marketplace`.

    default: plugin_marketplace

  - `id: string`

    The plugin marketplace's ID, prefixed `marketplace_`.

  - `created_at: string`

    RFC 3339.

    format: date-time

  - `default_installation_preference: BetaPluginInstallationPreference or null`

    Organization plugin marketplace: the organization-wide setting every Plugin in it with no setting of its own gets. Null for a member's personal plugin marketplace. One of `required`, `auto_install`, `available`, `not_available`; a value this API does not yet name is returned as stored.

    - `"auto_install"`

    - `"available"`

    - `"not_available"`

    - `"required"`

  - `last_sync_ended_at: string or null`

    RFC 3339. When the most recent synchronization attempt to finish did so, whatever its outcome; for a repository plugin marketplace no synchronization has run on yet, when it was created. Null for a plugin marketplace that is not synchronized from a repository.

    format: date-time

  - `last_sync_read_sha: string or null`

    The commit the last synchronization attempt that reached the repository read, whether or not its content was then accepted (see `sync_status`); an attempt that ends `failed_auth` or `failed_transient` leaves it unchanged. Null until an attempt has first read the repository, and for a plugin marketplace that is not synchronized from a repository.

  - `name: string`

    Fixed for the plugin marketplace's lifetime.

  - `owner: BetaPluginOwner`

    The organization, or the member whose personal plugin marketplace it is.

    - `BetaPluginOwnerOrganization object`

      - `type: "organization"`

        The Plugin lives in a plugin marketplace the organization owns.

        default: organization

    - `BetaPluginOwnerUser object`

      - `type: "user"`

        The Plugin lives in one member's personal plugin marketplace.

        default: user

      - `user_id: string`

        The member's User ID.

  - `source: BetaPluginMarketplaceSource`

    Where the plugin marketplace's Plugins come from: `manual` when they are uploaded; `github`, `gitlab` or `public_git` when they are synchronized from the Git repository the owner connected, into which nothing can be uploaded; `directory` is Anthropic's own catalog, which this API does not list. A value this API does not yet name is returned as stored.

    - `"directory"`

    - `"github"`

    - `"gitlab"`

    - `"manual"`

    - `"public_git"`

  - `sync_status: "failed_auth" or "failed_content" or "failed_limits" or 3 more or null`

    Outcome of the plugin marketplace's most recent synchronization: one of `success`, `in_progress`, `failed_content`, `failed_transient`, `failed_auth`, `failed_limits`; a value this API does not yet name is returned as stored. Null until a synchronization is first attempted — so always for a `manual` plugin marketplace.

    - `"failed_auth"`

    - `"failed_content"`

    - `"failed_limits"`

    - `"failed_transient"`

    - `"in_progress"`

    - `"success"`

#### Errors

Any method can also return the general [HTTP errors](https://platform.claude.com/docs/en/api/errors?sdk=http).

Each code below is the value of `error.details.error_code` in the response body.

- `sandbox_egress_restricted` (HTTP status 403)

  The request came from a Claude sandbox with restricted network access, which is not allowed to make this request. Send it from outside the sandbox, or from a sandbox with unrestricted network access.

#### Example

```bash
curl https://api.anthropic.com/v1/organizations/plugin_marketplaces/$MARKETPLACE_ID \
    -H 'Content-Type: application/json' \
    -H 'anthropic-version: 2026-10-21' \
    -H "Authorization: Bearer $ANTHROPIC_API_KEY" \
    -d '{
          "default_installation_preference": "available"
        }'
```

##### Response (200)

```json
{
  "id": "marketplace_01HxQ3v9KpZ2mTn8RwLc4Ys7",
  "created_at": "2026-03-14T09:26:53.589793Z",
  "default_installation_preference": "auto_install",
  "last_sync_ended_at": "2026-03-14T09:26:53.589793Z",
  "last_sync_read_sha": "9fceb02d0ae598e95dc970b74767f19372d61af8",
  "name": "engineering-tools",
  "owner": {
    "type": "organization"
  },
  "source": "directory",
  "sync_status": "success",
  "type": "plugin_marketplace"
}
```

### Validate Plugin Marketplace Repository

**POST** `/v1/organizations/plugin_marketplaces/validate_repository`

Check whether a plugin marketplace held in a public GitHub repository would
synchronize into claude.ai, without connecting or storing it.

To check a `.zip` of the marketplace directory instead, use Validate Plugin Marketplace Archive.

The report says whether `marketplace.json` is well-formed, which plugins a
synchronization would skip and why, and which plugins have warnings. A repository that is missing, private, or has no such branch or commit is reported, not refused: the response is a report with `valid: false`.
Plugin sources outside the marketplace
are fetched anonymously from GitHub, so a private one is reported as not found or as
needing a GitHub sign-in; a source on any other host is not fetched here, and the
report notes that it will be checked when the marketplace actually synchronizes.

Nothing is recorded on the Compliance API activity feed.

For a worked example, see [Validate marketplace content](https://platform.claude.com/docs/en/manage-claude/plugins-api?sdk=http#validate-marketplace-content)
in the Plugins API guide.

**Accepted credentials:** an Admin API key with the `read:plugins` or `write:plugins` scope; `read:org_audit` and `read:compliance_org_data` do not grant it.

**Rate limit:** 10 requests per minute per organization, shared by both validation endpoints. Each request also counts toward the 300 per minute that Plugins API `GET` requests share.

The `anthropic-beta: ce-plugins-2026-09-01` header is accepted but not required. A request without it must send `anthropic-version`. The Plugins API is available to Claude Enterprise organizations only. It is not available to Claude Platform (Claude Console) organizations, or to organizations with HIPAA readiness enabled.

#### Headers

- `"anthropic-version": optional string`

  The version of the Claude API you want to use.

  Read more about versioning and our version history [here](https://platform.claude.com/docs/en/api/versioning?sdk=http).

- `"anthropic-beta": optional array of AnthropicBeta`

  Optional header to specify the beta version(s) you want to use.

  - `string`

  - `"computer-use-2024-10-22"`

  - `"computer-use-2025-01-24"`

  - `"output-128k-2025-02-19"`

  - `"mcp-client-2025-04-04"`

  - `"mcp-client-2025-11-20"`

  - `"dev-full-thinking-2025-05-14"`

  - `"interleaved-thinking-2025-05-14"`

  - `"code-execution-2025-05-22"`

  - `"context-1m-2025-08-07"`

  - `"context-management-2025-06-27"`

  - `"model-context-window-exceeded-2025-08-26"`

  - `"fast-mode-2026-02-01"`

  - `"output-300k-2026-03-24"`

  - `"user-profiles-2026-03-24"`

  - `"user-profiles-2026-08-18"`

  - `"user-profiles-2026-09-04"`

  - `"advisor-tool-2026-03-01"`

  - `"managed-agents-2026-04-01"`

  - `"dreaming-2026-04-21"`

  - `"thinking-token-count-2026-05-13"`

  - `"server-side-fallback-2026-06-01"`

  - `"server-side-fallback-2026-07-01"`

  - `"fallback-credit-2026-06-01"`

  - `"fallback-credit-2026-07-01"`

  - `"agent-memory-2026-07-22"`

  - `"mid-conversation-tool-changes-2026-07-01"`

  - `"compact-2026-01-12"`

  - `"computer-use-2025-11-24"`

  - `"mcp-tunnels-2026-06-22"`

  - `"structured-outputs-2025-11-13"`

  - `"task-budgets-2026-03-13"`

  - `"thinking-display-updates-2026-08-18"`

  - `"mid-conversation-output-config-2026-07-01"`

  - `"thinking-binding-controls-2026-08-01"`

  - `"mid-conversation-system-clear-at-2026-08-21"`

  - `"compact-2026-09-04"`

  - `"inline-tools-2026-09-15"`

  - `"mcp-client-2026-09-15"`

  - `"ce-plugins-2026-09-01"`

  - `"spend-limit-reads-2026-09-26"`

  - `"telemetry-destinations-2026-08-11"`

  - `"webhooks-2026-10-07"`

  - `"admin-user-sign-out-2026-10-08"`

  - `"message-threads-2026-08-12"`

  - `"analytics-usage-cost-2026-08-24"`

  - `"experimental-claude-tag-2026-10-21"`

  - `"admin-ip-allowlist-2026-10-22"`

  - `"ce-claude-code-managed-settings-2026-10-06"`

  - `"ce-connectors-2026-09-16"`

  - `"ce-project-tags-2026-10-09"`

  - `"efs-2026-10-01"`

  - `"google-managed-data-controls-2026-09-01"`

  - `"mcp-client-2026-11-21"`

  - `"platform-efs-attestation-2026-11-05"`

  - `"resumption-2026-10-08"`

  - `"thinking-display-titles-2026-12-01"`

  - `"user-profiles-billing-2026-10-01"`

#### Body parameters

- `repository_url: string`

  The `https://` URL of a public repository on github.com that holds the marketplace. A URL longer than 2,048 characters, on any other host or scheme, with a port other than 443 or 80, with credentials in it, or that does not name exactly `owner/repo` (a trailing `.git` or `/` is accepted) is a 400. A private or missing repository is reported in the response, not refused.

  minLength: 1

- `ref: optional string or null`

  The branch to validate the tip of, or the full 40-character SHA of the commit to validate. When omitted, the branch a synchronization would read (usually the repository's default branch); if that is not the default branch, the report's `ref` says which branch was read. An empty string, a value longer than 255 characters, or one that contains `..` or a character other than ASCII letters, digits, `.`, `_`, `-`, `+`, and `/`, is a 400. Any other value that is not a 40-character SHA is read as a branch name; if the repository has no such branch, the response is a report with `valid: false`, not a 400.

  minLength: 1

#### Returns

- `BetaPluginMarketplaceValidationReport object`

  The outcome of validating plugin marketplace content: a report, not a
  stored object, so nothing in it can be retrieved afterwards.

  - `type: "plugin_marketplace_validation_report"`

    Always `plugin_marketplace_validation_report`.

    default: plugin_marketplace_validation_report

  - `commit_sha: string or null`

    The full SHA of the commit that was validated: for a repository, the commit that was read; for an uploaded archive, the commit recorded in the archive's comment (as a Git host's download writes it; not verified), else null.

  - `manifest_error: string or null`

    Set when nothing could be validated: the repository or archive could not be read, or marketplace.json is missing, malformed or over a limit. Null otherwise.

  - `manifest_error_code: string or null`

    A stable identifier for `manifest_error`; null when that is. For these codes, try the same request again later: `marketplace_host_rate_limited`, `marketplace_host_server_error`, `marketplace_host_timeout`, `marketplace_host_unreachable`, `marketplace_repo_access_denied`, `marketplace_validate_deadline_exceeded`, `marketplace_validate_network_error`. Any other code usually means something to fix, which `manifest_error` describes. More codes may be added. `marketplace_validate_deadline_exceeded` can recur when plugin sources outside the marketplace are too many or too large.

  - `plugin_errors: array of BetaPluginMarketplaceValidationPluginErrorObject`

    One entry per plugin a synchronization would skip entirely, keyed by the plugin's name in marketplace.json.

    - `error: string`

      Why the plugin would be skipped by a synchronization.

    - `error_code: string`

      A stable identifier for the reason — the value to branch on. For these codes, try the same request again later: `marketplace_host_rate_limited`, `marketplace_host_server_error`, `marketplace_host_timeout`, `marketplace_host_unreachable`, `marketplace_repo_access_denied`, `marketplace_sync_transient_fetch_budget_exhausted`. Any other code usually means something to fix, which `error` describes. More codes may be added.

    - `name: string`

      The plugin's name, as its entry in marketplace.json declares it.

  - `plugin_warnings: array of BetaPluginMarketplaceValidationPluginWarnings`

    One entry per plugin that has warnings, keyed by the plugin's name in marketplace.json.

    - `name: string`

      The plugin's name, as its entry in marketplace.json declares it.

    - `warnings: array of BetaPluginMarketplaceValidationPluginWarning`

      The plugin's warnings.

      - `error_code: string`

        A stable identifier for the kind of warning. `message` says what to do, if anything. More codes may be added.

      - `message: string`

        What the warning is about, such as what would be left out and why.

  - `ref: string or null`

    For a repository, the branch that was read by name: the one requested, or else the branch a synchronization of this repository is set to read. Null when no branch is named or set and the repository's default branch was read, for a request by commit SHA, and for an uploaded archive.

  - `total_plugin_count: number`

    How many plugins marketplace.json declares; 0 when it could not be read.

  - `valid: boolean`

    True when marketplace.json is well-formed and no plugin would be skipped; warnings never make it false.

#### Errors

Any method can also return the general [HTTP errors](https://platform.claude.com/docs/en/api/errors?sdk=http).

Each code below is the value of `error.details.error_code` in the response body.

- `sandbox_egress_restricted` (HTTP status 403)

  The request came from a Claude sandbox with restricted network access, which is not allowed to make this request. Send it from outside the sandbox, or from a sandbox with unrestricted network access.

#### Example

```bash
curl https://api.anthropic.com/v1/organizations/plugin_marketplaces/validate_repository \
    -H 'Content-Type: application/json' \
    -H 'anthropic-version: 2026-10-21' \
    -H "Authorization: Bearer $ANTHROPIC_API_KEY" \
    -d '{
          "repository_url": "https://github.com/example-org/example-marketplace",
          "ref": "main"
        }'
```

##### Response (200)

```json
{
  "commit_sha": "9fceb02d0ae598e95dc970b74767f19372d61af8",
  "manifest_error": "manifest_error",
  "manifest_error_code": "marketplace_sync_manifest_not_found",
  "plugin_errors": [
    {
      "error": "error",
      "error_code": "marketplace_sync_plugin_missing_manifest",
      "name": "name"
    }
  ],
  "plugin_warnings": [
    {
      "name": "name",
      "warnings": [
        {
          "error_code": "marketplace_sync_zipball_symlink_dangling",
          "message": "message"
        }
      ]
    }
  ],
  "ref": "main",
  "total_plugin_count": 0,
  "type": "plugin_marketplace_validation_report",
  "valid": false
}
```

### Validate Plugin Marketplace Archive

**POST** `/v1/organizations/plugin_marketplaces/validate_archive`

Check whether a plugin marketplace, uploaded as a `.zip` of the marketplace
directory, would synchronize into claude.ai, without connecting or storing it.

To check a public GitHub repository instead, use Validate Plugin Marketplace Repository.

The report says whether `marketplace.json` is well-formed, which plugins a
synchronization would skip and why, and which plugins have warnings. An archive that cannot be read as a marketplace is reported, not refused: the response is a report with `valid: false`.
Plugin sources outside the marketplace
are fetched anonymously from GitHub, so a private one is reported as not found or as
needing a GitHub sign-in; a source on any other host is not fetched here, and the
report notes that it will be checked when the marketplace actually synchronizes.

Nothing is recorded on the Compliance API activity feed.

For a worked example, see [Validate marketplace content](https://platform.claude.com/docs/en/manage-claude/plugins-api?sdk=http#validate-marketplace-content)
in the Plugins API guide.

**Accepted credentials:** an Admin API key with the `read:plugins` or `write:plugins` scope; `read:org_audit` and `read:compliance_org_data` do not grant it.

**Rate limit:** 10 requests per minute per organization, shared by both validation endpoints. Each request also counts toward the 300 per minute that Plugins API `GET` requests share.

The `anthropic-beta: ce-plugins-2026-09-01` header is accepted but not required. A request without it must send `anthropic-version`. The Plugins API is available to Claude Enterprise organizations only. It is not available to Claude Platform (Claude Console) organizations, or to organizations with HIPAA readiness enabled.

#### Headers

- `"anthropic-version": optional string`

  The version of the Claude API you want to use.

  Read more about versioning and our version history [here](https://platform.claude.com/docs/en/api/versioning?sdk=http).

- `"anthropic-beta": optional array of AnthropicBeta`

  Optional header to specify the beta version(s) you want to use.

  - `string`

  - `"computer-use-2024-10-22"`

  - `"computer-use-2025-01-24"`

  - `"output-128k-2025-02-19"`

  - `"mcp-client-2025-04-04"`

  - `"mcp-client-2025-11-20"`

  - `"dev-full-thinking-2025-05-14"`

  - `"interleaved-thinking-2025-05-14"`

  - `"code-execution-2025-05-22"`

  - `"context-1m-2025-08-07"`

  - `"context-management-2025-06-27"`

  - `"model-context-window-exceeded-2025-08-26"`

  - `"fast-mode-2026-02-01"`

  - `"output-300k-2026-03-24"`

  - `"user-profiles-2026-03-24"`

  - `"user-profiles-2026-08-18"`

  - `"user-profiles-2026-09-04"`

  - `"advisor-tool-2026-03-01"`

  - `"managed-agents-2026-04-01"`

  - `"dreaming-2026-04-21"`

  - `"thinking-token-count-2026-05-13"`

  - `"server-side-fallback-2026-06-01"`

  - `"server-side-fallback-2026-07-01"`

  - `"fallback-credit-2026-06-01"`

  - `"fallback-credit-2026-07-01"`

  - `"agent-memory-2026-07-22"`

  - `"mid-conversation-tool-changes-2026-07-01"`

  - `"compact-2026-01-12"`

  - `"computer-use-2025-11-24"`

  - `"mcp-tunnels-2026-06-22"`

  - `"structured-outputs-2025-11-13"`

  - `"task-budgets-2026-03-13"`

  - `"thinking-display-updates-2026-08-18"`

  - `"mid-conversation-output-config-2026-07-01"`

  - `"thinking-binding-controls-2026-08-01"`

  - `"mid-conversation-system-clear-at-2026-08-21"`

  - `"compact-2026-09-04"`

  - `"inline-tools-2026-09-15"`

  - `"mcp-client-2026-09-15"`

  - `"ce-plugins-2026-09-01"`

  - `"spend-limit-reads-2026-09-26"`

  - `"telemetry-destinations-2026-08-11"`

  - `"webhooks-2026-10-07"`

  - `"admin-user-sign-out-2026-10-08"`

  - `"message-threads-2026-08-12"`

  - `"analytics-usage-cost-2026-08-24"`

  - `"experimental-claude-tag-2026-10-21"`

  - `"admin-ip-allowlist-2026-10-22"`

  - `"ce-claude-code-managed-settings-2026-10-06"`

  - `"ce-connectors-2026-09-16"`

  - `"ce-project-tags-2026-10-09"`

  - `"efs-2026-10-01"`

  - `"google-managed-data-controls-2026-09-01"`

  - `"mcp-client-2026-11-21"`

  - `"platform-efs-attestation-2026-11-05"`

  - `"resumption-2026-10-08"`

  - `"thinking-display-titles-2026-12-01"`

  - `"user-profiles-billing-2026-10-01"`

#### Body parameters (form-data)

- `archive: file`

  A .zip of the marketplace directory (its contents at the root, or wrapped in one folder as a Git host's download produces), sent as a file part with a filename; DEFLATE- or STORE-compressed, at most 32 MB. A part sent without a filename, a second archive part, or any other form field is a 400; a larger archive is a 413.

  format: binary

#### Returns

- `BetaPluginMarketplaceValidationReport object`

  The outcome of validating plugin marketplace content: a report, not a
  stored object, so nothing in it can be retrieved afterwards.

  - `type: "plugin_marketplace_validation_report"`

    Always `plugin_marketplace_validation_report`.

    default: plugin_marketplace_validation_report

  - `commit_sha: string or null`

    The full SHA of the commit that was validated: for a repository, the commit that was read; for an uploaded archive, the commit recorded in the archive's comment (as a Git host's download writes it; not verified), else null.

  - `manifest_error: string or null`

    Set when nothing could be validated: the repository or archive could not be read, or marketplace.json is missing, malformed or over a limit. Null otherwise.

  - `manifest_error_code: string or null`

    A stable identifier for `manifest_error`; null when that is. For these codes, try the same request again later: `marketplace_host_rate_limited`, `marketplace_host_server_error`, `marketplace_host_timeout`, `marketplace_host_unreachable`, `marketplace_repo_access_denied`, `marketplace_validate_deadline_exceeded`, `marketplace_validate_network_error`. Any other code usually means something to fix, which `manifest_error` describes. More codes may be added. `marketplace_validate_deadline_exceeded` can recur when plugin sources outside the marketplace are too many or too large.

  - `plugin_errors: array of BetaPluginMarketplaceValidationPluginErrorObject`

    One entry per plugin a synchronization would skip entirely, keyed by the plugin's name in marketplace.json.

    - `error: string`

      Why the plugin would be skipped by a synchronization.

    - `error_code: string`

      A stable identifier for the reason — the value to branch on. For these codes, try the same request again later: `marketplace_host_rate_limited`, `marketplace_host_server_error`, `marketplace_host_timeout`, `marketplace_host_unreachable`, `marketplace_repo_access_denied`, `marketplace_sync_transient_fetch_budget_exhausted`. Any other code usually means something to fix, which `error` describes. More codes may be added.

    - `name: string`

      The plugin's name, as its entry in marketplace.json declares it.

  - `plugin_warnings: array of BetaPluginMarketplaceValidationPluginWarnings`

    One entry per plugin that has warnings, keyed by the plugin's name in marketplace.json.

    - `name: string`

      The plugin's name, as its entry in marketplace.json declares it.

    - `warnings: array of BetaPluginMarketplaceValidationPluginWarning`

      The plugin's warnings.

      - `error_code: string`

        A stable identifier for the kind of warning. `message` says what to do, if anything. More codes may be added.

      - `message: string`

        What the warning is about, such as what would be left out and why.

  - `ref: string or null`

    For a repository, the branch that was read by name: the one requested, or else the branch a synchronization of this repository is set to read. Null when no branch is named or set and the repository's default branch was read, for a request by commit SHA, and for an uploaded archive.

  - `total_plugin_count: number`

    How many plugins marketplace.json declares; 0 when it could not be read.

  - `valid: boolean`

    True when marketplace.json is well-formed and no plugin would be skipped; warnings never make it false.

#### Errors

Any method can also return the general [HTTP errors](https://platform.claude.com/docs/en/api/errors?sdk=http).

Each code below is the value of `error.details.error_code` in the response body.

- `unsupported_charset` (HTTP status 400)

  The request's `Content-Type` header names a charset other than UTF-8, ISO-8859-1 or US-ASCII. Send the request with no charset, or with one of these.

- `sandbox_egress_restricted` (HTTP status 403)

  The request came from a Claude sandbox with restricted network access, which is not allowed to make this request. Send it from outside the sandbox, or from a sandbox with unrestricted network access.

#### Example

```bash
curl https://api.anthropic.com/v1/organizations/plugin_marketplaces/validate_archive \
    -H 'Content-Type: multipart/form-data' \
    -H 'anthropic-version: 2026-10-21' \
    -H "Authorization: Bearer $ANTHROPIC_API_KEY" \
    -F 'archive=@/path/to/archive'
```

##### Response (200)

```json
{
  "commit_sha": "9fceb02d0ae598e95dc970b74767f19372d61af8",
  "manifest_error": "manifest_error",
  "manifest_error_code": "marketplace_sync_manifest_not_found",
  "plugin_errors": [
    {
      "error": "error",
      "error_code": "marketplace_sync_plugin_missing_manifest",
      "name": "name"
    }
  ],
  "plugin_warnings": [
    {
      "name": "name",
      "warnings": [
        {
          "error_code": "marketplace_sync_zipball_symlink_dangling",
          "message": "message"
        }
      ]
    }
  ],
  "ref": "main",
  "total_plugin_count": 0,
  "type": "plugin_marketplace_validation_report",
  "valid": false
}
```

## Beta › Organization › Academy › Enrollments

### List Academy Enrollments

**GET** `/v1/organizations/academy/enrollments`

List the Academy Enrollments of the organization's members. Each one shows a member's progress in one Claude Academy course.

The list includes only current members' enrollments that count toward the organization. An enrollment usually counts toward the organization that the member was signed in to when they enrolled. An enrollment can leave the list without notice, such as when a member leaves the organization or deletes their Claude Academy data.

**Accepted credentials:** an Admin API key with the `read:academy` scope.

This endpoint is available to Claude Enterprise organizations only. It is not available to Claude Platform (Claude Console) organizations, or to organizations with HIPAA readiness enabled.

#### Query parameters

- `limit: optional number`

  Number of items to return per page.

  Defaults to `20`. Ranges from `1` to `1000`.

  default: 20, minimum: 1, maximum: 1000

- `order: optional "asc" or "desc"`

  Sort direction. Defaults to `desc`, newest first.

  default: desc

  - `"asc"`

  - `"desc"`

- `order_by: optional "created_at" or "updated_at"`

  Timestamp field to sort by. Defaults to `created_at`. Enrollments with the same timestamp are sorted by `id`.

  default: created_at

  - `"created_at"`

  - `"updated_at"`

- `page: optional string`

  Optionally set to the `next_page` token from the previous response.

  minLength: 1, maxLength: 1024

- `"updated_at[gt]": optional string`

  Filter by `updated_at`, as an RFC 3339 timestamp. Set `order_by=updated_at` too. You can combine [gte], [gt], [lte] and [lt]. [gte] and [gt] also return enrollments updated slightly before the timestamp.

  format: date-time

- `"updated_at[gte]": optional string`

  Filter by `updated_at`, as an RFC 3339 timestamp. Set `order_by=updated_at` too. You can combine [gte], [gt], [lte] and [lt]. [gte] and [gt] also return enrollments updated slightly before the timestamp.

  format: date-time

- `"updated_at[lt]": optional string`

  Filter by `updated_at`, as an RFC 3339 timestamp. Set `order_by=updated_at` too. You can combine [gte], [gt], [lte] and [lt]. [gte] and [gt] also return enrollments updated slightly before the timestamp.

  format: date-time

- `"updated_at[lte]": optional string`

  Filter by `updated_at`, as an RFC 3339 timestamp. Set `order_by=updated_at` too. You can combine [gte], [gt], [lte] and [lt]. [gte] and [gt] also return enrollments updated slightly before the timestamp.

  format: date-time

#### Headers

- `"anthropic-version": optional string`

  The version of the Claude API you want to use.

  Read more about versioning and our version history [here](https://platform.claude.com/docs/en/api/versioning?sdk=http).

- `"anthropic-beta": optional array of AnthropicBeta`

  Optional header to specify the beta version(s) you want to use.

  - `string`

  - `"computer-use-2024-10-22"`

  - `"computer-use-2025-01-24"`

  - `"output-128k-2025-02-19"`

  - `"mcp-client-2025-04-04"`

  - `"mcp-client-2025-11-20"`

  - `"dev-full-thinking-2025-05-14"`

  - `"interleaved-thinking-2025-05-14"`

  - `"code-execution-2025-05-22"`

  - `"context-1m-2025-08-07"`

  - `"context-management-2025-06-27"`

  - `"model-context-window-exceeded-2025-08-26"`

  - `"fast-mode-2026-02-01"`

  - `"output-300k-2026-03-24"`

  - `"user-profiles-2026-03-24"`

  - `"user-profiles-2026-08-18"`

  - `"user-profiles-2026-09-04"`

  - `"advisor-tool-2026-03-01"`

  - `"managed-agents-2026-04-01"`

  - `"dreaming-2026-04-21"`

  - `"thinking-token-count-2026-05-13"`

  - `"server-side-fallback-2026-06-01"`

  - `"server-side-fallback-2026-07-01"`

  - `"fallback-credit-2026-06-01"`

  - `"fallback-credit-2026-07-01"`

  - `"agent-memory-2026-07-22"`

  - `"mid-conversation-tool-changes-2026-07-01"`

  - `"compact-2026-01-12"`

  - `"computer-use-2025-11-24"`

  - `"mcp-tunnels-2026-06-22"`

  - `"structured-outputs-2025-11-13"`

  - `"task-budgets-2026-03-13"`

  - `"thinking-display-updates-2026-08-18"`

  - `"mid-conversation-output-config-2026-07-01"`

  - `"thinking-binding-controls-2026-08-01"`

  - `"mid-conversation-system-clear-at-2026-08-21"`

  - `"compact-2026-09-04"`

  - `"inline-tools-2026-09-15"`

  - `"mcp-client-2026-09-15"`

  - `"ce-plugins-2026-09-01"`

  - `"spend-limit-reads-2026-09-26"`

  - `"telemetry-destinations-2026-08-11"`

  - `"webhooks-2026-10-07"`

  - `"admin-user-sign-out-2026-10-08"`

  - `"message-threads-2026-08-12"`

  - `"analytics-usage-cost-2026-08-24"`

  - `"experimental-claude-tag-2026-10-21"`

  - `"admin-ip-allowlist-2026-10-22"`

  - `"ce-claude-code-managed-settings-2026-10-06"`

  - `"ce-connectors-2026-09-16"`

  - `"ce-project-tags-2026-10-09"`

  - `"efs-2026-10-01"`

  - `"google-managed-data-controls-2026-09-01"`

  - `"mcp-client-2026-11-21"`

  - `"platform-efs-attestation-2026-11-05"`

  - `"resumption-2026-10-08"`

  - `"thinking-display-titles-2026-12-01"`

  - `"user-profiles-billing-2026-10-01"`

#### Returns

- `data: array of BetaAcademyEnrollment`

  - `type: "academy_enrollment"`

    default: academy_enrollment

  - `id: string`

    Tagged ID of the enrollment (`acen_` prefix).

  - `actor: BetaAcademyEnrollmentActor`

    The member whose enrollment this is. Check `type` before reading the other fields, because other types can be added.

    - `BetaAcademyEnrollmentUserActor object`

      The member whose enrollment this is.

      - `type: "user_actor"`

        default: user_actor

      - `email_address: string or null`

        The member's email address; null if they have no verified one.

      - `user_id: string`

        Tagged ID of the user (`user_` prefix).

  - `badge_issued_at: string or null`

    RFC 3339 timestamp of when the member's badge for the course was issued; null while the member has no badge.

    format: date-time

  - `course_id: string`

    ID of the course (`acco_` prefix).

  - `course_title: string or null`

    The course's current title, in English; null when the course is no longer offered to the organization.

  - `created_at: string`

    RFC 3339 timestamp of when the member first enrolled.

    format: date-time

  - `status: BetaAcademyEnrollmentStatus`

    How far the member got. Treat a `type` that you do not recognize as not completed.

    - `BetaAcademyEnrollmentEnrolledStatus object`

      The member has enrolled.

      - `type: "enrolled"`

        default: enrolled

    - `BetaAcademyEnrollmentInProgressStatus object`

      The member has started a lesson.

      - `type: "in_progress"`

        default: in_progress

    - `BetaAcademyEnrollmentCompletedStatus object`

      The member has completed the course.

      - `type: "completed"`

        default: completed

      - `completed_at: string or null`

        RFC 3339 timestamp of when the member completed the course; null when the date is not known.

        format: date-time

    - `BetaAcademyEnrollmentWithdrawnStatus object`

      The member has withdrawn from the course.

      - `type: "withdrawn"`

        default: withdrawn

  - `updated_at: string`

    RFC 3339 timestamp of the latest of: when Claude Academy recorded the enrollment, the last change to `status` or `badge_issued_at`, and when the member moved the enrollment to this organization.

    format: date-time

- `next_page: string or null`

  Token to provide in as `page` in the subsequent request to retrieve the next page of data.

#### Example

```bash
curl https://api.anthropic.com/v1/organizations/academy/enrollments \
    -H 'anthropic-version: 2026-10-21' \
    -H "Authorization: Bearer $ANTHROPIC_API_KEY"
```

##### Response (200)

```json
{
  "data": [
    {
      "id": "acen_01HXYZABCDEFGH",
      "actor": {
        "email_address": "user@example.com",
        "type": "user_actor",
        "user_id": "user_01WxYzAbCdEfGhJkMnPqRsTu"
      },
      "badge_issued_at": "2026-12-08T18:04:10Z",
      "course_id": "acco_tk9do23ky8ac",
      "course_title": "Claude Code 101",
      "created_at": "2026-12-03T16:20:00Z",
      "status": {
        "type": "enrolled"
      },
      "type": "academy_enrollment",
      "updated_at": "2026-12-08T18:04:10Z"
    }
  ],
  "next_page": "next_page"
}
```

## Beta › Organization › Connectors

### List Connectors

**GET** `/v1/organizations/connectors`

List the organization's Connectors, the most recently added first.

A Connector is a remote MCP server the organization has added for its members: from
the connector directory in claude.ai, as a custom connector by URL, by approving a
Connector Request, or added by Anthropic (see `created_by`). A removed connector is not
listed. `enabled` is the owner's on/off switch, and `tool_policies` are the most the
owner lets members allow for each tool, with `*` as the connector-wide default. What
each RBAC Role grants for a connector is on the List Connector RBAC Roles endpoint.

**Accepted credentials:** an Admin API key with the `read:connectors` or `read:org_audit` scope, or a Compliance Access Key with the `read:compliance_org_data` scope. That scope is accepted only while the Compliance API is enabled.

Every request must include the beta header `anthropic-beta: ce-connectors-2026-09-16`. A request without it returns `404`, exactly as if the endpoint did not exist. The Connectors API is in beta and is available to Claude Enterprise organizations only. It is not available to Claude Platform (Claude Console) organizations, or to organizations with HIPAA readiness enabled.

#### Query parameters

- `"created_at[gt]": optional string`

  RFC 3339 timestamp bound; combine [gte], [gt], [lte], [lt].

  format: date-time

- `"created_at[gte]": optional string`

  RFC 3339 timestamp bound; combine [gte], [gt], [lte], [lt].

  format: date-time

- `"created_at[lt]": optional string`

  RFC 3339 timestamp bound; combine [gte], [gt], [lte], [lt].

  format: date-time

- `"created_at[lte]": optional string`

  RFC 3339 timestamp bound; combine [gte], [gt], [lte], [lt].

  format: date-time

- `"directory_connector_ids[]": optional array of string`

  Only connectors added from these directory listings (prefixed `mcpd_`); at most 100.

- `enabled: optional boolean`

  Only connectors whose `enabled` switch has this value.

- `installation_source: optional "custom" or "directory"`

  Only connectors added this way: `directory` or `custom`.

  - `"custom"`

  - `"directory"`

- `limit: optional number`

  Page size; default 20, max 100.

  default: 20, minimum: 1, maximum: 100

- `organization_id: optional string`

  For a `read:compliance_org_data` or `read:org_audit` key created for all of a parent organization's linked organizations: a child organization of that parent to read instead of the organization the key was created in, given as the organization's UUID or its `org_`-prefixed ID. A value that is neither returns a 400; an organization that is not a child of the key's parent, or where the Connectors API is not available, returns a 404. Any other key may pass only its own organization's ID here; another organization returns a 404. A key with no organization of its own must always pass `organization_id`.

- `page: optional string`

  Opaque cursor from a previous response's `next_page`.

#### Headers

- `"anthropic-beta": array of AnthropicBeta`

  This endpoint is in beta: requests must send `ce-connectors-2026-09-16` in this header.

  - `string`

  - `"computer-use-2024-10-22"`

  - `"computer-use-2025-01-24"`

  - `"output-128k-2025-02-19"`

  - `"mcp-client-2025-04-04"`

  - `"mcp-client-2025-11-20"`

  - `"dev-full-thinking-2025-05-14"`

  - `"interleaved-thinking-2025-05-14"`

  - `"code-execution-2025-05-22"`

  - `"context-1m-2025-08-07"`

  - `"context-management-2025-06-27"`

  - `"model-context-window-exceeded-2025-08-26"`

  - `"fast-mode-2026-02-01"`

  - `"output-300k-2026-03-24"`

  - `"user-profiles-2026-03-24"`

  - `"user-profiles-2026-08-18"`

  - `"user-profiles-2026-09-04"`

  - `"advisor-tool-2026-03-01"`

  - `"managed-agents-2026-04-01"`

  - `"dreaming-2026-04-21"`

  - `"thinking-token-count-2026-05-13"`

  - `"server-side-fallback-2026-06-01"`

  - `"server-side-fallback-2026-07-01"`

  - `"fallback-credit-2026-06-01"`

  - `"fallback-credit-2026-07-01"`

  - `"agent-memory-2026-07-22"`

  - `"mid-conversation-tool-changes-2026-07-01"`

  - `"compact-2026-01-12"`

  - `"computer-use-2025-11-24"`

  - `"mcp-tunnels-2026-06-22"`

  - `"structured-outputs-2025-11-13"`

  - `"task-budgets-2026-03-13"`

  - `"thinking-display-updates-2026-08-18"`

  - `"mid-conversation-output-config-2026-07-01"`

  - `"thinking-binding-controls-2026-08-01"`

  - `"mid-conversation-system-clear-at-2026-08-21"`

  - `"compact-2026-09-04"`

  - `"inline-tools-2026-09-15"`

  - `"mcp-client-2026-09-15"`

  - `"ce-plugins-2026-09-01"`

  - `"spend-limit-reads-2026-09-26"`

  - `"telemetry-destinations-2026-08-11"`

  - `"webhooks-2026-10-07"`

  - `"admin-user-sign-out-2026-10-08"`

  - `"message-threads-2026-08-12"`

  - `"analytics-usage-cost-2026-08-24"`

  - `"experimental-claude-tag-2026-10-21"`

  - `"admin-ip-allowlist-2026-10-22"`

  - `"ce-claude-code-managed-settings-2026-10-06"`

  - `"ce-connectors-2026-09-16"`

  - `"ce-project-tags-2026-10-09"`

  - `"efs-2026-10-01"`

  - `"google-managed-data-controls-2026-09-01"`

  - `"mcp-client-2026-11-21"`

  - `"platform-efs-attestation-2026-11-05"`

  - `"resumption-2026-10-08"`

  - `"thinking-display-titles-2026-12-01"`

  - `"user-profiles-billing-2026-10-01"`

#### Returns

- `data: array of BetaConnector`

  - `type: "connector"`

    Object type. Always `connector`.

    default: connector

  - `id: string`

    Tagged ID of the connector (`mcpsrv_` prefix).

  - `created_at: string`

    RFC 3339 datetime string: when the organization added the connector.

    format: date-time

  - `created_by: BetaConnectorUserActor or BetaConnectorAPIActor or BetaConnectorSystemActor or null`

    Who added the connector: a `user_actor` for a member, an `api_actor` for an Admin API key, or a `system_actor` for an automated Anthropic process (see its `service`). null when this is not known: a connector at the URL of one of the default connectors Anthropic adds to organizations, added before 2026-07-01 UTC, when either Anthropic or a member may have added it; or, rarely, one added by an account that no longer exists. A `user_actor`'s `name` and `email_address` are null once the person has left the organization or deleted their account.

    - `BetaConnectorUserActor object`

      A member of the organization, by identity only: their user ID, name and
      email address.

      - `type: "user_actor"`

        Actor type. Always `user_actor`.

        default: user_actor

      - `email_address: string or null`

        The member's email address; null if the account was deleted.

      - `name: string or null`

        The member's full name; null if not set or the account was deleted.

      - `user_id: string`

        Tagged ID of the user (`user_` prefix).

    - `BetaConnectorAPIActor object`

      The Admin API key that acted, identified by its ID.

      - `type: "api_actor"`

        Actor type. Always `api_actor`.

        default: api_actor

      - `api_key_id: string`

        Tagged ID of the API key (`apikey_` prefix).

    - `BetaConnectorSystemActor object`

      An automated Anthropic process, acting without a member or an API key.

      - `type: "system_actor"`

        Actor type. Always `system_actor`.

        default: system_actor

      - `service: string or null`

        Which Anthropic process acted: `default-connectors`, which adds an organization's default connectors, or `connector-migration`, which turned the organization's earlier Google integrations (Gmail, Google Calendar, Google Drive) into connectors. Always set on a Connector.

  - `directory_connector: BetaDirectoryConnector or null`

    The directory listing the connector was added from; null for a custom connector.

    - `type: "directory_connector"`

      Object type. Always `directory_connector`.

      default: directory_connector

    - `id: string`

      Tagged ID of the directory listing (`mcpd_` prefix). The same for every organization; distinct from the `mcpsrv_` ID an organization's enabled connector has.

    - `description: string or null`

      The listing's one-line description; null when the listing gives none, or once delisted.

    - `directory_url: string or null`

      The listing's page in the connector directory on claude.ai; null when the listing has no page yet, or once delisted.

    - `name: string or null`

      The listing's display name as members see it; when the directory no longer lists the connector, the name it last gave it, or null.

    - `url: string or null`

      The origin (scheme://host[:port]) of the server's URL, never its path or query; null when the listing has no fixed URL (none, or one chosen at enable time), or once delisted.

  - `enabled: boolean`

    The owner's on/off switch: false exactly when `tool_policies` has a `*` entry of `blocked`.

  - `installation_source: "custom" or "directory"`

    `directory` when added from a directory listing, otherwise `custom`.

    - `"custom"`

    - `"directory"`

  - `managed_auth: boolean`

    Whether managed sign-in through the organization's identity provider is on.

  - `name: string or null`

    Display name; null when it cannot currently be read.

  - `tool_policies: array of BetaConnectorToolPolicy`

    The most the owner lets members allow for each tool. A tool without an entry is unrestricted; `*` comes first, then entries by `tool_name`, each name once.

    - `max_permission: "allow" or "ask" or "blocked"`

      The most a member may choose for the tool: `allow` (Claude calls it without asking), `ask` (the member approves each call) or `blocked` (the tool cannot be used).

      - `"allow"`

      - `"ask"`

      - `"blocked"`

    - `tool_name: string`

      The tool's name, or `*` for the connector-wide default.

  - `updated_at: string`

    RFC 3339 datetime string: when the connector's name, URL or other settings last changed. Setting a tool restriction alone does not change it.

    format: date-time

  - `updated_by: BetaConnectorUserActor or BetaConnectorAPIActor or null`

    Who last changed the connector's own settings; null until someone has, or when the last change was Anthropic's. A `user_actor`'s `name` and `email_address` follow the same rule as on `created_by`.

    - `BetaConnectorUserActor object`

      A member of the organization, by identity only: their user ID, name and
      email address.

    - `BetaConnectorAPIActor object`

      The Admin API key that acted, identified by its ID.

  - `url: string or null`

    The origin (scheme://host[:port]) of the connector's URL, never its path or query; null when the stored URL has no publishable origin.

- `next_page: string or null`

  Token to provide in as `page` in the subsequent request to retrieve the next page of data.

#### Errors

Any method can also return the general [HTTP errors](https://platform.claude.com/docs/en/api/errors?sdk=http).

Each code below is the value of `error.details.error_code` in the response body.

- `too_many_connectors` (HTTP status 400)

  The organization has more connectors than this endpoint can list or, with the `enabled` filter, more connector tool restrictions than it can filter by, and retrying will not help. The message says whether listing without `enabled` will.

#### Example

```bash
curl https://api.anthropic.com/v1/organizations/connectors \
    -H 'anthropic-version: 2026-10-21' \
    -H 'anthropic-beta: ce-connectors-2026-09-16' \
    -H "Authorization: Bearer $ANTHROPIC_API_KEY"
```

##### Response (200)

```json
{
  "data": [
    {
      "id": "id",
      "created_at": "2019-12-27T18:11:19.117Z",
      "created_by": {
        "email_address": "email_address",
        "name": "name",
        "type": "user_actor",
        "user_id": "user_id"
      },
      "directory_connector": {
        "id": "id",
        "description": "description",
        "directory_url": "directory_url",
        "name": "name",
        "type": "directory_connector",
        "url": "url"
      },
      "enabled": true,
      "installation_source": "custom",
      "managed_auth": true,
      "name": "name",
      "tool_policies": [
        {
          "max_permission": "allow",
          "tool_name": "tool_name"
        }
      ],
      "type": "connector",
      "updated_at": "2019-12-27T18:11:19.117Z",
      "updated_by": {
        "email_address": "email_address",
        "name": "name",
        "type": "user_actor",
        "user_id": "user_id"
      },
      "url": "url"
    }
  ],
  "next_page": "next_page"
}
```

### Get Connector

**GET** `/v1/organizations/connectors/{connector_id}`

Retrieve one of the organization's Connectors by ID.

A connector the organization has removed returns `404`.

**Accepted credentials:** an Admin API key with the `read:connectors` or `read:org_audit` scope, or a Compliance Access Key with the `read:compliance_org_data` scope. That scope is accepted only while the Compliance API is enabled.

Every request must include the beta header `anthropic-beta: ce-connectors-2026-09-16`. A request without it returns `404`, exactly as if the endpoint did not exist. The Connectors API is in beta and is available to Claude Enterprise organizations only. It is not available to Claude Platform (Claude Console) organizations, or to organizations with HIPAA readiness enabled.

#### Path parameters

- `connector_id: string`

  ID of the Connector (prefixed `mcpsrv_`).

#### Query parameters

- `organization_id: optional string`

  For a `read:compliance_org_data` or `read:org_audit` key created for all of a parent organization's linked organizations: a child organization of that parent to read instead of the organization the key was created in, given as the organization's UUID or its `org_`-prefixed ID. A value that is neither returns a 400; an organization that is not a child of the key's parent, or where the Connectors API is not available, returns a 404. Any other key may pass only its own organization's ID here; another organization returns a 404. A key with no organization of its own must always pass `organization_id`.

#### Headers

- `"anthropic-beta": array of AnthropicBeta`

  This endpoint is in beta: requests must send `ce-connectors-2026-09-16` in this header.

  - `string`

  - `"computer-use-2024-10-22"`

  - `"computer-use-2025-01-24"`

  - `"output-128k-2025-02-19"`

  - `"mcp-client-2025-04-04"`

  - `"mcp-client-2025-11-20"`

  - `"dev-full-thinking-2025-05-14"`

  - `"interleaved-thinking-2025-05-14"`

  - `"code-execution-2025-05-22"`

  - `"context-1m-2025-08-07"`

  - `"context-management-2025-06-27"`

  - `"model-context-window-exceeded-2025-08-26"`

  - `"fast-mode-2026-02-01"`

  - `"output-300k-2026-03-24"`

  - `"user-profiles-2026-03-24"`

  - `"user-profiles-2026-08-18"`

  - `"user-profiles-2026-09-04"`

  - `"advisor-tool-2026-03-01"`

  - `"managed-agents-2026-04-01"`

  - `"dreaming-2026-04-21"`

  - `"thinking-token-count-2026-05-13"`

  - `"server-side-fallback-2026-06-01"`

  - `"server-side-fallback-2026-07-01"`

  - `"fallback-credit-2026-06-01"`

  - `"fallback-credit-2026-07-01"`

  - `"agent-memory-2026-07-22"`

  - `"mid-conversation-tool-changes-2026-07-01"`

  - `"compact-2026-01-12"`

  - `"computer-use-2025-11-24"`

  - `"mcp-tunnels-2026-06-22"`

  - `"structured-outputs-2025-11-13"`

  - `"task-budgets-2026-03-13"`

  - `"thinking-display-updates-2026-08-18"`

  - `"mid-conversation-output-config-2026-07-01"`

  - `"thinking-binding-controls-2026-08-01"`

  - `"mid-conversation-system-clear-at-2026-08-21"`

  - `"compact-2026-09-04"`

  - `"inline-tools-2026-09-15"`

  - `"mcp-client-2026-09-15"`

  - `"ce-plugins-2026-09-01"`

  - `"spend-limit-reads-2026-09-26"`

  - `"telemetry-destinations-2026-08-11"`

  - `"webhooks-2026-10-07"`

  - `"admin-user-sign-out-2026-10-08"`

  - `"message-threads-2026-08-12"`

  - `"analytics-usage-cost-2026-08-24"`

  - `"experimental-claude-tag-2026-10-21"`

  - `"admin-ip-allowlist-2026-10-22"`

  - `"ce-claude-code-managed-settings-2026-10-06"`

  - `"ce-connectors-2026-09-16"`

  - `"ce-project-tags-2026-10-09"`

  - `"efs-2026-10-01"`

  - `"google-managed-data-controls-2026-09-01"`

  - `"mcp-client-2026-11-21"`

  - `"platform-efs-attestation-2026-11-05"`

  - `"resumption-2026-10-08"`

  - `"thinking-display-titles-2026-12-01"`

  - `"user-profiles-billing-2026-10-01"`

#### Returns

- `BetaConnector object`

  A remote MCP server the organization has added. `enabled` is false exactly when
  `tool_policies` has a `*` entry of `blocked`, and `installation_source` is
  `directory` exactly when `directory_connector` is set.

  - `type: "connector"`

    Object type. Always `connector`.

    default: connector

  - `id: string`

    Tagged ID of the connector (`mcpsrv_` prefix).

  - `created_at: string`

    RFC 3339 datetime string: when the organization added the connector.

    format: date-time

  - `created_by: BetaConnectorUserActor or BetaConnectorAPIActor or BetaConnectorSystemActor or null`

    Who added the connector: a `user_actor` for a member, an `api_actor` for an Admin API key, or a `system_actor` for an automated Anthropic process (see its `service`). null when this is not known: a connector at the URL of one of the default connectors Anthropic adds to organizations, added before 2026-07-01 UTC, when either Anthropic or a member may have added it; or, rarely, one added by an account that no longer exists. A `user_actor`'s `name` and `email_address` are null once the person has left the organization or deleted their account.

    - `BetaConnectorUserActor object`

      A member of the organization, by identity only: their user ID, name and
      email address.

      - `type: "user_actor"`

        Actor type. Always `user_actor`.

        default: user_actor

      - `email_address: string or null`

        The member's email address; null if the account was deleted.

      - `name: string or null`

        The member's full name; null if not set or the account was deleted.

      - `user_id: string`

        Tagged ID of the user (`user_` prefix).

    - `BetaConnectorAPIActor object`

      The Admin API key that acted, identified by its ID.

      - `type: "api_actor"`

        Actor type. Always `api_actor`.

        default: api_actor

      - `api_key_id: string`

        Tagged ID of the API key (`apikey_` prefix).

    - `BetaConnectorSystemActor object`

      An automated Anthropic process, acting without a member or an API key.

      - `type: "system_actor"`

        Actor type. Always `system_actor`.

        default: system_actor

      - `service: string or null`

        Which Anthropic process acted: `default-connectors`, which adds an organization's default connectors, or `connector-migration`, which turned the organization's earlier Google integrations (Gmail, Google Calendar, Google Drive) into connectors. Always set on a Connector.

  - `directory_connector: BetaDirectoryConnector or null`

    The directory listing the connector was added from; null for a custom connector.

    - `type: "directory_connector"`

      Object type. Always `directory_connector`.

      default: directory_connector

    - `id: string`

      Tagged ID of the directory listing (`mcpd_` prefix). The same for every organization; distinct from the `mcpsrv_` ID an organization's enabled connector has.

    - `description: string or null`

      The listing's one-line description; null when the listing gives none, or once delisted.

    - `directory_url: string or null`

      The listing's page in the connector directory on claude.ai; null when the listing has no page yet, or once delisted.

    - `name: string or null`

      The listing's display name as members see it; when the directory no longer lists the connector, the name it last gave it, or null.

    - `url: string or null`

      The origin (scheme://host[:port]) of the server's URL, never its path or query; null when the listing has no fixed URL (none, or one chosen at enable time), or once delisted.

  - `enabled: boolean`

    The owner's on/off switch: false exactly when `tool_policies` has a `*` entry of `blocked`.

  - `installation_source: "custom" or "directory"`

    `directory` when added from a directory listing, otherwise `custom`.

    - `"custom"`

    - `"directory"`

  - `managed_auth: boolean`

    Whether managed sign-in through the organization's identity provider is on.

  - `name: string or null`

    Display name; null when it cannot currently be read.

  - `tool_policies: array of BetaConnectorToolPolicy`

    The most the owner lets members allow for each tool. A tool without an entry is unrestricted; `*` comes first, then entries by `tool_name`, each name once.

    - `max_permission: "allow" or "ask" or "blocked"`

      The most a member may choose for the tool: `allow` (Claude calls it without asking), `ask` (the member approves each call) or `blocked` (the tool cannot be used).

      - `"allow"`

      - `"ask"`

      - `"blocked"`

    - `tool_name: string`

      The tool's name, or `*` for the connector-wide default.

  - `updated_at: string`

    RFC 3339 datetime string: when the connector's name, URL or other settings last changed. Setting a tool restriction alone does not change it.

    format: date-time

  - `updated_by: BetaConnectorUserActor or BetaConnectorAPIActor or null`

    Who last changed the connector's own settings; null until someone has, or when the last change was Anthropic's. A `user_actor`'s `name` and `email_address` follow the same rule as on `created_by`.

    - `BetaConnectorUserActor object`

      A member of the organization, by identity only: their user ID, name and
      email address.

    - `BetaConnectorAPIActor object`

      The Admin API key that acted, identified by its ID.

  - `url: string or null`

    The origin (scheme://host[:port]) of the connector's URL, never its path or query; null when the stored URL has no publishable origin.

#### Example

```bash
curl https://api.anthropic.com/v1/organizations/connectors/$CONNECTOR_ID \
    -H 'anthropic-version: 2026-10-21' \
    -H 'anthropic-beta: ce-connectors-2026-09-16' \
    -H "Authorization: Bearer $ANTHROPIC_API_KEY"
```

##### Response (200)

```json
{
  "id": "id",
  "created_at": "2019-12-27T18:11:19.117Z",
  "created_by": {
    "email_address": "email_address",
    "name": "name",
    "type": "user_actor",
    "user_id": "user_id"
  },
  "directory_connector": {
    "id": "id",
    "description": "description",
    "directory_url": "directory_url",
    "name": "name",
    "type": "directory_connector",
    "url": "url"
  },
  "enabled": true,
  "installation_source": "custom",
  "managed_auth": true,
  "name": "name",
  "tool_policies": [
    {
      "max_permission": "allow",
      "tool_name": "tool_name"
    }
  ],
  "type": "connector",
  "updated_at": "2019-12-27T18:11:19.117Z",
  "updated_by": {
    "email_address": "email_address",
    "name": "name",
    "type": "user_actor",
    "user_id": "user_id"
  },
  "url": "url"
}
```

## Beta › Organization › Connectors › RBAC Roles

### List Connector RBAC Roles

**GET** `/v1/organizations/connectors/{connector_id}/rbac_roles`

List what each of the organization's RBAC Roles grants for one Connector.

There is one entry per RBAC Role the organization has, whether or not the role grants
the connector, in the order the List RBAC Roles endpoint returns the roles. RBAC Roles
limit only members whose organization role is `managed`. Such a member may use the
connector when any RBAC Role they hold grants it, and the Connector's `enabled` switch
and `tool_policies` still apply. An organization with no RBAC Roles gets an empty
list. Read a role's `display_name` with the Get RBAC Role endpoint, which needs its
own scopes.

An entry's `permission` is `unknown` when this endpoint did not determine that role's
access, because the role holds more permissions than this endpoint reads or was no
longer found when its permissions were read. Do not read `unknown` as `blocked`. Read
the page again, and if the value persists, list that role's permissions with the List
RBAC Role Permissions endpoint, which needs one of its own scopes, such as
`read:org_audit`.

**Accepted credentials:** an Admin API key with the `read:connectors` or `read:org_audit` scope, or a Compliance Access Key with the `read:compliance_org_data` scope. That scope is accepted only while the Compliance API is enabled.

Every request must include the beta header `anthropic-beta: ce-connectors-2026-09-16`. A request without it returns `404`, exactly as if the endpoint did not exist. The Connectors API is in beta and is available to Claude Enterprise organizations only. It is not available to Claude Platform (Claude Console) organizations, or to organizations with HIPAA readiness enabled.

#### Path parameters

- `connector_id: string`

  ID of the Connector (prefixed `mcpsrv_`).

#### Query parameters

- `limit: optional number`

  Page size; default 20, max 100.

  default: 20, minimum: 1, maximum: 100

- `organization_id: optional string`

  For a `read:compliance_org_data` or `read:org_audit` key created for all of a parent organization's linked organizations: a child organization of that parent to read instead of the organization the key was created in, given as the organization's UUID or its `org_`-prefixed ID. A value that is neither returns a 400; an organization that is not a child of the key's parent, or where the Connectors API is not available, returns a 404. Any other key may pass only its own organization's ID here; another organization returns a 404. A key with no organization of its own must always pass `organization_id`.

- `page: optional string`

  Opaque cursor from a previous response's `next_page`.

#### Headers

- `"anthropic-beta": array of AnthropicBeta`

  This endpoint is in beta: requests must send `ce-connectors-2026-09-16` in this header.

  - `string`

  - `"computer-use-2024-10-22"`

  - `"computer-use-2025-01-24"`

  - `"output-128k-2025-02-19"`

  - `"mcp-client-2025-04-04"`

  - `"mcp-client-2025-11-20"`

  - `"dev-full-thinking-2025-05-14"`

  - `"interleaved-thinking-2025-05-14"`

  - `"code-execution-2025-05-22"`

  - `"context-1m-2025-08-07"`

  - `"context-management-2025-06-27"`

  - `"model-context-window-exceeded-2025-08-26"`

  - `"fast-mode-2026-02-01"`

  - `"output-300k-2026-03-24"`

  - `"user-profiles-2026-03-24"`

  - `"user-profiles-2026-08-18"`

  - `"user-profiles-2026-09-04"`

  - `"advisor-tool-2026-03-01"`

  - `"managed-agents-2026-04-01"`

  - `"dreaming-2026-04-21"`

  - `"thinking-token-count-2026-05-13"`

  - `"server-side-fallback-2026-06-01"`

  - `"server-side-fallback-2026-07-01"`

  - `"fallback-credit-2026-06-01"`

  - `"fallback-credit-2026-07-01"`

  - `"agent-memory-2026-07-22"`

  - `"mid-conversation-tool-changes-2026-07-01"`

  - `"compact-2026-01-12"`

  - `"computer-use-2025-11-24"`

  - `"mcp-tunnels-2026-06-22"`

  - `"structured-outputs-2025-11-13"`

  - `"task-budgets-2026-03-13"`

  - `"thinking-display-updates-2026-08-18"`

  - `"mid-conversation-output-config-2026-07-01"`

  - `"thinking-binding-controls-2026-08-01"`

  - `"mid-conversation-system-clear-at-2026-08-21"`

  - `"compact-2026-09-04"`

  - `"inline-tools-2026-09-15"`

  - `"mcp-client-2026-09-15"`

  - `"ce-plugins-2026-09-01"`

  - `"spend-limit-reads-2026-09-26"`

  - `"telemetry-destinations-2026-08-11"`

  - `"webhooks-2026-10-07"`

  - `"admin-user-sign-out-2026-10-08"`

  - `"message-threads-2026-08-12"`

  - `"analytics-usage-cost-2026-08-24"`

  - `"experimental-claude-tag-2026-10-21"`

  - `"admin-ip-allowlist-2026-10-22"`

  - `"ce-claude-code-managed-settings-2026-10-06"`

  - `"ce-connectors-2026-09-16"`

  - `"ce-project-tags-2026-10-09"`

  - `"efs-2026-10-01"`

  - `"google-managed-data-controls-2026-09-01"`

  - `"mcp-client-2026-11-21"`

  - `"platform-efs-attestation-2026-11-05"`

  - `"resumption-2026-10-08"`

  - `"thinking-display-titles-2026-12-01"`

  - `"user-profiles-billing-2026-10-01"`

#### Returns

- `data: array of BetaConnectorRBACRole`

  - `type: "connector_rbac_role"`

    Object type. Always `connector_rbac_role`.

    default: connector_rbac_role

  - `connector_id: string`

    Tagged ID of the connector (`mcpsrv_` prefix).

  - `granted_via: "all_connectors" or "connector" or null`

    null when `permission` is `blocked` or `unknown`; otherwise `connector` when a tool-access grant of the role is on this connector or one of its tools, and `all_connectors` when only the role's grant on all connectors grants it. It says where a grant exists, not which grant set the level.

    - `"all_connectors"`

    - `"connector"`

  - `permission: "allow" or "ask" or "blocked" or 2 more`

    `allow` (members need not approve each tool call), `ask` (members approve tool calls), `blocked` (the role does not grant the connector), `custom` (the role grants some of the connector's tools individually) or `unknown` (this endpoint did not read the role's grants, because the role holds more permissions than this endpoint reads or was no longer found when its grants were read; list them with the List RBAC Role Permissions endpoint).

    - `"allow"`

    - `"ask"`

    - `"blocked"`

    - `"custom"`

    - `"unknown"`

  - `rbac_role_id: string`

    Tagged ID of the RBAC Role (`rbac_role_` prefix), as the RBAC Roles endpoints list it.

- `next_page: string or null`

  Token to provide in as `page` in the subsequent request to retrieve the next page of data.

#### Example

```bash
curl https://api.anthropic.com/v1/organizations/connectors/$CONNECTOR_ID/rbac_roles \
    -H 'anthropic-version: 2026-10-21' \
    -H 'anthropic-beta: ce-connectors-2026-09-16' \
    -H "Authorization: Bearer $ANTHROPIC_API_KEY"
```

##### Response (200)

```json
{
  "data": [
    {
      "connector_id": "connector_id",
      "granted_via": "all_connectors",
      "permission": "allow",
      "rbac_role_id": "rbac_role_id",
      "type": "connector_rbac_role"
    }
  ],
  "next_page": "next_page"
}
```

## Beta › Organization › Connector Requests

### List Connector Requests

**GET** `/v1/organizations/connector_requests`

List the organization's Connector Requests, the most recently requested first.

A Connector Request gathers the requests that the organization's members make, in
claude.ai's connector directory, for one connector. There is one per directory connector
that a current member has asked for, identified by `directory_connector.id`, with no ID
of its own. Its `status` is `pending` while any member is waiting for a decision, and
otherwise reports the most recent decision, made through this API or by an owner in
claude.ai. When a member asks again after a decision, the same Connector Request
returns to `pending`. Only current members' requests count: when a member leaves,
their requests stop counting, and a Connector Request with no requester left is no
longer returned.

Filters combine, and apply again on every page, so a Connector Request decided while
you page through `status[]=pending` drops out of later pages, and one asked for again
while you page can appear twice or be skipped. A recent decision or block change,
made through this API or in claude.ai, may not show in reads right away.

**Accepted credentials:** an Admin API key with the `read:connectors` or `read:org_audit` scope, or a Compliance Access Key with the `read:compliance_org_data` scope. That scope is accepted only while the Compliance API is enabled.

Every request must include the beta header `anthropic-beta: ce-connectors-2026-09-16`. A request without it returns `404`, exactly as if the endpoint did not exist. The Connectors API is in beta and is available to Claude Enterprise organizations only. It is not available to Claude Platform (Claude Console) organizations, or to organizations with HIPAA readiness enabled.

#### Query parameters

- `"actor_ids[]": optional array of string`

  Only the Connector Requests these members asked for (user IDs, prefixed `user_`); at most 100.

- `"directory_connector_ids[]": optional array of string`

  Only the Connector Requests for these directory connectors (prefixed `mcpd_`); at most 100.

- `limit: optional number`

  Page size; default 20, max 100.

  default: 20, minimum: 1, maximum: 100

- `organization_id: optional string`

  For a `read:compliance_org_data` or `read:org_audit` key created for all of a parent organization's linked organizations: a child organization of that parent to read instead of the organization the key was created in, given as the organization's UUID or its `org_`-prefixed ID. A value that is neither returns a 400; an organization that is not a child of the key's parent, or where the Connectors API is not available, returns a 404. Any other key may pass only its own organization's ID here; another organization returns a 404. A key with no organization of its own must always pass `organization_id`.

- `page: optional string`

  Opaque cursor from a previous response's `next_page`.

- `"status[]": optional array of BetaConnectorRequestStatus`

  Only Connector Requests with these statuses. Omit for all.

  - `"approved"`

  - `"denied"`

  - `"pending"`

#### Headers

- `"anthropic-beta": array of AnthropicBeta`

  This endpoint is in beta: requests must send `ce-connectors-2026-09-16` in this header.

  - `string`

  - `"computer-use-2024-10-22"`

  - `"computer-use-2025-01-24"`

  - `"output-128k-2025-02-19"`

  - `"mcp-client-2025-04-04"`

  - `"mcp-client-2025-11-20"`

  - `"dev-full-thinking-2025-05-14"`

  - `"interleaved-thinking-2025-05-14"`

  - `"code-execution-2025-05-22"`

  - `"context-1m-2025-08-07"`

  - `"context-management-2025-06-27"`

  - `"model-context-window-exceeded-2025-08-26"`

  - `"fast-mode-2026-02-01"`

  - `"output-300k-2026-03-24"`

  - `"user-profiles-2026-03-24"`

  - `"user-profiles-2026-08-18"`

  - `"user-profiles-2026-09-04"`

  - `"advisor-tool-2026-03-01"`

  - `"managed-agents-2026-04-01"`

  - `"dreaming-2026-04-21"`

  - `"thinking-token-count-2026-05-13"`

  - `"server-side-fallback-2026-06-01"`

  - `"server-side-fallback-2026-07-01"`

  - `"fallback-credit-2026-06-01"`

  - `"fallback-credit-2026-07-01"`

  - `"agent-memory-2026-07-22"`

  - `"mid-conversation-tool-changes-2026-07-01"`

  - `"compact-2026-01-12"`

  - `"computer-use-2025-11-24"`

  - `"mcp-tunnels-2026-06-22"`

  - `"structured-outputs-2025-11-13"`

  - `"task-budgets-2026-03-13"`

  - `"thinking-display-updates-2026-08-18"`

  - `"mid-conversation-output-config-2026-07-01"`

  - `"thinking-binding-controls-2026-08-01"`

  - `"mid-conversation-system-clear-at-2026-08-21"`

  - `"compact-2026-09-04"`

  - `"inline-tools-2026-09-15"`

  - `"mcp-client-2026-09-15"`

  - `"ce-plugins-2026-09-01"`

  - `"spend-limit-reads-2026-09-26"`

  - `"telemetry-destinations-2026-08-11"`

  - `"webhooks-2026-10-07"`

  - `"admin-user-sign-out-2026-10-08"`

  - `"message-threads-2026-08-12"`

  - `"analytics-usage-cost-2026-08-24"`

  - `"experimental-claude-tag-2026-10-21"`

  - `"admin-ip-allowlist-2026-10-22"`

  - `"ce-claude-code-managed-settings-2026-10-06"`

  - `"ce-connectors-2026-09-16"`

  - `"ce-project-tags-2026-10-09"`

  - `"efs-2026-10-01"`

  - `"google-managed-data-controls-2026-09-01"`

  - `"mcp-client-2026-11-21"`

  - `"platform-efs-attestation-2026-11-05"`

  - `"resumption-2026-10-08"`

  - `"thinking-display-titles-2026-12-01"`

  - `"user-profiles-billing-2026-10-01"`

#### Returns

- `data: array of BetaConnectorRequest`

  - `type: "connector_request"`

    Object type. Always `connector_request`.

    default: connector_request

  - `blocked: boolean`

    Whether a Connector Request Block is set on the connector, so that members cannot ask for it.

  - `connector_id: string or null`

    ID of the organization's Connector for this listing (prefixed `mcpsrv_`), however it was added. null while the organization has none, including after it removed one.

  - `created_at: string`

    RFC 3339 datetime string: when the earliest of its current requesters asked.

    format: date-time

  - `directory_connector: BetaDirectoryConnector`

    The directory connector the members asked for.

    - `type: "directory_connector"`

      Object type. Always `directory_connector`.

      default: directory_connector

    - `id: string`

      Tagged ID of the directory listing (`mcpd_` prefix). The same for every organization; distinct from the `mcpsrv_` ID an organization's enabled connector has.

    - `description: string or null`

      The listing's one-line description; null when the listing gives none, or once delisted.

    - `directory_url: string or null`

      The listing's page in the connector directory on claude.ai; null when the listing has no page yet, or once delisted.

    - `name: string or null`

      The listing's display name as members see it; when the directory no longer lists the connector, the name it last gave it, or null.

    - `url: string or null`

      The origin (scheme://host[:port]) of the server's URL, never its path or query; null when the listing has no fixed URL (none, or one chosen at enable time), or once delisted.

  - `latest_requested_at: string`

    RFC 3339 datetime string: when a member most recently asked.

    format: date-time

  - `resolution_id: string or null`

    Identifies the decision that `status` reports (prefixed `rsln_`); the same on every requester that decision answered. null while `pending`, or when that decision was made before decisions had identifiers.

  - `resolved_at: string or null`

    RFC 3339 datetime string: when the decision that `status` reports was made; null while `pending`.

    format: date-time

  - `resolved_by: BetaConnectorRequestResolvedBy or null`

    Who made the decision that `status` reports: an `api_actor` for an Admin API key, named even after the key is deleted, or a `user_actor` for an owner in claude.ai. null while `pending`, when the deciding owner has left the organization or deleted their account, or when Anthropic enabled the connector.

    - `BetaConnectorUserActor object`

      A member of the organization, by identity only: their user ID, name and
      email address.

      - `type: "user_actor"`

        Actor type. Always `user_actor`.

        default: user_actor

      - `email_address: string or null`

        The member's email address; null if the account was deleted.

      - `name: string or null`

        The member's full name; null if not set or the account was deleted.

      - `user_id: string`

        Tagged ID of the user (`user_` prefix).

    - `BetaConnectorAPIActor object`

      The Admin API key that acted, identified by its ID.

      - `type: "api_actor"`

        Actor type. Always `api_actor`.

        default: api_actor

      - `api_key_id: string`

        Tagged ID of the API key (`apikey_` prefix).

  - `status: BetaConnectorRequestStatus`

    `pending` while any member is waiting for a decision; otherwise the most recent decision, `approved` or `denied`, whether made through this API or in claude.ai. It reports the requests, not whether the connector is enabled now.

    - `"approved"`

    - `"denied"`

    - `"pending"`

- `next_page: string or null`

  Token to provide in as `page` in the subsequent request to retrieve the next page of data.

#### Errors

Any method can also return the general [HTTP errors](https://platform.claude.com/docs/en/api/errors?sdk=http).

Each code below is the value of `error.details.error_code` in the response body.

- `too_many_connector_requests` (HTTP status 400)

  There are more connector requests than this endpoint can read in one call, and retrying will not help. The message says which filter, if any, narrows the call.

#### Example

```bash
curl https://api.anthropic.com/v1/organizations/connector_requests \
    -H 'anthropic-version: 2026-10-21' \
    -H 'anthropic-beta: ce-connectors-2026-09-16' \
    -H "Authorization: Bearer $ANTHROPIC_API_KEY"
```

##### Response (200)

```json
{
  "data": [
    {
      "blocked": true,
      "connector_id": "connector_id",
      "created_at": "2019-12-27T18:11:19.117Z",
      "directory_connector": {
        "id": "id",
        "description": "description",
        "directory_url": "directory_url",
        "name": "name",
        "type": "directory_connector",
        "url": "url"
      },
      "latest_requested_at": "2019-12-27T18:11:19.117Z",
      "resolution_id": "resolution_id",
      "resolved_at": "2019-12-27T18:11:19.117Z",
      "resolved_by": {
        "email_address": "email_address",
        "name": "name",
        "type": "user_actor",
        "user_id": "user_id"
      },
      "status": "approved",
      "type": "connector_request"
    }
  ],
  "next_page": "next_page"
}
```

### Get Connector Request

**GET** `/v1/organizations/connector_requests/{directory_connector_id}`

Retrieve the organization's Connector Request for one directory connector.

Returns `404` when no current member of the organization has asked for the connector.

**Accepted credentials:** an Admin API key with the `read:connectors` or `read:org_audit` scope, or a Compliance Access Key with the `read:compliance_org_data` scope. That scope is accepted only while the Compliance API is enabled.

Every request must include the beta header `anthropic-beta: ce-connectors-2026-09-16`. A request without it returns `404`, exactly as if the endpoint did not exist. The Connectors API is in beta and is available to Claude Enterprise organizations only. It is not available to Claude Platform (Claude Console) organizations, or to organizations with HIPAA readiness enabled.

#### Path parameters

- `directory_connector_id: string`

  ID of the connector's listing in the connector directory (prefixed `mcpd_`), the same ID as `directory_connector.id` on Connector Requests and Connector Request Blocks.

#### Query parameters

- `organization_id: optional string`

  For a `read:compliance_org_data` or `read:org_audit` key created for all of a parent organization's linked organizations: a child organization of that parent to read instead of the organization the key was created in, given as the organization's UUID or its `org_`-prefixed ID. A value that is neither returns a 400; an organization that is not a child of the key's parent, or where the Connectors API is not available, returns a 404. Any other key may pass only its own organization's ID here; another organization returns a 404. A key with no organization of its own must always pass `organization_id`.

#### Headers

- `"anthropic-beta": array of AnthropicBeta`

  This endpoint is in beta: requests must send `ce-connectors-2026-09-16` in this header.

  - `string`

  - `"computer-use-2024-10-22"`

  - `"computer-use-2025-01-24"`

  - `"output-128k-2025-02-19"`

  - `"mcp-client-2025-04-04"`

  - `"mcp-client-2025-11-20"`

  - `"dev-full-thinking-2025-05-14"`

  - `"interleaved-thinking-2025-05-14"`

  - `"code-execution-2025-05-22"`

  - `"context-1m-2025-08-07"`

  - `"context-management-2025-06-27"`

  - `"model-context-window-exceeded-2025-08-26"`

  - `"fast-mode-2026-02-01"`

  - `"output-300k-2026-03-24"`

  - `"user-profiles-2026-03-24"`

  - `"user-profiles-2026-08-18"`

  - `"user-profiles-2026-09-04"`

  - `"advisor-tool-2026-03-01"`

  - `"managed-agents-2026-04-01"`

  - `"dreaming-2026-04-21"`

  - `"thinking-token-count-2026-05-13"`

  - `"server-side-fallback-2026-06-01"`

  - `"server-side-fallback-2026-07-01"`

  - `"fallback-credit-2026-06-01"`

  - `"fallback-credit-2026-07-01"`

  - `"agent-memory-2026-07-22"`

  - `"mid-conversation-tool-changes-2026-07-01"`

  - `"compact-2026-01-12"`

  - `"computer-use-2025-11-24"`

  - `"mcp-tunnels-2026-06-22"`

  - `"structured-outputs-2025-11-13"`

  - `"task-budgets-2026-03-13"`

  - `"thinking-display-updates-2026-08-18"`

  - `"mid-conversation-output-config-2026-07-01"`

  - `"thinking-binding-controls-2026-08-01"`

  - `"mid-conversation-system-clear-at-2026-08-21"`

  - `"compact-2026-09-04"`

  - `"inline-tools-2026-09-15"`

  - `"mcp-client-2026-09-15"`

  - `"ce-plugins-2026-09-01"`

  - `"spend-limit-reads-2026-09-26"`

  - `"telemetry-destinations-2026-08-11"`

  - `"webhooks-2026-10-07"`

  - `"admin-user-sign-out-2026-10-08"`

  - `"message-threads-2026-08-12"`

  - `"analytics-usage-cost-2026-08-24"`

  - `"experimental-claude-tag-2026-10-21"`

  - `"admin-ip-allowlist-2026-10-22"`

  - `"ce-claude-code-managed-settings-2026-10-06"`

  - `"ce-connectors-2026-09-16"`

  - `"ce-project-tags-2026-10-09"`

  - `"efs-2026-10-01"`

  - `"google-managed-data-controls-2026-09-01"`

  - `"mcp-client-2026-11-21"`

  - `"platform-efs-attestation-2026-11-05"`

  - `"resumption-2026-10-08"`

  - `"thinking-display-titles-2026-12-01"`

  - `"user-profiles-billing-2026-10-01"`

#### Returns

- `BetaConnectorRequest object`

  The requests the organization's current members made for one directory connector,
  gathered into one object. It has no ID of its own and is addressed by
  `directory_connector.id`.

  - `type: "connector_request"`

    Object type. Always `connector_request`.

    default: connector_request

  - `blocked: boolean`

    Whether a Connector Request Block is set on the connector, so that members cannot ask for it.

  - `connector_id: string or null`

    ID of the organization's Connector for this listing (prefixed `mcpsrv_`), however it was added. null while the organization has none, including after it removed one.

  - `created_at: string`

    RFC 3339 datetime string: when the earliest of its current requesters asked.

    format: date-time

  - `directory_connector: BetaDirectoryConnector`

    The directory connector the members asked for.

    - `type: "directory_connector"`

      Object type. Always `directory_connector`.

      default: directory_connector

    - `id: string`

      Tagged ID of the directory listing (`mcpd_` prefix). The same for every organization; distinct from the `mcpsrv_` ID an organization's enabled connector has.

    - `description: string or null`

      The listing's one-line description; null when the listing gives none, or once delisted.

    - `directory_url: string or null`

      The listing's page in the connector directory on claude.ai; null when the listing has no page yet, or once delisted.

    - `name: string or null`

      The listing's display name as members see it; when the directory no longer lists the connector, the name it last gave it, or null.

    - `url: string or null`

      The origin (scheme://host[:port]) of the server's URL, never its path or query; null when the listing has no fixed URL (none, or one chosen at enable time), or once delisted.

  - `latest_requested_at: string`

    RFC 3339 datetime string: when a member most recently asked.

    format: date-time

  - `resolution_id: string or null`

    Identifies the decision that `status` reports (prefixed `rsln_`); the same on every requester that decision answered. null while `pending`, or when that decision was made before decisions had identifiers.

  - `resolved_at: string or null`

    RFC 3339 datetime string: when the decision that `status` reports was made; null while `pending`.

    format: date-time

  - `resolved_by: BetaConnectorRequestResolvedBy or null`

    Who made the decision that `status` reports: an `api_actor` for an Admin API key, named even after the key is deleted, or a `user_actor` for an owner in claude.ai. null while `pending`, when the deciding owner has left the organization or deleted their account, or when Anthropic enabled the connector.

    - `BetaConnectorUserActor object`

      A member of the organization, by identity only: their user ID, name and
      email address.

      - `type: "user_actor"`

        Actor type. Always `user_actor`.

        default: user_actor

      - `email_address: string or null`

        The member's email address; null if the account was deleted.

      - `name: string or null`

        The member's full name; null if not set or the account was deleted.

      - `user_id: string`

        Tagged ID of the user (`user_` prefix).

    - `BetaConnectorAPIActor object`

      The Admin API key that acted, identified by its ID.

      - `type: "api_actor"`

        Actor type. Always `api_actor`.

        default: api_actor

      - `api_key_id: string`

        Tagged ID of the API key (`apikey_` prefix).

  - `status: BetaConnectorRequestStatus`

    `pending` while any member is waiting for a decision; otherwise the most recent decision, `approved` or `denied`, whether made through this API or in claude.ai. It reports the requests, not whether the connector is enabled now.

    - `"approved"`

    - `"denied"`

    - `"pending"`

#### Errors

Any method can also return the general [HTTP errors](https://platform.claude.com/docs/en/api/errors?sdk=http).

Each code below is the value of `error.details.error_code` in the response body.

- `too_many_connector_requests` (HTTP status 400)

  There are more connector requests than this endpoint can read in one call, and retrying will not help. The message says which filter, if any, narrows the call.

#### Example

```bash
curl https://api.anthropic.com/v1/organizations/connector_requests/$DIRECTORY_CONNECTOR_ID \
    -H 'anthropic-version: 2026-10-21' \
    -H 'anthropic-beta: ce-connectors-2026-09-16' \
    -H "Authorization: Bearer $ANTHROPIC_API_KEY"
```

##### Response (200)

```json
{
  "blocked": true,
  "connector_id": "connector_id",
  "created_at": "2019-12-27T18:11:19.117Z",
  "directory_connector": {
    "id": "id",
    "description": "description",
    "directory_url": "directory_url",
    "name": "name",
    "type": "directory_connector",
    "url": "url"
  },
  "latest_requested_at": "2019-12-27T18:11:19.117Z",
  "resolution_id": "resolution_id",
  "resolved_at": "2019-12-27T18:11:19.117Z",
  "resolved_by": {
    "email_address": "email_address",
    "name": "name",
    "type": "user_actor",
    "user_id": "user_id"
  },
  "status": "approved",
  "type": "connector_request"
}
```

### Approve Connector Request

**POST** `/v1/organizations/connector_requests/{directory_connector_id}/approve`

Approve the organization's Connector Request for one directory connector: enable the
connector for the organization and approve every member waiting on it.

The connector is enabled exactly as when an owner enables it in claude.ai with no
options: under the listing's name and URL, without managed sign-in, and with no RBAC
Role assignment, so members whose role grants all connectors can use it at once. Every
waiting member is approved, with this key as `resolved_by` and one new `resolution_id`,
any Connector Request Block on the connector is removed, and the returned Connector
Request's `connector_id` is the enabled Connector's ID. If the organization already has
a Connector for the listing, nothing is created and the members are approved against it.

The call is accepted while the Connector Request is `pending` or `approved`. While it is
`approved` and the organization still has the Connector, the call enables nothing and
only removes any block. While it is `denied`, the call returns a `400` with error code
`connector_request_denied`, because enabling a connector with nobody waiting would
leave the status `denied`. Enable the connector in claude.ai's settings instead, or
remove any Connector Request Block and approve after a member asks again.

Some connectors cannot be enabled through this API while the organization has no
Connector for the listing, and return a `400`: one that needs input at enable time that
only claude.ai's settings can take (`connector_requires_setup`, whose `details.setup`
says which input), one the organization enabled earlier and has since removed
(`connector_previously_removed`), any connector while the organization must accept
legal terms each time it enables one (`legal_attestation_required`), and one that
cannot be enabled in claude.ai either (`connector_unavailable`). In the first three
cases an owner can enable the connector in claude.ai, which approves this request; in
the last, deny the request so that the members waiting on it are answered. Approvals
that enable a connector are also rate limited for each organization, beyond the Admin
API's request limits, and a `429` means nothing changed.

Approving is done in steps that each take effect on their own. A `503` means the call
may have stopped part of the way: a Connector it enabled stays enabled, members it
approved stay approved, and repeating the call finishes it. A `503` with error code
`block_not_removed` means that everything but removing the block was done. Repeat the
call, or delete the Connector Request Block, to finish.

**Accepted credentials:** an Admin API key with the `write:connector_requests` scope.

Every request must include the beta header `anthropic-beta: ce-connectors-2026-09-16`. A request without it returns `404`, exactly as if the endpoint did not exist. The Connectors API is in beta and is available to Claude Enterprise organizations only. It is not available to Claude Platform (Claude Console) organizations, or to organizations with HIPAA readiness enabled.

#### Path parameters

- `directory_connector_id: string`

  ID of the connector's listing in the connector directory (prefixed `mcpd_`), the same ID as `directory_connector.id` on Connector Requests and Connector Request Blocks.

#### Headers

- `"anthropic-beta": array of AnthropicBeta`

  This endpoint is in beta: requests must send `ce-connectors-2026-09-16` in this header.

  - `string`

  - `"computer-use-2024-10-22"`

  - `"computer-use-2025-01-24"`

  - `"output-128k-2025-02-19"`

  - `"mcp-client-2025-04-04"`

  - `"mcp-client-2025-11-20"`

  - `"dev-full-thinking-2025-05-14"`

  - `"interleaved-thinking-2025-05-14"`

  - `"code-execution-2025-05-22"`

  - `"context-1m-2025-08-07"`

  - `"context-management-2025-06-27"`

  - `"model-context-window-exceeded-2025-08-26"`

  - `"fast-mode-2026-02-01"`

  - `"output-300k-2026-03-24"`

  - `"user-profiles-2026-03-24"`

  - `"user-profiles-2026-08-18"`

  - `"user-profiles-2026-09-04"`

  - `"advisor-tool-2026-03-01"`

  - `"managed-agents-2026-04-01"`

  - `"dreaming-2026-04-21"`

  - `"thinking-token-count-2026-05-13"`

  - `"server-side-fallback-2026-06-01"`

  - `"server-side-fallback-2026-07-01"`

  - `"fallback-credit-2026-06-01"`

  - `"fallback-credit-2026-07-01"`

  - `"agent-memory-2026-07-22"`

  - `"mid-conversation-tool-changes-2026-07-01"`

  - `"compact-2026-01-12"`

  - `"computer-use-2025-11-24"`

  - `"mcp-tunnels-2026-06-22"`

  - `"structured-outputs-2025-11-13"`

  - `"task-budgets-2026-03-13"`

  - `"thinking-display-updates-2026-08-18"`

  - `"mid-conversation-output-config-2026-07-01"`

  - `"thinking-binding-controls-2026-08-01"`

  - `"mid-conversation-system-clear-at-2026-08-21"`

  - `"compact-2026-09-04"`

  - `"inline-tools-2026-09-15"`

  - `"mcp-client-2026-09-15"`

  - `"ce-plugins-2026-09-01"`

  - `"spend-limit-reads-2026-09-26"`

  - `"telemetry-destinations-2026-08-11"`

  - `"webhooks-2026-10-07"`

  - `"admin-user-sign-out-2026-10-08"`

  - `"message-threads-2026-08-12"`

  - `"analytics-usage-cost-2026-08-24"`

  - `"experimental-claude-tag-2026-10-21"`

  - `"admin-ip-allowlist-2026-10-22"`

  - `"ce-claude-code-managed-settings-2026-10-06"`

  - `"ce-connectors-2026-09-16"`

  - `"ce-project-tags-2026-10-09"`

  - `"efs-2026-10-01"`

  - `"google-managed-data-controls-2026-09-01"`

  - `"mcp-client-2026-11-21"`

  - `"platform-efs-attestation-2026-11-05"`

  - `"resumption-2026-10-08"`

  - `"thinking-display-titles-2026-12-01"`

  - `"user-profiles-billing-2026-10-01"`

#### Returns

- `BetaConnectorRequest object`

  The requests the organization's current members made for one directory connector,
  gathered into one object. It has no ID of its own and is addressed by
  `directory_connector.id`.

  - `type: "connector_request"`

    Object type. Always `connector_request`.

    default: connector_request

  - `blocked: boolean`

    Whether a Connector Request Block is set on the connector, so that members cannot ask for it.

  - `connector_id: string or null`

    ID of the organization's Connector for this listing (prefixed `mcpsrv_`), however it was added. null while the organization has none, including after it removed one.

  - `created_at: string`

    RFC 3339 datetime string: when the earliest of its current requesters asked.

    format: date-time

  - `directory_connector: BetaDirectoryConnector`

    The directory connector the members asked for.

    - `type: "directory_connector"`

      Object type. Always `directory_connector`.

      default: directory_connector

    - `id: string`

      Tagged ID of the directory listing (`mcpd_` prefix). The same for every organization; distinct from the `mcpsrv_` ID an organization's enabled connector has.

    - `description: string or null`

      The listing's one-line description; null when the listing gives none, or once delisted.

    - `directory_url: string or null`

      The listing's page in the connector directory on claude.ai; null when the listing has no page yet, or once delisted.

    - `name: string or null`

      The listing's display name as members see it; when the directory no longer lists the connector, the name it last gave it, or null.

    - `url: string or null`

      The origin (scheme://host[:port]) of the server's URL, never its path or query; null when the listing has no fixed URL (none, or one chosen at enable time), or once delisted.

  - `latest_requested_at: string`

    RFC 3339 datetime string: when a member most recently asked.

    format: date-time

  - `resolution_id: string or null`

    Identifies the decision that `status` reports (prefixed `rsln_`); the same on every requester that decision answered. null while `pending`, or when that decision was made before decisions had identifiers.

  - `resolved_at: string or null`

    RFC 3339 datetime string: when the decision that `status` reports was made; null while `pending`.

    format: date-time

  - `resolved_by: BetaConnectorRequestResolvedBy or null`

    Who made the decision that `status` reports: an `api_actor` for an Admin API key, named even after the key is deleted, or a `user_actor` for an owner in claude.ai. null while `pending`, when the deciding owner has left the organization or deleted their account, or when Anthropic enabled the connector.

    - `BetaConnectorUserActor object`

      A member of the organization, by identity only: their user ID, name and
      email address.

      - `type: "user_actor"`

        Actor type. Always `user_actor`.

        default: user_actor

      - `email_address: string or null`

        The member's email address; null if the account was deleted.

      - `name: string or null`

        The member's full name; null if not set or the account was deleted.

      - `user_id: string`

        Tagged ID of the user (`user_` prefix).

    - `BetaConnectorAPIActor object`

      The Admin API key that acted, identified by its ID.

      - `type: "api_actor"`

        Actor type. Always `api_actor`.

        default: api_actor

      - `api_key_id: string`

        Tagged ID of the API key (`apikey_` prefix).

  - `status: BetaConnectorRequestStatus`

    `pending` while any member is waiting for a decision; otherwise the most recent decision, `approved` or `denied`, whether made through this API or in claude.ai. It reports the requests, not whether the connector is enabled now.

    - `"approved"`

    - `"denied"`

    - `"pending"`

#### Errors

Any method can also return the general [HTTP errors](https://platform.claude.com/docs/en/api/errors?sdk=http).

Each code below is the value of `error.details.error_code` in the response body.

- `cmek_key_disabled` (HTTP status 400)

  The workspace's customer-managed encryption key is disabled or revoked. Re-enable the key, then retry.

- `connector_previously_removed` (HTTP status 400)

  The organization enabled this connector earlier and has since removed it, and only an owner in claude.ai can enable it again, which approves the Connector Request.

- `connector_request_denied` (HTTP status 400)

  The Connector Request was denied and no member is waiting on it, so it cannot be approved. Enable the connector in claude.ai's settings, or remove any Connector Request Block and approve after a member asks again.

- `connector_requires_setup` (HTTP status 400)

  Enabling the connector needs input that only claude.ai's settings can take, so it cannot be enabled through this API. An owner who enables it in claude.ai approves the Connector Request.

- `connector_unavailable` (HTTP status 400)

  The connector cannot be enabled for the organization, through this API or in claude.ai: for example, the connector directory no longer lists it or does not offer it to the organization. Deny the Connector Request so that the members waiting on it are answered.

- `legal_attestation_required` (HTTP status 400)

  The organization must accept legal terms each time it enables a connector, which only a signed-in owner can do, so the connector cannot be enabled through this API. An owner who enables it in claude.ai approves the Connector Request.

- `too_many_connector_requests` (HTTP status 400)

  There are more connector requests than this endpoint can read in one call, and retrying will not help. The message says which filter, if any, narrows the call.

- `sandbox_egress_restricted` (HTTP status 403)

  The request came from a Claude sandbox with restricted network access, which is not allowed to make this request. Send it from outside the sandbox, or from a sandbox with unrestricted network access.

- `block_not_removed` (HTTP status 503)

  The connector was enabled and the Connector Request approved, but its Connector Request Block could not be removed. Repeat the request, or delete the block, to finish.

#### Example

```bash
curl https://api.anthropic.com/v1/organizations/connector_requests/$DIRECTORY_CONNECTOR_ID/approve \
    -X POST \
    -H 'Content-Length: 0' \
    -H 'anthropic-version: 2026-10-21' \
    -H 'anthropic-beta: ce-connectors-2026-09-16' \
    -H "Authorization: Bearer $ANTHROPIC_API_KEY"
```

##### Response (200)

```json
{
  "blocked": true,
  "connector_id": "connector_id",
  "created_at": "2019-12-27T18:11:19.117Z",
  "directory_connector": {
    "id": "id",
    "description": "description",
    "directory_url": "directory_url",
    "name": "name",
    "type": "directory_connector",
    "url": "url"
  },
  "latest_requested_at": "2019-12-27T18:11:19.117Z",
  "resolution_id": "resolution_id",
  "resolved_at": "2019-12-27T18:11:19.117Z",
  "resolved_by": {
    "email_address": "email_address",
    "name": "name",
    "type": "user_actor",
    "user_id": "user_id"
  },
  "status": "approved",
  "type": "connector_request"
}
```

### Deny Connector Request

**POST** `/v1/organizations/connector_requests/{directory_connector_id}/deny`

Deny the organization's Connector Request for one directory connector: every member
waiting on it is denied, and with `block` the connector is also blocked, so that
members can no longer ask for it.

The denial uses this key as `resolved_by` and one new `resolution_id`. Members are not
emailed, and claude.ai shows them the outcome. The call is also accepted as a retry
while the Connector Request is `denied`, and then sets the block if `block` is true
and no block is set yet. While the Connector Request is `approved`, the call returns a `400`
with error code `connector_request_approved`. Set a Connector Request Block instead if
members should not be able to ask for the connector again.

Denying is done in steps that each take effect on their own. A `503` means the call may
have stopped part of the way: members it denied stay denied, and repeating the call
finishes it. A `503` with error code `block_not_recorded` means that the members were
denied but the block was not recorded. Repeat the call to finish.

**Accepted credentials:** an Admin API key with the `write:connector_requests` scope.

Every request must include the beta header `anthropic-beta: ce-connectors-2026-09-16`. A request without it returns `404`, exactly as if the endpoint did not exist. The Connectors API is in beta and is available to Claude Enterprise organizations only. It is not available to Claude Platform (Claude Console) organizations, or to organizations with HIPAA readiness enabled.

#### Path parameters

- `directory_connector_id: string`

  ID of the connector's listing in the connector directory (prefixed `mcpd_`), the same ID as `directory_connector.id` on Connector Requests and Connector Request Blocks.

#### Headers

- `"anthropic-beta": array of AnthropicBeta`

  This endpoint is in beta: requests must send `ce-connectors-2026-09-16` in this header.

  - `string`

  - `"computer-use-2024-10-22"`

  - `"computer-use-2025-01-24"`

  - `"output-128k-2025-02-19"`

  - `"mcp-client-2025-04-04"`

  - `"mcp-client-2025-11-20"`

  - `"dev-full-thinking-2025-05-14"`

  - `"interleaved-thinking-2025-05-14"`

  - `"code-execution-2025-05-22"`

  - `"context-1m-2025-08-07"`

  - `"context-management-2025-06-27"`

  - `"model-context-window-exceeded-2025-08-26"`

  - `"fast-mode-2026-02-01"`

  - `"output-300k-2026-03-24"`

  - `"user-profiles-2026-03-24"`

  - `"user-profiles-2026-08-18"`

  - `"user-profiles-2026-09-04"`

  - `"advisor-tool-2026-03-01"`

  - `"managed-agents-2026-04-01"`

  - `"dreaming-2026-04-21"`

  - `"thinking-token-count-2026-05-13"`

  - `"server-side-fallback-2026-06-01"`

  - `"server-side-fallback-2026-07-01"`

  - `"fallback-credit-2026-06-01"`

  - `"fallback-credit-2026-07-01"`

  - `"agent-memory-2026-07-22"`

  - `"mid-conversation-tool-changes-2026-07-01"`

  - `"compact-2026-01-12"`

  - `"computer-use-2025-11-24"`

  - `"mcp-tunnels-2026-06-22"`

  - `"structured-outputs-2025-11-13"`

  - `"task-budgets-2026-03-13"`

  - `"thinking-display-updates-2026-08-18"`

  - `"mid-conversation-output-config-2026-07-01"`

  - `"thinking-binding-controls-2026-08-01"`

  - `"mid-conversation-system-clear-at-2026-08-21"`

  - `"compact-2026-09-04"`

  - `"inline-tools-2026-09-15"`

  - `"mcp-client-2026-09-15"`

  - `"ce-plugins-2026-09-01"`

  - `"spend-limit-reads-2026-09-26"`

  - `"telemetry-destinations-2026-08-11"`

  - `"webhooks-2026-10-07"`

  - `"admin-user-sign-out-2026-10-08"`

  - `"message-threads-2026-08-12"`

  - `"analytics-usage-cost-2026-08-24"`

  - `"experimental-claude-tag-2026-10-21"`

  - `"admin-ip-allowlist-2026-10-22"`

  - `"ce-claude-code-managed-settings-2026-10-06"`

  - `"ce-connectors-2026-09-16"`

  - `"ce-project-tags-2026-10-09"`

  - `"efs-2026-10-01"`

  - `"google-managed-data-controls-2026-09-01"`

  - `"mcp-client-2026-11-21"`

  - `"platform-efs-attestation-2026-11-05"`

  - `"resumption-2026-10-08"`

  - `"thinking-display-titles-2026-12-01"`

  - `"user-profiles-billing-2026-10-01"`

#### Body parameters

- `block: optional boolean`

  Also set a Connector Request Block on the connector, so that members can no longer ask for it. Defaults to `false`.

#### Returns

- `BetaConnectorRequest object`

  The requests the organization's current members made for one directory connector,
  gathered into one object. It has no ID of its own and is addressed by
  `directory_connector.id`.

  - `type: "connector_request"`

    Object type. Always `connector_request`.

    default: connector_request

  - `blocked: boolean`

    Whether a Connector Request Block is set on the connector, so that members cannot ask for it.

  - `connector_id: string or null`

    ID of the organization's Connector for this listing (prefixed `mcpsrv_`), however it was added. null while the organization has none, including after it removed one.

  - `created_at: string`

    RFC 3339 datetime string: when the earliest of its current requesters asked.

    format: date-time

  - `directory_connector: BetaDirectoryConnector`

    The directory connector the members asked for.

    - `type: "directory_connector"`

      Object type. Always `directory_connector`.

      default: directory_connector

    - `id: string`

      Tagged ID of the directory listing (`mcpd_` prefix). The same for every organization; distinct from the `mcpsrv_` ID an organization's enabled connector has.

    - `description: string or null`

      The listing's one-line description; null when the listing gives none, or once delisted.

    - `directory_url: string or null`

      The listing's page in the connector directory on claude.ai; null when the listing has no page yet, or once delisted.

    - `name: string or null`

      The listing's display name as members see it; when the directory no longer lists the connector, the name it last gave it, or null.

    - `url: string or null`

      The origin (scheme://host[:port]) of the server's URL, never its path or query; null when the listing has no fixed URL (none, or one chosen at enable time), or once delisted.

  - `latest_requested_at: string`

    RFC 3339 datetime string: when a member most recently asked.

    format: date-time

  - `resolution_id: string or null`

    Identifies the decision that `status` reports (prefixed `rsln_`); the same on every requester that decision answered. null while `pending`, or when that decision was made before decisions had identifiers.

  - `resolved_at: string or null`

    RFC 3339 datetime string: when the decision that `status` reports was made; null while `pending`.

    format: date-time

  - `resolved_by: BetaConnectorRequestResolvedBy or null`

    Who made the decision that `status` reports: an `api_actor` for an Admin API key, named even after the key is deleted, or a `user_actor` for an owner in claude.ai. null while `pending`, when the deciding owner has left the organization or deleted their account, or when Anthropic enabled the connector.

    - `BetaConnectorUserActor object`

      A member of the organization, by identity only: their user ID, name and
      email address.

      - `type: "user_actor"`

        Actor type. Always `user_actor`.

        default: user_actor

      - `email_address: string or null`

        The member's email address; null if the account was deleted.

      - `name: string or null`

        The member's full name; null if not set or the account was deleted.

      - `user_id: string`

        Tagged ID of the user (`user_` prefix).

    - `BetaConnectorAPIActor object`

      The Admin API key that acted, identified by its ID.

      - `type: "api_actor"`

        Actor type. Always `api_actor`.

        default: api_actor

      - `api_key_id: string`

        Tagged ID of the API key (`apikey_` prefix).

  - `status: BetaConnectorRequestStatus`

    `pending` while any member is waiting for a decision; otherwise the most recent decision, `approved` or `denied`, whether made through this API or in claude.ai. It reports the requests, not whether the connector is enabled now.

    - `"approved"`

    - `"denied"`

    - `"pending"`

#### Errors

Any method can also return the general [HTTP errors](https://platform.claude.com/docs/en/api/errors?sdk=http).

Each code below is the value of `error.details.error_code` in the response body.

- `connector_request_approved` (HTTP status 400)

  The Connector Request is already approved and no member is waiting on it, so it cannot be denied. Set a Connector Request Block if members should not be able to ask for the connector again.

- `too_many_connector_requests` (HTTP status 400)

  There are more connector requests than this endpoint can read in one call, and retrying will not help. The message says which filter, if any, narrows the call.

- `sandbox_egress_restricted` (HTTP status 403)

  The request came from a Claude sandbox with restricted network access, which is not allowed to make this request. Send it from outside the sandbox, or from a sandbox with unrestricted network access.

- `block_not_recorded` (HTTP status 503)

  The members waiting on the connector were denied, but the Connector Request Block could not be recorded. Repeat the request to finish.

#### Example

```bash
curl https://api.anthropic.com/v1/organizations/connector_requests/$DIRECTORY_CONNECTOR_ID/deny \
    -X POST \
    -H 'anthropic-version: 2026-10-21' \
    -H 'anthropic-beta: ce-connectors-2026-09-16' \
    -H "Authorization: Bearer $ANTHROPIC_API_KEY"
```

##### Response (200)

```json
{
  "blocked": true,
  "connector_id": "connector_id",
  "created_at": "2019-12-27T18:11:19.117Z",
  "directory_connector": {
    "id": "id",
    "description": "description",
    "directory_url": "directory_url",
    "name": "name",
    "type": "directory_connector",
    "url": "url"
  },
  "latest_requested_at": "2019-12-27T18:11:19.117Z",
  "resolution_id": "resolution_id",
  "resolved_at": "2019-12-27T18:11:19.117Z",
  "resolved_by": {
    "email_address": "email_address",
    "name": "name",
    "type": "user_actor",
    "user_id": "user_id"
  },
  "status": "approved",
  "type": "connector_request"
}
```

## Beta › Organization › Connector Requests › Requesters

### List Connector Request Requesters

**GET** `/v1/organizations/connector_requests/{directory_connector_id}/requesters`

List the members who asked for one directory connector, one entry per request, newest
first.

A member who asked again after a decision has one entry per request, and only current
members' requests are listed. The entries that one decision answered share its
`resolution_id`, so filter by `resolution_ids[]` to list the members one decision
answered. Returns `404` when no current member of the organization has asked for the
connector.

**Accepted credentials:** an Admin API key with the `read:connectors` or `read:org_audit` scope, or a Compliance Access Key with the `read:compliance_org_data` scope. That scope is accepted only while the Compliance API is enabled.

Every request must include the beta header `anthropic-beta: ce-connectors-2026-09-16`. A request without it returns `404`, exactly as if the endpoint did not exist. The Connectors API is in beta and is available to Claude Enterprise organizations only. It is not available to Claude Platform (Claude Console) organizations, or to organizations with HIPAA readiness enabled.

#### Path parameters

- `directory_connector_id: string`

  ID of the connector's listing in the connector directory (prefixed `mcpd_`), the same ID as `directory_connector.id` on Connector Requests and Connector Request Blocks.

#### Query parameters

- `"actor_ids[]": optional array of string`

  Only these members' requests (user IDs, prefixed `user_`); at most 100.

- `limit: optional number`

  Page size; default 20, max 100.

  default: 20, minimum: 1, maximum: 100

- `organization_id: optional string`

  For a `read:compliance_org_data` or `read:org_audit` key created for all of a parent organization's linked organizations: a child organization of that parent to read instead of the organization the key was created in, given as the organization's UUID or its `org_`-prefixed ID. A value that is neither returns a 400; an organization that is not a child of the key's parent, or where the Connectors API is not available, returns a 404. Any other key may pass only its own organization's ID here; another organization returns a 404. A key with no organization of its own must always pass `organization_id`.

- `page: optional string`

  Opaque cursor from a previous response's `next_page`.

- `"resolution_ids[]": optional array of string`

  Only the requests these decisions answered (`resolution_id` values, prefixed `rsln_`); at most 100.

- `"status[]": optional array of BetaConnectorRequestStatus`

  Only requests with these statuses. Omit for all.

  - `"approved"`

  - `"denied"`

  - `"pending"`

#### Headers

- `"anthropic-beta": array of AnthropicBeta`

  This endpoint is in beta: requests must send `ce-connectors-2026-09-16` in this header.

  - `string`

  - `"computer-use-2024-10-22"`

  - `"computer-use-2025-01-24"`

  - `"output-128k-2025-02-19"`

  - `"mcp-client-2025-04-04"`

  - `"mcp-client-2025-11-20"`

  - `"dev-full-thinking-2025-05-14"`

  - `"interleaved-thinking-2025-05-14"`

  - `"code-execution-2025-05-22"`

  - `"context-1m-2025-08-07"`

  - `"context-management-2025-06-27"`

  - `"model-context-window-exceeded-2025-08-26"`

  - `"fast-mode-2026-02-01"`

  - `"output-300k-2026-03-24"`

  - `"user-profiles-2026-03-24"`

  - `"user-profiles-2026-08-18"`

  - `"user-profiles-2026-09-04"`

  - `"advisor-tool-2026-03-01"`

  - `"managed-agents-2026-04-01"`

  - `"dreaming-2026-04-21"`

  - `"thinking-token-count-2026-05-13"`

  - `"server-side-fallback-2026-06-01"`

  - `"server-side-fallback-2026-07-01"`

  - `"fallback-credit-2026-06-01"`

  - `"fallback-credit-2026-07-01"`

  - `"agent-memory-2026-07-22"`

  - `"mid-conversation-tool-changes-2026-07-01"`

  - `"compact-2026-01-12"`

  - `"computer-use-2025-11-24"`

  - `"mcp-tunnels-2026-06-22"`

  - `"structured-outputs-2025-11-13"`

  - `"task-budgets-2026-03-13"`

  - `"thinking-display-updates-2026-08-18"`

  - `"mid-conversation-output-config-2026-07-01"`

  - `"thinking-binding-controls-2026-08-01"`

  - `"mid-conversation-system-clear-at-2026-08-21"`

  - `"compact-2026-09-04"`

  - `"inline-tools-2026-09-15"`

  - `"mcp-client-2026-09-15"`

  - `"ce-plugins-2026-09-01"`

  - `"spend-limit-reads-2026-09-26"`

  - `"telemetry-destinations-2026-08-11"`

  - `"webhooks-2026-10-07"`

  - `"admin-user-sign-out-2026-10-08"`

  - `"message-threads-2026-08-12"`

  - `"analytics-usage-cost-2026-08-24"`

  - `"experimental-claude-tag-2026-10-21"`

  - `"admin-ip-allowlist-2026-10-22"`

  - `"ce-claude-code-managed-settings-2026-10-06"`

  - `"ce-connectors-2026-09-16"`

  - `"ce-project-tags-2026-10-09"`

  - `"efs-2026-10-01"`

  - `"google-managed-data-controls-2026-09-01"`

  - `"mcp-client-2026-11-21"`

  - `"platform-efs-attestation-2026-11-05"`

  - `"resumption-2026-10-08"`

  - `"thinking-display-titles-2026-12-01"`

  - `"user-profiles-billing-2026-10-01"`

#### Returns

- `data: array of BetaConnectorRequestRequester`

  - `type: "connector_request_requester"`

    Object type. Always `connector_request_requester`.

    default: connector_request_requester

  - `actor: BetaConnectorUserActor or BetaConnectorAPIActor`

    The member who asked, as a `user_actor`.

    - `BetaConnectorUserActor object`

      A member of the organization, by identity only: their user ID, name and
      email address.

      - `type: "user_actor"`

        Actor type. Always `user_actor`.

        default: user_actor

      - `email_address: string or null`

        The member's email address; null if the account was deleted.

      - `name: string or null`

        The member's full name; null if not set or the account was deleted.

      - `user_id: string`

        Tagged ID of the user (`user_` prefix).

    - `BetaConnectorAPIActor object`

      The Admin API key that acted, identified by its ID.

      - `type: "api_actor"`

        Actor type. Always `api_actor`.

        default: api_actor

      - `api_key_id: string`

        Tagged ID of the API key (`apikey_` prefix).

  - `created_at: string`

    RFC 3339 datetime string: when the member asked.

    format: date-time

  - `directory_connector_id: string`

    The Connector Request this entry belongs to: the directory connector's ID (prefixed `mcpd_`).

  - `resolution_id: string or null`

    Identifies the decision that answered this request (prefixed `rsln_`), as on a Connector Request's `resolution_id`, and null in the same cases.

  - `resolved_at: string or null`

    RFC 3339 datetime string: when this request was decided; null while `pending`.

    format: date-time

  - `resolved_by: BetaConnectorRequestResolvedBy or null`

    Who decided this request, as on a Connector Request's `resolved_by`, and null in the same cases.

    - `BetaConnectorUserActor object`

      A member of the organization, by identity only: their user ID, name and
      email address.

    - `BetaConnectorAPIActor object`

      The Admin API key that acted, identified by its ID.

  - `status: BetaConnectorRequestStatus`

    `pending` until this request is decided, then `approved` or `denied`.

    - `"approved"`

    - `"denied"`

    - `"pending"`

- `next_page: string or null`

  Token to provide in as `page` in the subsequent request to retrieve the next page of data.

#### Errors

Any method can also return the general [HTTP errors](https://platform.claude.com/docs/en/api/errors?sdk=http).

Each code below is the value of `error.details.error_code` in the response body.

- `too_many_connector_requests` (HTTP status 400)

  There are more connector requests than this endpoint can read in one call, and retrying will not help. The message says which filter, if any, narrows the call.

#### Example

```bash
curl https://api.anthropic.com/v1/organizations/connector_requests/$DIRECTORY_CONNECTOR_ID/requesters \
    -H 'anthropic-version: 2026-10-21' \
    -H 'anthropic-beta: ce-connectors-2026-09-16' \
    -H "Authorization: Bearer $ANTHROPIC_API_KEY"
```

##### Response (200)

```json
{
  "data": [
    {
      "actor": {
        "email_address": "email_address",
        "name": "name",
        "type": "user_actor",
        "user_id": "user_id"
      },
      "created_at": "2019-12-27T18:11:19.117Z",
      "directory_connector_id": "directory_connector_id",
      "resolution_id": "resolution_id",
      "resolved_at": "2019-12-27T18:11:19.117Z",
      "resolved_by": {
        "email_address": "email_address",
        "name": "name",
        "type": "user_actor",
        "user_id": "user_id"
      },
      "status": "approved",
      "type": "connector_request_requester"
    }
  ],
  "next_page": "next_page"
}
```

## Beta › Organization › Connector Request Blocks

### List Connector Request Blocks

**GET** `/v1/organizations/connector_request_blocks`

List the organization's Connector Request Blocks, the most recently set first.

A Connector Request Block stops the organization's members from asking for one directory
connector in claude.ai. It is identified by `directory_connector.id` and has no ID of
its own. A block is set with the Set Connector Request Block endpoint, by denying a
Connector Request with `block`, or by an owner who declines the connector with a block
in claude.ai, and it does not expire. It is removed with the Delete Connector Request
Block endpoint, by approving the connector's Connector Request, or when an owner enables
the connector in claude.ai. A block can exist for a connector that nobody asked for,
and is independent of a Connector Request's `status`.

**Accepted credentials:** an Admin API key with the `read:connectors` or `read:org_audit` scope, or a Compliance Access Key with the `read:compliance_org_data` scope. That scope is accepted only while the Compliance API is enabled.

Every request must include the beta header `anthropic-beta: ce-connectors-2026-09-16`. A request without it returns `404`, exactly as if the endpoint did not exist. The Connectors API is in beta and is available to Claude Enterprise organizations only. It is not available to Claude Platform (Claude Console) organizations, or to organizations with HIPAA readiness enabled.

#### Query parameters

- `limit: optional number`

  Page size; default 20, max 1000.

  default: 20, minimum: 1, maximum: 1000

- `organization_id: optional string`

  For a `read:compliance_org_data` or `read:org_audit` key created for all of a parent organization's linked organizations: a child organization of that parent to read instead of the organization the key was created in, given as the organization's UUID or its `org_`-prefixed ID. A value that is neither returns a 400; an organization that is not a child of the key's parent, or where the Connectors API is not available, returns a 404. Any other key may pass only its own organization's ID here; another organization returns a 404. A key with no organization of its own must always pass `organization_id`.

- `page: optional string`

  Opaque cursor from a previous response's `next_page`.

#### Headers

- `"anthropic-beta": array of AnthropicBeta`

  This endpoint is in beta: requests must send `ce-connectors-2026-09-16` in this header.

  - `string`

  - `"computer-use-2024-10-22"`

  - `"computer-use-2025-01-24"`

  - `"output-128k-2025-02-19"`

  - `"mcp-client-2025-04-04"`

  - `"mcp-client-2025-11-20"`

  - `"dev-full-thinking-2025-05-14"`

  - `"interleaved-thinking-2025-05-14"`

  - `"code-execution-2025-05-22"`

  - `"context-1m-2025-08-07"`

  - `"context-management-2025-06-27"`

  - `"model-context-window-exceeded-2025-08-26"`

  - `"fast-mode-2026-02-01"`

  - `"output-300k-2026-03-24"`

  - `"user-profiles-2026-03-24"`

  - `"user-profiles-2026-08-18"`

  - `"user-profiles-2026-09-04"`

  - `"advisor-tool-2026-03-01"`

  - `"managed-agents-2026-04-01"`

  - `"dreaming-2026-04-21"`

  - `"thinking-token-count-2026-05-13"`

  - `"server-side-fallback-2026-06-01"`

  - `"server-side-fallback-2026-07-01"`

  - `"fallback-credit-2026-06-01"`

  - `"fallback-credit-2026-07-01"`

  - `"agent-memory-2026-07-22"`

  - `"mid-conversation-tool-changes-2026-07-01"`

  - `"compact-2026-01-12"`

  - `"computer-use-2025-11-24"`

  - `"mcp-tunnels-2026-06-22"`

  - `"structured-outputs-2025-11-13"`

  - `"task-budgets-2026-03-13"`

  - `"thinking-display-updates-2026-08-18"`

  - `"mid-conversation-output-config-2026-07-01"`

  - `"thinking-binding-controls-2026-08-01"`

  - `"mid-conversation-system-clear-at-2026-08-21"`

  - `"compact-2026-09-04"`

  - `"inline-tools-2026-09-15"`

  - `"mcp-client-2026-09-15"`

  - `"ce-plugins-2026-09-01"`

  - `"spend-limit-reads-2026-09-26"`

  - `"telemetry-destinations-2026-08-11"`

  - `"webhooks-2026-10-07"`

  - `"admin-user-sign-out-2026-10-08"`

  - `"message-threads-2026-08-12"`

  - `"analytics-usage-cost-2026-08-24"`

  - `"experimental-claude-tag-2026-10-21"`

  - `"admin-ip-allowlist-2026-10-22"`

  - `"ce-claude-code-managed-settings-2026-10-06"`

  - `"ce-connectors-2026-09-16"`

  - `"ce-project-tags-2026-10-09"`

  - `"efs-2026-10-01"`

  - `"google-managed-data-controls-2026-09-01"`

  - `"mcp-client-2026-11-21"`

  - `"platform-efs-attestation-2026-11-05"`

  - `"resumption-2026-10-08"`

  - `"thinking-display-titles-2026-12-01"`

  - `"user-profiles-billing-2026-10-01"`

#### Returns

- `data: array of BetaConnectorRequestBlock`

  - `type: "connector_request_block"`

    Object type. Always `connector_request_block`.

    default: connector_request_block

  - `created_at: string`

    RFC 3339 datetime string: when the block was last set. Setting a block through this API when one is already present does not change it, and an owner who declines the connector with a block again in claude.ai moves it.

    format: date-time

  - `directory_connector: BetaDirectoryConnector`

    The blocked directory connector. When the connector directory does not show the listing to the organization, only `id` is set.

    - `type: "directory_connector"`

      Object type. Always `directory_connector`.

      default: directory_connector

    - `id: string`

      Tagged ID of the directory listing (`mcpd_` prefix). The same for every organization; distinct from the `mcpsrv_` ID an organization's enabled connector has.

    - `description: string or null`

      The listing's one-line description; null when the listing gives none, or once delisted.

    - `directory_url: string or null`

      The listing's page in the connector directory on claude.ai; null when the listing has no page yet, or once delisted.

    - `name: string or null`

      The listing's display name as members see it; when the directory no longer lists the connector, the name it last gave it, or null.

    - `url: string or null`

      The origin (scheme://host[:port]) of the server's URL, never its path or query; null when the listing has no fixed URL (none, or one chosen at enable time), or once delisted.

- `next_page: string or null`

  Token to provide in as `page` in the subsequent request to retrieve the next page of data.

#### Example

```bash
curl https://api.anthropic.com/v1/organizations/connector_request_blocks \
    -H 'anthropic-version: 2026-10-21' \
    -H 'anthropic-beta: ce-connectors-2026-09-16' \
    -H "Authorization: Bearer $ANTHROPIC_API_KEY"
```

##### Response (200)

```json
{
  "data": [
    {
      "created_at": "2019-12-27T18:11:19.117Z",
      "directory_connector": {
        "id": "id",
        "description": "description",
        "directory_url": "directory_url",
        "name": "name",
        "type": "directory_connector",
        "url": "url"
      },
      "type": "connector_request_block"
    }
  ],
  "next_page": "next_page"
}
```

### Get Connector Request Block

**GET** `/v1/organizations/connector_request_blocks/{directory_connector_id}`

Retrieve the organization's Connector Request Block for one directory connector.

Returns `404` when the connector is not blocked.

**Accepted credentials:** an Admin API key with the `read:connectors` or `read:org_audit` scope, or a Compliance Access Key with the `read:compliance_org_data` scope. That scope is accepted only while the Compliance API is enabled.

Every request must include the beta header `anthropic-beta: ce-connectors-2026-09-16`. A request without it returns `404`, exactly as if the endpoint did not exist. The Connectors API is in beta and is available to Claude Enterprise organizations only. It is not available to Claude Platform (Claude Console) organizations, or to organizations with HIPAA readiness enabled.

#### Path parameters

- `directory_connector_id: string`

  ID of the connector's listing in the connector directory (prefixed `mcpd_`), the same ID as `directory_connector.id` on Connector Requests and Connector Request Blocks.

#### Query parameters

- `organization_id: optional string`

  For a `read:compliance_org_data` or `read:org_audit` key created for all of a parent organization's linked organizations: a child organization of that parent to read instead of the organization the key was created in, given as the organization's UUID or its `org_`-prefixed ID. A value that is neither returns a 400; an organization that is not a child of the key's parent, or where the Connectors API is not available, returns a 404. Any other key may pass only its own organization's ID here; another organization returns a 404. A key with no organization of its own must always pass `organization_id`.

#### Headers

- `"anthropic-beta": array of AnthropicBeta`

  This endpoint is in beta: requests must send `ce-connectors-2026-09-16` in this header.

  - `string`

  - `"computer-use-2024-10-22"`

  - `"computer-use-2025-01-24"`

  - `"output-128k-2025-02-19"`

  - `"mcp-client-2025-04-04"`

  - `"mcp-client-2025-11-20"`

  - `"dev-full-thinking-2025-05-14"`

  - `"interleaved-thinking-2025-05-14"`

  - `"code-execution-2025-05-22"`

  - `"context-1m-2025-08-07"`

  - `"context-management-2025-06-27"`

  - `"model-context-window-exceeded-2025-08-26"`

  - `"fast-mode-2026-02-01"`

  - `"output-300k-2026-03-24"`

  - `"user-profiles-2026-03-24"`

  - `"user-profiles-2026-08-18"`

  - `"user-profiles-2026-09-04"`

  - `"advisor-tool-2026-03-01"`

  - `"managed-agents-2026-04-01"`

  - `"dreaming-2026-04-21"`

  - `"thinking-token-count-2026-05-13"`

  - `"server-side-fallback-2026-06-01"`

  - `"server-side-fallback-2026-07-01"`

  - `"fallback-credit-2026-06-01"`

  - `"fallback-credit-2026-07-01"`

  - `"agent-memory-2026-07-22"`

  - `"mid-conversation-tool-changes-2026-07-01"`

  - `"compact-2026-01-12"`

  - `"computer-use-2025-11-24"`

  - `"mcp-tunnels-2026-06-22"`

  - `"structured-outputs-2025-11-13"`

  - `"task-budgets-2026-03-13"`

  - `"thinking-display-updates-2026-08-18"`

  - `"mid-conversation-output-config-2026-07-01"`

  - `"thinking-binding-controls-2026-08-01"`

  - `"mid-conversation-system-clear-at-2026-08-21"`

  - `"compact-2026-09-04"`

  - `"inline-tools-2026-09-15"`

  - `"mcp-client-2026-09-15"`

  - `"ce-plugins-2026-09-01"`

  - `"spend-limit-reads-2026-09-26"`

  - `"telemetry-destinations-2026-08-11"`

  - `"webhooks-2026-10-07"`

  - `"admin-user-sign-out-2026-10-08"`

  - `"message-threads-2026-08-12"`

  - `"analytics-usage-cost-2026-08-24"`

  - `"experimental-claude-tag-2026-10-21"`

  - `"admin-ip-allowlist-2026-10-22"`

  - `"ce-claude-code-managed-settings-2026-10-06"`

  - `"ce-connectors-2026-09-16"`

  - `"ce-project-tags-2026-10-09"`

  - `"efs-2026-10-01"`

  - `"google-managed-data-controls-2026-09-01"`

  - `"mcp-client-2026-11-21"`

  - `"platform-efs-attestation-2026-11-05"`

  - `"resumption-2026-10-08"`

  - `"thinking-display-titles-2026-12-01"`

  - `"user-profiles-billing-2026-10-01"`

#### Returns

- `BetaConnectorRequestBlock object`

  Stops the organization's members from asking for one directory connector. It has
  no ID of its own and is addressed by `directory_connector.id`.

  - `type: "connector_request_block"`

    Object type. Always `connector_request_block`.

    default: connector_request_block

  - `created_at: string`

    RFC 3339 datetime string: when the block was last set. Setting a block through this API when one is already present does not change it, and an owner who declines the connector with a block again in claude.ai moves it.

    format: date-time

  - `directory_connector: BetaDirectoryConnector`

    The blocked directory connector. When the connector directory does not show the listing to the organization, only `id` is set.

    - `type: "directory_connector"`

      Object type. Always `directory_connector`.

      default: directory_connector

    - `id: string`

      Tagged ID of the directory listing (`mcpd_` prefix). The same for every organization; distinct from the `mcpsrv_` ID an organization's enabled connector has.

    - `description: string or null`

      The listing's one-line description; null when the listing gives none, or once delisted.

    - `directory_url: string or null`

      The listing's page in the connector directory on claude.ai; null when the listing has no page yet, or once delisted.

    - `name: string or null`

      The listing's display name as members see it; when the directory no longer lists the connector, the name it last gave it, or null.

    - `url: string or null`

      The origin (scheme://host[:port]) of the server's URL, never its path or query; null when the listing has no fixed URL (none, or one chosen at enable time), or once delisted.

#### Example

```bash
curl https://api.anthropic.com/v1/organizations/connector_request_blocks/$DIRECTORY_CONNECTOR_ID \
    -H 'anthropic-version: 2026-10-21' \
    -H 'anthropic-beta: ce-connectors-2026-09-16' \
    -H "Authorization: Bearer $ANTHROPIC_API_KEY"
```

##### Response (200)

```json
{
  "created_at": "2019-12-27T18:11:19.117Z",
  "directory_connector": {
    "id": "id",
    "description": "description",
    "directory_url": "directory_url",
    "name": "name",
    "type": "directory_connector",
    "url": "url"
  },
  "type": "connector_request_block"
}
```

### Set Connector Request Block

**POST** `/v1/organizations/connector_request_blocks/{directory_connector_id}`

Block one directory connector for the organization, whether or not any member asked
for it.

Members can no longer ask for the connector, and every member waiting on it is denied,
as the Deny Connector Request endpoint does. The block is set whatever the Connector
Request's `status`. A block that is already present is left as it is and returned. Only
a connector that the connector directory lists and shows to the organization can be
blocked with this endpoint, and any other returns `404`. To block one that it no longer
shows, deny its Connector Request with `block`. A block on a connector that the
organization has enabled takes effect once the connector is removed.

Setting a block is done in steps that each take effect on their own. A `503` means the
call may have stopped part of the way: members it denied stay denied, no block was
recorded, and repeating the call finishes it. A `503` with error code
`block_not_recorded` means that every waiting member was denied but the block was not
recorded. Repeat the call to finish. If the directory has stopped showing the
connector meanwhile, the repeat returns `404`, and denying its Connector Request with
`block` sets the block instead.

**Accepted credentials:** an Admin API key with the `write:connector_requests` scope.

Every request must include the beta header `anthropic-beta: ce-connectors-2026-09-16`. A request without it returns `404`, exactly as if the endpoint did not exist. The Connectors API is in beta and is available to Claude Enterprise organizations only. It is not available to Claude Platform (Claude Console) organizations, or to organizations with HIPAA readiness enabled.

#### Path parameters

- `directory_connector_id: string`

  ID of the connector's listing in the connector directory (prefixed `mcpd_`), the same ID as `directory_connector.id` on Connector Requests and Connector Request Blocks.

#### Headers

- `"anthropic-beta": array of AnthropicBeta`

  This endpoint is in beta: requests must send `ce-connectors-2026-09-16` in this header.

  - `string`

  - `"computer-use-2024-10-22"`

  - `"computer-use-2025-01-24"`

  - `"output-128k-2025-02-19"`

  - `"mcp-client-2025-04-04"`

  - `"mcp-client-2025-11-20"`

  - `"dev-full-thinking-2025-05-14"`

  - `"interleaved-thinking-2025-05-14"`

  - `"code-execution-2025-05-22"`

  - `"context-1m-2025-08-07"`

  - `"context-management-2025-06-27"`

  - `"model-context-window-exceeded-2025-08-26"`

  - `"fast-mode-2026-02-01"`

  - `"output-300k-2026-03-24"`

  - `"user-profiles-2026-03-24"`

  - `"user-profiles-2026-08-18"`

  - `"user-profiles-2026-09-04"`

  - `"advisor-tool-2026-03-01"`

  - `"managed-agents-2026-04-01"`

  - `"dreaming-2026-04-21"`

  - `"thinking-token-count-2026-05-13"`

  - `"server-side-fallback-2026-06-01"`

  - `"server-side-fallback-2026-07-01"`

  - `"fallback-credit-2026-06-01"`

  - `"fallback-credit-2026-07-01"`

  - `"agent-memory-2026-07-22"`

  - `"mid-conversation-tool-changes-2026-07-01"`

  - `"compact-2026-01-12"`

  - `"computer-use-2025-11-24"`

  - `"mcp-tunnels-2026-06-22"`

  - `"structured-outputs-2025-11-13"`

  - `"task-budgets-2026-03-13"`

  - `"thinking-display-updates-2026-08-18"`

  - `"mid-conversation-output-config-2026-07-01"`

  - `"thinking-binding-controls-2026-08-01"`

  - `"mid-conversation-system-clear-at-2026-08-21"`

  - `"compact-2026-09-04"`

  - `"inline-tools-2026-09-15"`

  - `"mcp-client-2026-09-15"`

  - `"ce-plugins-2026-09-01"`

  - `"spend-limit-reads-2026-09-26"`

  - `"telemetry-destinations-2026-08-11"`

  - `"webhooks-2026-10-07"`

  - `"admin-user-sign-out-2026-10-08"`

  - `"message-threads-2026-08-12"`

  - `"analytics-usage-cost-2026-08-24"`

  - `"experimental-claude-tag-2026-10-21"`

  - `"admin-ip-allowlist-2026-10-22"`

  - `"ce-claude-code-managed-settings-2026-10-06"`

  - `"ce-connectors-2026-09-16"`

  - `"ce-project-tags-2026-10-09"`

  - `"efs-2026-10-01"`

  - `"google-managed-data-controls-2026-09-01"`

  - `"mcp-client-2026-11-21"`

  - `"platform-efs-attestation-2026-11-05"`

  - `"resumption-2026-10-08"`

  - `"thinking-display-titles-2026-12-01"`

  - `"user-profiles-billing-2026-10-01"`

#### Returns

- `BetaConnectorRequestBlock object`

  Stops the organization's members from asking for one directory connector. It has
  no ID of its own and is addressed by `directory_connector.id`.

  - `type: "connector_request_block"`

    Object type. Always `connector_request_block`.

    default: connector_request_block

  - `created_at: string`

    RFC 3339 datetime string: when the block was last set. Setting a block through this API when one is already present does not change it, and an owner who declines the connector with a block again in claude.ai moves it.

    format: date-time

  - `directory_connector: BetaDirectoryConnector`

    The blocked directory connector. When the connector directory does not show the listing to the organization, only `id` is set.

    - `type: "directory_connector"`

      Object type. Always `directory_connector`.

      default: directory_connector

    - `id: string`

      Tagged ID of the directory listing (`mcpd_` prefix). The same for every organization; distinct from the `mcpsrv_` ID an organization's enabled connector has.

    - `description: string or null`

      The listing's one-line description; null when the listing gives none, or once delisted.

    - `directory_url: string or null`

      The listing's page in the connector directory on claude.ai; null when the listing has no page yet, or once delisted.

    - `name: string or null`

      The listing's display name as members see it; when the directory no longer lists the connector, the name it last gave it, or null.

    - `url: string or null`

      The origin (scheme://host[:port]) of the server's URL, never its path or query; null when the listing has no fixed URL (none, or one chosen at enable time), or once delisted.

#### Errors

Any method can also return the general [HTTP errors](https://platform.claude.com/docs/en/api/errors?sdk=http).

Each code below is the value of `error.details.error_code` in the response body.

- `sandbox_egress_restricted` (HTTP status 403)

  The request came from a Claude sandbox with restricted network access, which is not allowed to make this request. Send it from outside the sandbox, or from a sandbox with unrestricted network access.

- `block_not_recorded` (HTTP status 503)

  The members waiting on the connector were denied, but the Connector Request Block could not be recorded. Repeat the request to finish.

#### Example

```bash
curl https://api.anthropic.com/v1/organizations/connector_request_blocks/$DIRECTORY_CONNECTOR_ID \
    -X POST \
    -H 'Content-Length: 0' \
    -H 'anthropic-version: 2026-10-21' \
    -H 'anthropic-beta: ce-connectors-2026-09-16' \
    -H "Authorization: Bearer $ANTHROPIC_API_KEY"
```

##### Response (200)

```json
{
  "created_at": "2019-12-27T18:11:19.117Z",
  "directory_connector": {
    "id": "id",
    "description": "description",
    "directory_url": "directory_url",
    "name": "name",
    "type": "directory_connector",
    "url": "url"
  },
  "type": "connector_request_block"
}
```

### Delete Connector Request Block

**DELETE** `/v1/organizations/connector_request_blocks/{directory_connector_id}`

Remove the organization's Connector Request Block for one directory connector, so that
members can ask for the connector again.

Nothing else changes: members waiting on the connector keep waiting, and the connector
is not enabled. Returns `404` when the connector is not blocked, including when its
block was already removed.

**Accepted credentials:** an Admin API key with the `write:connector_requests` scope.

Every request must include the beta header `anthropic-beta: ce-connectors-2026-09-16`. A request without it returns `404`, exactly as if the endpoint did not exist. The Connectors API is in beta and is available to Claude Enterprise organizations only. It is not available to Claude Platform (Claude Console) organizations, or to organizations with HIPAA readiness enabled.

#### Path parameters

- `directory_connector_id: string`

  ID of the connector's listing in the connector directory (prefixed `mcpd_`), the same ID as `directory_connector.id` on Connector Requests and Connector Request Blocks.

#### Headers

- `"anthropic-beta": array of AnthropicBeta`

  This endpoint is in beta: requests must send `ce-connectors-2026-09-16` in this header.

  - `string`

  - `"computer-use-2024-10-22"`

  - `"computer-use-2025-01-24"`

  - `"output-128k-2025-02-19"`

  - `"mcp-client-2025-04-04"`

  - `"mcp-client-2025-11-20"`

  - `"dev-full-thinking-2025-05-14"`

  - `"interleaved-thinking-2025-05-14"`

  - `"code-execution-2025-05-22"`

  - `"context-1m-2025-08-07"`

  - `"context-management-2025-06-27"`

  - `"model-context-window-exceeded-2025-08-26"`

  - `"fast-mode-2026-02-01"`

  - `"output-300k-2026-03-24"`

  - `"user-profiles-2026-03-24"`

  - `"user-profiles-2026-08-18"`

  - `"user-profiles-2026-09-04"`

  - `"advisor-tool-2026-03-01"`

  - `"managed-agents-2026-04-01"`

  - `"dreaming-2026-04-21"`

  - `"thinking-token-count-2026-05-13"`

  - `"server-side-fallback-2026-06-01"`

  - `"server-side-fallback-2026-07-01"`

  - `"fallback-credit-2026-06-01"`

  - `"fallback-credit-2026-07-01"`

  - `"agent-memory-2026-07-22"`

  - `"mid-conversation-tool-changes-2026-07-01"`

  - `"compact-2026-01-12"`

  - `"computer-use-2025-11-24"`

  - `"mcp-tunnels-2026-06-22"`

  - `"structured-outputs-2025-11-13"`

  - `"task-budgets-2026-03-13"`

  - `"thinking-display-updates-2026-08-18"`

  - `"mid-conversation-output-config-2026-07-01"`

  - `"thinking-binding-controls-2026-08-01"`

  - `"mid-conversation-system-clear-at-2026-08-21"`

  - `"compact-2026-09-04"`

  - `"inline-tools-2026-09-15"`

  - `"mcp-client-2026-09-15"`

  - `"ce-plugins-2026-09-01"`

  - `"spend-limit-reads-2026-09-26"`

  - `"telemetry-destinations-2026-08-11"`

  - `"webhooks-2026-10-07"`

  - `"admin-user-sign-out-2026-10-08"`

  - `"message-threads-2026-08-12"`

  - `"analytics-usage-cost-2026-08-24"`

  - `"experimental-claude-tag-2026-10-21"`

  - `"admin-ip-allowlist-2026-10-22"`

  - `"ce-claude-code-managed-settings-2026-10-06"`

  - `"ce-connectors-2026-09-16"`

  - `"ce-project-tags-2026-10-09"`

  - `"efs-2026-10-01"`

  - `"google-managed-data-controls-2026-09-01"`

  - `"mcp-client-2026-11-21"`

  - `"platform-efs-attestation-2026-11-05"`

  - `"resumption-2026-10-08"`

  - `"thinking-display-titles-2026-12-01"`

  - `"user-profiles-billing-2026-10-01"`

#### Returns

- `BetaDeletedConnectorRequestBlock object`

  - `type: "connector_request_block_deleted"`

    Object type. Always `connector_request_block_deleted`.

    default: connector_request_block_deleted

  - `directory_connector_id: string`

    The directory connector whose block was removed (prefixed `mcpd_`).

#### Errors

Any method can also return the general [HTTP errors](https://platform.claude.com/docs/en/api/errors?sdk=http).

Each code below is the value of `error.details.error_code` in the response body.

- `sandbox_egress_restricted` (HTTP status 403)

  The request came from a Claude sandbox with restricted network access, which is not allowed to make this request. Send it from outside the sandbox, or from a sandbox with unrestricted network access.

#### Example

```bash
curl https://api.anthropic.com/v1/organizations/connector_request_blocks/$DIRECTORY_CONNECTOR_ID \
    -X DELETE \
    -H 'anthropic-version: 2026-10-21' \
    -H 'anthropic-beta: ce-connectors-2026-09-16' \
    -H "Authorization: Bearer $ANTHROPIC_API_KEY"
```

##### Response (200)

```json
{
  "directory_connector_id": "directory_connector_id",
  "type": "connector_request_block_deleted"
}
```

## Beta › Organization › Telemetry Destinations

### Create a Telemetry Destination

**POST** `/v1/organizations/telemetry_destinations`

Register an OpenTelemetry destination for the organization.

The destination starts in state `enabled`. An organization can have at most 10 destinations, including disabled ones.

See the [OpenTelemetry export guide](https://platform.claude.com/docs/en/manage-claude/opentelemetry/api?sdk=http#add-a-destination) to learn more about adding a destination.

#### Headers

- `"anthropic-version": optional string`

  The version of the Claude API you want to use.

  Read more about versioning and our version history [here](https://platform.claude.com/docs/en/api/versioning?sdk=http).

- `"anthropic-beta": optional array of AnthropicBeta`

  Optional header to specify the beta version(s) you want to use.

  - `string`

  - `"computer-use-2024-10-22"`

  - `"computer-use-2025-01-24"`

  - `"output-128k-2025-02-19"`

  - `"mcp-client-2025-04-04"`

  - `"mcp-client-2025-11-20"`

  - `"dev-full-thinking-2025-05-14"`

  - `"interleaved-thinking-2025-05-14"`

  - `"code-execution-2025-05-22"`

  - `"context-1m-2025-08-07"`

  - `"context-management-2025-06-27"`

  - `"model-context-window-exceeded-2025-08-26"`

  - `"fast-mode-2026-02-01"`

  - `"output-300k-2026-03-24"`

  - `"user-profiles-2026-03-24"`

  - `"user-profiles-2026-08-18"`

  - `"user-profiles-2026-09-04"`

  - `"advisor-tool-2026-03-01"`

  - `"managed-agents-2026-04-01"`

  - `"dreaming-2026-04-21"`

  - `"thinking-token-count-2026-05-13"`

  - `"server-side-fallback-2026-06-01"`

  - `"server-side-fallback-2026-07-01"`

  - `"fallback-credit-2026-06-01"`

  - `"fallback-credit-2026-07-01"`

  - `"agent-memory-2026-07-22"`

  - `"mid-conversation-tool-changes-2026-07-01"`

  - `"compact-2026-01-12"`

  - `"computer-use-2025-11-24"`

  - `"mcp-tunnels-2026-06-22"`

  - `"structured-outputs-2025-11-13"`

  - `"task-budgets-2026-03-13"`

  - `"thinking-display-updates-2026-08-18"`

  - `"mid-conversation-output-config-2026-07-01"`

  - `"thinking-binding-controls-2026-08-01"`

  - `"mid-conversation-system-clear-at-2026-08-21"`

  - `"compact-2026-09-04"`

  - `"inline-tools-2026-09-15"`

  - `"mcp-client-2026-09-15"`

  - `"ce-plugins-2026-09-01"`

  - `"spend-limit-reads-2026-09-26"`

  - `"telemetry-destinations-2026-08-11"`

  - `"webhooks-2026-10-07"`

  - `"admin-user-sign-out-2026-10-08"`

  - `"message-threads-2026-08-12"`

  - `"analytics-usage-cost-2026-08-24"`

  - `"experimental-claude-tag-2026-10-21"`

  - `"admin-ip-allowlist-2026-10-22"`

  - `"ce-claude-code-managed-settings-2026-10-06"`

  - `"ce-connectors-2026-09-16"`

  - `"ce-project-tags-2026-10-09"`

  - `"efs-2026-10-01"`

  - `"google-managed-data-controls-2026-09-01"`

  - `"mcp-client-2026-11-21"`

  - `"platform-efs-attestation-2026-11-05"`

  - `"resumption-2026-10-08"`

  - `"thinking-display-titles-2026-12-01"`

  - `"user-profiles-billing-2026-10-01"`

#### Body parameters

- `endpoint_url: string`

  The base URL of your collector's OTLP/HTTP endpoint, for example `https://gateway.example.com`.

  The URL must use `https` and a hostname, not an IP address. The port, if given, must be 443. The URL must not contain a query string, a fragment, or a username and password. At most 2,048 characters.

  A path prefix, such as `/otlp`, is allowed. Don't include the per-signal path (`/v1/traces`), because the API appends it on delivery. If your collector takes traces on another path, also set `traces.endpoint_url`.

  minLength: 1, maxLength: 2048

- `workspaces: BetaTelemetryDestinationWorkspacesParams`

  Which of the organization's workspaces the destination covers.

  - `BetaTelemetryDestinationWorkspacesAllParams object`

    Cover every workspace of the organization. Doesn't take `workspace_ids`.

    An update that sets `all` empties the destination's workspace list.

    - `type: "all"`

  - `BetaTelemetryDestinationWorkspacesIncludeParams object`

    Cover only the workspaces on the list.

    - `type: "include"`

    - `workspace_ids: optional array of string`

      The IDs of the workspaces on the destination's list (`wrkspc_...`). At most 100 per request.

      On create, these workspaces become the destination's list. If you leave `workspace_ids` out, the list starts empty. If the API refuses one of the IDs, it doesn't create the destination.

      On update, `workspace_ids` replaces the whole list. A workspace that stays on the list keeps its entry and its `created_at`. An empty array empties the list. If you leave `workspace_ids` out and the type stays the same, the list doesn't change. If you leave it out and the type changes, the new list starts empty. After a change to `include` without `workspace_ids`, the destination doesn't cover any workspace until one is added. After a change to `exclude` without `workspace_ids`, it covers every workspace.

      An ID sent more than once is added once. An archived workspace can't be added to a list. An update can keep an archived workspace that is already on the list.

  - `BetaTelemetryDestinationWorkspacesExcludeParams object`

    Cover every workspace of the organization except the workspaces on the list.

    - `type: "exclude"`

    - `workspace_ids: optional array of string`

      The IDs of the workspaces on the destination's list (`wrkspc_...`). At most 100 per request.

      On create, these workspaces become the destination's list. If you leave `workspace_ids` out, the list starts empty. If the API refuses one of the IDs, it doesn't create the destination.

      On update, `workspace_ids` replaces the whole list. A workspace that stays on the list keeps its entry and its `created_at`. An empty array empties the list. If you leave `workspace_ids` out and the type stays the same, the list doesn't change. If you leave it out and the type changes, the new list starts empty. After a change to `include` without `workspace_ids`, the destination doesn't cover any workspace until one is added. After a change to `exclude` without `workspace_ids`, it covers every workspace.

      An ID sent more than once is added once. An archived workspace can't be added to a list. An update can keep an archived workspace that is already on the list.

- `display_name: optional string or null`

  Human-readable name for the destination. Optional. 1 to 255 characters.

- `headers: optional map[string]`

  Request headers that the API sends with every delivery, typically your collector's authentication header (for example `authorization`).

  The API never returns the values. Reads show only `header_names`.

  At most 20 headers. Names are at most 128 characters. Two names can't differ only in case. Values are printable ASCII, at most 4,096 characters, and can't begin or end with a space. Names and values together are at most 16,384 bytes.

  Reserved names are rejected, for example `host`, `cookie`, `user-agent`, and names that start with `content-`, `proxy-`, `x-forwarded-`, or `anthropic-`. For this check, `_` in a name counts as `-`.

- `traces: optional BetaTelemetryDestinationTracesParams or null`

  The settings for the traces that the destination receives. If you leave it out, every setting takes its default.

  - `content_mode: optional BetaTelemetryDestinationContentMode or null`

    What the exported spans contain. Defaults to `metadata_only` on create.

    On update, `null` sets `metadata_only`.

    - `"metadata_only"`

      The spans contain identifiers, timing, status, token counts, and similar metadata. They don't contain prompt text, completion text, or tool inputs and outputs.

    - `"content"`

      The spans contain the same metadata as `metadata_only`, plus message and tool content.

      An organization with a data-handling restriction, such as under HIPAA, can't choose this mode. The API exports only metadata for such an organization, even to a destination that already has `content`.

  - `enabled: optional boolean`

    Whether the destination receives traces. Defaults to true on create. It cannot be null.

  - `endpoint_url: optional string or null`

    The full URL of your collector's traces endpoint, for a collector that takes traces on a path other than `/v1/traces`. The API posts traces to it exactly as given and appends nothing.

    The same rules as for the destination's `endpoint_url` apply, except that any path is allowed. It must have the same scheme, host, and port as the destination's `endpoint_url`. At most 2,048 characters.

    On create, `null` is the same as leaving it out. On update, `null` removes it. The API then posts traces to the destination's `endpoint_url` with `/v1/traces` appended. A change of this URL alone keeps the registered headers.

    maxLength: 2048

  - `max_content_bytes: optional number or null`

    The most bytes of content that one exported span can contain, from 1 up to the API's maximum. `null` sets no bound, so only the API's maximum applies.

    On create, leaving it out is the same as `null`. The error for a value above the maximum states the maximum.

    format: int32

#### Returns

- `BetaTelemetryDestination object`

  An OpenTelemetry destination: an OTLP/HTTP endpoint, the request headers sent with every delivery to it, what the exported spans contain, and which workspaces it covers. A destination belongs to an organization. A workspace's spans go to every enabled destination that covers it.

  - `type: "telemetry_destination"`

  - `id: string`

    The unique ID of the destination (`tdst_...`).

  - `created_at: string`

    Time the destination was created.

    format: date-time

  - `delivery_health: BetaTelemetryDestinationDeliveryHealth`

    The most recent delivery results for this destination.

    - `traces: BetaTelemetryDestinationSignalDeliveryHealth`

      The most recent results of the deliveries of spans to this destination.

      - `last_error: string or null`

        A message that describes the most recent failed delivery to the destination, or `null` if no delivery has failed yet.

        Examples are `temporary DNS failure`, `TLS failure`, `timeout`, `connection failure`, `invalid address`, `HTTP error (status 503)`, and `redirect (status 301)`. The message is `invalid address` both for a hostname that doesn't exist and for an address that isn't publicly routable. It never contains the endpoint's response body, a header value, a network address, or TLS details.

        `last_error` and `last_error_at` always change together. A later successful delivery doesn't clear them. If `last_success_at` is later than `last_error_at`, a delivery has succeeded since this failure.

        See the [OpenTelemetry export guide](https://platform.claude.com/docs/en/manage-claude/opentelemetry/api?sdk=http#delivery-errors) to learn the likely cause of each error.

      - `last_error_at: string or null`

        Time of the failure that `last_error` describes. Changes together with `last_error`. Null until a delivery first fails.

        format: date-time

      - `last_success_at: string or null`

        Time of the most recent successful delivery to the destination, or `null` if no delivery has succeeded yet.

        format: date-time

  - `display_name: string or null`

    Human-readable name for the destination. Null when none was set.

  - `endpoint_url: string`

    The base URL of the destination's OTLP/HTTP endpoint, exactly as registered.

    The API appends the per-signal path, such as `/v1/traces`, on delivery, unless `traces.endpoint_url` is set.

  - `header_names: array of string`

    Names of the registered request headers. Header values are write-only and are never returned.

  - `state: BetaTelemetryDestinationState`

    Whether the destination receives deliveries.

    - `BetaTelemetryDestinationStateEnabled object`

      The telemetry destination receives the spans of the workspaces that it covers.

      - `type: "enabled"`

    - `BetaTelemetryDestinationStateDisabled object`

      The API doesn't deliver anything to the telemetry destination.

      Spans produced while it is disabled aren't delivered later.

      - `type: "disabled"`

      - `reason: BetaTelemetryDestinationDisabledReason`

        Whether a caller or the API disabled the destination and, when the API did, why. Read-only.

        - `BetaTelemetryDestinationDisabledReasonCaller object`

          A caller disabled the destination with an update that set `state` to `disabled`.

          - `type: "caller"`

        - `BetaTelemetryDestinationDisabledReasonSustainedFailure object`

          The API disabled the destination because deliveries to it failed, with no successful delivery in between, for longer than a threshold that Anthropic configures and that is not part of this contract. The reason is `invalid_address` instead when the most recent failed delivery failed with an invalid address.

          - `type: "sustained_failure"`

        - `BetaTelemetryDestinationDisabledReasonInvalidAddress object`

          The API disabled the destination because deliveries to it failed for longer than the same threshold as for `sustained_failure`, and the most recent failed delivery failed with an invalid address: the DNS answer says that the endpoint's hostname doesn't exist or doesn't have an address, or the address that the API would connect to isn't publicly routable or is reserved, for example a loopback, link-local, private-network, or cloud-metadata address. The API doesn't connect to such an address, and retries the delivery a bounded number of times as it does after a timeout. A timeout or a server failure of the DNS lookup is a temporary DNS failure instead, not an invalid address.

          - `type: "invalid_address"`

        - `BetaTelemetryDestinationDisabledReasonRedirect object`

          The API disabled the destination because the endpoint answered a delivery with a 3xx status. Redirects are never followed, and one such answer disables the destination at once.

          - `type: "redirect"`

  - `traces: BetaTelemetryDestinationTraces`

    The destination's settings for the traces it receives.

    - `content_mode: BetaTelemetryDestinationContentMode`

      What the exported spans contain.

      - `"metadata_only"`

        The spans contain identifiers, timing, status, token counts, and similar metadata. They don't contain prompt text, completion text, or tool inputs and outputs.

      - `"content"`

        The spans contain the same metadata as `metadata_only`, plus message and tool content.

        An organization with a data-handling restriction, such as under HIPAA, can't choose this mode. The API exports only metadata for such an organization, even to a destination that already has `content`.

    - `enabled: boolean`

      Whether the destination receives traces. A destination whose `enabled` is false keeps its other settings.

    - `endpoint_url: string or null`

      The full URL that the API posts traces to, exactly as registered, or `null` if the destination doesn't have one.

      When it is `null`, the API posts traces to the destination's `endpoint_url` with `/v1/traces` appended.

    - `max_content_bytes: number or null`

      The most bytes of content that one exported span can contain, or `null` if only the API's maximum applies.

      Content means model prompts and responses, and tool inputs and outputs. The API shortens longer content to this size before it delivers the span. A destination whose `content_mode` is `metadata_only` keeps this value. It applies once `content_mode` is `content`.

      format: int32

  - `updated_at: string`

    Time of the last change to the destination's configuration or state. Changes to `delivery_health` don't change it.

    An update that sets a header value always changes it, even when the value is the same as before. Adding or removing a single workspace on the destination's list doesn't change it. An update that changes the list does.

    format: date-time

  - `workspaces: BetaTelemetryDestinationWorkspaces`

    Which of the organization's workspaces the destination covers.

    - `BetaTelemetryDestinationWorkspacesAll object`

      The destination covers every workspace of the organization, including the default workspace, archived workspaces, and workspaces created later. It doesn't have a list.

      - `type: "all"`

    - `BetaTelemetryDestinationWorkspacesInclude object`

      The destination covers the workspaces on its list, and no others.

      - `type: "include"`

    - `BetaTelemetryDestinationWorkspacesExclude object`

      The destination covers every workspace of the organization except the workspaces on its list. A workspace created later is covered until it is added to the list.

      - `type: "exclude"`

#### Example

```bash
curl https://api.anthropic.com/v1/organizations/telemetry_destinations \
    -H 'Content-Type: application/json' \
    -H 'anthropic-version: 2026-10-21' \
    -H "Authorization: Bearer $ANTHROPIC_API_KEY" \
    -d '{
          "endpoint_url": "https://gateway.example.com",
          "workspaces": {
            "type": "all"
          }
        }'
```

##### Response (200)

```json
{
  "id": "id",
  "created_at": "2019-12-27T18:11:19.117Z",
  "delivery_health": {
    "traces": {
      "last_error": "last_error",
      "last_error_at": "2019-12-27T18:11:19.117Z",
      "last_success_at": "2019-12-27T18:11:19.117Z"
    }
  },
  "display_name": "display_name",
  "endpoint_url": "endpoint_url",
  "header_names": [
    "string"
  ],
  "state": {
    "type": "enabled"
  },
  "traces": {
    "content_mode": "metadata_only",
    "enabled": true,
    "endpoint_url": "endpoint_url",
    "max_content_bytes": 0
  },
  "type": "telemetry_destination",
  "updated_at": "2019-12-27T18:11:19.117Z",
  "workspaces": {
    "type": "all"
  }
}
```

#### Example (Claude Platform on AWS)

```bash
curl https://aws-external-anthropic.$AWS_REGION.api.aws/v1/organizations/telemetry_destinations \
    -H 'Content-Type: application/json' \
    -H 'anthropic-version: 2026-10-21' \
    --aws-sigv4 "aws:amz:$AWS_REGION:aws-external-anthropic" \
    --user "$AWS_ACCESS_KEY_ID:$AWS_SECRET_ACCESS_KEY" \
    -H "x-amz-security-token: $AWS_SESSION_TOKEN" \
    -H "anthropic-workspace-id: $ANTHROPIC_AWS_WORKSPACE_ID" \
    -d '{
          "endpoint_url": "https://gateway.example.com",
          "workspaces": {
            "type": "all"
          }
        }'
```

#### Example (Google Cloud, Anthropic managed)

```bash
curl https://claude.googleapis.com/v1/projects/$ANTHROPIC_GOOGLE_CLOUD_PROJECT/locations/global/claudeOrganization/invoke/v1/organizations/telemetry_destinations \
    -H 'Content-Type: application/json' \
    -H 'anthropic-version: 2026-10-21' \
    -H "Authorization: Bearer $(gcloud auth application-default print-access-token)" \
    -d '{
          "endpoint_url": "https://gateway.example.com",
          "workspaces": {
            "type": "all"
          }
        }'
```

### List Telemetry Destinations

**GET** `/v1/organizations/telemetry_destinations`

List the organization's destinations, newest first, optionally only those that cover given workspaces.

See the [OpenTelemetry export guide](https://platform.claude.com/docs/en/manage-claude/opentelemetry/api?sdk=http) to learn more about destinations.

#### Query parameters

- `limit: optional number`

  Number of destinations to return per page, between 1 and 1,000. Defaults to 20.

  format: int32

- `page: optional string`

  Opaque cursor from a previous response's `next_page`. Leave it out to get the first page.

- `"workspace_ids[]": optional array of string`

  Return only the destinations that cover at least one of these workspaces (`wrkspc_...`).

  Send at most 100 IDs, as `workspace_ids[]`. A destination covers a workspace when its `workspaces.type` is `all`, when its `include` list has the workspace, or when its `exclude` list doesn't have it. Destinations in either state can match. An ID that isn't the ID of one of the organization's workspaces doesn't match any destination, not even one whose type is `all`.

#### Headers

- `"anthropic-version": optional string`

  The version of the Claude API you want to use.

  Read more about versioning and our version history [here](https://platform.claude.com/docs/en/api/versioning?sdk=http).

- `"anthropic-beta": optional array of AnthropicBeta`

  Optional header to specify the beta version(s) you want to use.

  - `string`

  - `"computer-use-2024-10-22"`

  - `"computer-use-2025-01-24"`

  - `"output-128k-2025-02-19"`

  - `"mcp-client-2025-04-04"`

  - `"mcp-client-2025-11-20"`

  - `"dev-full-thinking-2025-05-14"`

  - `"interleaved-thinking-2025-05-14"`

  - `"code-execution-2025-05-22"`

  - `"context-1m-2025-08-07"`

  - `"context-management-2025-06-27"`

  - `"model-context-window-exceeded-2025-08-26"`

  - `"fast-mode-2026-02-01"`

  - `"output-300k-2026-03-24"`

  - `"user-profiles-2026-03-24"`

  - `"user-profiles-2026-08-18"`

  - `"user-profiles-2026-09-04"`

  - `"advisor-tool-2026-03-01"`

  - `"managed-agents-2026-04-01"`

  - `"dreaming-2026-04-21"`

  - `"thinking-token-count-2026-05-13"`

  - `"server-side-fallback-2026-06-01"`

  - `"server-side-fallback-2026-07-01"`

  - `"fallback-credit-2026-06-01"`

  - `"fallback-credit-2026-07-01"`

  - `"agent-memory-2026-07-22"`

  - `"mid-conversation-tool-changes-2026-07-01"`

  - `"compact-2026-01-12"`

  - `"computer-use-2025-11-24"`

  - `"mcp-tunnels-2026-06-22"`

  - `"structured-outputs-2025-11-13"`

  - `"task-budgets-2026-03-13"`

  - `"thinking-display-updates-2026-08-18"`

  - `"mid-conversation-output-config-2026-07-01"`

  - `"thinking-binding-controls-2026-08-01"`

  - `"mid-conversation-system-clear-at-2026-08-21"`

  - `"compact-2026-09-04"`

  - `"inline-tools-2026-09-15"`

  - `"mcp-client-2026-09-15"`

  - `"ce-plugins-2026-09-01"`

  - `"spend-limit-reads-2026-09-26"`

  - `"telemetry-destinations-2026-08-11"`

  - `"webhooks-2026-10-07"`

  - `"admin-user-sign-out-2026-10-08"`

  - `"message-threads-2026-08-12"`

  - `"analytics-usage-cost-2026-08-24"`

  - `"experimental-claude-tag-2026-10-21"`

  - `"admin-ip-allowlist-2026-10-22"`

  - `"ce-claude-code-managed-settings-2026-10-06"`

  - `"ce-connectors-2026-09-16"`

  - `"ce-project-tags-2026-10-09"`

  - `"efs-2026-10-01"`

  - `"google-managed-data-controls-2026-09-01"`

  - `"mcp-client-2026-11-21"`

  - `"platform-efs-attestation-2026-11-05"`

  - `"resumption-2026-10-08"`

  - `"thinking-display-titles-2026-12-01"`

  - `"user-profiles-billing-2026-10-01"`

#### Returns

- `data: array of BetaTelemetryDestination`

  Destinations on this page, newest first.

  - `type: "telemetry_destination"`

  - `id: string`

    The unique ID of the destination (`tdst_...`).

  - `created_at: string`

    Time the destination was created.

    format: date-time

  - `delivery_health: BetaTelemetryDestinationDeliveryHealth`

    The most recent delivery results for this destination.

    - `traces: BetaTelemetryDestinationSignalDeliveryHealth`

      The most recent results of the deliveries of spans to this destination.

      - `last_error: string or null`

        A message that describes the most recent failed delivery to the destination, or `null` if no delivery has failed yet.

        Examples are `temporary DNS failure`, `TLS failure`, `timeout`, `connection failure`, `invalid address`, `HTTP error (status 503)`, and `redirect (status 301)`. The message is `invalid address` both for a hostname that doesn't exist and for an address that isn't publicly routable. It never contains the endpoint's response body, a header value, a network address, or TLS details.

        `last_error` and `last_error_at` always change together. A later successful delivery doesn't clear them. If `last_success_at` is later than `last_error_at`, a delivery has succeeded since this failure.

        See the [OpenTelemetry export guide](https://platform.claude.com/docs/en/manage-claude/opentelemetry/api?sdk=http#delivery-errors) to learn the likely cause of each error.

      - `last_error_at: string or null`

        Time of the failure that `last_error` describes. Changes together with `last_error`. Null until a delivery first fails.

        format: date-time

      - `last_success_at: string or null`

        Time of the most recent successful delivery to the destination, or `null` if no delivery has succeeded yet.

        format: date-time

  - `display_name: string or null`

    Human-readable name for the destination. Null when none was set.

  - `endpoint_url: string`

    The base URL of the destination's OTLP/HTTP endpoint, exactly as registered.

    The API appends the per-signal path, such as `/v1/traces`, on delivery, unless `traces.endpoint_url` is set.

  - `header_names: array of string`

    Names of the registered request headers. Header values are write-only and are never returned.

  - `state: BetaTelemetryDestinationState`

    Whether the destination receives deliveries.

    - `BetaTelemetryDestinationStateEnabled object`

      The telemetry destination receives the spans of the workspaces that it covers.

      - `type: "enabled"`

    - `BetaTelemetryDestinationStateDisabled object`

      The API doesn't deliver anything to the telemetry destination.

      Spans produced while it is disabled aren't delivered later.

      - `type: "disabled"`

      - `reason: BetaTelemetryDestinationDisabledReason`

        Whether a caller or the API disabled the destination and, when the API did, why. Read-only.

        - `BetaTelemetryDestinationDisabledReasonCaller object`

          A caller disabled the destination with an update that set `state` to `disabled`.

          - `type: "caller"`

        - `BetaTelemetryDestinationDisabledReasonSustainedFailure object`

          The API disabled the destination because deliveries to it failed, with no successful delivery in between, for longer than a threshold that Anthropic configures and that is not part of this contract. The reason is `invalid_address` instead when the most recent failed delivery failed with an invalid address.

          - `type: "sustained_failure"`

        - `BetaTelemetryDestinationDisabledReasonInvalidAddress object`

          The API disabled the destination because deliveries to it failed for longer than the same threshold as for `sustained_failure`, and the most recent failed delivery failed with an invalid address: the DNS answer says that the endpoint's hostname doesn't exist or doesn't have an address, or the address that the API would connect to isn't publicly routable or is reserved, for example a loopback, link-local, private-network, or cloud-metadata address. The API doesn't connect to such an address, and retries the delivery a bounded number of times as it does after a timeout. A timeout or a server failure of the DNS lookup is a temporary DNS failure instead, not an invalid address.

          - `type: "invalid_address"`

        - `BetaTelemetryDestinationDisabledReasonRedirect object`

          The API disabled the destination because the endpoint answered a delivery with a 3xx status. Redirects are never followed, and one such answer disables the destination at once.

          - `type: "redirect"`

  - `traces: BetaTelemetryDestinationTraces`

    The destination's settings for the traces it receives.

    - `content_mode: BetaTelemetryDestinationContentMode`

      What the exported spans contain.

      - `"metadata_only"`

        The spans contain identifiers, timing, status, token counts, and similar metadata. They don't contain prompt text, completion text, or tool inputs and outputs.

      - `"content"`

        The spans contain the same metadata as `metadata_only`, plus message and tool content.

        An organization with a data-handling restriction, such as under HIPAA, can't choose this mode. The API exports only metadata for such an organization, even to a destination that already has `content`.

    - `enabled: boolean`

      Whether the destination receives traces. A destination whose `enabled` is false keeps its other settings.

    - `endpoint_url: string or null`

      The full URL that the API posts traces to, exactly as registered, or `null` if the destination doesn't have one.

      When it is `null`, the API posts traces to the destination's `endpoint_url` with `/v1/traces` appended.

    - `max_content_bytes: number or null`

      The most bytes of content that one exported span can contain, or `null` if only the API's maximum applies.

      Content means model prompts and responses, and tool inputs and outputs. The API shortens longer content to this size before it delivers the span. A destination whose `content_mode` is `metadata_only` keeps this value. It applies once `content_mode` is `content`.

      format: int32

  - `updated_at: string`

    Time of the last change to the destination's configuration or state. Changes to `delivery_health` don't change it.

    An update that sets a header value always changes it, even when the value is the same as before. Adding or removing a single workspace on the destination's list doesn't change it. An update that changes the list does.

    format: date-time

  - `workspaces: BetaTelemetryDestinationWorkspaces`

    Which of the organization's workspaces the destination covers.

    - `BetaTelemetryDestinationWorkspacesAll object`

      The destination covers every workspace of the organization, including the default workspace, archived workspaces, and workspaces created later. It doesn't have a list.

      - `type: "all"`

    - `BetaTelemetryDestinationWorkspacesInclude object`

      The destination covers the workspaces on its list, and no others.

      - `type: "include"`

    - `BetaTelemetryDestinationWorkspacesExclude object`

      The destination covers every workspace of the organization except the workspaces on its list. A workspace created later is covered until it is added to the list.

      - `type: "exclude"`

- `next_page: string or null`

  Cursor for the next page. Null on the last page.

#### Example

```bash
curl https://api.anthropic.com/v1/organizations/telemetry_destinations \
    -H 'anthropic-version: 2026-10-21' \
    -H "Authorization: Bearer $ANTHROPIC_API_KEY"
```

##### Response (200)

```json
{
  "data": [
    {
      "id": "id",
      "created_at": "2019-12-27T18:11:19.117Z",
      "delivery_health": {
        "traces": {
          "last_error": "last_error",
          "last_error_at": "2019-12-27T18:11:19.117Z",
          "last_success_at": "2019-12-27T18:11:19.117Z"
        }
      },
      "display_name": "display_name",
      "endpoint_url": "endpoint_url",
      "header_names": [
        "string"
      ],
      "state": {
        "type": "enabled"
      },
      "traces": {
        "content_mode": "metadata_only",
        "enabled": true,
        "endpoint_url": "endpoint_url",
        "max_content_bytes": 0
      },
      "type": "telemetry_destination",
      "updated_at": "2019-12-27T18:11:19.117Z",
      "workspaces": {
        "type": "all"
      }
    }
  ],
  "next_page": "next_page"
}
```

#### Example (Claude Platform on AWS)

```bash
curl https://aws-external-anthropic.$AWS_REGION.api.aws/v1/organizations/telemetry_destinations \
    -H 'anthropic-version: 2026-10-21' \
    --aws-sigv4 "aws:amz:$AWS_REGION:aws-external-anthropic" \
    --user "$AWS_ACCESS_KEY_ID:$AWS_SECRET_ACCESS_KEY" \
    -H "x-amz-security-token: $AWS_SESSION_TOKEN" \
    -H "anthropic-workspace-id: $ANTHROPIC_AWS_WORKSPACE_ID"
```

#### Example (Google Cloud, Anthropic managed)

```bash
curl https://claude.googleapis.com/v1/projects/$ANTHROPIC_GOOGLE_CLOUD_PROJECT/locations/global/claudeOrganization/invoke/v1/organizations/telemetry_destinations \
    -H 'anthropic-version: 2026-10-21' \
    -H "Authorization: Bearer $(gcloud auth application-default print-access-token)"
```

### Retrieve a Telemetry Destination

**GET** `/v1/organizations/telemetry_destinations/{destination_id}`

Read a destination's configuration, state, and most recent delivery results.

See the [OpenTelemetry export guide](https://platform.claude.com/docs/en/manage-claude/opentelemetry/api?sdk=http#delivery-and-health) to learn how the API delivers spans and when it disables a destination.

#### Path parameters

- `destination_id: string`

  ID of the destination (`tdst_...`).

#### Headers

- `"anthropic-version": optional string`

  The version of the Claude API you want to use.

  Read more about versioning and our version history [here](https://platform.claude.com/docs/en/api/versioning?sdk=http).

- `"anthropic-beta": optional array of AnthropicBeta`

  Optional header to specify the beta version(s) you want to use.

  - `string`

  - `"computer-use-2024-10-22"`

  - `"computer-use-2025-01-24"`

  - `"output-128k-2025-02-19"`

  - `"mcp-client-2025-04-04"`

  - `"mcp-client-2025-11-20"`

  - `"dev-full-thinking-2025-05-14"`

  - `"interleaved-thinking-2025-05-14"`

  - `"code-execution-2025-05-22"`

  - `"context-1m-2025-08-07"`

  - `"context-management-2025-06-27"`

  - `"model-context-window-exceeded-2025-08-26"`

  - `"fast-mode-2026-02-01"`

  - `"output-300k-2026-03-24"`

  - `"user-profiles-2026-03-24"`

  - `"user-profiles-2026-08-18"`

  - `"user-profiles-2026-09-04"`

  - `"advisor-tool-2026-03-01"`

  - `"managed-agents-2026-04-01"`

  - `"dreaming-2026-04-21"`

  - `"thinking-token-count-2026-05-13"`

  - `"server-side-fallback-2026-06-01"`

  - `"server-side-fallback-2026-07-01"`

  - `"fallback-credit-2026-06-01"`

  - `"fallback-credit-2026-07-01"`

  - `"agent-memory-2026-07-22"`

  - `"mid-conversation-tool-changes-2026-07-01"`

  - `"compact-2026-01-12"`

  - `"computer-use-2025-11-24"`

  - `"mcp-tunnels-2026-06-22"`

  - `"structured-outputs-2025-11-13"`

  - `"task-budgets-2026-03-13"`

  - `"thinking-display-updates-2026-08-18"`

  - `"mid-conversation-output-config-2026-07-01"`

  - `"thinking-binding-controls-2026-08-01"`

  - `"mid-conversation-system-clear-at-2026-08-21"`

  - `"compact-2026-09-04"`

  - `"inline-tools-2026-09-15"`

  - `"mcp-client-2026-09-15"`

  - `"ce-plugins-2026-09-01"`

  - `"spend-limit-reads-2026-09-26"`

  - `"telemetry-destinations-2026-08-11"`

  - `"webhooks-2026-10-07"`

  - `"admin-user-sign-out-2026-10-08"`

  - `"message-threads-2026-08-12"`

  - `"analytics-usage-cost-2026-08-24"`

  - `"experimental-claude-tag-2026-10-21"`

  - `"admin-ip-allowlist-2026-10-22"`

  - `"ce-claude-code-managed-settings-2026-10-06"`

  - `"ce-connectors-2026-09-16"`

  - `"ce-project-tags-2026-10-09"`

  - `"efs-2026-10-01"`

  - `"google-managed-data-controls-2026-09-01"`

  - `"mcp-client-2026-11-21"`

  - `"platform-efs-attestation-2026-11-05"`

  - `"resumption-2026-10-08"`

  - `"thinking-display-titles-2026-12-01"`

  - `"user-profiles-billing-2026-10-01"`

#### Returns

- `BetaTelemetryDestination object`

  An OpenTelemetry destination: an OTLP/HTTP endpoint, the request headers sent with every delivery to it, what the exported spans contain, and which workspaces it covers. A destination belongs to an organization. A workspace's spans go to every enabled destination that covers it.

  - `type: "telemetry_destination"`

  - `id: string`

    The unique ID of the destination (`tdst_...`).

  - `created_at: string`

    Time the destination was created.

    format: date-time

  - `delivery_health: BetaTelemetryDestinationDeliveryHealth`

    The most recent delivery results for this destination.

    - `traces: BetaTelemetryDestinationSignalDeliveryHealth`

      The most recent results of the deliveries of spans to this destination.

      - `last_error: string or null`

        A message that describes the most recent failed delivery to the destination, or `null` if no delivery has failed yet.

        Examples are `temporary DNS failure`, `TLS failure`, `timeout`, `connection failure`, `invalid address`, `HTTP error (status 503)`, and `redirect (status 301)`. The message is `invalid address` both for a hostname that doesn't exist and for an address that isn't publicly routable. It never contains the endpoint's response body, a header value, a network address, or TLS details.

        `last_error` and `last_error_at` always change together. A later successful delivery doesn't clear them. If `last_success_at` is later than `last_error_at`, a delivery has succeeded since this failure.

        See the [OpenTelemetry export guide](https://platform.claude.com/docs/en/manage-claude/opentelemetry/api?sdk=http#delivery-errors) to learn the likely cause of each error.

      - `last_error_at: string or null`

        Time of the failure that `last_error` describes. Changes together with `last_error`. Null until a delivery first fails.

        format: date-time

      - `last_success_at: string or null`

        Time of the most recent successful delivery to the destination, or `null` if no delivery has succeeded yet.

        format: date-time

  - `display_name: string or null`

    Human-readable name for the destination. Null when none was set.

  - `endpoint_url: string`

    The base URL of the destination's OTLP/HTTP endpoint, exactly as registered.

    The API appends the per-signal path, such as `/v1/traces`, on delivery, unless `traces.endpoint_url` is set.

  - `header_names: array of string`

    Names of the registered request headers. Header values are write-only and are never returned.

  - `state: BetaTelemetryDestinationState`

    Whether the destination receives deliveries.

    - `BetaTelemetryDestinationStateEnabled object`

      The telemetry destination receives the spans of the workspaces that it covers.

      - `type: "enabled"`

    - `BetaTelemetryDestinationStateDisabled object`

      The API doesn't deliver anything to the telemetry destination.

      Spans produced while it is disabled aren't delivered later.

      - `type: "disabled"`

      - `reason: BetaTelemetryDestinationDisabledReason`

        Whether a caller or the API disabled the destination and, when the API did, why. Read-only.

        - `BetaTelemetryDestinationDisabledReasonCaller object`

          A caller disabled the destination with an update that set `state` to `disabled`.

          - `type: "caller"`

        - `BetaTelemetryDestinationDisabledReasonSustainedFailure object`

          The API disabled the destination because deliveries to it failed, with no successful delivery in between, for longer than a threshold that Anthropic configures and that is not part of this contract. The reason is `invalid_address` instead when the most recent failed delivery failed with an invalid address.

          - `type: "sustained_failure"`

        - `BetaTelemetryDestinationDisabledReasonInvalidAddress object`

          The API disabled the destination because deliveries to it failed for longer than the same threshold as for `sustained_failure`, and the most recent failed delivery failed with an invalid address: the DNS answer says that the endpoint's hostname doesn't exist or doesn't have an address, or the address that the API would connect to isn't publicly routable or is reserved, for example a loopback, link-local, private-network, or cloud-metadata address. The API doesn't connect to such an address, and retries the delivery a bounded number of times as it does after a timeout. A timeout or a server failure of the DNS lookup is a temporary DNS failure instead, not an invalid address.

          - `type: "invalid_address"`

        - `BetaTelemetryDestinationDisabledReasonRedirect object`

          The API disabled the destination because the endpoint answered a delivery with a 3xx status. Redirects are never followed, and one such answer disables the destination at once.

          - `type: "redirect"`

  - `traces: BetaTelemetryDestinationTraces`

    The destination's settings for the traces it receives.

    - `content_mode: BetaTelemetryDestinationContentMode`

      What the exported spans contain.

      - `"metadata_only"`

        The spans contain identifiers, timing, status, token counts, and similar metadata. They don't contain prompt text, completion text, or tool inputs and outputs.

      - `"content"`

        The spans contain the same metadata as `metadata_only`, plus message and tool content.

        An organization with a data-handling restriction, such as under HIPAA, can't choose this mode. The API exports only metadata for such an organization, even to a destination that already has `content`.

    - `enabled: boolean`

      Whether the destination receives traces. A destination whose `enabled` is false keeps its other settings.

    - `endpoint_url: string or null`

      The full URL that the API posts traces to, exactly as registered, or `null` if the destination doesn't have one.

      When it is `null`, the API posts traces to the destination's `endpoint_url` with `/v1/traces` appended.

    - `max_content_bytes: number or null`

      The most bytes of content that one exported span can contain, or `null` if only the API's maximum applies.

      Content means model prompts and responses, and tool inputs and outputs. The API shortens longer content to this size before it delivers the span. A destination whose `content_mode` is `metadata_only` keeps this value. It applies once `content_mode` is `content`.

      format: int32

  - `updated_at: string`

    Time of the last change to the destination's configuration or state. Changes to `delivery_health` don't change it.

    An update that sets a header value always changes it, even when the value is the same as before. Adding or removing a single workspace on the destination's list doesn't change it. An update that changes the list does.

    format: date-time

  - `workspaces: BetaTelemetryDestinationWorkspaces`

    Which of the organization's workspaces the destination covers.

    - `BetaTelemetryDestinationWorkspacesAll object`

      The destination covers every workspace of the organization, including the default workspace, archived workspaces, and workspaces created later. It doesn't have a list.

      - `type: "all"`

    - `BetaTelemetryDestinationWorkspacesInclude object`

      The destination covers the workspaces on its list, and no others.

      - `type: "include"`

    - `BetaTelemetryDestinationWorkspacesExclude object`

      The destination covers every workspace of the organization except the workspaces on its list. A workspace created later is covered until it is added to the list.

      - `type: "exclude"`

#### Example

```bash
curl https://api.anthropic.com/v1/organizations/telemetry_destinations/$DESTINATION_ID \
    -H 'anthropic-version: 2026-10-21' \
    -H "Authorization: Bearer $ANTHROPIC_API_KEY"
```

##### Response (200)

```json
{
  "id": "id",
  "created_at": "2019-12-27T18:11:19.117Z",
  "delivery_health": {
    "traces": {
      "last_error": "last_error",
      "last_error_at": "2019-12-27T18:11:19.117Z",
      "last_success_at": "2019-12-27T18:11:19.117Z"
    }
  },
  "display_name": "display_name",
  "endpoint_url": "endpoint_url",
  "header_names": [
    "string"
  ],
  "state": {
    "type": "enabled"
  },
  "traces": {
    "content_mode": "metadata_only",
    "enabled": true,
    "endpoint_url": "endpoint_url",
    "max_content_bytes": 0
  },
  "type": "telemetry_destination",
  "updated_at": "2019-12-27T18:11:19.117Z",
  "workspaces": {
    "type": "all"
  }
}
```

#### Example (Claude Platform on AWS)

```bash
curl https://aws-external-anthropic.$AWS_REGION.api.aws/v1/organizations/telemetry_destinations/$DESTINATION_ID \
    -H 'anthropic-version: 2026-10-21' \
    --aws-sigv4 "aws:amz:$AWS_REGION:aws-external-anthropic" \
    --user "$AWS_ACCESS_KEY_ID:$AWS_SECRET_ACCESS_KEY" \
    -H "x-amz-security-token: $AWS_SESSION_TOKEN" \
    -H "anthropic-workspace-id: $ANTHROPIC_AWS_WORKSPACE_ID"
```

#### Example (Google Cloud, Anthropic managed)

```bash
curl https://claude.googleapis.com/v1/projects/$ANTHROPIC_GOOGLE_CLOUD_PROJECT/locations/global/claudeOrganization/invoke/v1/organizations/telemetry_destinations/$DESTINATION_ID \
    -H 'anthropic-version: 2026-10-21' \
    -H "Authorization: Bearer $(gcloud auth application-default print-access-token)"
```

### Update a Telemetry Destination

**POST** `/v1/organizations/telemetry_destinations/{destination_id}`

Change a telemetry destination's settings, its state, or which workspaces it covers.

Send at least one field. Omitted fields keep their stored values, except the registered headers, which a change of the endpoint's hostname or port removes. Only `display_name`, `traces`, `traces.endpoint_url`, `traces.content_mode`, `traces.max_content_bytes`, and individual `headers` values accept `null`.

If another request changes the destination while the update runs, the API returns a 409 `conflict_error`. Read the destination again, then retry the update.

See the [OpenTelemetry export guide](https://platform.claude.com/docs/en/manage-claude/opentelemetry/api?sdk=http#delivery-and-health) to learn more about changing a destination.

#### Path parameters

- `destination_id: string`

  ID of the destination (`tdst_...`).

#### Headers

- `"anthropic-version": optional string`

  The version of the Claude API you want to use.

  Read more about versioning and our version history [here](https://platform.claude.com/docs/en/api/versioning?sdk=http).

- `"anthropic-beta": optional array of AnthropicBeta`

  Optional header to specify the beta version(s) you want to use.

  - `string`

  - `"computer-use-2024-10-22"`

  - `"computer-use-2025-01-24"`

  - `"output-128k-2025-02-19"`

  - `"mcp-client-2025-04-04"`

  - `"mcp-client-2025-11-20"`

  - `"dev-full-thinking-2025-05-14"`

  - `"interleaved-thinking-2025-05-14"`

  - `"code-execution-2025-05-22"`

  - `"context-1m-2025-08-07"`

  - `"context-management-2025-06-27"`

  - `"model-context-window-exceeded-2025-08-26"`

  - `"fast-mode-2026-02-01"`

  - `"output-300k-2026-03-24"`

  - `"user-profiles-2026-03-24"`

  - `"user-profiles-2026-08-18"`

  - `"user-profiles-2026-09-04"`

  - `"advisor-tool-2026-03-01"`

  - `"managed-agents-2026-04-01"`

  - `"dreaming-2026-04-21"`

  - `"thinking-token-count-2026-05-13"`

  - `"server-side-fallback-2026-06-01"`

  - `"server-side-fallback-2026-07-01"`

  - `"fallback-credit-2026-06-01"`

  - `"fallback-credit-2026-07-01"`

  - `"agent-memory-2026-07-22"`

  - `"mid-conversation-tool-changes-2026-07-01"`

  - `"compact-2026-01-12"`

  - `"computer-use-2025-11-24"`

  - `"mcp-tunnels-2026-06-22"`

  - `"structured-outputs-2025-11-13"`

  - `"task-budgets-2026-03-13"`

  - `"thinking-display-updates-2026-08-18"`

  - `"mid-conversation-output-config-2026-07-01"`

  - `"thinking-binding-controls-2026-08-01"`

  - `"mid-conversation-system-clear-at-2026-08-21"`

  - `"compact-2026-09-04"`

  - `"inline-tools-2026-09-15"`

  - `"mcp-client-2026-09-15"`

  - `"ce-plugins-2026-09-01"`

  - `"spend-limit-reads-2026-09-26"`

  - `"telemetry-destinations-2026-08-11"`

  - `"webhooks-2026-10-07"`

  - `"admin-user-sign-out-2026-10-08"`

  - `"message-threads-2026-08-12"`

  - `"analytics-usage-cost-2026-08-24"`

  - `"experimental-claude-tag-2026-10-21"`

  - `"admin-ip-allowlist-2026-10-22"`

  - `"ce-claude-code-managed-settings-2026-10-06"`

  - `"ce-connectors-2026-09-16"`

  - `"ce-project-tags-2026-10-09"`

  - `"efs-2026-10-01"`

  - `"google-managed-data-controls-2026-09-01"`

  - `"mcp-client-2026-11-21"`

  - `"platform-efs-attestation-2026-11-05"`

  - `"resumption-2026-10-08"`

  - `"thinking-display-titles-2026-12-01"`

  - `"user-profiles-billing-2026-10-01"`

#### Body parameters

- `display_name: optional string or null`

  New human-readable name, 1 to 255 characters. Null clears it.

- `endpoint_url: optional string`

  The new base URL of the destination's OTLP/HTTP endpoint. The same rules as on create apply.

  A change of hostname or port first removes every registered header, so send the headers for the new endpoint in the same request. When the destination has a `traces.endpoint_url`, such a change must also set `traces.endpoint_url` to a URL with the new hostname and port, or to `null`. A change of the path alone keeps the headers.

  maxLength: 2048

- `headers: optional map[string] or null`

  Headers to set or remove. The API merges them into the destination's headers by name.

  Names compare case-insensitively. A string value sets or replaces that header. A `null` value removes it. Headers that you omit don't change. The field itself can't be `null`.

  A request that sets a header value must also include `endpoint_url`. The current URL is accepted.

  The resulting set must stay within the same limits as on create. When the request sets a value, each stored value that it doesn't set counts as 4,096 bytes toward the 16,384-byte limit, because you can't read its real length. So to change one header of a destination that has four or more other headers, send the values of the others again in the same request.

- `state: optional BetaTelemetryDestinationStateParams`

  Whether the destination receives deliveries after the update. The field can't be `null`.

  - `BetaTelemetryDestinationStateEnabledParams object`

    Start deliveries to the telemetry destination again.

    This doesn't reset `delivery_health`.

    - `type: "enabled"`

  - `BetaTelemetryDestinationStateDisabledParams object`

    Stop deliveries to the telemetry destination.

    Spans produced while it is disabled aren't delivered later. A destination that is already disabled keeps its `reason`.

    - `type: "disabled"`

- `traces: optional BetaTelemetryDestinationTracesParams or null`

  The traces settings to change. Omitted settings keep their stored values.

  `null` sets every traces setting to its create default.

  - `content_mode: optional BetaTelemetryDestinationContentMode or null`

    What the exported spans contain. Defaults to `metadata_only` on create.

    On update, `null` sets `metadata_only`.

    - `"metadata_only"`

      The spans contain identifiers, timing, status, token counts, and similar metadata. They don't contain prompt text, completion text, or tool inputs and outputs.

    - `"content"`

      The spans contain the same metadata as `metadata_only`, plus message and tool content.

      An organization with a data-handling restriction, such as under HIPAA, can't choose this mode. The API exports only metadata for such an organization, even to a destination that already has `content`.

  - `enabled: optional boolean`

    Whether the destination receives traces. Defaults to true on create. It cannot be null.

  - `endpoint_url: optional string or null`

    The full URL of your collector's traces endpoint, for a collector that takes traces on a path other than `/v1/traces`. The API posts traces to it exactly as given and appends nothing.

    The same rules as for the destination's `endpoint_url` apply, except that any path is allowed. It must have the same scheme, host, and port as the destination's `endpoint_url`. At most 2,048 characters.

    On create, `null` is the same as leaving it out. On update, `null` removes it. The API then posts traces to the destination's `endpoint_url` with `/v1/traces` appended. A change of this URL alone keeps the registered headers.

    maxLength: 2048

  - `max_content_bytes: optional number or null`

    The most bytes of content that one exported span can contain, from 1 up to the API's maximum. `null` sets no bound, so only the API's maximum applies.

    On create, leaving it out is the same as `null`. The error for a value above the maximum states the maximum.

    format: int32

- `workspaces: optional BetaTelemetryDestinationWorkspacesParams`

  The new workspace scope, in the same form as on create. The field can't be `null`.

  The API refuses an update that changes the type or sends `workspace_ids` while the destination's list has more than 750 workspaces.

  - `BetaTelemetryDestinationWorkspacesAllParams object`

    Cover every workspace of the organization. Doesn't take `workspace_ids`.

    An update that sets `all` empties the destination's workspace list.

    - `type: "all"`

  - `BetaTelemetryDestinationWorkspacesIncludeParams object`

    Cover only the workspaces on the list.

    - `type: "include"`

    - `workspace_ids: optional array of string`

      The IDs of the workspaces on the destination's list (`wrkspc_...`). At most 100 per request.

      On create, these workspaces become the destination's list. If you leave `workspace_ids` out, the list starts empty. If the API refuses one of the IDs, it doesn't create the destination.

      On update, `workspace_ids` replaces the whole list. A workspace that stays on the list keeps its entry and its `created_at`. An empty array empties the list. If you leave `workspace_ids` out and the type stays the same, the list doesn't change. If you leave it out and the type changes, the new list starts empty. After a change to `include` without `workspace_ids`, the destination doesn't cover any workspace until one is added. After a change to `exclude` without `workspace_ids`, it covers every workspace.

      An ID sent more than once is added once. An archived workspace can't be added to a list. An update can keep an archived workspace that is already on the list.

  - `BetaTelemetryDestinationWorkspacesExcludeParams object`

    Cover every workspace of the organization except the workspaces on the list.

    - `type: "exclude"`

    - `workspace_ids: optional array of string`

      The IDs of the workspaces on the destination's list (`wrkspc_...`). At most 100 per request.

      On create, these workspaces become the destination's list. If you leave `workspace_ids` out, the list starts empty. If the API refuses one of the IDs, it doesn't create the destination.

      On update, `workspace_ids` replaces the whole list. A workspace that stays on the list keeps its entry and its `created_at`. An empty array empties the list. If you leave `workspace_ids` out and the type stays the same, the list doesn't change. If you leave it out and the type changes, the new list starts empty. After a change to `include` without `workspace_ids`, the destination doesn't cover any workspace until one is added. After a change to `exclude` without `workspace_ids`, it covers every workspace.

      An ID sent more than once is added once. An archived workspace can't be added to a list. An update can keep an archived workspace that is already on the list.

#### Returns

- `BetaTelemetryDestination object`

  An OpenTelemetry destination: an OTLP/HTTP endpoint, the request headers sent with every delivery to it, what the exported spans contain, and which workspaces it covers. A destination belongs to an organization. A workspace's spans go to every enabled destination that covers it.

  - `type: "telemetry_destination"`

  - `id: string`

    The unique ID of the destination (`tdst_...`).

  - `created_at: string`

    Time the destination was created.

    format: date-time

  - `delivery_health: BetaTelemetryDestinationDeliveryHealth`

    The most recent delivery results for this destination.

    - `traces: BetaTelemetryDestinationSignalDeliveryHealth`

      The most recent results of the deliveries of spans to this destination.

      - `last_error: string or null`

        A message that describes the most recent failed delivery to the destination, or `null` if no delivery has failed yet.

        Examples are `temporary DNS failure`, `TLS failure`, `timeout`, `connection failure`, `invalid address`, `HTTP error (status 503)`, and `redirect (status 301)`. The message is `invalid address` both for a hostname that doesn't exist and for an address that isn't publicly routable. It never contains the endpoint's response body, a header value, a network address, or TLS details.

        `last_error` and `last_error_at` always change together. A later successful delivery doesn't clear them. If `last_success_at` is later than `last_error_at`, a delivery has succeeded since this failure.

        See the [OpenTelemetry export guide](https://platform.claude.com/docs/en/manage-claude/opentelemetry/api?sdk=http#delivery-errors) to learn the likely cause of each error.

      - `last_error_at: string or null`

        Time of the failure that `last_error` describes. Changes together with `last_error`. Null until a delivery first fails.

        format: date-time

      - `last_success_at: string or null`

        Time of the most recent successful delivery to the destination, or `null` if no delivery has succeeded yet.

        format: date-time

  - `display_name: string or null`

    Human-readable name for the destination. Null when none was set.

  - `endpoint_url: string`

    The base URL of the destination's OTLP/HTTP endpoint, exactly as registered.

    The API appends the per-signal path, such as `/v1/traces`, on delivery, unless `traces.endpoint_url` is set.

  - `header_names: array of string`

    Names of the registered request headers. Header values are write-only and are never returned.

  - `state: BetaTelemetryDestinationState`

    Whether the destination receives deliveries.

    - `BetaTelemetryDestinationStateEnabled object`

      The telemetry destination receives the spans of the workspaces that it covers.

      - `type: "enabled"`

    - `BetaTelemetryDestinationStateDisabled object`

      The API doesn't deliver anything to the telemetry destination.

      Spans produced while it is disabled aren't delivered later.

      - `type: "disabled"`

      - `reason: BetaTelemetryDestinationDisabledReason`

        Whether a caller or the API disabled the destination and, when the API did, why. Read-only.

        - `BetaTelemetryDestinationDisabledReasonCaller object`

          A caller disabled the destination with an update that set `state` to `disabled`.

          - `type: "caller"`

        - `BetaTelemetryDestinationDisabledReasonSustainedFailure object`

          The API disabled the destination because deliveries to it failed, with no successful delivery in between, for longer than a threshold that Anthropic configures and that is not part of this contract. The reason is `invalid_address` instead when the most recent failed delivery failed with an invalid address.

          - `type: "sustained_failure"`

        - `BetaTelemetryDestinationDisabledReasonInvalidAddress object`

          The API disabled the destination because deliveries to it failed for longer than the same threshold as for `sustained_failure`, and the most recent failed delivery failed with an invalid address: the DNS answer says that the endpoint's hostname doesn't exist or doesn't have an address, or the address that the API would connect to isn't publicly routable or is reserved, for example a loopback, link-local, private-network, or cloud-metadata address. The API doesn't connect to such an address, and retries the delivery a bounded number of times as it does after a timeout. A timeout or a server failure of the DNS lookup is a temporary DNS failure instead, not an invalid address.

          - `type: "invalid_address"`

        - `BetaTelemetryDestinationDisabledReasonRedirect object`

          The API disabled the destination because the endpoint answered a delivery with a 3xx status. Redirects are never followed, and one such answer disables the destination at once.

          - `type: "redirect"`

  - `traces: BetaTelemetryDestinationTraces`

    The destination's settings for the traces it receives.

    - `content_mode: BetaTelemetryDestinationContentMode`

      What the exported spans contain.

      - `"metadata_only"`

        The spans contain identifiers, timing, status, token counts, and similar metadata. They don't contain prompt text, completion text, or tool inputs and outputs.

      - `"content"`

        The spans contain the same metadata as `metadata_only`, plus message and tool content.

        An organization with a data-handling restriction, such as under HIPAA, can't choose this mode. The API exports only metadata for such an organization, even to a destination that already has `content`.

    - `enabled: boolean`

      Whether the destination receives traces. A destination whose `enabled` is false keeps its other settings.

    - `endpoint_url: string or null`

      The full URL that the API posts traces to, exactly as registered, or `null` if the destination doesn't have one.

      When it is `null`, the API posts traces to the destination's `endpoint_url` with `/v1/traces` appended.

    - `max_content_bytes: number or null`

      The most bytes of content that one exported span can contain, or `null` if only the API's maximum applies.

      Content means model prompts and responses, and tool inputs and outputs. The API shortens longer content to this size before it delivers the span. A destination whose `content_mode` is `metadata_only` keeps this value. It applies once `content_mode` is `content`.

      format: int32

  - `updated_at: string`

    Time of the last change to the destination's configuration or state. Changes to `delivery_health` don't change it.

    An update that sets a header value always changes it, even when the value is the same as before. Adding or removing a single workspace on the destination's list doesn't change it. An update that changes the list does.

    format: date-time

  - `workspaces: BetaTelemetryDestinationWorkspaces`

    Which of the organization's workspaces the destination covers.

    - `BetaTelemetryDestinationWorkspacesAll object`

      The destination covers every workspace of the organization, including the default workspace, archived workspaces, and workspaces created later. It doesn't have a list.

      - `type: "all"`

    - `BetaTelemetryDestinationWorkspacesInclude object`

      The destination covers the workspaces on its list, and no others.

      - `type: "include"`

    - `BetaTelemetryDestinationWorkspacesExclude object`

      The destination covers every workspace of the organization except the workspaces on its list. A workspace created later is covered until it is added to the list.

      - `type: "exclude"`

#### Example

```bash
curl https://api.anthropic.com/v1/organizations/telemetry_destinations/$DESTINATION_ID \
    -H 'Content-Type: application/json' \
    -H 'anthropic-version: 2026-10-21' \
    -H "Authorization: Bearer $ANTHROPIC_API_KEY" \
    -d '{}'
```

##### Response (200)

```json
{
  "id": "id",
  "created_at": "2019-12-27T18:11:19.117Z",
  "delivery_health": {
    "traces": {
      "last_error": "last_error",
      "last_error_at": "2019-12-27T18:11:19.117Z",
      "last_success_at": "2019-12-27T18:11:19.117Z"
    }
  },
  "display_name": "display_name",
  "endpoint_url": "endpoint_url",
  "header_names": [
    "string"
  ],
  "state": {
    "type": "enabled"
  },
  "traces": {
    "content_mode": "metadata_only",
    "enabled": true,
    "endpoint_url": "endpoint_url",
    "max_content_bytes": 0
  },
  "type": "telemetry_destination",
  "updated_at": "2019-12-27T18:11:19.117Z",
  "workspaces": {
    "type": "all"
  }
}
```

#### Example (Claude Platform on AWS)

```bash
curl https://aws-external-anthropic.$AWS_REGION.api.aws/v1/organizations/telemetry_destinations/$DESTINATION_ID \
    -H 'Content-Type: application/json' \
    -H 'anthropic-version: 2026-10-21' \
    --aws-sigv4 "aws:amz:$AWS_REGION:aws-external-anthropic" \
    --user "$AWS_ACCESS_KEY_ID:$AWS_SECRET_ACCESS_KEY" \
    -H "x-amz-security-token: $AWS_SESSION_TOKEN" \
    -H "anthropic-workspace-id: $ANTHROPIC_AWS_WORKSPACE_ID" \
    -d '{}'
```

#### Example (Google Cloud, Anthropic managed)

```bash
curl https://claude.googleapis.com/v1/projects/$ANTHROPIC_GOOGLE_CLOUD_PROJECT/locations/global/claudeOrganization/invoke/v1/organizations/telemetry_destinations/$DESTINATION_ID \
    -H 'Content-Type: application/json' \
    -H 'anthropic-version: 2026-10-21' \
    -H "Authorization: Bearer $(gcloud auth application-default print-access-token)" \
    -d '{}'
```

### Delete a Telemetry Destination

**DELETE** `/v1/organizations/telemetry_destinations/{destination_id}`

Delete a destination and its workspace list.

The API stops sending spans to the destination. The spans of the workspaces it covered still go to the other destinations that cover them. A deleted destination can't be read, listed, or restored.

See the [OpenTelemetry export guide](https://platform.claude.com/docs/en/manage-claude/opentelemetry/api?sdk=http#delivery-and-health) to learn more about managing a destination.

#### Path parameters

- `destination_id: string`

  ID of the destination (`tdst_...`).

#### Headers

- `"anthropic-version": optional string`

  The version of the Claude API you want to use.

  Read more about versioning and our version history [here](https://platform.claude.com/docs/en/api/versioning?sdk=http).

- `"anthropic-beta": optional array of AnthropicBeta`

  Optional header to specify the beta version(s) you want to use.

  - `string`

  - `"computer-use-2024-10-22"`

  - `"computer-use-2025-01-24"`

  - `"output-128k-2025-02-19"`

  - `"mcp-client-2025-04-04"`

  - `"mcp-client-2025-11-20"`

  - `"dev-full-thinking-2025-05-14"`

  - `"interleaved-thinking-2025-05-14"`

  - `"code-execution-2025-05-22"`

  - `"context-1m-2025-08-07"`

  - `"context-management-2025-06-27"`

  - `"model-context-window-exceeded-2025-08-26"`

  - `"fast-mode-2026-02-01"`

  - `"output-300k-2026-03-24"`

  - `"user-profiles-2026-03-24"`

  - `"user-profiles-2026-08-18"`

  - `"user-profiles-2026-09-04"`

  - `"advisor-tool-2026-03-01"`

  - `"managed-agents-2026-04-01"`

  - `"dreaming-2026-04-21"`

  - `"thinking-token-count-2026-05-13"`

  - `"server-side-fallback-2026-06-01"`

  - `"server-side-fallback-2026-07-01"`

  - `"fallback-credit-2026-06-01"`

  - `"fallback-credit-2026-07-01"`

  - `"agent-memory-2026-07-22"`

  - `"mid-conversation-tool-changes-2026-07-01"`

  - `"compact-2026-01-12"`

  - `"computer-use-2025-11-24"`

  - `"mcp-tunnels-2026-06-22"`

  - `"structured-outputs-2025-11-13"`

  - `"task-budgets-2026-03-13"`

  - `"thinking-display-updates-2026-08-18"`

  - `"mid-conversation-output-config-2026-07-01"`

  - `"thinking-binding-controls-2026-08-01"`

  - `"mid-conversation-system-clear-at-2026-08-21"`

  - `"compact-2026-09-04"`

  - `"inline-tools-2026-09-15"`

  - `"mcp-client-2026-09-15"`

  - `"ce-plugins-2026-09-01"`

  - `"spend-limit-reads-2026-09-26"`

  - `"telemetry-destinations-2026-08-11"`

  - `"webhooks-2026-10-07"`

  - `"admin-user-sign-out-2026-10-08"`

  - `"message-threads-2026-08-12"`

  - `"analytics-usage-cost-2026-08-24"`

  - `"experimental-claude-tag-2026-10-21"`

  - `"admin-ip-allowlist-2026-10-22"`

  - `"ce-claude-code-managed-settings-2026-10-06"`

  - `"ce-connectors-2026-09-16"`

  - `"ce-project-tags-2026-10-09"`

  - `"efs-2026-10-01"`

  - `"google-managed-data-controls-2026-09-01"`

  - `"mcp-client-2026-11-21"`

  - `"platform-efs-attestation-2026-11-05"`

  - `"resumption-2026-10-08"`

  - `"thinking-display-titles-2026-12-01"`

  - `"user-profiles-billing-2026-10-01"`

#### Returns

- `BetaDeletedTelemetryDestination object`

  Confirmation that a destination was deleted.

  - `type: "telemetry_destination_deleted"`

  - `telemetry_destination_id: string`

    ID of the deleted destination (`tdst_...`).

#### Example

```bash
curl https://api.anthropic.com/v1/organizations/telemetry_destinations/$DESTINATION_ID \
    -X DELETE \
    -H 'anthropic-version: 2026-10-21' \
    -H "Authorization: Bearer $ANTHROPIC_API_KEY"
```

##### Response (200)

```json
{
  "telemetry_destination_id": "telemetry_destination_id",
  "type": "telemetry_destination_deleted"
}
```

#### Example (Claude Platform on AWS)

```bash
curl https://aws-external-anthropic.$AWS_REGION.api.aws/v1/organizations/telemetry_destinations/$DESTINATION_ID \
    -X DELETE \
    -H 'anthropic-version: 2026-10-21' \
    --aws-sigv4 "aws:amz:$AWS_REGION:aws-external-anthropic" \
    --user "$AWS_ACCESS_KEY_ID:$AWS_SECRET_ACCESS_KEY" \
    -H "x-amz-security-token: $AWS_SESSION_TOKEN" \
    -H "anthropic-workspace-id: $ANTHROPIC_AWS_WORKSPACE_ID"
```

#### Example (Google Cloud, Anthropic managed)

```bash
curl https://claude.googleapis.com/v1/projects/$ANTHROPIC_GOOGLE_CLOUD_PROJECT/locations/global/claudeOrganization/invoke/v1/organizations/telemetry_destinations/$DESTINATION_ID \
    -X DELETE \
    -H 'anthropic-version: 2026-10-21' \
    -H "Authorization: Bearer $(gcloud auth application-default print-access-token)"
```

### Test a Telemetry Destination

**POST** `/v1/organizations/telemetry_destinations/{destination_id}/test`

Send one test span, named `anthropic.test`, to the destination with its registered headers, once and without retries, and report the destination's answer. The response is 200 whether or not the destination answered with a 2xx status: its `result` has the type `success`, or the type `failure` and the reason in `error`. The destination's configuration, `state` and `delivery_health` do not change. A disabled destination can be tested too. Wait 10 seconds between tests of one destination; a request that comes sooner may be answered with status 429.

#### Path parameters

- `destination_id: string`

  ID of the destination to test (starts with `tdst_`).

#### Headers

- `"anthropic-version": optional string`

  The version of the Claude API you want to use.

  Read more about versioning and our version history [here](https://platform.claude.com/docs/en/api/versioning?sdk=http).

- `"anthropic-beta": optional array of AnthropicBeta`

  Optional header to specify the beta version(s) you want to use.

  - `string`

  - `"computer-use-2024-10-22"`

  - `"computer-use-2025-01-24"`

  - `"output-128k-2025-02-19"`

  - `"mcp-client-2025-04-04"`

  - `"mcp-client-2025-11-20"`

  - `"dev-full-thinking-2025-05-14"`

  - `"interleaved-thinking-2025-05-14"`

  - `"code-execution-2025-05-22"`

  - `"context-1m-2025-08-07"`

  - `"context-management-2025-06-27"`

  - `"model-context-window-exceeded-2025-08-26"`

  - `"fast-mode-2026-02-01"`

  - `"output-300k-2026-03-24"`

  - `"user-profiles-2026-03-24"`

  - `"user-profiles-2026-08-18"`

  - `"user-profiles-2026-09-04"`

  - `"advisor-tool-2026-03-01"`

  - `"managed-agents-2026-04-01"`

  - `"dreaming-2026-04-21"`

  - `"thinking-token-count-2026-05-13"`

  - `"server-side-fallback-2026-06-01"`

  - `"server-side-fallback-2026-07-01"`

  - `"fallback-credit-2026-06-01"`

  - `"fallback-credit-2026-07-01"`

  - `"agent-memory-2026-07-22"`

  - `"mid-conversation-tool-changes-2026-07-01"`

  - `"compact-2026-01-12"`

  - `"computer-use-2025-11-24"`

  - `"mcp-tunnels-2026-06-22"`

  - `"structured-outputs-2025-11-13"`

  - `"task-budgets-2026-03-13"`

  - `"thinking-display-updates-2026-08-18"`

  - `"mid-conversation-output-config-2026-07-01"`

  - `"thinking-binding-controls-2026-08-01"`

  - `"mid-conversation-system-clear-at-2026-08-21"`

  - `"compact-2026-09-04"`

  - `"inline-tools-2026-09-15"`

  - `"mcp-client-2026-09-15"`

  - `"ce-plugins-2026-09-01"`

  - `"spend-limit-reads-2026-09-26"`

  - `"telemetry-destinations-2026-08-11"`

  - `"webhooks-2026-10-07"`

  - `"admin-user-sign-out-2026-10-08"`

  - `"message-threads-2026-08-12"`

  - `"analytics-usage-cost-2026-08-24"`

  - `"experimental-claude-tag-2026-10-21"`

  - `"admin-ip-allowlist-2026-10-22"`

  - `"ce-claude-code-managed-settings-2026-10-06"`

  - `"ce-connectors-2026-09-16"`

  - `"ce-project-tags-2026-10-09"`

  - `"efs-2026-10-01"`

  - `"google-managed-data-controls-2026-09-01"`

  - `"mcp-client-2026-11-21"`

  - `"platform-efs-attestation-2026-11-05"`

  - `"resumption-2026-10-08"`

  - `"thinking-display-titles-2026-12-01"`

  - `"user-profiles-billing-2026-10-01"`

#### Returns

- `BetaTelemetryDestinationTestResponse object`

  The result of one test span sent to a destination.

  - `type: "telemetry_destination_test"`

  - `result: BetaTelemetryDestinationTestResult`

    How the test went: `success` when the destination answered with a 2xx status, else `failure` with the reason.

    - `BetaTelemetryDestinationTestSuccess object`

      The destination answered the test span with a 2xx status.

      - `type: "success"`

    - `BetaTelemetryDestinationTestFailure object`

      The test span was not delivered.

      - `type: "failure"`

      - `error: string`

        A message that describes why the test span was not delivered, including the HTTP status code when the destination returned one. Examples: `HTTP error (status 403)`, `timeout`, `TLS failure`. It has the same form as the destination's `delivery_health.last_error` and never contains the destination's response body, any header value, a network address, or TLS details.

#### Example

```bash
curl https://api.anthropic.com/v1/organizations/telemetry_destinations/$DESTINATION_ID/test \
    -X POST \
    -H 'Content-Length: 0' \
    -H 'anthropic-version: 2026-10-21' \
    -H "Authorization: Bearer $ANTHROPIC_API_KEY"
```

##### Response (200)

```json
{
  "result": {
    "type": "success"
  },
  "type": "telemetry_destination_test"
}
```

#### Example (Claude Platform on AWS)

```bash
curl https://aws-external-anthropic.$AWS_REGION.api.aws/v1/organizations/telemetry_destinations/$DESTINATION_ID/test \
    -X POST \
    -H 'anthropic-version: 2026-10-21' \
    --aws-sigv4 "aws:amz:$AWS_REGION:aws-external-anthropic" \
    --user "$AWS_ACCESS_KEY_ID:$AWS_SECRET_ACCESS_KEY" \
    -H "x-amz-security-token: $AWS_SESSION_TOKEN" \
    -H "anthropic-workspace-id: $ANTHROPIC_AWS_WORKSPACE_ID"
```

#### Example (Google Cloud, Anthropic managed)

```bash
curl https://claude.googleapis.com/v1/projects/$ANTHROPIC_GOOGLE_CLOUD_PROJECT/locations/global/claudeOrganization/invoke/v1/organizations/telemetry_destinations/$DESTINATION_ID/test \
    -X POST \
    -H 'Content-Length: 0' \
    -H 'anthropic-version: 2026-10-21' \
    -H "Authorization: Bearer $(gcloud auth application-default print-access-token)"
```

## Beta › Organization › Telemetry Destinations › Workspaces

### List Telemetry Destination Workspaces

**GET** `/v1/organizations/telemetry_destinations/{destination_id}/workspaces`

List the workspaces on a destination's workspace list, newest entry first.

A destination whose `workspaces.type` is `all` doesn't have a list, so its page is empty. The list includes archived workspaces.

See the [OpenTelemetry export guide](https://platform.claude.com/docs/en/manage-claude/opentelemetry/api?sdk=http#choose-workspaces-for-a-destination) to learn more about choosing the workspaces of a destination.

#### Path parameters

- `destination_id: string`

  ID of the destination (`tdst_...`).

#### Query parameters

- `limit: optional number`

  Number of entries to return per page, between 1 and 1,000. Defaults to 20.

  format: int32

- `page: optional string`

  Opaque cursor from a previous response's `next_page`. Leave it out to get the first page.

#### Headers

- `"anthropic-version": optional string`

  The version of the Claude API you want to use.

  Read more about versioning and our version history [here](https://platform.claude.com/docs/en/api/versioning?sdk=http).

- `"anthropic-beta": optional array of AnthropicBeta`

  Optional header to specify the beta version(s) you want to use.

  - `string`

  - `"computer-use-2024-10-22"`

  - `"computer-use-2025-01-24"`

  - `"output-128k-2025-02-19"`

  - `"mcp-client-2025-04-04"`

  - `"mcp-client-2025-11-20"`

  - `"dev-full-thinking-2025-05-14"`

  - `"interleaved-thinking-2025-05-14"`

  - `"code-execution-2025-05-22"`

  - `"context-1m-2025-08-07"`

  - `"context-management-2025-06-27"`

  - `"model-context-window-exceeded-2025-08-26"`

  - `"fast-mode-2026-02-01"`

  - `"output-300k-2026-03-24"`

  - `"user-profiles-2026-03-24"`

  - `"user-profiles-2026-08-18"`

  - `"user-profiles-2026-09-04"`

  - `"advisor-tool-2026-03-01"`

  - `"managed-agents-2026-04-01"`

  - `"dreaming-2026-04-21"`

  - `"thinking-token-count-2026-05-13"`

  - `"server-side-fallback-2026-06-01"`

  - `"server-side-fallback-2026-07-01"`

  - `"fallback-credit-2026-06-01"`

  - `"fallback-credit-2026-07-01"`

  - `"agent-memory-2026-07-22"`

  - `"mid-conversation-tool-changes-2026-07-01"`

  - `"compact-2026-01-12"`

  - `"computer-use-2025-11-24"`

  - `"mcp-tunnels-2026-06-22"`

  - `"structured-outputs-2025-11-13"`

  - `"task-budgets-2026-03-13"`

  - `"thinking-display-updates-2026-08-18"`

  - `"mid-conversation-output-config-2026-07-01"`

  - `"thinking-binding-controls-2026-08-01"`

  - `"mid-conversation-system-clear-at-2026-08-21"`

  - `"compact-2026-09-04"`

  - `"inline-tools-2026-09-15"`

  - `"mcp-client-2026-09-15"`

  - `"ce-plugins-2026-09-01"`

  - `"spend-limit-reads-2026-09-26"`

  - `"telemetry-destinations-2026-08-11"`

  - `"webhooks-2026-10-07"`

  - `"admin-user-sign-out-2026-10-08"`

  - `"message-threads-2026-08-12"`

  - `"analytics-usage-cost-2026-08-24"`

  - `"experimental-claude-tag-2026-10-21"`

  - `"admin-ip-allowlist-2026-10-22"`

  - `"ce-claude-code-managed-settings-2026-10-06"`

  - `"ce-connectors-2026-09-16"`

  - `"ce-project-tags-2026-10-09"`

  - `"efs-2026-10-01"`

  - `"google-managed-data-controls-2026-09-01"`

  - `"mcp-client-2026-11-21"`

  - `"platform-efs-attestation-2026-11-05"`

  - `"resumption-2026-10-08"`

  - `"thinking-display-titles-2026-12-01"`

  - `"user-profiles-billing-2026-10-01"`

#### Returns

- `data: array of BetaTelemetryDestinationWorkspace`

  Entries on this page, newest first.

  - `type: "telemetry_destination_workspace"`

  - `created_at: string`

    Time the workspace was added to the list.

    format: date-time

  - `telemetry_destination_id: string`

    ID of the telemetry destination (`tdst_...`).

  - `workspace_id: string`

    ID of the workspace (`wrkspc_...`).

- `next_page: string or null`

  Cursor for the next page. Null on the last page.

#### Example

```bash
curl https://api.anthropic.com/v1/organizations/telemetry_destinations/$DESTINATION_ID/workspaces \
    -H 'anthropic-version: 2026-10-21' \
    -H "Authorization: Bearer $ANTHROPIC_API_KEY"
```

##### Response (200)

```json
{
  "data": [
    {
      "created_at": "2019-12-27T18:11:19.117Z",
      "telemetry_destination_id": "telemetry_destination_id",
      "type": "telemetry_destination_workspace",
      "workspace_id": "workspace_id"
    }
  ],
  "next_page": "next_page"
}
```

#### Example (Claude Platform on AWS)

```bash
curl https://aws-external-anthropic.$AWS_REGION.api.aws/v1/organizations/telemetry_destinations/$DESTINATION_ID/workspaces \
    -H 'anthropic-version: 2026-10-21' \
    --aws-sigv4 "aws:amz:$AWS_REGION:aws-external-anthropic" \
    --user "$AWS_ACCESS_KEY_ID:$AWS_SECRET_ACCESS_KEY" \
    -H "x-amz-security-token: $AWS_SESSION_TOKEN" \
    -H "anthropic-workspace-id: $ANTHROPIC_AWS_WORKSPACE_ID"
```

#### Example (Google Cloud, Anthropic managed)

```bash
curl https://claude.googleapis.com/v1/projects/$ANTHROPIC_GOOGLE_CLOUD_PROJECT/locations/global/claudeOrganization/invoke/v1/organizations/telemetry_destinations/$DESTINATION_ID/workspaces \
    -H 'anthropic-version: 2026-10-21' \
    -H "Authorization: Bearer $(gcloud auth application-default print-access-token)"
```

### Add a Telemetry Destination Workspace

**POST** `/v1/organizations/telemetry_destinations/{destination_id}/workspaces/{workspace_id}`

Add one workspace to a destination's workspace list.

Under `include` the workspace's spans start going to the destination. Under `exclude` they stop. A list holds at most 1,000 workspaces.

Adding a workspace that is already on the list changes nothing and returns the existing entry. An archived workspace that isn't on the list yet can't be added. A destination whose `workspaces.type` is `all` doesn't have a list, so the API returns 400. To change which workspaces such a destination covers, update its `workspaces`.

See the [OpenTelemetry export guide](https://platform.claude.com/docs/en/manage-claude/opentelemetry/api?sdk=http#choose-workspaces-for-a-destination) to learn more about choosing the workspaces of a destination.

#### Path parameters

- `destination_id: string`

  ID of the destination (`tdst_...`).

- `workspace_id: string`

  ID of the workspace to add (`wrkspc_...`).

#### Headers

- `"anthropic-version": optional string`

  The version of the Claude API you want to use.

  Read more about versioning and our version history [here](https://platform.claude.com/docs/en/api/versioning?sdk=http).

- `"anthropic-beta": optional array of AnthropicBeta`

  Optional header to specify the beta version(s) you want to use.

  - `string`

  - `"computer-use-2024-10-22"`

  - `"computer-use-2025-01-24"`

  - `"output-128k-2025-02-19"`

  - `"mcp-client-2025-04-04"`

  - `"mcp-client-2025-11-20"`

  - `"dev-full-thinking-2025-05-14"`

  - `"interleaved-thinking-2025-05-14"`

  - `"code-execution-2025-05-22"`

  - `"context-1m-2025-08-07"`

  - `"context-management-2025-06-27"`

  - `"model-context-window-exceeded-2025-08-26"`

  - `"fast-mode-2026-02-01"`

  - `"output-300k-2026-03-24"`

  - `"user-profiles-2026-03-24"`

  - `"user-profiles-2026-08-18"`

  - `"user-profiles-2026-09-04"`

  - `"advisor-tool-2026-03-01"`

  - `"managed-agents-2026-04-01"`

  - `"dreaming-2026-04-21"`

  - `"thinking-token-count-2026-05-13"`

  - `"server-side-fallback-2026-06-01"`

  - `"server-side-fallback-2026-07-01"`

  - `"fallback-credit-2026-06-01"`

  - `"fallback-credit-2026-07-01"`

  - `"agent-memory-2026-07-22"`

  - `"mid-conversation-tool-changes-2026-07-01"`

  - `"compact-2026-01-12"`

  - `"computer-use-2025-11-24"`

  - `"mcp-tunnels-2026-06-22"`

  - `"structured-outputs-2025-11-13"`

  - `"task-budgets-2026-03-13"`

  - `"thinking-display-updates-2026-08-18"`

  - `"mid-conversation-output-config-2026-07-01"`

  - `"thinking-binding-controls-2026-08-01"`

  - `"mid-conversation-system-clear-at-2026-08-21"`

  - `"compact-2026-09-04"`

  - `"inline-tools-2026-09-15"`

  - `"mcp-client-2026-09-15"`

  - `"ce-plugins-2026-09-01"`

  - `"spend-limit-reads-2026-09-26"`

  - `"telemetry-destinations-2026-08-11"`

  - `"webhooks-2026-10-07"`

  - `"admin-user-sign-out-2026-10-08"`

  - `"message-threads-2026-08-12"`

  - `"analytics-usage-cost-2026-08-24"`

  - `"experimental-claude-tag-2026-10-21"`

  - `"admin-ip-allowlist-2026-10-22"`

  - `"ce-claude-code-managed-settings-2026-10-06"`

  - `"ce-connectors-2026-09-16"`

  - `"ce-project-tags-2026-10-09"`

  - `"efs-2026-10-01"`

  - `"google-managed-data-controls-2026-09-01"`

  - `"mcp-client-2026-11-21"`

  - `"platform-efs-attestation-2026-11-05"`

  - `"resumption-2026-10-08"`

  - `"thinking-display-titles-2026-12-01"`

  - `"user-profiles-billing-2026-10-01"`

#### Returns

- `BetaTelemetryDestinationWorkspace object`

  A workspace on a telemetry destination's workspace list.

  Under `include`, the destination covers the workspace. Under `exclude`, the destination covers every workspace except this one. The entry doesn't have an `id`. Its `telemetry_destination_id` and `workspace_id` together identify it.

  - `type: "telemetry_destination_workspace"`

  - `created_at: string`

    Time the workspace was added to the list.

    format: date-time

  - `telemetry_destination_id: string`

    ID of the telemetry destination (`tdst_...`).

  - `workspace_id: string`

    ID of the workspace (`wrkspc_...`).

#### Example

```bash
curl https://api.anthropic.com/v1/organizations/telemetry_destinations/$DESTINATION_ID/workspaces/$WORKSPACE_ID \
    -X POST \
    -H 'Content-Length: 0' \
    -H 'anthropic-version: 2026-10-21' \
    -H "Authorization: Bearer $ANTHROPIC_API_KEY"
```

##### Response (200)

```json
{
  "created_at": "2019-12-27T18:11:19.117Z",
  "telemetry_destination_id": "telemetry_destination_id",
  "type": "telemetry_destination_workspace",
  "workspace_id": "workspace_id"
}
```

#### Example (Claude Platform on AWS)

```bash
curl https://aws-external-anthropic.$AWS_REGION.api.aws/v1/organizations/telemetry_destinations/$DESTINATION_ID/workspaces/$WORKSPACE_ID \
    -X POST \
    -H 'anthropic-version: 2026-10-21' \
    --aws-sigv4 "aws:amz:$AWS_REGION:aws-external-anthropic" \
    --user "$AWS_ACCESS_KEY_ID:$AWS_SECRET_ACCESS_KEY" \
    -H "x-amz-security-token: $AWS_SESSION_TOKEN" \
    -H "anthropic-workspace-id: $ANTHROPIC_AWS_WORKSPACE_ID"
```

#### Example (Google Cloud, Anthropic managed)

```bash
curl https://claude.googleapis.com/v1/projects/$ANTHROPIC_GOOGLE_CLOUD_PROJECT/locations/global/claudeOrganization/invoke/v1/organizations/telemetry_destinations/$DESTINATION_ID/workspaces/$WORKSPACE_ID \
    -X POST \
    -H 'Content-Length: 0' \
    -H 'anthropic-version: 2026-10-21' \
    -H "Authorization: Bearer $(gcloud auth application-default print-access-token)"
```

### Remove a Telemetry Destination Workspace

**DELETE** `/v1/organizations/telemetry_destinations/{destination_id}/workspaces/{workspace_id}`

Remove one workspace from a destination's workspace list.

Under `include` the workspace's spans stop going to the destination. Under `exclude` they start. An archived workspace can be removed too.

The API returns 404 when the workspace isn't on the list. A destination whose `workspaces.type` is `all` doesn't have a list, so the API returns 400.

See the [OpenTelemetry export guide](https://platform.claude.com/docs/en/manage-claude/opentelemetry/api?sdk=http#choose-workspaces-for-a-destination) to learn more about choosing the workspaces of a destination.

#### Path parameters

- `destination_id: string`

  ID of the destination (`tdst_...`).

- `workspace_id: string`

  ID of the workspace to remove (`wrkspc_...`).

#### Headers

- `"anthropic-version": optional string`

  The version of the Claude API you want to use.

  Read more about versioning and our version history [here](https://platform.claude.com/docs/en/api/versioning?sdk=http).

- `"anthropic-beta": optional array of AnthropicBeta`

  Optional header to specify the beta version(s) you want to use.

  - `string`

  - `"computer-use-2024-10-22"`

  - `"computer-use-2025-01-24"`

  - `"output-128k-2025-02-19"`

  - `"mcp-client-2025-04-04"`

  - `"mcp-client-2025-11-20"`

  - `"dev-full-thinking-2025-05-14"`

  - `"interleaved-thinking-2025-05-14"`

  - `"code-execution-2025-05-22"`

  - `"context-1m-2025-08-07"`

  - `"context-management-2025-06-27"`

  - `"model-context-window-exceeded-2025-08-26"`

  - `"fast-mode-2026-02-01"`

  - `"output-300k-2026-03-24"`

  - `"user-profiles-2026-03-24"`

  - `"user-profiles-2026-08-18"`

  - `"user-profiles-2026-09-04"`

  - `"advisor-tool-2026-03-01"`

  - `"managed-agents-2026-04-01"`

  - `"dreaming-2026-04-21"`

  - `"thinking-token-count-2026-05-13"`

  - `"server-side-fallback-2026-06-01"`

  - `"server-side-fallback-2026-07-01"`

  - `"fallback-credit-2026-06-01"`

  - `"fallback-credit-2026-07-01"`

  - `"agent-memory-2026-07-22"`

  - `"mid-conversation-tool-changes-2026-07-01"`

  - `"compact-2026-01-12"`

  - `"computer-use-2025-11-24"`

  - `"mcp-tunnels-2026-06-22"`

  - `"structured-outputs-2025-11-13"`

  - `"task-budgets-2026-03-13"`

  - `"thinking-display-updates-2026-08-18"`

  - `"mid-conversation-output-config-2026-07-01"`

  - `"thinking-binding-controls-2026-08-01"`

  - `"mid-conversation-system-clear-at-2026-08-21"`

  - `"compact-2026-09-04"`

  - `"inline-tools-2026-09-15"`

  - `"mcp-client-2026-09-15"`

  - `"ce-plugins-2026-09-01"`

  - `"spend-limit-reads-2026-09-26"`

  - `"telemetry-destinations-2026-08-11"`

  - `"webhooks-2026-10-07"`

  - `"admin-user-sign-out-2026-10-08"`

  - `"message-threads-2026-08-12"`

  - `"analytics-usage-cost-2026-08-24"`

  - `"experimental-claude-tag-2026-10-21"`

  - `"admin-ip-allowlist-2026-10-22"`

  - `"ce-claude-code-managed-settings-2026-10-06"`

  - `"ce-connectors-2026-09-16"`

  - `"ce-project-tags-2026-10-09"`

  - `"efs-2026-10-01"`

  - `"google-managed-data-controls-2026-09-01"`

  - `"mcp-client-2026-11-21"`

  - `"platform-efs-attestation-2026-11-05"`

  - `"resumption-2026-10-08"`

  - `"thinking-display-titles-2026-12-01"`

  - `"user-profiles-billing-2026-10-01"`

#### Returns

- `BetaDeletedTelemetryDestinationWorkspace object`

  Confirmation that a workspace was removed from a destination's list.

  - `type: "telemetry_destination_workspace_deleted"`

  - `telemetry_destination_id: string`

    ID of the telemetry destination (`tdst_...`).

  - `workspace_id: string`

    ID of the workspace that was removed (`wrkspc_...`).

#### Example

```bash
curl https://api.anthropic.com/v1/organizations/telemetry_destinations/$DESTINATION_ID/workspaces/$WORKSPACE_ID \
    -X DELETE \
    -H 'anthropic-version: 2026-10-21' \
    -H "Authorization: Bearer $ANTHROPIC_API_KEY"
```

##### Response (200)

```json
{
  "telemetry_destination_id": "telemetry_destination_id",
  "type": "telemetry_destination_workspace_deleted",
  "workspace_id": "workspace_id"
}
```

#### Example (Claude Platform on AWS)

```bash
curl https://aws-external-anthropic.$AWS_REGION.api.aws/v1/organizations/telemetry_destinations/$DESTINATION_ID/workspaces/$WORKSPACE_ID \
    -X DELETE \
    -H 'anthropic-version: 2026-10-21' \
    --aws-sigv4 "aws:amz:$AWS_REGION:aws-external-anthropic" \
    --user "$AWS_ACCESS_KEY_ID:$AWS_SECRET_ACCESS_KEY" \
    -H "x-amz-security-token: $AWS_SESSION_TOKEN" \
    -H "anthropic-workspace-id: $ANTHROPIC_AWS_WORKSPACE_ID"
```

#### Example (Google Cloud, Anthropic managed)

```bash
curl https://claude.googleapis.com/v1/projects/$ANTHROPIC_GOOGLE_CLOUD_PROJECT/locations/global/claudeOrganization/invoke/v1/organizations/telemetry_destinations/$DESTINATION_ID/workspaces/$WORKSPACE_ID \
    -X DELETE \
    -H 'anthropic-version: 2026-10-21' \
    -H "Authorization: Bearer $(gcloud auth application-default print-access-token)"
```

## Beta › Organization › Webhooks

### Create Organization Webhook Endpoint

**POST** `/v1/organizations/webhooks`

Create an organization webhook endpoint.

An organization webhook endpoint belongs to the organization rather than to one of its workspaces. An organization can have at most 32 organization
webhook endpoints, enabled or disabled.

The response includes the endpoint's signing secret. No read returns it, so store
it when you receive it.

Every request must include the beta header `anthropic-beta: webhooks-2026-10-07`. A request without it returns `404`, exactly as if this API did not exist. Anthropic turns organization webhook endpoints on for each organization; until yours is on, requests also return `404`. Organization webhook endpoints are in beta and are not available to organizations with HIPAA readiness enabled.

#### Headers

- `"anthropic-version": optional string`

  The version of the Claude API you want to use.

  Read more about versioning and our version history [here](https://platform.claude.com/docs/en/api/versioning?sdk=http).

- `"anthropic-beta": array of AnthropicBeta`

  This endpoint is in beta: requests must send `webhooks-2026-10-07` in this header.

  - `string`

  - `"computer-use-2024-10-22"`

  - `"computer-use-2025-01-24"`

  - `"output-128k-2025-02-19"`

  - `"mcp-client-2025-04-04"`

  - `"mcp-client-2025-11-20"`

  - `"dev-full-thinking-2025-05-14"`

  - `"interleaved-thinking-2025-05-14"`

  - `"code-execution-2025-05-22"`

  - `"context-1m-2025-08-07"`

  - `"context-management-2025-06-27"`

  - `"model-context-window-exceeded-2025-08-26"`

  - `"fast-mode-2026-02-01"`

  - `"output-300k-2026-03-24"`

  - `"user-profiles-2026-03-24"`

  - `"user-profiles-2026-08-18"`

  - `"user-profiles-2026-09-04"`

  - `"advisor-tool-2026-03-01"`

  - `"managed-agents-2026-04-01"`

  - `"dreaming-2026-04-21"`

  - `"thinking-token-count-2026-05-13"`

  - `"server-side-fallback-2026-06-01"`

  - `"server-side-fallback-2026-07-01"`

  - `"fallback-credit-2026-06-01"`

  - `"fallback-credit-2026-07-01"`

  - `"agent-memory-2026-07-22"`

  - `"mid-conversation-tool-changes-2026-07-01"`

  - `"compact-2026-01-12"`

  - `"computer-use-2025-11-24"`

  - `"mcp-tunnels-2026-06-22"`

  - `"structured-outputs-2025-11-13"`

  - `"task-budgets-2026-03-13"`

  - `"thinking-display-updates-2026-08-18"`

  - `"mid-conversation-output-config-2026-07-01"`

  - `"thinking-binding-controls-2026-08-01"`

  - `"mid-conversation-system-clear-at-2026-08-21"`

  - `"compact-2026-09-04"`

  - `"inline-tools-2026-09-15"`

  - `"mcp-client-2026-09-15"`

  - `"ce-plugins-2026-09-01"`

  - `"spend-limit-reads-2026-09-26"`

  - `"telemetry-destinations-2026-08-11"`

  - `"webhooks-2026-10-07"`

  - `"admin-user-sign-out-2026-10-08"`

  - `"message-threads-2026-08-12"`

  - `"analytics-usage-cost-2026-08-24"`

  - `"experimental-claude-tag-2026-10-21"`

  - `"admin-ip-allowlist-2026-10-22"`

  - `"ce-claude-code-managed-settings-2026-10-06"`

  - `"ce-connectors-2026-09-16"`

  - `"ce-project-tags-2026-10-09"`

  - `"efs-2026-10-01"`

  - `"google-managed-data-controls-2026-09-01"`

  - `"mcp-client-2026-11-21"`

  - `"platform-efs-attestation-2026-11-05"`

  - `"resumption-2026-10-08"`

  - `"thinking-display-titles-2026-12-01"`

  - `"user-profiles-billing-2026-10-01"`

#### Body parameters

- `enabled_events: array of "external_key.failed" or "external_key.recovered" or "external_storage.failed" or 4 more`

  The event types to deliver to the endpoint. Must list at least one.

  - `"external_key.failed"`

  - `"external_key.recovered"`

  - `"external_storage.failed"`

  - `"external_storage.recovered"`

  - `"user_profile.enforcement_action_opened"`

  - `"user_profile.enforcement_action_resolved"`

  - `"user_profile.program_status_updated"`

- `url: string`

  The HTTPS URL that deliveries are sent to.

  minLength: 1

- `description: optional string`

  Notes about the endpoint.

- `name: optional string`

  A short label for the endpoint.

#### Returns

- `BetaNewOrganizationWebhookEndpoint object`

  A new organization webhook endpoint, with its signing secret.

  - `id: string`

    ID of the webhook endpoint.

  - `created_at: string`

    When the endpoint was created, in RFC 3339 format.

    format: date-time

  - `description: string`

    Notes about the endpoint. An empty string when none were given.

  - `disabled_reason: string`

    Why Anthropic disabled the endpoint automatically. An empty string when the endpoint is enabled, or when you disabled it.

  - `enabled_events: array of "external_key.failed" or "external_key.recovered" or "external_storage.failed" or 4 more`

    The event types delivered to the endpoint.

    - `"external_key.failed"`

    - `"external_key.recovered"`

    - `"external_storage.failed"`

    - `"external_storage.recovered"`

    - `"user_profile.enforcement_action_opened"`

    - `"user_profile.enforcement_action_resolved"`

    - `"user_profile.program_status_updated"`

  - `name: string`

    A short label for the endpoint. An empty string when none was given.

  - `signing_secret: string`

    The secret Anthropic signs deliveries to the endpoint with (prefix `whsec_`). No other response returns it, so store it now. To replace it, regenerate the signing secret.

  - `state: BetaOrganizationWebhookEndpointState`

    Whether deliveries are sent to the endpoint.

    - `"disabled"`

    - `"enabled"`

  - `updated_at: string`

    When the endpoint was last changed, in RFC 3339 format.

    format: date-time

  - `url: string`

    The HTTPS URL that deliveries are sent to.

#### Example

```bash
curl https://api.anthropic.com/v1/organizations/webhooks \
    -H 'Content-Type: application/json' \
    -H 'anthropic-version: 2026-10-21' \
    -H 'anthropic-beta: webhooks-2026-10-07' \
    -H "Authorization: Bearer $ANTHROPIC_API_KEY" \
    -d '{
          "enabled_events": [
            "user_profile.enforcement_action_opened",
            "user_profile.enforcement_action_resolved"
          ],
          "url": "https://example.com/anthropic-webhooks",
          "name": "Enforcement actions"
        }'
```

##### Response (200)

```json
{
  "id": "id",
  "created_at": "2019-12-27T18:11:19.117Z",
  "description": "description",
  "disabled_reason": "disabled_reason",
  "enabled_events": [
    "external_key.failed"
  ],
  "name": "name",
  "signing_secret": "signing_secret",
  "state": "disabled",
  "updated_at": "2019-12-27T18:11:19.117Z",
  "url": "url"
}
```

### List Organization Webhook Endpoints

**GET** `/v1/organizations/webhooks`

List the organization's webhook endpoints.

An organization webhook endpoint belongs to the organization rather than to one of its workspaces. The list does not include webhook endpoints that
belong to a workspace.

Every request must include the beta header `anthropic-beta: webhooks-2026-10-07`. A request without it returns `404`, exactly as if this API did not exist. Anthropic turns organization webhook endpoints on for each organization; until yours is on, requests also return `404`. Organization webhook endpoints are in beta and are not available to organizations with HIPAA readiness enabled.

#### Query parameters

- `after_id: optional string`

  ID of the object to use as a cursor for pagination. When provided, returns the page of results immediately after this object.

- `before_id: optional string`

  ID of a webhook endpoint to use as a cursor. Returns the first `limit` endpoints that come before it in list order, not the `limit` endpoints just before it.

- `limit: optional number`

  Number of items to return per page, up to `100`. The default, `0`, means `20`.

  default: 0, minimum: 0, maximum: 100

- `order: optional "asc" or "desc"`

  Sort order by `created_at`. Defaults to `desc`, newest first.

  - `"asc"`

  - `"desc"`

#### Headers

- `"anthropic-version": optional string`

  The version of the Claude API you want to use.

  Read more about versioning and our version history [here](https://platform.claude.com/docs/en/api/versioning?sdk=http).

- `"anthropic-beta": array of AnthropicBeta`

  This endpoint is in beta: requests must send `webhooks-2026-10-07` in this header.

  - `string`

  - `"computer-use-2024-10-22"`

  - `"computer-use-2025-01-24"`

  - `"output-128k-2025-02-19"`

  - `"mcp-client-2025-04-04"`

  - `"mcp-client-2025-11-20"`

  - `"dev-full-thinking-2025-05-14"`

  - `"interleaved-thinking-2025-05-14"`

  - `"code-execution-2025-05-22"`

  - `"context-1m-2025-08-07"`

  - `"context-management-2025-06-27"`

  - `"model-context-window-exceeded-2025-08-26"`

  - `"fast-mode-2026-02-01"`

  - `"output-300k-2026-03-24"`

  - `"user-profiles-2026-03-24"`

  - `"user-profiles-2026-08-18"`

  - `"user-profiles-2026-09-04"`

  - `"advisor-tool-2026-03-01"`

  - `"managed-agents-2026-04-01"`

  - `"dreaming-2026-04-21"`

  - `"thinking-token-count-2026-05-13"`

  - `"server-side-fallback-2026-06-01"`

  - `"server-side-fallback-2026-07-01"`

  - `"fallback-credit-2026-06-01"`

  - `"fallback-credit-2026-07-01"`

  - `"agent-memory-2026-07-22"`

  - `"mid-conversation-tool-changes-2026-07-01"`

  - `"compact-2026-01-12"`

  - `"computer-use-2025-11-24"`

  - `"mcp-tunnels-2026-06-22"`

  - `"structured-outputs-2025-11-13"`

  - `"task-budgets-2026-03-13"`

  - `"thinking-display-updates-2026-08-18"`

  - `"mid-conversation-output-config-2026-07-01"`

  - `"thinking-binding-controls-2026-08-01"`

  - `"mid-conversation-system-clear-at-2026-08-21"`

  - `"compact-2026-09-04"`

  - `"inline-tools-2026-09-15"`

  - `"mcp-client-2026-09-15"`

  - `"ce-plugins-2026-09-01"`

  - `"spend-limit-reads-2026-09-26"`

  - `"telemetry-destinations-2026-08-11"`

  - `"webhooks-2026-10-07"`

  - `"admin-user-sign-out-2026-10-08"`

  - `"message-threads-2026-08-12"`

  - `"analytics-usage-cost-2026-08-24"`

  - `"experimental-claude-tag-2026-10-21"`

  - `"admin-ip-allowlist-2026-10-22"`

  - `"ce-claude-code-managed-settings-2026-10-06"`

  - `"ce-connectors-2026-09-16"`

  - `"ce-project-tags-2026-10-09"`

  - `"efs-2026-10-01"`

  - `"google-managed-data-controls-2026-09-01"`

  - `"mcp-client-2026-11-21"`

  - `"platform-efs-attestation-2026-11-05"`

  - `"resumption-2026-10-08"`

  - `"thinking-display-titles-2026-12-01"`

  - `"user-profiles-billing-2026-10-01"`

#### Returns

- `data: array of BetaOrganizationWebhookEndpoint`

  The organization webhook endpoints on this page.

  - `id: string`

    ID of the webhook endpoint.

  - `created_at: string`

    When the endpoint was created, in RFC 3339 format.

    format: date-time

  - `description: string`

    Notes about the endpoint. An empty string when none were given.

  - `disabled_reason: string`

    Why Anthropic disabled the endpoint automatically. An empty string when the endpoint is enabled, or when you disabled it.

  - `enabled_events: array of "external_key.failed" or "external_key.recovered" or "external_storage.failed" or 4 more`

    The event types delivered to the endpoint.

    - `"external_key.failed"`

    - `"external_key.recovered"`

    - `"external_storage.failed"`

    - `"external_storage.recovered"`

    - `"user_profile.enforcement_action_opened"`

    - `"user_profile.enforcement_action_resolved"`

    - `"user_profile.program_status_updated"`

  - `name: string`

    A short label for the endpoint. An empty string when none was given.

  - `state: BetaOrganizationWebhookEndpointState`

    Whether deliveries are sent to the endpoint.

    - `"disabled"`

    - `"enabled"`

  - `updated_at: string`

    When the endpoint was last changed, in RFC 3339 format.

    format: date-time

  - `url: string`

    The HTTPS URL that deliveries are sent to.

- `has_more: boolean`

  Whether more endpoints follow this page in list order. With `before_id`, only endpoints before the cursor count.

- `first_id: optional string or null`

  First ID in the `data` list.

- `last_id: optional string or null`

  Last ID in the `data` list. Can be used as the `after_id` for the next page.

#### Example

```bash
curl https://api.anthropic.com/v1/organizations/webhooks \
    -H 'anthropic-version: 2026-10-21' \
    -H 'anthropic-beta: webhooks-2026-10-07' \
    -H "Authorization: Bearer $ANTHROPIC_API_KEY"
```

##### Response (200)

```json
{
  "data": [
    {
      "id": "id",
      "created_at": "2019-12-27T18:11:19.117Z",
      "description": "description",
      "disabled_reason": "disabled_reason",
      "enabled_events": [
        "external_key.failed"
      ],
      "name": "name",
      "state": "disabled",
      "updated_at": "2019-12-27T18:11:19.117Z",
      "url": "url"
    }
  ],
  "has_more": true,
  "first_id": "first_id",
  "last_id": "last_id"
}
```

### Get Organization Webhook Endpoint

**GET** `/v1/organizations/webhooks/{webhook_endpoint_id}`

Retrieve an organization webhook endpoint by ID.

Every request must include the beta header `anthropic-beta: webhooks-2026-10-07`. A request without it returns `404`, exactly as if this API did not exist. Anthropic turns organization webhook endpoints on for each organization; until yours is on, requests also return `404`. Organization webhook endpoints are in beta and are not available to organizations with HIPAA readiness enabled.

#### Path parameters

- `webhook_endpoint_id: string`

  ID of the webhook endpoint.

  maxLength: 2048

#### Headers

- `"anthropic-version": optional string`

  The version of the Claude API you want to use.

  Read more about versioning and our version history [here](https://platform.claude.com/docs/en/api/versioning?sdk=http).

- `"anthropic-beta": array of AnthropicBeta`

  This endpoint is in beta: requests must send `webhooks-2026-10-07` in this header.

  - `string`

  - `"computer-use-2024-10-22"`

  - `"computer-use-2025-01-24"`

  - `"output-128k-2025-02-19"`

  - `"mcp-client-2025-04-04"`

  - `"mcp-client-2025-11-20"`

  - `"dev-full-thinking-2025-05-14"`

  - `"interleaved-thinking-2025-05-14"`

  - `"code-execution-2025-05-22"`

  - `"context-1m-2025-08-07"`

  - `"context-management-2025-06-27"`

  - `"model-context-window-exceeded-2025-08-26"`

  - `"fast-mode-2026-02-01"`

  - `"output-300k-2026-03-24"`

  - `"user-profiles-2026-03-24"`

  - `"user-profiles-2026-08-18"`

  - `"user-profiles-2026-09-04"`

  - `"advisor-tool-2026-03-01"`

  - `"managed-agents-2026-04-01"`

  - `"dreaming-2026-04-21"`

  - `"thinking-token-count-2026-05-13"`

  - `"server-side-fallback-2026-06-01"`

  - `"server-side-fallback-2026-07-01"`

  - `"fallback-credit-2026-06-01"`

  - `"fallback-credit-2026-07-01"`

  - `"agent-memory-2026-07-22"`

  - `"mid-conversation-tool-changes-2026-07-01"`

  - `"compact-2026-01-12"`

  - `"computer-use-2025-11-24"`

  - `"mcp-tunnels-2026-06-22"`

  - `"structured-outputs-2025-11-13"`

  - `"task-budgets-2026-03-13"`

  - `"thinking-display-updates-2026-08-18"`

  - `"mid-conversation-output-config-2026-07-01"`

  - `"thinking-binding-controls-2026-08-01"`

  - `"mid-conversation-system-clear-at-2026-08-21"`

  - `"compact-2026-09-04"`

  - `"inline-tools-2026-09-15"`

  - `"mcp-client-2026-09-15"`

  - `"ce-plugins-2026-09-01"`

  - `"spend-limit-reads-2026-09-26"`

  - `"telemetry-destinations-2026-08-11"`

  - `"webhooks-2026-10-07"`

  - `"admin-user-sign-out-2026-10-08"`

  - `"message-threads-2026-08-12"`

  - `"analytics-usage-cost-2026-08-24"`

  - `"experimental-claude-tag-2026-10-21"`

  - `"admin-ip-allowlist-2026-10-22"`

  - `"ce-claude-code-managed-settings-2026-10-06"`

  - `"ce-connectors-2026-09-16"`

  - `"ce-project-tags-2026-10-09"`

  - `"efs-2026-10-01"`

  - `"google-managed-data-controls-2026-09-01"`

  - `"mcp-client-2026-11-21"`

  - `"platform-efs-attestation-2026-11-05"`

  - `"resumption-2026-10-08"`

  - `"thinking-display-titles-2026-12-01"`

  - `"user-profiles-billing-2026-10-01"`

#### Returns

- `BetaOrganizationWebhookEndpoint object`

  A webhook endpoint that belongs to the organization rather than to one of
  its workspaces.

  - `id: string`

    ID of the webhook endpoint.

  - `created_at: string`

    When the endpoint was created, in RFC 3339 format.

    format: date-time

  - `description: string`

    Notes about the endpoint. An empty string when none were given.

  - `disabled_reason: string`

    Why Anthropic disabled the endpoint automatically. An empty string when the endpoint is enabled, or when you disabled it.

  - `enabled_events: array of "external_key.failed" or "external_key.recovered" or "external_storage.failed" or 4 more`

    The event types delivered to the endpoint.

    - `"external_key.failed"`

    - `"external_key.recovered"`

    - `"external_storage.failed"`

    - `"external_storage.recovered"`

    - `"user_profile.enforcement_action_opened"`

    - `"user_profile.enforcement_action_resolved"`

    - `"user_profile.program_status_updated"`

  - `name: string`

    A short label for the endpoint. An empty string when none was given.

  - `state: BetaOrganizationWebhookEndpointState`

    Whether deliveries are sent to the endpoint.

    - `"disabled"`

    - `"enabled"`

  - `updated_at: string`

    When the endpoint was last changed, in RFC 3339 format.

    format: date-time

  - `url: string`

    The HTTPS URL that deliveries are sent to.

#### Example

```bash
curl https://api.anthropic.com/v1/organizations/webhooks/$WEBHOOK_ENDPOINT_ID \
    -H 'anthropic-version: 2026-10-21' \
    -H 'anthropic-beta: webhooks-2026-10-07' \
    -H "Authorization: Bearer $ANTHROPIC_API_KEY"
```

##### Response (200)

```json
{
  "id": "id",
  "created_at": "2019-12-27T18:11:19.117Z",
  "description": "description",
  "disabled_reason": "disabled_reason",
  "enabled_events": [
    "external_key.failed"
  ],
  "name": "name",
  "state": "disabled",
  "updated_at": "2019-12-27T18:11:19.117Z",
  "url": "url"
}
```

### Update Organization Webhook Endpoint

**POST** `/v1/organizations/webhooks/{webhook_endpoint_id}`

Update an organization webhook endpoint. Only the fields you send are changed.

Every request must include the beta header `anthropic-beta: webhooks-2026-10-07`. A request without it returns `404`, exactly as if this API did not exist. Anthropic turns organization webhook endpoints on for each organization; until yours is on, requests also return `404`. Organization webhook endpoints are in beta and are not available to organizations with HIPAA readiness enabled.

#### Path parameters

- `webhook_endpoint_id: string`

  ID of the webhook endpoint.

  maxLength: 2048

#### Headers

- `"anthropic-version": optional string`

  The version of the Claude API you want to use.

  Read more about versioning and our version history [here](https://platform.claude.com/docs/en/api/versioning?sdk=http).

- `"anthropic-beta": array of AnthropicBeta`

  This endpoint is in beta: requests must send `webhooks-2026-10-07` in this header.

  - `string`

  - `"computer-use-2024-10-22"`

  - `"computer-use-2025-01-24"`

  - `"output-128k-2025-02-19"`

  - `"mcp-client-2025-04-04"`

  - `"mcp-client-2025-11-20"`

  - `"dev-full-thinking-2025-05-14"`

  - `"interleaved-thinking-2025-05-14"`

  - `"code-execution-2025-05-22"`

  - `"context-1m-2025-08-07"`

  - `"context-management-2025-06-27"`

  - `"model-context-window-exceeded-2025-08-26"`

  - `"fast-mode-2026-02-01"`

  - `"output-300k-2026-03-24"`

  - `"user-profiles-2026-03-24"`

  - `"user-profiles-2026-08-18"`

  - `"user-profiles-2026-09-04"`

  - `"advisor-tool-2026-03-01"`

  - `"managed-agents-2026-04-01"`

  - `"dreaming-2026-04-21"`

  - `"thinking-token-count-2026-05-13"`

  - `"server-side-fallback-2026-06-01"`

  - `"server-side-fallback-2026-07-01"`

  - `"fallback-credit-2026-06-01"`

  - `"fallback-credit-2026-07-01"`

  - `"agent-memory-2026-07-22"`

  - `"mid-conversation-tool-changes-2026-07-01"`

  - `"compact-2026-01-12"`

  - `"computer-use-2025-11-24"`

  - `"mcp-tunnels-2026-06-22"`

  - `"structured-outputs-2025-11-13"`

  - `"task-budgets-2026-03-13"`

  - `"thinking-display-updates-2026-08-18"`

  - `"mid-conversation-output-config-2026-07-01"`

  - `"thinking-binding-controls-2026-08-01"`

  - `"mid-conversation-system-clear-at-2026-08-21"`

  - `"compact-2026-09-04"`

  - `"inline-tools-2026-09-15"`

  - `"mcp-client-2026-09-15"`

  - `"ce-plugins-2026-09-01"`

  - `"spend-limit-reads-2026-09-26"`

  - `"telemetry-destinations-2026-08-11"`

  - `"webhooks-2026-10-07"`

  - `"admin-user-sign-out-2026-10-08"`

  - `"message-threads-2026-08-12"`

  - `"analytics-usage-cost-2026-08-24"`

  - `"experimental-claude-tag-2026-10-21"`

  - `"admin-ip-allowlist-2026-10-22"`

  - `"ce-claude-code-managed-settings-2026-10-06"`

  - `"ce-connectors-2026-09-16"`

  - `"ce-project-tags-2026-10-09"`

  - `"efs-2026-10-01"`

  - `"google-managed-data-controls-2026-09-01"`

  - `"mcp-client-2026-11-21"`

  - `"platform-efs-attestation-2026-11-05"`

  - `"resumption-2026-10-08"`

  - `"thinking-display-titles-2026-12-01"`

  - `"user-profiles-billing-2026-10-01"`

#### Body parameters

- `description: optional string`

  Notes about the endpoint.

- `enabled_events: optional array of "external_key.failed" or "external_key.recovered" or "external_storage.failed" or 4 more`

  The event types to deliver to the endpoint. Replaces the whole set; an empty list leaves it unchanged.

  - `"external_key.failed"`

  - `"external_key.recovered"`

  - `"external_storage.failed"`

  - `"external_storage.recovered"`

  - `"user_profile.enforcement_action_opened"`

  - `"user_profile.enforcement_action_resolved"`

  - `"user_profile.program_status_updated"`

- `name: optional string`

  A short label for the endpoint.

- `state: optional "disabled" or "enabled"`

  `disabled` stops deliveries. `enabled` resumes them and clears `disabled_reason`. Events that happen while the endpoint is disabled are never delivered.

  - `"disabled"`

  - `"enabled"`

- `url: optional string`

  The HTTPS URL that deliveries are sent to.

  minLength: 1

#### Returns

- `BetaOrganizationWebhookEndpoint object`

  A webhook endpoint that belongs to the organization rather than to one of
  its workspaces.

  - `id: string`

    ID of the webhook endpoint.

  - `created_at: string`

    When the endpoint was created, in RFC 3339 format.

    format: date-time

  - `description: string`

    Notes about the endpoint. An empty string when none were given.

  - `disabled_reason: string`

    Why Anthropic disabled the endpoint automatically. An empty string when the endpoint is enabled, or when you disabled it.

  - `enabled_events: array of "external_key.failed" or "external_key.recovered" or "external_storage.failed" or 4 more`

    The event types delivered to the endpoint.

    - `"external_key.failed"`

    - `"external_key.recovered"`

    - `"external_storage.failed"`

    - `"external_storage.recovered"`

    - `"user_profile.enforcement_action_opened"`

    - `"user_profile.enforcement_action_resolved"`

    - `"user_profile.program_status_updated"`

  - `name: string`

    A short label for the endpoint. An empty string when none was given.

  - `state: BetaOrganizationWebhookEndpointState`

    Whether deliveries are sent to the endpoint.

    - `"disabled"`

    - `"enabled"`

  - `updated_at: string`

    When the endpoint was last changed, in RFC 3339 format.

    format: date-time

  - `url: string`

    The HTTPS URL that deliveries are sent to.

#### Example

```bash
curl https://api.anthropic.com/v1/organizations/webhooks/$WEBHOOK_ENDPOINT_ID \
    -H 'Content-Type: application/json' \
    -H 'anthropic-version: 2026-10-21' \
    -H 'anthropic-beta: webhooks-2026-10-07' \
    -H "Authorization: Bearer $ANTHROPIC_API_KEY" \
    -d '{}'
```

##### Response (200)

```json
{
  "id": "id",
  "created_at": "2019-12-27T18:11:19.117Z",
  "description": "description",
  "disabled_reason": "disabled_reason",
  "enabled_events": [
    "external_key.failed"
  ],
  "name": "name",
  "state": "disabled",
  "updated_at": "2019-12-27T18:11:19.117Z",
  "url": "url"
}
```

### Delete Organization Webhook Endpoint

**DELETE** `/v1/organizations/webhooks/{webhook_endpoint_id}`

Delete an organization webhook endpoint.

Every request must include the beta header `anthropic-beta: webhooks-2026-10-07`. A request without it returns `404`, exactly as if this API did not exist. Anthropic turns organization webhook endpoints on for each organization; until yours is on, requests also return `404`. Organization webhook endpoints are in beta and are not available to organizations with HIPAA readiness enabled.

#### Path parameters

- `webhook_endpoint_id: string`

  ID of the webhook endpoint.

  maxLength: 2048

#### Headers

- `"anthropic-version": optional string`

  The version of the Claude API you want to use.

  Read more about versioning and our version history [here](https://platform.claude.com/docs/en/api/versioning?sdk=http).

- `"anthropic-beta": array of AnthropicBeta`

  This endpoint is in beta: requests must send `webhooks-2026-10-07` in this header.

  - `string`

  - `"computer-use-2024-10-22"`

  - `"computer-use-2025-01-24"`

  - `"output-128k-2025-02-19"`

  - `"mcp-client-2025-04-04"`

  - `"mcp-client-2025-11-20"`

  - `"dev-full-thinking-2025-05-14"`

  - `"interleaved-thinking-2025-05-14"`

  - `"code-execution-2025-05-22"`

  - `"context-1m-2025-08-07"`

  - `"context-management-2025-06-27"`

  - `"model-context-window-exceeded-2025-08-26"`

  - `"fast-mode-2026-02-01"`

  - `"output-300k-2026-03-24"`

  - `"user-profiles-2026-03-24"`

  - `"user-profiles-2026-08-18"`

  - `"user-profiles-2026-09-04"`

  - `"advisor-tool-2026-03-01"`

  - `"managed-agents-2026-04-01"`

  - `"dreaming-2026-04-21"`

  - `"thinking-token-count-2026-05-13"`

  - `"server-side-fallback-2026-06-01"`

  - `"server-side-fallback-2026-07-01"`

  - `"fallback-credit-2026-06-01"`

  - `"fallback-credit-2026-07-01"`

  - `"agent-memory-2026-07-22"`

  - `"mid-conversation-tool-changes-2026-07-01"`

  - `"compact-2026-01-12"`

  - `"computer-use-2025-11-24"`

  - `"mcp-tunnels-2026-06-22"`

  - `"structured-outputs-2025-11-13"`

  - `"task-budgets-2026-03-13"`

  - `"thinking-display-updates-2026-08-18"`

  - `"mid-conversation-output-config-2026-07-01"`

  - `"thinking-binding-controls-2026-08-01"`

  - `"mid-conversation-system-clear-at-2026-08-21"`

  - `"compact-2026-09-04"`

  - `"inline-tools-2026-09-15"`

  - `"mcp-client-2026-09-15"`

  - `"ce-plugins-2026-09-01"`

  - `"spend-limit-reads-2026-09-26"`

  - `"telemetry-destinations-2026-08-11"`

  - `"webhooks-2026-10-07"`

  - `"admin-user-sign-out-2026-10-08"`

  - `"message-threads-2026-08-12"`

  - `"analytics-usage-cost-2026-08-24"`

  - `"experimental-claude-tag-2026-10-21"`

  - `"admin-ip-allowlist-2026-10-22"`

  - `"ce-claude-code-managed-settings-2026-10-06"`

  - `"ce-connectors-2026-09-16"`

  - `"ce-project-tags-2026-10-09"`

  - `"efs-2026-10-01"`

  - `"google-managed-data-controls-2026-09-01"`

  - `"mcp-client-2026-11-21"`

  - `"platform-efs-attestation-2026-11-05"`

  - `"resumption-2026-10-08"`

  - `"thinking-display-titles-2026-12-01"`

  - `"user-profiles-billing-2026-10-01"`

#### Returns

- `BetaDeletedOrganizationWebhookEndpoint object`

  A deleted organization webhook endpoint.

  - `type: "webhook_endpoint_deleted"`

    Always `webhook_endpoint_deleted`.

    default: webhook_endpoint_deleted

  - `webhook_endpoint_id: string`

    ID of the deleted webhook endpoint.

  - `id: string`

    **Deprecated**: Use `webhook_endpoint_id` instead; `id` always has the same value.

    ID of the deleted webhook endpoint.

#### Errors

Any method can also return the general [HTTP errors](https://platform.claude.com/docs/en/api/errors?sdk=http).

Each code below is the value of `error.details.error_code` in the response body.

- `sandbox_egress_restricted` (HTTP status 403)

  The request came from a Claude sandbox with restricted network access, which is not allowed to make this request. Send it from outside the sandbox, or from a sandbox with unrestricted network access.

#### Example

```bash
curl https://api.anthropic.com/v1/organizations/webhooks/$WEBHOOK_ENDPOINT_ID \
    -X DELETE \
    -H 'anthropic-version: 2026-10-21' \
    -H 'anthropic-beta: webhooks-2026-10-07' \
    -H "Authorization: Bearer $ANTHROPIC_API_KEY"
```

##### Response (200)

```json
{
  "id": "id",
  "type": "webhook_endpoint_deleted",
  "webhook_endpoint_id": "webhook_endpoint_id"
}
```

### Regenerate Organization Webhook Endpoint Signing Secret

**POST** `/v1/organizations/webhooks/{webhook_endpoint_id}/regenerate_signing_secret`

Replace an organization webhook endpoint's signing secret. The old secret stops
working immediately. The new secret is returned only in this response.

Every request must include the beta header `anthropic-beta: webhooks-2026-10-07`. A request without it returns `404`, exactly as if this API did not exist. Anthropic turns organization webhook endpoints on for each organization; until yours is on, requests also return `404`. Organization webhook endpoints are in beta and are not available to organizations with HIPAA readiness enabled.

#### Path parameters

- `webhook_endpoint_id: string`

  ID of the webhook endpoint.

  maxLength: 2048

#### Headers

- `"anthropic-version": optional string`

  The version of the Claude API you want to use.

  Read more about versioning and our version history [here](https://platform.claude.com/docs/en/api/versioning?sdk=http).

- `"anthropic-beta": array of AnthropicBeta`

  This endpoint is in beta: requests must send `webhooks-2026-10-07` in this header.

  - `string`

  - `"computer-use-2024-10-22"`

  - `"computer-use-2025-01-24"`

  - `"output-128k-2025-02-19"`

  - `"mcp-client-2025-04-04"`

  - `"mcp-client-2025-11-20"`

  - `"dev-full-thinking-2025-05-14"`

  - `"interleaved-thinking-2025-05-14"`

  - `"code-execution-2025-05-22"`

  - `"context-1m-2025-08-07"`

  - `"context-management-2025-06-27"`

  - `"model-context-window-exceeded-2025-08-26"`

  - `"fast-mode-2026-02-01"`

  - `"output-300k-2026-03-24"`

  - `"user-profiles-2026-03-24"`

  - `"user-profiles-2026-08-18"`

  - `"user-profiles-2026-09-04"`

  - `"advisor-tool-2026-03-01"`

  - `"managed-agents-2026-04-01"`

  - `"dreaming-2026-04-21"`

  - `"thinking-token-count-2026-05-13"`

  - `"server-side-fallback-2026-06-01"`

  - `"server-side-fallback-2026-07-01"`

  - `"fallback-credit-2026-06-01"`

  - `"fallback-credit-2026-07-01"`

  - `"agent-memory-2026-07-22"`

  - `"mid-conversation-tool-changes-2026-07-01"`

  - `"compact-2026-01-12"`

  - `"computer-use-2025-11-24"`

  - `"mcp-tunnels-2026-06-22"`

  - `"structured-outputs-2025-11-13"`

  - `"task-budgets-2026-03-13"`

  - `"thinking-display-updates-2026-08-18"`

  - `"mid-conversation-output-config-2026-07-01"`

  - `"thinking-binding-controls-2026-08-01"`

  - `"mid-conversation-system-clear-at-2026-08-21"`

  - `"compact-2026-09-04"`

  - `"inline-tools-2026-09-15"`

  - `"mcp-client-2026-09-15"`

  - `"ce-plugins-2026-09-01"`

  - `"spend-limit-reads-2026-09-26"`

  - `"telemetry-destinations-2026-08-11"`

  - `"webhooks-2026-10-07"`

  - `"admin-user-sign-out-2026-10-08"`

  - `"message-threads-2026-08-12"`

  - `"analytics-usage-cost-2026-08-24"`

  - `"experimental-claude-tag-2026-10-21"`

  - `"admin-ip-allowlist-2026-10-22"`

  - `"ce-claude-code-managed-settings-2026-10-06"`

  - `"ce-connectors-2026-09-16"`

  - `"ce-project-tags-2026-10-09"`

  - `"efs-2026-10-01"`

  - `"google-managed-data-controls-2026-09-01"`

  - `"mcp-client-2026-11-21"`

  - `"platform-efs-attestation-2026-11-05"`

  - `"resumption-2026-10-08"`

  - `"thinking-display-titles-2026-12-01"`

  - `"user-profiles-billing-2026-10-01"`

#### Returns

- `BetaOrganizationWebhookEndpointSigningSecret object`

  An organization webhook endpoint's new signing secret.

  - `signing_secret: string`

    The new signing secret. Deliveries are signed with it from now on, and no other response returns it.

#### Errors

Any method can also return the general [HTTP errors](https://platform.claude.com/docs/en/api/errors?sdk=http).

Each code below is the value of `error.details.error_code` in the response body.

- `sandbox_egress_restricted` (HTTP status 403)

  The request came from a Claude sandbox with restricted network access, which is not allowed to make this request. Send it from outside the sandbox, or from a sandbox with unrestricted network access.

#### Example

```bash
curl https://api.anthropic.com/v1/organizations/webhooks/$WEBHOOK_ENDPOINT_ID/regenerate_signing_secret \
    -X POST \
    -H 'Content-Length: 0' \
    -H 'anthropic-version: 2026-10-21' \
    -H 'anthropic-beta: webhooks-2026-10-07' \
    -H "Authorization: Bearer $ANTHROPIC_API_KEY"
```

##### Response (200)

```json
{
  "signing_secret": "signing_secret"
}
```

## Beta › Organization › Apps › Project Tag Keys

### List Project Tag Keys

**GET** `/v1/organizations/apps/project_tag_keys`

List the organization's tag keys, newest first.

**Accepted credentials:** an organization-level Admin API key with the `read:project_tags` scope.

Every request must include the beta header `anthropic-beta: ce-project-tags-2026-10-09`. The SDKs and the `ant` CLI send it for you. A request without it, or from an organization that doesn't have access to project tags, returns `404`. The Admin API for project tags is in beta for eligible Claude Enterprise organizations. See [Before you begin](https://platform.claude.com/docs/en/manage-claude/project-tags?sdk=http#before-you-begin).

#### Query parameters

- `include_archived: optional boolean`

  Whether to include archived tag keys. Defaults to `false`.

  default: false

- `limit: optional number`

  Number of items to return per page.

  Defaults to `20`. Ranges from `1` to `1000`.

  default: 20, minimum: 1, maximum: 1000

- `page: optional string`

  Cursor from the previous response's `next_page`. Send it with the same `include_archived` as that request. Otherwise, the request returns `400`.

  maxLength: 1024

#### Headers

- `"anthropic-version": optional string`

  The version of the Claude API you want to use.

  Read more about versioning and our version history [here](https://platform.claude.com/docs/en/api/versioning?sdk=http).

- `"anthropic-beta": array of AnthropicBeta`

  This endpoint is in beta: requests must send `ce-project-tags-2026-10-09` in this header.

  - `string`

  - `"computer-use-2024-10-22"`

  - `"computer-use-2025-01-24"`

  - `"output-128k-2025-02-19"`

  - `"mcp-client-2025-04-04"`

  - `"mcp-client-2025-11-20"`

  - `"dev-full-thinking-2025-05-14"`

  - `"interleaved-thinking-2025-05-14"`

  - `"code-execution-2025-05-22"`

  - `"context-1m-2025-08-07"`

  - `"context-management-2025-06-27"`

  - `"model-context-window-exceeded-2025-08-26"`

  - `"fast-mode-2026-02-01"`

  - `"output-300k-2026-03-24"`

  - `"user-profiles-2026-03-24"`

  - `"user-profiles-2026-08-18"`

  - `"user-profiles-2026-09-04"`

  - `"advisor-tool-2026-03-01"`

  - `"managed-agents-2026-04-01"`

  - `"dreaming-2026-04-21"`

  - `"thinking-token-count-2026-05-13"`

  - `"server-side-fallback-2026-06-01"`

  - `"server-side-fallback-2026-07-01"`

  - `"fallback-credit-2026-06-01"`

  - `"fallback-credit-2026-07-01"`

  - `"agent-memory-2026-07-22"`

  - `"mid-conversation-tool-changes-2026-07-01"`

  - `"compact-2026-01-12"`

  - `"computer-use-2025-11-24"`

  - `"mcp-tunnels-2026-06-22"`

  - `"structured-outputs-2025-11-13"`

  - `"task-budgets-2026-03-13"`

  - `"thinking-display-updates-2026-08-18"`

  - `"mid-conversation-output-config-2026-07-01"`

  - `"thinking-binding-controls-2026-08-01"`

  - `"mid-conversation-system-clear-at-2026-08-21"`

  - `"compact-2026-09-04"`

  - `"inline-tools-2026-09-15"`

  - `"mcp-client-2026-09-15"`

  - `"ce-plugins-2026-09-01"`

  - `"spend-limit-reads-2026-09-26"`

  - `"telemetry-destinations-2026-08-11"`

  - `"webhooks-2026-10-07"`

  - `"admin-user-sign-out-2026-10-08"`

  - `"message-threads-2026-08-12"`

  - `"analytics-usage-cost-2026-08-24"`

  - `"experimental-claude-tag-2026-10-21"`

  - `"admin-ip-allowlist-2026-10-22"`

  - `"ce-claude-code-managed-settings-2026-10-06"`

  - `"ce-connectors-2026-09-16"`

  - `"ce-project-tags-2026-10-09"`

  - `"efs-2026-10-01"`

  - `"google-managed-data-controls-2026-09-01"`

  - `"mcp-client-2026-11-21"`

  - `"platform-efs-attestation-2026-11-05"`

  - `"resumption-2026-10-08"`

  - `"thinking-display-titles-2026-12-01"`

  - `"user-profiles-billing-2026-10-01"`

#### Returns

- `data: array of BetaProjectTagKey`

  Tag keys on this page, newest first.

  - `type: "project_tag_key"`

    Object type. Always `project_tag_key`.

    default: project_tag_key

  - `id: string`

    ID of the tag key (prefixed `tkey_`).

  - `allow_any_value: boolean`

    Whether a project can be given a value that is not on the key's list. If `true`, it can be given any valid value except the key's archived listed values. If `false`, it can be given only the key's active listed values.

  - `allow_on_chats_and_sessions: boolean`

    Whether the tag key is also allowed on chats and sessions. Always `false` while the key is archived.

  - `archived_at: string or null`

    RFC 3339 datetime at which the tag key was archived, or `null` while it is active.

    format: date-time

  - `created_at: string`

    RFC 3339 datetime at which the tag key was created.

    format: date-time

  - `key: string`

    The key's name, as it appears in a project's `tags`.

- `next_page: string or null`

  Opaque cursor for the next page, or `null` if there are no more results. Pass it as `page`.

#### Errors

Any method can also return the general [HTTP errors](https://platform.claude.com/docs/en/api/errors?sdk=http).

Each code below is the value of `error.details.error_code` in the response body.

- `cmek_key_disabled` (HTTP status 400)

  The workspace's customer-managed encryption key is disabled or revoked. Re-enable the key, then retry.

- `sandbox_egress_restricted` (HTTP status 403)

  The request came from a Claude sandbox with restricted network access, which is not allowed to make this request. Send it from outside the sandbox, or from a sandbox with unrestricted network access.

#### Example

```bash
curl https://api.anthropic.com/v1/organizations/apps/project_tag_keys \
    -H 'anthropic-version: 2026-10-21' \
    -H 'anthropic-beta: ce-project-tags-2026-10-09' \
    -H "Authorization: Bearer $ANTHROPIC_API_KEY"
```

##### Response (200)

```json
{
  "data": [
    {
      "id": "id",
      "allow_any_value": true,
      "allow_on_chats_and_sessions": true,
      "archived_at": "2019-12-27T18:11:19.117Z",
      "created_at": "2019-12-27T18:11:19.117Z",
      "key": "key",
      "type": "project_tag_key"
    }
  ],
  "next_page": "next_page"
}
```

### Get Project Tag Key

**GET** `/v1/organizations/apps/project_tag_keys/{project_tag_key_id}`

Retrieve a tag key, archived or not.

**Accepted credentials:** an organization-level Admin API key with the `read:project_tags` scope.

Every request must include the beta header `anthropic-beta: ce-project-tags-2026-10-09`. The SDKs and the `ant` CLI send it for you. A request without it, or from an organization that doesn't have access to project tags, returns `404`. The Admin API for project tags is in beta for eligible Claude Enterprise organizations. See [Before you begin](https://platform.claude.com/docs/en/manage-claude/project-tags?sdk=http#before-you-begin).

#### Path parameters

- `project_tag_key_id: string`

  ID of the tag key (prefixed `tkey_`).

#### Headers

- `"anthropic-version": optional string`

  The version of the Claude API you want to use.

  Read more about versioning and our version history [here](https://platform.claude.com/docs/en/api/versioning?sdk=http).

- `"anthropic-beta": array of AnthropicBeta`

  This endpoint is in beta: requests must send `ce-project-tags-2026-10-09` in this header.

  - `string`

  - `"computer-use-2024-10-22"`

  - `"computer-use-2025-01-24"`

  - `"output-128k-2025-02-19"`

  - `"mcp-client-2025-04-04"`

  - `"mcp-client-2025-11-20"`

  - `"dev-full-thinking-2025-05-14"`

  - `"interleaved-thinking-2025-05-14"`

  - `"code-execution-2025-05-22"`

  - `"context-1m-2025-08-07"`

  - `"context-management-2025-06-27"`

  - `"model-context-window-exceeded-2025-08-26"`

  - `"fast-mode-2026-02-01"`

  - `"output-300k-2026-03-24"`

  - `"user-profiles-2026-03-24"`

  - `"user-profiles-2026-08-18"`

  - `"user-profiles-2026-09-04"`

  - `"advisor-tool-2026-03-01"`

  - `"managed-agents-2026-04-01"`

  - `"dreaming-2026-04-21"`

  - `"thinking-token-count-2026-05-13"`

  - `"server-side-fallback-2026-06-01"`

  - `"server-side-fallback-2026-07-01"`

  - `"fallback-credit-2026-06-01"`

  - `"fallback-credit-2026-07-01"`

  - `"agent-memory-2026-07-22"`

  - `"mid-conversation-tool-changes-2026-07-01"`

  - `"compact-2026-01-12"`

  - `"computer-use-2025-11-24"`

  - `"mcp-tunnels-2026-06-22"`

  - `"structured-outputs-2025-11-13"`

  - `"task-budgets-2026-03-13"`

  - `"thinking-display-updates-2026-08-18"`

  - `"mid-conversation-output-config-2026-07-01"`

  - `"thinking-binding-controls-2026-08-01"`

  - `"mid-conversation-system-clear-at-2026-08-21"`

  - `"compact-2026-09-04"`

  - `"inline-tools-2026-09-15"`

  - `"mcp-client-2026-09-15"`

  - `"ce-plugins-2026-09-01"`

  - `"spend-limit-reads-2026-09-26"`

  - `"telemetry-destinations-2026-08-11"`

  - `"webhooks-2026-10-07"`

  - `"admin-user-sign-out-2026-10-08"`

  - `"message-threads-2026-08-12"`

  - `"analytics-usage-cost-2026-08-24"`

  - `"experimental-claude-tag-2026-10-21"`

  - `"admin-ip-allowlist-2026-10-22"`

  - `"ce-claude-code-managed-settings-2026-10-06"`

  - `"ce-connectors-2026-09-16"`

  - `"ce-project-tags-2026-10-09"`

  - `"efs-2026-10-01"`

  - `"google-managed-data-controls-2026-09-01"`

  - `"mcp-client-2026-11-21"`

  - `"platform-efs-attestation-2026-11-05"`

  - `"resumption-2026-10-08"`

  - `"thinking-display-titles-2026-12-01"`

  - `"user-profiles-billing-2026-10-01"`

#### Returns

- `BetaProjectTagKey object`

  One tag key the organization defined in claude.ai.

  - `type: "project_tag_key"`

    Object type. Always `project_tag_key`.

    default: project_tag_key

  - `id: string`

    ID of the tag key (prefixed `tkey_`).

  - `allow_any_value: boolean`

    Whether a project can be given a value that is not on the key's list. If `true`, it can be given any valid value except the key's archived listed values. If `false`, it can be given only the key's active listed values.

  - `allow_on_chats_and_sessions: boolean`

    Whether the tag key is also allowed on chats and sessions. Always `false` while the key is archived.

  - `archived_at: string or null`

    RFC 3339 datetime at which the tag key was archived, or `null` while it is active.

    format: date-time

  - `created_at: string`

    RFC 3339 datetime at which the tag key was created.

    format: date-time

  - `key: string`

    The key's name, as it appears in a project's `tags`.

#### Errors

Any method can also return the general [HTTP errors](https://platform.claude.com/docs/en/api/errors?sdk=http).

Each code below is the value of `error.details.error_code` in the response body.

- `cmek_key_disabled` (HTTP status 400)

  The workspace's customer-managed encryption key is disabled or revoked. Re-enable the key, then retry.

- `sandbox_egress_restricted` (HTTP status 403)

  The request came from a Claude sandbox with restricted network access, which is not allowed to make this request. Send it from outside the sandbox, or from a sandbox with unrestricted network access.

#### Example

```bash
curl https://api.anthropic.com/v1/organizations/apps/project_tag_keys/$PROJECT_TAG_KEY_ID \
    -H 'anthropic-version: 2026-10-21' \
    -H 'anthropic-beta: ce-project-tags-2026-10-09' \
    -H "Authorization: Bearer $ANTHROPIC_API_KEY"
```

##### Response (200)

```json
{
  "id": "id",
  "allow_any_value": true,
  "allow_on_chats_and_sessions": true,
  "archived_at": "2019-12-27T18:11:19.117Z",
  "created_at": "2019-12-27T18:11:19.117Z",
  "key": "key",
  "type": "project_tag_key"
}
```

## Beta › Organization › Apps › Project Tag Keys › Values

### List Project Tag Values

**GET** `/v1/organizations/apps/project_tag_keys/{project_tag_key_id}/values`

List the values on a tag key's list, ordered by their lower-case form.

If the key's `allow_any_value` is `true`, the request returns a `400` with error code `tag_key_not_list`, even if the key still has a list from before it was switched to allow any value.

**Accepted credentials:** an organization-level Admin API key with the `read:project_tags` scope.

Every request must include the beta header `anthropic-beta: ce-project-tags-2026-10-09`. The SDKs and the `ant` CLI send it for you. A request without it, or from an organization that doesn't have access to project tags, returns `404`. The Admin API for project tags is in beta for eligible Claude Enterprise organizations. See [Before you begin](https://platform.claude.com/docs/en/manage-claude/project-tags?sdk=http#before-you-begin).

#### Path parameters

- `project_tag_key_id: string`

  ID of the tag key (prefixed `tkey_`).

#### Query parameters

- `include_archived: optional boolean`

  Whether to include archived values. Defaults to `false`.

  default: false

- `limit: optional number`

  Number of items to return per page.

  Defaults to `20`. Ranges from `1` to `100`.

  default: 20, minimum: 1, maximum: 100

- `page: optional string`

  Cursor from the previous response's `next_page`. Send it with the same `include_archived` and `prefix` as that request. Otherwise, the request returns `400`.

  maxLength: 48000

- `prefix: optional string`

  Only return values that begin with this text, ignoring letter case. Must be 1 to 256 characters.

  minLength: 1, maxLength: 256

#### Headers

- `"anthropic-version": optional string`

  The version of the Claude API you want to use.

  Read more about versioning and our version history [here](https://platform.claude.com/docs/en/api/versioning?sdk=http).

- `"anthropic-beta": array of AnthropicBeta`

  This endpoint is in beta: requests must send `ce-project-tags-2026-10-09` in this header.

  - `string`

  - `"computer-use-2024-10-22"`

  - `"computer-use-2025-01-24"`

  - `"output-128k-2025-02-19"`

  - `"mcp-client-2025-04-04"`

  - `"mcp-client-2025-11-20"`

  - `"dev-full-thinking-2025-05-14"`

  - `"interleaved-thinking-2025-05-14"`

  - `"code-execution-2025-05-22"`

  - `"context-1m-2025-08-07"`

  - `"context-management-2025-06-27"`

  - `"model-context-window-exceeded-2025-08-26"`

  - `"fast-mode-2026-02-01"`

  - `"output-300k-2026-03-24"`

  - `"user-profiles-2026-03-24"`

  - `"user-profiles-2026-08-18"`

  - `"user-profiles-2026-09-04"`

  - `"advisor-tool-2026-03-01"`

  - `"managed-agents-2026-04-01"`

  - `"dreaming-2026-04-21"`

  - `"thinking-token-count-2026-05-13"`

  - `"server-side-fallback-2026-06-01"`

  - `"server-side-fallback-2026-07-01"`

  - `"fallback-credit-2026-06-01"`

  - `"fallback-credit-2026-07-01"`

  - `"agent-memory-2026-07-22"`

  - `"mid-conversation-tool-changes-2026-07-01"`

  - `"compact-2026-01-12"`

  - `"computer-use-2025-11-24"`

  - `"mcp-tunnels-2026-06-22"`

  - `"structured-outputs-2025-11-13"`

  - `"task-budgets-2026-03-13"`

  - `"thinking-display-updates-2026-08-18"`

  - `"mid-conversation-output-config-2026-07-01"`

  - `"thinking-binding-controls-2026-08-01"`

  - `"mid-conversation-system-clear-at-2026-08-21"`

  - `"compact-2026-09-04"`

  - `"inline-tools-2026-09-15"`

  - `"mcp-client-2026-09-15"`

  - `"ce-plugins-2026-09-01"`

  - `"spend-limit-reads-2026-09-26"`

  - `"telemetry-destinations-2026-08-11"`

  - `"webhooks-2026-10-07"`

  - `"admin-user-sign-out-2026-10-08"`

  - `"message-threads-2026-08-12"`

  - `"analytics-usage-cost-2026-08-24"`

  - `"experimental-claude-tag-2026-10-21"`

  - `"admin-ip-allowlist-2026-10-22"`

  - `"ce-claude-code-managed-settings-2026-10-06"`

  - `"ce-connectors-2026-09-16"`

  - `"ce-project-tags-2026-10-09"`

  - `"efs-2026-10-01"`

  - `"google-managed-data-controls-2026-09-01"`

  - `"mcp-client-2026-11-21"`

  - `"platform-efs-attestation-2026-11-05"`

  - `"resumption-2026-10-08"`

  - `"thinking-display-titles-2026-12-01"`

  - `"user-profiles-billing-2026-10-01"`

#### Returns

- `data: array of BetaProjectTagValue`

  Listed values on this page, ordered by their lower-case form.

  - `type: "project_tag_value"`

    Object type. Always `project_tag_value`.

    default: project_tag_value

  - `archived_at: string or null`

    RFC 3339 datetime at which the value was archived, or `null` while it is active.

    format: date-time

  - `created_at: string`

    RFC 3339 datetime at which the tag key first had this value, whether it was added to the list or set on a project.

    format: date-time

  - `project_tag_key_id: string`

    ID of the tag key the value belongs to (prefixed `tkey_`).

  - `value: string`

    The value's text. Unique within its tag key and matched exactly, including letter case.

- `next_page: string or null`

  Opaque cursor for the next page, or `null` if there are no more results. Pass it as `page`.

#### Errors

Any method can also return the general [HTTP errors](https://platform.claude.com/docs/en/api/errors?sdk=http).

Each code below is the value of `error.details.error_code` in the response body.

- `cmek_key_disabled` (HTTP status 400)

  The workspace's customer-managed encryption key is disabled or revoked. Re-enable the key, then retry.

- `tag_key_not_list` (HTTP status 400)

  The tag key accepts any value, so this API does not list its values or add values to it. An owner can switch it to a list in claude.ai's settings.

- `sandbox_egress_restricted` (HTTP status 403)

  The request came from a Claude sandbox with restricted network access, which is not allowed to make this request. Send it from outside the sandbox, or from a sandbox with unrestricted network access.

#### Example

```bash
curl https://api.anthropic.com/v1/organizations/apps/project_tag_keys/$PROJECT_TAG_KEY_ID/values \
    -H 'anthropic-version: 2026-10-21' \
    -H 'anthropic-beta: ce-project-tags-2026-10-09' \
    -H "Authorization: Bearer $ANTHROPIC_API_KEY"
```

##### Response (200)

```json
{
  "data": [
    {
      "archived_at": "2019-12-27T18:11:19.117Z",
      "created_at": "2019-12-27T18:11:19.117Z",
      "project_tag_key_id": "project_tag_key_id",
      "type": "project_tag_value",
      "value": "value"
    }
  ],
  "next_page": "next_page"
}
```

### Add Project Tag Value

**POST** `/v1/organizations/apps/project_tag_keys/{project_tag_key_id}/values`

Add a value to a tag key's list. A value that's already on the list is returned unchanged. If it's archived, it stays archived, so check `archived_at` in the response.

If the key's `allow_any_value` is `true`, the request returns a `400` with error code `tag_key_not_list`. If the key is archived, it returns a `400` with error code `tag_key_archived`.

**Accepted credentials:** an organization-level Admin API key with the `write:project_tags` scope.

Every request must include the beta header `anthropic-beta: ce-project-tags-2026-10-09`. The SDKs and the `ant` CLI send it for you. A request without it, or from an organization that doesn't have access to project tags, returns `404`. The Admin API for project tags is in beta for eligible Claude Enterprise organizations. See [Before you begin](https://platform.claude.com/docs/en/manage-claude/project-tags?sdk=http#before-you-begin).

A write that returns `503` may have applied. Retrying it is safe.

#### Path parameters

- `project_tag_key_id: string`

  ID of the tag key (prefixed `tkey_`).

#### Headers

- `"anthropic-version": optional string`

  The version of the Claude API you want to use.

  Read more about versioning and our version history [here](https://platform.claude.com/docs/en/api/versioning?sdk=http).

- `"anthropic-beta": array of AnthropicBeta`

  This endpoint is in beta: requests must send `ce-project-tags-2026-10-09` in this header.

  - `string`

  - `"computer-use-2024-10-22"`

  - `"computer-use-2025-01-24"`

  - `"output-128k-2025-02-19"`

  - `"mcp-client-2025-04-04"`

  - `"mcp-client-2025-11-20"`

  - `"dev-full-thinking-2025-05-14"`

  - `"interleaved-thinking-2025-05-14"`

  - `"code-execution-2025-05-22"`

  - `"context-1m-2025-08-07"`

  - `"context-management-2025-06-27"`

  - `"model-context-window-exceeded-2025-08-26"`

  - `"fast-mode-2026-02-01"`

  - `"output-300k-2026-03-24"`

  - `"user-profiles-2026-03-24"`

  - `"user-profiles-2026-08-18"`

  - `"user-profiles-2026-09-04"`

  - `"advisor-tool-2026-03-01"`

  - `"managed-agents-2026-04-01"`

  - `"dreaming-2026-04-21"`

  - `"thinking-token-count-2026-05-13"`

  - `"server-side-fallback-2026-06-01"`

  - `"server-side-fallback-2026-07-01"`

  - `"fallback-credit-2026-06-01"`

  - `"fallback-credit-2026-07-01"`

  - `"agent-memory-2026-07-22"`

  - `"mid-conversation-tool-changes-2026-07-01"`

  - `"compact-2026-01-12"`

  - `"computer-use-2025-11-24"`

  - `"mcp-tunnels-2026-06-22"`

  - `"structured-outputs-2025-11-13"`

  - `"task-budgets-2026-03-13"`

  - `"thinking-display-updates-2026-08-18"`

  - `"mid-conversation-output-config-2026-07-01"`

  - `"thinking-binding-controls-2026-08-01"`

  - `"mid-conversation-system-clear-at-2026-08-21"`

  - `"compact-2026-09-04"`

  - `"inline-tools-2026-09-15"`

  - `"mcp-client-2026-09-15"`

  - `"ce-plugins-2026-09-01"`

  - `"spend-limit-reads-2026-09-26"`

  - `"telemetry-destinations-2026-08-11"`

  - `"webhooks-2026-10-07"`

  - `"admin-user-sign-out-2026-10-08"`

  - `"message-threads-2026-08-12"`

  - `"analytics-usage-cost-2026-08-24"`

  - `"experimental-claude-tag-2026-10-21"`

  - `"admin-ip-allowlist-2026-10-22"`

  - `"ce-claude-code-managed-settings-2026-10-06"`

  - `"ce-connectors-2026-09-16"`

  - `"ce-project-tags-2026-10-09"`

  - `"efs-2026-10-01"`

  - `"google-managed-data-controls-2026-09-01"`

  - `"mcp-client-2026-11-21"`

  - `"platform-efs-attestation-2026-11-05"`

  - `"resumption-2026-10-08"`

  - `"thinking-display-titles-2026-12-01"`

  - `"user-profiles-billing-2026-10-01"`

#### Body parameters

- `value: string`

  The value to add, 1 to 256 characters. A value that's already on the list, compared exactly and case-sensitively, is returned unchanged. If it's archived, it stays archived, so check `archived_at` in the response.

  minLength: 1, maxLength: 256

#### Returns

- `BetaProjectTagValue object`

  One of a tag key's listed values.

  - `type: "project_tag_value"`

    Object type. Always `project_tag_value`.

    default: project_tag_value

  - `archived_at: string or null`

    RFC 3339 datetime at which the value was archived, or `null` while it is active.

    format: date-time

  - `created_at: string`

    RFC 3339 datetime at which the tag key first had this value, whether it was added to the list or set on a project.

    format: date-time

  - `project_tag_key_id: string`

    ID of the tag key the value belongs to (prefixed `tkey_`).

  - `value: string`

    The value's text. Unique within its tag key and matched exactly, including letter case.

#### Errors

Any method can also return the general [HTTP errors](https://platform.claude.com/docs/en/api/errors?sdk=http).

Each code below is the value of `error.details.error_code` in the response body.

- `cmek_key_disabled` (HTTP status 400)

  The workspace's customer-managed encryption key is disabled or revoked. Re-enable the key, then retry.

- `invalid_tag_value` (HTTP status 400)

  A tag value is not a string of 1 to 256 characters with no leading or trailing whitespace, no `anthropic:` prefix in any letter case, and no control, line-break, invisible or blank-looking characters. A project's tags also take `null`, which removes a key's value.

- `tag_key_archived` (HTTP status 400)

  The tag key is archived. Values cannot be added to it, and a project's value for it can only be removed or sent back unchanged.

- `tag_key_not_list` (HTTP status 400)

  The tag key accepts any value, so this API does not list its values or add values to it. An owner can switch it to a list in claude.ai's settings.

- `too_many_listed_tag_values` (HTTP status 400)

  The tag key already has the maximum number of active values on its list. Archive values in claude.ai's settings first.

- `sandbox_egress_restricted` (HTTP status 403)

  The request came from a Claude sandbox with restricted network access, which is not allowed to make this request. Send it from outside the sandbox, or from a sandbox with unrestricted network access.

#### Example

```bash
curl https://api.anthropic.com/v1/organizations/apps/project_tag_keys/$PROJECT_TAG_KEY_ID/values \
    -H 'Content-Type: application/json' \
    -H 'anthropic-version: 2026-10-21' \
    -H 'anthropic-beta: ce-project-tags-2026-10-09' \
    -H "Authorization: Bearer $ANTHROPIC_API_KEY" \
    -d '{
          "value": "x"
        }'
```

##### Response (200)

```json
{
  "archived_at": "2019-12-27T18:11:19.117Z",
  "created_at": "2019-12-27T18:11:19.117Z",
  "project_tag_key_id": "project_tag_key_id",
  "type": "project_tag_value",
  "value": "value"
}
```

## Beta › Organization › Apps › Projects › Tags

### Get Project Tags

**GET** `/v1/organizations/apps/projects/{claude_project_id}/tags`

Retrieve a project's tags.

Not every project can have tags. See [Which projects can have tags](https://platform.claude.com/docs/en/manage-claude/project-tags?sdk=http#which-projects-can-have-tags).

**Accepted credentials:** an organization-level Admin API key with the `read:project_tags` scope.

Every request must include the beta header `anthropic-beta: ce-project-tags-2026-10-09`. The SDKs and the `ant` CLI send it for you. A request without it, or from an organization that doesn't have access to project tags, returns `404`. The Admin API for project tags is in beta for eligible Claude Enterprise organizations. See [Before you begin](https://platform.claude.com/docs/en/manage-claude/project-tags?sdk=http#before-you-begin).

#### Path parameters

- `claude_project_id: string`

  ID of the project. Treat it as an opaque string. These endpoints don't list projects. To get the ID, see [Find a project's ID](https://platform.claude.com/docs/en/manage-claude/project-tags?sdk=http#find-a-projects-id).

#### Headers

- `"anthropic-version": optional string`

  The version of the Claude API you want to use.

  Read more about versioning and our version history [here](https://platform.claude.com/docs/en/api/versioning?sdk=http).

- `"anthropic-beta": array of AnthropicBeta`

  This endpoint is in beta: requests must send `ce-project-tags-2026-10-09` in this header.

  - `string`

  - `"computer-use-2024-10-22"`

  - `"computer-use-2025-01-24"`

  - `"output-128k-2025-02-19"`

  - `"mcp-client-2025-04-04"`

  - `"mcp-client-2025-11-20"`

  - `"dev-full-thinking-2025-05-14"`

  - `"interleaved-thinking-2025-05-14"`

  - `"code-execution-2025-05-22"`

  - `"context-1m-2025-08-07"`

  - `"context-management-2025-06-27"`

  - `"model-context-window-exceeded-2025-08-26"`

  - `"fast-mode-2026-02-01"`

  - `"output-300k-2026-03-24"`

  - `"user-profiles-2026-03-24"`

  - `"user-profiles-2026-08-18"`

  - `"user-profiles-2026-09-04"`

  - `"advisor-tool-2026-03-01"`

  - `"managed-agents-2026-04-01"`

  - `"dreaming-2026-04-21"`

  - `"thinking-token-count-2026-05-13"`

  - `"server-side-fallback-2026-06-01"`

  - `"server-side-fallback-2026-07-01"`

  - `"fallback-credit-2026-06-01"`

  - `"fallback-credit-2026-07-01"`

  - `"agent-memory-2026-07-22"`

  - `"mid-conversation-tool-changes-2026-07-01"`

  - `"compact-2026-01-12"`

  - `"computer-use-2025-11-24"`

  - `"mcp-tunnels-2026-06-22"`

  - `"structured-outputs-2025-11-13"`

  - `"task-budgets-2026-03-13"`

  - `"thinking-display-updates-2026-08-18"`

  - `"mid-conversation-output-config-2026-07-01"`

  - `"thinking-binding-controls-2026-08-01"`

  - `"mid-conversation-system-clear-at-2026-08-21"`

  - `"compact-2026-09-04"`

  - `"inline-tools-2026-09-15"`

  - `"mcp-client-2026-09-15"`

  - `"ce-plugins-2026-09-01"`

  - `"spend-limit-reads-2026-09-26"`

  - `"telemetry-destinations-2026-08-11"`

  - `"webhooks-2026-10-07"`

  - `"admin-user-sign-out-2026-10-08"`

  - `"message-threads-2026-08-12"`

  - `"analytics-usage-cost-2026-08-24"`

  - `"experimental-claude-tag-2026-10-21"`

  - `"admin-ip-allowlist-2026-10-22"`

  - `"ce-claude-code-managed-settings-2026-10-06"`

  - `"ce-connectors-2026-09-16"`

  - `"ce-project-tags-2026-10-09"`

  - `"efs-2026-10-01"`

  - `"google-managed-data-controls-2026-09-01"`

  - `"mcp-client-2026-11-21"`

  - `"platform-efs-attestation-2026-11-05"`

  - `"resumption-2026-10-08"`

  - `"thinking-display-titles-2026-12-01"`

  - `"user-profiles-billing-2026-10-01"`

#### Returns

- `BetaProjectTags object`

  A project's tags.

  - `type: "project_tags"`

    Object type. Always `project_tags`.

    default: project_tags

  - `claude_project_id: string`

    The project's ID. Treat it as an opaque string.

  - `tags: map[string]`

    The project's tags. Each name is a tag key's `key`, and each value is the project's value for that key. Archived keys are included. A key with no value is absent, and the object is empty when the project has no tags.

#### Errors

Any method can also return the general [HTTP errors](https://platform.claude.com/docs/en/api/errors?sdk=http).

Each code below is the value of `error.details.error_code` in the response body.

- `cmek_key_disabled` (HTTP status 400)

  The workspace's customer-managed encryption key is disabled or revoked. Re-enable the key, then retry.

- `sandbox_egress_restricted` (HTTP status 403)

  The request came from a Claude sandbox with restricted network access, which is not allowed to make this request. Send it from outside the sandbox, or from a sandbox with unrestricted network access.

#### Example

```bash
curl https://api.anthropic.com/v1/organizations/apps/projects/$CLAUDE_PROJECT_ID/tags \
    -H 'anthropic-version: 2026-10-21' \
    -H 'anthropic-beta: ce-project-tags-2026-10-09' \
    -H "Authorization: Bearer $ANTHROPIC_API_KEY"
```

##### Response (200)

```json
{
  "claude_project_id": "claude_project_id",
  "tags": {
    "foo": "string"
  },
  "type": "project_tags"
}
```

### Update Project Tags

**POST** `/v1/organizations/apps/projects/{claude_project_id}/tags`

Set or remove a project's tags, merging the changes into the tags it has. Values for keys you don't name are kept.

Not every project can have tags. See [Which projects can have tags](https://platform.claude.com/docs/en/manage-claude/project-tags?sdk=http#which-projects-can-have-tags).

A tag set with an upgraded project's classic ID stays on the classic project and doesn't reach the upgraded project.

On the project that the request names, all of the changes apply, or none do. A project can have values for at most 16 tag keys, archived keys included. The limit applies to the result, so one request can remove a tag and add another.

**Accepted credentials:** an organization-level Admin API key with the `write:project_tags` scope.

Every request must include the beta header `anthropic-beta: ce-project-tags-2026-10-09`. The SDKs and the `ant` CLI send it for you. A request without it, or from an organization that doesn't have access to project tags, returns `404`. The Admin API for project tags is in beta for eligible Claude Enterprise organizations. See [Before you begin](https://platform.claude.com/docs/en/manage-claude/project-tags?sdk=http#before-you-begin).

A write that returns `503` may have applied. Retrying it is safe.

#### Path parameters

- `claude_project_id: string`

  ID of the project. Treat it as an opaque string. These endpoints don't list projects. To get the ID, see [Find a project's ID](https://platform.claude.com/docs/en/manage-claude/project-tags?sdk=http#find-a-projects-id).

#### Headers

- `"anthropic-version": optional string`

  The version of the Claude API you want to use.

  Read more about versioning and our version history [here](https://platform.claude.com/docs/en/api/versioning?sdk=http).

- `"anthropic-beta": array of AnthropicBeta`

  This endpoint is in beta: requests must send `ce-project-tags-2026-10-09` in this header.

  - `string`

  - `"computer-use-2024-10-22"`

  - `"computer-use-2025-01-24"`

  - `"output-128k-2025-02-19"`

  - `"mcp-client-2025-04-04"`

  - `"mcp-client-2025-11-20"`

  - `"dev-full-thinking-2025-05-14"`

  - `"interleaved-thinking-2025-05-14"`

  - `"code-execution-2025-05-22"`

  - `"context-1m-2025-08-07"`

  - `"context-management-2025-06-27"`

  - `"model-context-window-exceeded-2025-08-26"`

  - `"fast-mode-2026-02-01"`

  - `"output-300k-2026-03-24"`

  - `"user-profiles-2026-03-24"`

  - `"user-profiles-2026-08-18"`

  - `"user-profiles-2026-09-04"`

  - `"advisor-tool-2026-03-01"`

  - `"managed-agents-2026-04-01"`

  - `"dreaming-2026-04-21"`

  - `"thinking-token-count-2026-05-13"`

  - `"server-side-fallback-2026-06-01"`

  - `"server-side-fallback-2026-07-01"`

  - `"fallback-credit-2026-06-01"`

  - `"fallback-credit-2026-07-01"`

  - `"agent-memory-2026-07-22"`

  - `"mid-conversation-tool-changes-2026-07-01"`

  - `"compact-2026-01-12"`

  - `"computer-use-2025-11-24"`

  - `"mcp-tunnels-2026-06-22"`

  - `"structured-outputs-2025-11-13"`

  - `"task-budgets-2026-03-13"`

  - `"thinking-display-updates-2026-08-18"`

  - `"mid-conversation-output-config-2026-07-01"`

  - `"thinking-binding-controls-2026-08-01"`

  - `"mid-conversation-system-clear-at-2026-08-21"`

  - `"compact-2026-09-04"`

  - `"inline-tools-2026-09-15"`

  - `"mcp-client-2026-09-15"`

  - `"ce-plugins-2026-09-01"`

  - `"spend-limit-reads-2026-09-26"`

  - `"telemetry-destinations-2026-08-11"`

  - `"webhooks-2026-10-07"`

  - `"admin-user-sign-out-2026-10-08"`

  - `"message-threads-2026-08-12"`

  - `"analytics-usage-cost-2026-08-24"`

  - `"experimental-claude-tag-2026-10-21"`

  - `"admin-ip-allowlist-2026-10-22"`

  - `"ce-claude-code-managed-settings-2026-10-06"`

  - `"ce-connectors-2026-09-16"`

  - `"ce-project-tags-2026-10-09"`

  - `"efs-2026-10-01"`

  - `"google-managed-data-controls-2026-09-01"`

  - `"mcp-client-2026-11-21"`

  - `"platform-efs-attestation-2026-11-05"`

  - `"resumption-2026-10-08"`

  - `"thinking-display-titles-2026-12-01"`

  - `"user-profiles-billing-2026-10-01"`

#### Body parameters

- `tags: map[string]`

  Changes to merge into the project's tags, at most 64 tag keys. Each name must match a tag key's `key` exactly, including letter case. A string of 1 to 256 characters sets or replaces the tag key's value, and `null` removes it. Tag keys that you don't name keep their values, and `{}` changes nothing.

#### Returns

- `BetaProjectTags object`

  A project's tags.

  - `type: "project_tags"`

    Object type. Always `project_tags`.

    default: project_tags

  - `claude_project_id: string`

    The project's ID. Treat it as an opaque string.

  - `tags: map[string]`

    The project's tags. Each name is a tag key's `key`, and each value is the project's value for that key. Archived keys are included. A key with no value is absent, and the object is empty when the project has no tags.

#### Errors

Any method can also return the general [HTTP errors](https://platform.claude.com/docs/en/api/errors?sdk=http).

Each code below is the value of `error.details.error_code` in the response body.

- `cmek_key_disabled` (HTTP status 400)

  The workspace's customer-managed encryption key is disabled or revoked. Re-enable the key, then retry.

- `invalid_tag_value` (HTTP status 400)

  A tag value is not a string of 1 to 256 characters with no leading or trailing whitespace, no `anthropic:` prefix in any letter case, and no control, line-break, invisible or blank-looking characters. A project's tags also take `null`, which removes a key's value.

- `tag_key_archived` (HTTP status 400)

  The tag key is archived. Values cannot be added to it, and a project's value for it can only be removed or sent back unchanged.

- `tag_value_archived` (HTTP status 400)

  The tag key accepts any value except the archived values on its list, and this is one of them, so only a project that already has it can keep it. Use another value.

- `tag_value_not_on_list` (HTTP status 400)

  The tag key accepts only its active listed values, or the value the project already has. Add the value to the list first; an archived value must be made active again in claude.ai's settings.

- `too_many_unlisted_tag_values` (HTTP status 400)

  The tag key accepts any value and has reached its limit of different values that are not on its list. Use a value it has had before, use another tag key, or have an owner switch it to a list in claude.ai's settings and add the value to the list.

- `unknown_tag_key` (HTTP status 400)

  A key in `tags` does not exactly match the name of one of the organization's tag keys (case-sensitive).

- `sandbox_egress_restricted` (HTTP status 403)

  The request came from a Claude sandbox with restricted network access, which is not allowed to make this request. Send it from outside the sandbox, or from a sandbox with unrestricted network access.

#### Example

```bash
curl https://api.anthropic.com/v1/organizations/apps/projects/$CLAUDE_PROJECT_ID/tags \
    -H 'Content-Type: application/json' \
    -H 'anthropic-version: 2026-10-21' \
    -H 'anthropic-beta: ce-project-tags-2026-10-09' \
    -H "Authorization: Bearer $ANTHROPIC_API_KEY" \
    -d '{
          "tags": {
            "foo": "x"
          }
        }'
```

##### Response (200)

```json
{
  "claude_project_id": "claude_project_id",
  "tags": {
    "foo": "string"
  },
  "type": "project_tags"
}
```

## Beta › Organization › Claude Code › Managed Settings › Configuration

### Get Claude Code Managed Settings Configuration

**GET** `/v1/organizations/claude_code/managed_settings/configuration`

Retrieve the organization's Claude Code managed settings mode and RBAC Group order.

**Accepted credentials:** an organization-level Admin API key with the `read:claude_code_managed_settings` scope.

Every request must include the beta header `anthropic-beta: ce-claude-code-managed-settings-2026-10-06`. A request without it, or from an organization not enabled for this beta, returns `404`. The Claude Code Managed Settings API is in beta and is available to Claude Enterprise organizations only.

#### Headers

- `"anthropic-version": optional string`

  The version of the Claude API you want to use.

  Read more about versioning and our version history [here](https://platform.claude.com/docs/en/api/versioning?sdk=http).

- `"anthropic-beta": array of AnthropicBeta`

  This endpoint is in beta: requests must send `ce-claude-code-managed-settings-2026-10-06` in this header.

  - `string`

  - `"computer-use-2024-10-22"`

  - `"computer-use-2025-01-24"`

  - `"output-128k-2025-02-19"`

  - `"mcp-client-2025-04-04"`

  - `"mcp-client-2025-11-20"`

  - `"dev-full-thinking-2025-05-14"`

  - `"interleaved-thinking-2025-05-14"`

  - `"code-execution-2025-05-22"`

  - `"context-1m-2025-08-07"`

  - `"context-management-2025-06-27"`

  - `"model-context-window-exceeded-2025-08-26"`

  - `"fast-mode-2026-02-01"`

  - `"output-300k-2026-03-24"`

  - `"user-profiles-2026-03-24"`

  - `"user-profiles-2026-08-18"`

  - `"user-profiles-2026-09-04"`

  - `"advisor-tool-2026-03-01"`

  - `"managed-agents-2026-04-01"`

  - `"dreaming-2026-04-21"`

  - `"thinking-token-count-2026-05-13"`

  - `"server-side-fallback-2026-06-01"`

  - `"server-side-fallback-2026-07-01"`

  - `"fallback-credit-2026-06-01"`

  - `"fallback-credit-2026-07-01"`

  - `"agent-memory-2026-07-22"`

  - `"mid-conversation-tool-changes-2026-07-01"`

  - `"compact-2026-01-12"`

  - `"computer-use-2025-11-24"`

  - `"mcp-tunnels-2026-06-22"`

  - `"structured-outputs-2025-11-13"`

  - `"task-budgets-2026-03-13"`

  - `"thinking-display-updates-2026-08-18"`

  - `"mid-conversation-output-config-2026-07-01"`

  - `"thinking-binding-controls-2026-08-01"`

  - `"mid-conversation-system-clear-at-2026-08-21"`

  - `"compact-2026-09-04"`

  - `"inline-tools-2026-09-15"`

  - `"mcp-client-2026-09-15"`

  - `"ce-plugins-2026-09-01"`

  - `"spend-limit-reads-2026-09-26"`

  - `"telemetry-destinations-2026-08-11"`

  - `"webhooks-2026-10-07"`

  - `"admin-user-sign-out-2026-10-08"`

  - `"message-threads-2026-08-12"`

  - `"analytics-usage-cost-2026-08-24"`

  - `"experimental-claude-tag-2026-10-21"`

  - `"admin-ip-allowlist-2026-10-22"`

  - `"ce-claude-code-managed-settings-2026-10-06"`

  - `"ce-connectors-2026-09-16"`

  - `"ce-project-tags-2026-10-09"`

  - `"efs-2026-10-01"`

  - `"google-managed-data-controls-2026-09-01"`

  - `"mcp-client-2026-11-21"`

  - `"platform-efs-attestation-2026-11-05"`

  - `"resumption-2026-10-08"`

  - `"thinking-display-titles-2026-12-01"`

  - `"user-profiles-billing-2026-10-01"`

#### Returns

- `BetaClaudeCodeManagedSettingsConfiguration object`

  - `type: "claude_code_managed_settings_configuration"`

    Always `claude_code_managed_settings_configuration`.

    default: claude_code_managed_settings_configuration

  - `mode: BetaClaudeCodeManagedSettingsMode`

    How the organization serves managed settings. In `organization` mode every member receives the organization settings, which are set in claude.ai. In `rbac_groups` mode each member receives the settings of the first RBAC Group in `rbac_group_order` that they belong to. A member in none of them receives the default settings, or no settings if no default is set.

    - `BetaClaudeCodeManagedSettingsOrganizationMode object`

      - `type: "organization"`

        Always `organization`.

        default: organization

    - `BetaClaudeCodeManagedSettingsRBACGroupsMode object`

      - `type: "rbac_groups"`

        Always `rbac_groups`.

        default: rbac_groups

  - `mode_updated_at: string or null`

    When the mode last changed, in RFC 3339 format, or `null` if it never has.

    format: date-time

  - `rbac_group_order: array of string`

    The ID of every RBAC Group with settings, deleted groups included, highest precedence first.

  - `rbac_group_order_version: string`

    An opaque version of `rbac_group_order`, which changes whenever the order does. Send it back with a new order.

#### Example

```bash
curl https://api.anthropic.com/v1/organizations/claude_code/managed_settings/configuration \
    -H 'anthropic-version: 2026-10-21' \
    -H 'anthropic-beta: ce-claude-code-managed-settings-2026-10-06' \
    -H "Authorization: Bearer $ANTHROPIC_API_KEY"
```

##### Response (200)

```json
{
  "mode": {
    "type": "organization"
  },
  "mode_updated_at": "2019-12-27T18:11:19.117Z",
  "rbac_group_order": [
    "rbac_group_012rppKaSVsmTo6NqRDXQXNF"
  ],
  "rbac_group_order_version": "rbac_group_order_version",
  "type": "claude_code_managed_settings_configuration"
}
```

### Update Claude Code Managed Settings Configuration

**POST** `/v1/organizations/claude_code/managed_settings/configuration`

Change the organization's Claude Code managed settings mode, the RBAC Group order, or both, in one atomic write.

To change the order, send `rbac_group_order` with the `rbac_group_order_version` from the read the change is based on. If the order has changed since that read, the request returns `409`: read it again and retry. To switch modes only if the order has not changed, send the current `rbac_group_order` and `rbac_group_order_version` with the new `mode`.

A switch to `rbac_groups` mode with no RBAC Group settings and no default settings copies the organization settings into a new default, in the same write, so members keep the settings they had. The copy does not follow later changes to the organization settings. If the organization settings cannot be copied, the request returns `400` and changes nothing. If they cannot be read, are over 1 MiB or are not valid, setting the default settings first avoids the copy.

After a switch to `rbac_groups` mode, a member in no listed RBAC Group receives the default settings, or no settings if no default is set, not the organization settings.

**Accepted credentials:** an organization-level Admin API key with the `write:claude_code_managed_settings` scope.

Every request must include the beta header `anthropic-beta: ce-claude-code-managed-settings-2026-10-06`. A request without it, or from an organization not enabled for this beta, returns `404`. The Claude Code Managed Settings API is in beta and is available to Claude Enterprise organizations only.

A write that returns `503` may have applied. Retrying it is safe.

#### Headers

- `"anthropic-version": optional string`

  The version of the Claude API you want to use.

  Read more about versioning and our version history [here](https://platform.claude.com/docs/en/api/versioning?sdk=http).

- `"anthropic-beta": array of AnthropicBeta`

  This endpoint is in beta: requests must send `ce-claude-code-managed-settings-2026-10-06` in this header.

  - `string`

  - `"computer-use-2024-10-22"`

  - `"computer-use-2025-01-24"`

  - `"output-128k-2025-02-19"`

  - `"mcp-client-2025-04-04"`

  - `"mcp-client-2025-11-20"`

  - `"dev-full-thinking-2025-05-14"`

  - `"interleaved-thinking-2025-05-14"`

  - `"code-execution-2025-05-22"`

  - `"context-1m-2025-08-07"`

  - `"context-management-2025-06-27"`

  - `"model-context-window-exceeded-2025-08-26"`

  - `"fast-mode-2026-02-01"`

  - `"output-300k-2026-03-24"`

  - `"user-profiles-2026-03-24"`

  - `"user-profiles-2026-08-18"`

  - `"user-profiles-2026-09-04"`

  - `"advisor-tool-2026-03-01"`

  - `"managed-agents-2026-04-01"`

  - `"dreaming-2026-04-21"`

  - `"thinking-token-count-2026-05-13"`

  - `"server-side-fallback-2026-06-01"`

  - `"server-side-fallback-2026-07-01"`

  - `"fallback-credit-2026-06-01"`

  - `"fallback-credit-2026-07-01"`

  - `"agent-memory-2026-07-22"`

  - `"mid-conversation-tool-changes-2026-07-01"`

  - `"compact-2026-01-12"`

  - `"computer-use-2025-11-24"`

  - `"mcp-tunnels-2026-06-22"`

  - `"structured-outputs-2025-11-13"`

  - `"task-budgets-2026-03-13"`

  - `"thinking-display-updates-2026-08-18"`

  - `"mid-conversation-output-config-2026-07-01"`

  - `"thinking-binding-controls-2026-08-01"`

  - `"mid-conversation-system-clear-at-2026-08-21"`

  - `"compact-2026-09-04"`

  - `"inline-tools-2026-09-15"`

  - `"mcp-client-2026-09-15"`

  - `"ce-plugins-2026-09-01"`

  - `"spend-limit-reads-2026-09-26"`

  - `"telemetry-destinations-2026-08-11"`

  - `"webhooks-2026-10-07"`

  - `"admin-user-sign-out-2026-10-08"`

  - `"message-threads-2026-08-12"`

  - `"analytics-usage-cost-2026-08-24"`

  - `"experimental-claude-tag-2026-10-21"`

  - `"admin-ip-allowlist-2026-10-22"`

  - `"ce-claude-code-managed-settings-2026-10-06"`

  - `"ce-connectors-2026-09-16"`

  - `"ce-project-tags-2026-10-09"`

  - `"efs-2026-10-01"`

  - `"google-managed-data-controls-2026-09-01"`

  - `"mcp-client-2026-11-21"`

  - `"platform-efs-attestation-2026-11-05"`

  - `"resumption-2026-10-08"`

  - `"thinking-display-titles-2026-12-01"`

  - `"user-profiles-billing-2026-10-01"`

#### Body parameters

- `mode: optional BetaClaudeCodeManagedSettingsModeParam`

  The new mode, as an object such as `{"type": "rbac_groups"}`.

  - `BetaClaudeCodeManagedSettingsOrganizationModeParam object`

    - `type: "organization"`

  - `BetaClaudeCodeManagedSettingsRBACGroupsModeParam object`

    - `type: "rbac_groups"`

- `rbac_group_order: optional array of string`

  Every RBAC Group that has settings, each listed once, in the new order, highest precedence first. Requires `rbac_group_order_version`.

- `rbac_group_order_version: optional string`

  The `rbac_group_order_version` from the read this change is based on. Requires `rbac_group_order`.

#### Returns

- `BetaClaudeCodeManagedSettingsConfiguration object`

  - `type: "claude_code_managed_settings_configuration"`

    Always `claude_code_managed_settings_configuration`.

    default: claude_code_managed_settings_configuration

  - `mode: BetaClaudeCodeManagedSettingsMode`

    How the organization serves managed settings. In `organization` mode every member receives the organization settings, which are set in claude.ai. In `rbac_groups` mode each member receives the settings of the first RBAC Group in `rbac_group_order` that they belong to. A member in none of them receives the default settings, or no settings if no default is set.

    - `BetaClaudeCodeManagedSettingsOrganizationMode object`

      - `type: "organization"`

        Always `organization`.

        default: organization

    - `BetaClaudeCodeManagedSettingsRBACGroupsMode object`

      - `type: "rbac_groups"`

        Always `rbac_groups`.

        default: rbac_groups

  - `mode_updated_at: string or null`

    When the mode last changed, in RFC 3339 format, or `null` if it never has.

    format: date-time

  - `rbac_group_order: array of string`

    The ID of every RBAC Group with settings, deleted groups included, highest precedence first.

  - `rbac_group_order_version: string`

    An opaque version of `rbac_group_order`, which changes whenever the order does. Send it back with a new order.

#### Errors

Any method can also return the general [HTTP errors](https://platform.claude.com/docs/en/api/errors?sdk=http).

Each code below is the value of `error.details.error_code` in the response body.

- `cmek_key_disabled` (HTTP status 400)

  The workspace's customer-managed encryption key is disabled or revoked. Re-enable the key, then retry.

- `request_body_timeout` (HTTP status 400)

  The request body did not finish arriving in time, so nothing was done. Send a smaller body, or send it over a faster connection.

- `settings_document_limit_exceeded` (HTTP status 400)

  The organization has reached its limit of settings documents, counting unused ones. An owner can remove unused documents in claude.ai. Deleting a group's settings or clearing the default settings also frees a document, if nothing else uses it. None of these works once the organization has also reached its settings history limit.

- `settings_history_limit_exceeded` (HTTP status 400)

  The organization has reached its settings history limit, a cap on stored versions of its settings documents. Nothing in the API or claude.ai lowers the count, so contact support. Creating or deleting group settings, creating or clearing the default settings, and reordering are refused. Changing the mode still works, unless it would copy the organization settings into a new default.

- `sandbox_egress_restricted` (HTTP status 403)

  The request came from a Claude sandbox with restricted network access, which is not allowed to make this request. Send it from outside the sandbox, or from a sandbox with unrestricted network access.

#### Example

```bash
curl https://api.anthropic.com/v1/organizations/claude_code/managed_settings/configuration \
    -H 'Content-Type: application/json' \
    -H 'anthropic-version: 2026-10-21' \
    -H 'anthropic-beta: ce-claude-code-managed-settings-2026-10-06' \
    -H "Authorization: Bearer $ANTHROPIC_API_KEY" \
    -d '{}'
```

##### Response (200)

```json
{
  "mode": {
    "type": "organization"
  },
  "mode_updated_at": "2019-12-27T18:11:19.117Z",
  "rbac_group_order": [
    "rbac_group_012rppKaSVsmTo6NqRDXQXNF"
  ],
  "rbac_group_order_version": "rbac_group_order_version",
  "type": "claude_code_managed_settings_configuration"
}
```

## Beta › Organization › Claude Code › Managed Settings › RBAC Groups

### List RBAC Group Claude Code Managed Settings

**GET** `/v1/organizations/claude_code/managed_settings/rbac_groups`

List the RBAC Groups that have Claude Code managed settings, highest precedence first.

Each entry gives the group's status and timestamps, not its settings. The list includes deleted groups that still have settings, and leaves out the default settings. If the order changes between pages, the request returns `409`: list again from the first page.

**Accepted credentials:** an organization-level Admin API key with the `read:claude_code_managed_settings` scope.

Every request must include the beta header `anthropic-beta: ce-claude-code-managed-settings-2026-10-06`. A request without it, or from an organization not enabled for this beta, returns `404`. The Claude Code Managed Settings API is in beta and is available to Claude Enterprise organizations only.

#### Query parameters

- `limit: optional number`

  Number of items to return per page.

  Defaults to `20`. Ranges from `1` to `100`.

  minimum: 1, maximum: 100

- `page: optional string`

  Optionally set to the `next_page` token from the previous response.

#### Headers

- `"anthropic-version": optional string`

  The version of the Claude API you want to use.

  Read more about versioning and our version history [here](https://platform.claude.com/docs/en/api/versioning?sdk=http).

- `"anthropic-beta": array of AnthropicBeta`

  This endpoint is in beta: requests must send `ce-claude-code-managed-settings-2026-10-06` in this header.

  - `string`

  - `"computer-use-2024-10-22"`

  - `"computer-use-2025-01-24"`

  - `"output-128k-2025-02-19"`

  - `"mcp-client-2025-04-04"`

  - `"mcp-client-2025-11-20"`

  - `"dev-full-thinking-2025-05-14"`

  - `"interleaved-thinking-2025-05-14"`

  - `"code-execution-2025-05-22"`

  - `"context-1m-2025-08-07"`

  - `"context-management-2025-06-27"`

  - `"model-context-window-exceeded-2025-08-26"`

  - `"fast-mode-2026-02-01"`

  - `"output-300k-2026-03-24"`

  - `"user-profiles-2026-03-24"`

  - `"user-profiles-2026-08-18"`

  - `"user-profiles-2026-09-04"`

  - `"advisor-tool-2026-03-01"`

  - `"managed-agents-2026-04-01"`

  - `"dreaming-2026-04-21"`

  - `"thinking-token-count-2026-05-13"`

  - `"server-side-fallback-2026-06-01"`

  - `"server-side-fallback-2026-07-01"`

  - `"fallback-credit-2026-06-01"`

  - `"fallback-credit-2026-07-01"`

  - `"agent-memory-2026-07-22"`

  - `"mid-conversation-tool-changes-2026-07-01"`

  - `"compact-2026-01-12"`

  - `"computer-use-2025-11-24"`

  - `"mcp-tunnels-2026-06-22"`

  - `"structured-outputs-2025-11-13"`

  - `"task-budgets-2026-03-13"`

  - `"thinking-display-updates-2026-08-18"`

  - `"mid-conversation-output-config-2026-07-01"`

  - `"thinking-binding-controls-2026-08-01"`

  - `"mid-conversation-system-clear-at-2026-08-21"`

  - `"compact-2026-09-04"`

  - `"inline-tools-2026-09-15"`

  - `"mcp-client-2026-09-15"`

  - `"ce-plugins-2026-09-01"`

  - `"spend-limit-reads-2026-09-26"`

  - `"telemetry-destinations-2026-08-11"`

  - `"webhooks-2026-10-07"`

  - `"admin-user-sign-out-2026-10-08"`

  - `"message-threads-2026-08-12"`

  - `"analytics-usage-cost-2026-08-24"`

  - `"experimental-claude-tag-2026-10-21"`

  - `"admin-ip-allowlist-2026-10-22"`

  - `"ce-claude-code-managed-settings-2026-10-06"`

  - `"ce-connectors-2026-09-16"`

  - `"ce-project-tags-2026-10-09"`

  - `"efs-2026-10-01"`

  - `"google-managed-data-controls-2026-09-01"`

  - `"mcp-client-2026-11-21"`

  - `"platform-efs-attestation-2026-11-05"`

  - `"resumption-2026-10-08"`

  - `"thinking-display-titles-2026-12-01"`

  - `"user-profiles-billing-2026-10-01"`

#### Returns

- `data: array of BetaClaudeCodeRBACGroupManagedSettingsSummary`

  The RBAC Groups with settings on this page, highest precedence first.

  - `type: "claude_code_rbac_group_managed_settings_summary"`

    Always `claude_code_rbac_group_managed_settings_summary`.

    default: claude_code_rbac_group_managed_settings_summary

  - `created_at: string`

    When the settings document this group uses was first stored, in RFC 3339 format. This can be earlier than when the group got its settings, and it changes if the group gets a different document.

    format: date-time

  - `rbac_group_id: string`

    The RBAC Group's ID, prefixed `rbac_group_`.

  - `rbac_group_status: BetaClaudeCodeRBACGroupStatus`

    Whether the group is still one of the organization's RBAC Groups. Its `type` is `active` if it is, `deleted` if it is not, and `unknown` if that cannot be checked right now. A deleted group's settings stay in `rbac_group_order` but match no member.

    - `BetaClaudeCodeRBACGroupStatusActive object`

      - `type: "active"`

        Always `active`.

        default: active

    - `BetaClaudeCodeRBACGroupStatusDeleted object`

      - `type: "deleted"`

        Always `deleted`.

        default: deleted

    - `BetaClaudeCodeRBACGroupStatusUnknown object`

      - `type: "unknown"`

        Always `unknown`.

        default: unknown

  - `updated_at: string`

    When this group's settings or its position in the order last changed, in RFC 3339 format. Its position changes whenever the number of groups ahead of it changes.

    format: date-time

- `next_page: string or null`

  Token to provide in as `page` in the subsequent request to retrieve the next page of data.

#### Example

```bash
curl https://api.anthropic.com/v1/organizations/claude_code/managed_settings/rbac_groups \
    -H 'anthropic-version: 2026-10-21' \
    -H 'anthropic-beta: ce-claude-code-managed-settings-2026-10-06' \
    -H "Authorization: Bearer $ANTHROPIC_API_KEY"
```

##### Response (200)

```json
{
  "data": [
    {
      "created_at": "2019-12-27T18:11:19.117Z",
      "rbac_group_id": "rbac_group_012rppKaSVsmTo6NqRDXQXNF",
      "rbac_group_status": {
        "type": "active"
      },
      "type": "claude_code_rbac_group_managed_settings_summary",
      "updated_at": "2019-12-27T18:11:19.117Z"
    }
  ],
  "next_page": "next_page"
}
```

### Get RBAC Group Claude Code Managed Settings

**GET** `/v1/organizations/claude_code/managed_settings/rbac_groups/{rbac_group_id}`

Retrieve an RBAC Group's Claude Code managed settings.

**Accepted credentials:** an organization-level Admin API key with the `read:claude_code_managed_settings` scope.

Every request must include the beta header `anthropic-beta: ce-claude-code-managed-settings-2026-10-06`. A request without it, or from an organization not enabled for this beta, returns `404`. The Claude Code Managed Settings API is in beta and is available to Claude Enterprise organizations only.

#### Path parameters

- `rbac_group_id: string`

  The RBAC Group's ID, prefixed `rbac_group_`.

#### Headers

- `"anthropic-version": optional string`

  The version of the Claude API you want to use.

  Read more about versioning and our version history [here](https://platform.claude.com/docs/en/api/versioning?sdk=http).

- `"anthropic-beta": array of AnthropicBeta`

  This endpoint is in beta: requests must send `ce-claude-code-managed-settings-2026-10-06` in this header.

  - `string`

  - `"computer-use-2024-10-22"`

  - `"computer-use-2025-01-24"`

  - `"output-128k-2025-02-19"`

  - `"mcp-client-2025-04-04"`

  - `"mcp-client-2025-11-20"`

  - `"dev-full-thinking-2025-05-14"`

  - `"interleaved-thinking-2025-05-14"`

  - `"code-execution-2025-05-22"`

  - `"context-1m-2025-08-07"`

  - `"context-management-2025-06-27"`

  - `"model-context-window-exceeded-2025-08-26"`

  - `"fast-mode-2026-02-01"`

  - `"output-300k-2026-03-24"`

  - `"user-profiles-2026-03-24"`

  - `"user-profiles-2026-08-18"`

  - `"user-profiles-2026-09-04"`

  - `"advisor-tool-2026-03-01"`

  - `"managed-agents-2026-04-01"`

  - `"dreaming-2026-04-21"`

  - `"thinking-token-count-2026-05-13"`

  - `"server-side-fallback-2026-06-01"`

  - `"server-side-fallback-2026-07-01"`

  - `"fallback-credit-2026-06-01"`

  - `"fallback-credit-2026-07-01"`

  - `"agent-memory-2026-07-22"`

  - `"mid-conversation-tool-changes-2026-07-01"`

  - `"compact-2026-01-12"`

  - `"computer-use-2025-11-24"`

  - `"mcp-tunnels-2026-06-22"`

  - `"structured-outputs-2025-11-13"`

  - `"task-budgets-2026-03-13"`

  - `"thinking-display-updates-2026-08-18"`

  - `"mid-conversation-output-config-2026-07-01"`

  - `"thinking-binding-controls-2026-08-01"`

  - `"mid-conversation-system-clear-at-2026-08-21"`

  - `"compact-2026-09-04"`

  - `"inline-tools-2026-09-15"`

  - `"mcp-client-2026-09-15"`

  - `"ce-plugins-2026-09-01"`

  - `"spend-limit-reads-2026-09-26"`

  - `"telemetry-destinations-2026-08-11"`

  - `"webhooks-2026-10-07"`

  - `"admin-user-sign-out-2026-10-08"`

  - `"message-threads-2026-08-12"`

  - `"analytics-usage-cost-2026-08-24"`

  - `"experimental-claude-tag-2026-10-21"`

  - `"admin-ip-allowlist-2026-10-22"`

  - `"ce-claude-code-managed-settings-2026-10-06"`

  - `"ce-connectors-2026-09-16"`

  - `"ce-project-tags-2026-10-09"`

  - `"efs-2026-10-01"`

  - `"google-managed-data-controls-2026-09-01"`

  - `"mcp-client-2026-11-21"`

  - `"platform-efs-attestation-2026-11-05"`

  - `"resumption-2026-10-08"`

  - `"thinking-display-titles-2026-12-01"`

  - `"user-profiles-billing-2026-10-01"`

#### Returns

- `BetaClaudeCodeRBACGroupManagedSettings object`

  - `type: "claude_code_rbac_group_managed_settings"`

    Always `claude_code_rbac_group_managed_settings`.

    default: claude_code_rbac_group_managed_settings

  - `created_at: string`

    When the settings document this group uses was first stored, in RFC 3339 format. This can be earlier than when the group got its settings, and it changes if the group gets a different document.

    format: date-time

  - `rbac_group_id: string`

    The RBAC Group's ID, prefixed `rbac_group_`.

  - `rbac_group_status: BetaClaudeCodeRBACGroupStatus`

    Whether the group is still one of the organization's RBAC Groups. Its `type` is `active` if it is, `deleted` if it is not, and `unknown` if that cannot be checked right now. A deleted group's settings stay in `rbac_group_order` but match no member.

    - `BetaClaudeCodeRBACGroupStatusActive object`

      - `type: "active"`

        Always `active`.

        default: active

    - `BetaClaudeCodeRBACGroupStatusDeleted object`

      - `type: "deleted"`

        Always `deleted`.

        default: deleted

    - `BetaClaudeCodeRBACGroupStatusUnknown object`

      - `type: "unknown"`

        Always `unknown`.

        default: unknown

  - `settings: map[unknown] or null`

    The group's settings document, or `null` if it can no longer be read. Replacing it fixes this.

  - `updated_at: string`

    When this group's settings or its position in the order last changed, in RFC 3339 format. Its position changes whenever the number of groups ahead of it changes.

    format: date-time

#### Errors

Any method can also return the general [HTTP errors](https://platform.claude.com/docs/en/api/errors?sdk=http).

Each code below is the value of `error.details.error_code` in the response body.

- `cmek_feature_unsupported` (HTTP status 400)

  This stored settings document currently cannot be read or replaced. Contact support, or, if you no longer need these settings, delete the group's settings or clear the default.

- `cmek_key_disabled` (HTTP status 400)

  The workspace's customer-managed encryption key is disabled or revoked. Re-enable the key, then retry.

- `rbac_group_managed_settings_not_found` (HTTP status 404)

  This RBAC Group has no Claude Code managed settings.

#### Example

```bash
curl https://api.anthropic.com/v1/organizations/claude_code/managed_settings/rbac_groups/$RBAC_GROUP_ID \
    -H 'anthropic-version: 2026-10-21' \
    -H 'anthropic-beta: ce-claude-code-managed-settings-2026-10-06' \
    -H "Authorization: Bearer $ANTHROPIC_API_KEY"
```

##### Response (200)

```json
{
  "created_at": "2019-12-27T18:11:19.117Z",
  "rbac_group_id": "rbac_group_012rppKaSVsmTo6NqRDXQXNF",
  "rbac_group_status": {
    "type": "active"
  },
  "settings": {
    "foo": "bar"
  },
  "type": "claude_code_rbac_group_managed_settings",
  "updated_at": "2019-12-27T18:11:19.117Z"
}
```

### Set RBAC Group Claude Code Managed Settings

**POST** `/v1/organizations/claude_code/managed_settings/rbac_groups/{rbac_group_id}`

Create or replace an RBAC Group's Claude Code managed settings.

New settings join the end of `rbac_group_order`, and existing settings keep their place. Until the group is moved up, its members who also belong to an earlier group keep that group's settings. In `organization` mode a write changes no member's settings until the organization switches to `rbac_groups` mode. Once a group has settings, that switch no longer copies the organization settings into default settings, so members in no RBAC Group in `rbac_group_order` receive no settings unless you set the default settings before the switch.

Get the group's ID from the RBAC Groups API. One key can hold `read:rbac_groups` and `write:claude_code_managed_settings`.

**Accepted credentials:** an organization-level Admin API key with the `write:claude_code_managed_settings` scope.

Every request must include the beta header `anthropic-beta: ce-claude-code-managed-settings-2026-10-06`. A request without it, or from an organization not enabled for this beta, returns `404`. The Claude Code Managed Settings API is in beta and is available to Claude Enterprise organizations only.

A write that returns `503` may have applied. Retrying it is safe.

#### Path parameters

- `rbac_group_id: string`

  The RBAC Group's ID, prefixed `rbac_group_`.

#### Headers

- `"anthropic-version": optional string`

  The version of the Claude API you want to use.

  Read more about versioning and our version history [here](https://platform.claude.com/docs/en/api/versioning?sdk=http).

- `"anthropic-beta": array of AnthropicBeta`

  This endpoint is in beta: requests must send `ce-claude-code-managed-settings-2026-10-06` in this header.

  - `string`

  - `"computer-use-2024-10-22"`

  - `"computer-use-2025-01-24"`

  - `"output-128k-2025-02-19"`

  - `"mcp-client-2025-04-04"`

  - `"mcp-client-2025-11-20"`

  - `"dev-full-thinking-2025-05-14"`

  - `"interleaved-thinking-2025-05-14"`

  - `"code-execution-2025-05-22"`

  - `"context-1m-2025-08-07"`

  - `"context-management-2025-06-27"`

  - `"model-context-window-exceeded-2025-08-26"`

  - `"fast-mode-2026-02-01"`

  - `"output-300k-2026-03-24"`

  - `"user-profiles-2026-03-24"`

  - `"user-profiles-2026-08-18"`

  - `"user-profiles-2026-09-04"`

  - `"advisor-tool-2026-03-01"`

  - `"managed-agents-2026-04-01"`

  - `"dreaming-2026-04-21"`

  - `"thinking-token-count-2026-05-13"`

  - `"server-side-fallback-2026-06-01"`

  - `"server-side-fallback-2026-07-01"`

  - `"fallback-credit-2026-06-01"`

  - `"fallback-credit-2026-07-01"`

  - `"agent-memory-2026-07-22"`

  - `"mid-conversation-tool-changes-2026-07-01"`

  - `"compact-2026-01-12"`

  - `"computer-use-2025-11-24"`

  - `"mcp-tunnels-2026-06-22"`

  - `"structured-outputs-2025-11-13"`

  - `"task-budgets-2026-03-13"`

  - `"thinking-display-updates-2026-08-18"`

  - `"mid-conversation-output-config-2026-07-01"`

  - `"thinking-binding-controls-2026-08-01"`

  - `"mid-conversation-system-clear-at-2026-08-21"`

  - `"compact-2026-09-04"`

  - `"inline-tools-2026-09-15"`

  - `"mcp-client-2026-09-15"`

  - `"ce-plugins-2026-09-01"`

  - `"spend-limit-reads-2026-09-26"`

  - `"telemetry-destinations-2026-08-11"`

  - `"webhooks-2026-10-07"`

  - `"admin-user-sign-out-2026-10-08"`

  - `"message-threads-2026-08-12"`

  - `"analytics-usage-cost-2026-08-24"`

  - `"experimental-claude-tag-2026-10-21"`

  - `"admin-ip-allowlist-2026-10-22"`

  - `"ce-claude-code-managed-settings-2026-10-06"`

  - `"ce-connectors-2026-09-16"`

  - `"ce-project-tags-2026-10-09"`

  - `"efs-2026-10-01"`

  - `"google-managed-data-controls-2026-09-01"`

  - `"mcp-client-2026-11-21"`

  - `"platform-efs-attestation-2026-11-05"`

  - `"resumption-2026-10-08"`

  - `"thinking-display-titles-2026-12-01"`

  - `"user-profiles-billing-2026-10-01"`

#### Body parameters

- `settings: map[unknown]`

  The whole settings document, a JSON object of Claude Code managed settings. It replaces any stored document. At most 1 MiB, measured as compact JSON with non-ASCII characters written as Unicode escapes.

#### Returns

- `BetaClaudeCodeRBACGroupManagedSettings object`

  - `type: "claude_code_rbac_group_managed_settings"`

    Always `claude_code_rbac_group_managed_settings`.

    default: claude_code_rbac_group_managed_settings

  - `created_at: string`

    When the settings document this group uses was first stored, in RFC 3339 format. This can be earlier than when the group got its settings, and it changes if the group gets a different document.

    format: date-time

  - `rbac_group_id: string`

    The RBAC Group's ID, prefixed `rbac_group_`.

  - `rbac_group_status: BetaClaudeCodeRBACGroupStatus`

    Whether the group is still one of the organization's RBAC Groups. Its `type` is `active` if it is, `deleted` if it is not, and `unknown` if that cannot be checked right now. A deleted group's settings stay in `rbac_group_order` but match no member.

    - `BetaClaudeCodeRBACGroupStatusActive object`

      - `type: "active"`

        Always `active`.

        default: active

    - `BetaClaudeCodeRBACGroupStatusDeleted object`

      - `type: "deleted"`

        Always `deleted`.

        default: deleted

    - `BetaClaudeCodeRBACGroupStatusUnknown object`

      - `type: "unknown"`

        Always `unknown`.

        default: unknown

  - `settings: map[unknown] or null`

    The group's settings document, or `null` if it can no longer be read. Replacing it fixes this.

  - `updated_at: string`

    When this group's settings or its position in the order last changed, in RFC 3339 format. Its position changes whenever the number of groups ahead of it changes.

    format: date-time

#### Errors

Any method can also return the general [HTTP errors](https://platform.claude.com/docs/en/api/errors?sdk=http).

Each code below is the value of `error.details.error_code` in the response body.

- `cmek_feature_unsupported` (HTTP status 400)

  This stored settings document currently cannot be read or replaced. Contact support, or, if you no longer need these settings, delete the group's settings or clear the default.

- `cmek_key_disabled` (HTTP status 400)

  The workspace's customer-managed encryption key is disabled or revoked. Re-enable the key, then retry.

- `rbac_group_order_limit_exceeded` (HTTP status 400)

  The RBAC Group order already has the most groups allowed. Delete another group's settings first.

- `request_body_timeout` (HTTP status 400)

  The request body did not finish arriving in time, so nothing was done. Send a smaller body, or send it over a faster connection.

- `settings_document_limit_exceeded` (HTTP status 400)

  The organization has reached its limit of settings documents, counting unused ones. An owner can remove unused documents in claude.ai. Deleting a group's settings or clearing the default settings also frees a document, if nothing else uses it. None of these works once the organization has also reached its settings history limit.

- `settings_history_limit_exceeded` (HTTP status 400)

  The organization has reached its settings history limit, a cap on stored versions of its settings documents. Nothing in the API or claude.ai lowers the count, so contact support. Creating or deleting group settings, creating or clearing the default settings, and reordering are refused. Changing the mode still works, unless it would copy the organization settings into a new default.

- `sandbox_egress_restricted` (HTTP status 403)

  The request came from a Claude sandbox with restricted network access, which is not allowed to make this request. Send it from outside the sandbox, or from a sandbox with unrestricted network access.

- `rbac_group_not_found` (HTTP status 404)

  The RBAC Group is not one of the organization's groups.

#### Example

```bash
curl https://api.anthropic.com/v1/organizations/claude_code/managed_settings/rbac_groups/$RBAC_GROUP_ID \
    -H 'Content-Type: application/json' \
    -H 'anthropic-version: 2026-10-21' \
    -H 'anthropic-beta: ce-claude-code-managed-settings-2026-10-06' \
    -H "Authorization: Bearer $ANTHROPIC_API_KEY" \
    -d '{
          "settings": {
            "permissions": {
              "deny": [
                "Read(./.env)"
              ]
            }
          }
        }'
```

##### Response (200)

```json
{
  "created_at": "2019-12-27T18:11:19.117Z",
  "rbac_group_id": "rbac_group_012rppKaSVsmTo6NqRDXQXNF",
  "rbac_group_status": {
    "type": "active"
  },
  "settings": {
    "foo": "bar"
  },
  "type": "claude_code_rbac_group_managed_settings",
  "updated_at": "2019-12-27T18:11:19.117Z"
}
```

### Delete RBAC Group Claude Code Managed Settings

**DELETE** `/v1/organizations/claude_code/managed_settings/rbac_groups/{rbac_group_id}`

Delete an RBAC Group's Claude Code managed settings and remove the group from `rbac_group_order`.

A group with no settings returns `404` with the error code `rbac_group_managed_settings_not_found`. That code on a retry of a delete that returned `503` means the settings are gone.

**Accepted credentials:** an organization-level Admin API key with the `write:claude_code_managed_settings` scope.

Every request must include the beta header `anthropic-beta: ce-claude-code-managed-settings-2026-10-06`. A request without it, or from an organization not enabled for this beta, returns `404`. The Claude Code Managed Settings API is in beta and is available to Claude Enterprise organizations only.

A write that returns `503` may have applied. Retrying it is safe.

#### Path parameters

- `rbac_group_id: string`

  The RBAC Group's ID, prefixed `rbac_group_`.

#### Headers

- `"anthropic-version": optional string`

  The version of the Claude API you want to use.

  Read more about versioning and our version history [here](https://platform.claude.com/docs/en/api/versioning?sdk=http).

- `"anthropic-beta": array of AnthropicBeta`

  This endpoint is in beta: requests must send `ce-claude-code-managed-settings-2026-10-06` in this header.

  - `string`

  - `"computer-use-2024-10-22"`

  - `"computer-use-2025-01-24"`

  - `"output-128k-2025-02-19"`

  - `"mcp-client-2025-04-04"`

  - `"mcp-client-2025-11-20"`

  - `"dev-full-thinking-2025-05-14"`

  - `"interleaved-thinking-2025-05-14"`

  - `"code-execution-2025-05-22"`

  - `"context-1m-2025-08-07"`

  - `"context-management-2025-06-27"`

  - `"model-context-window-exceeded-2025-08-26"`

  - `"fast-mode-2026-02-01"`

  - `"output-300k-2026-03-24"`

  - `"user-profiles-2026-03-24"`

  - `"user-profiles-2026-08-18"`

  - `"user-profiles-2026-09-04"`

  - `"advisor-tool-2026-03-01"`

  - `"managed-agents-2026-04-01"`

  - `"dreaming-2026-04-21"`

  - `"thinking-token-count-2026-05-13"`

  - `"server-side-fallback-2026-06-01"`

  - `"server-side-fallback-2026-07-01"`

  - `"fallback-credit-2026-06-01"`

  - `"fallback-credit-2026-07-01"`

  - `"agent-memory-2026-07-22"`

  - `"mid-conversation-tool-changes-2026-07-01"`

  - `"compact-2026-01-12"`

  - `"computer-use-2025-11-24"`

  - `"mcp-tunnels-2026-06-22"`

  - `"structured-outputs-2025-11-13"`

  - `"task-budgets-2026-03-13"`

  - `"thinking-display-updates-2026-08-18"`

  - `"mid-conversation-output-config-2026-07-01"`

  - `"thinking-binding-controls-2026-08-01"`

  - `"mid-conversation-system-clear-at-2026-08-21"`

  - `"compact-2026-09-04"`

  - `"inline-tools-2026-09-15"`

  - `"mcp-client-2026-09-15"`

  - `"ce-plugins-2026-09-01"`

  - `"spend-limit-reads-2026-09-26"`

  - `"telemetry-destinations-2026-08-11"`

  - `"webhooks-2026-10-07"`

  - `"admin-user-sign-out-2026-10-08"`

  - `"message-threads-2026-08-12"`

  - `"analytics-usage-cost-2026-08-24"`

  - `"experimental-claude-tag-2026-10-21"`

  - `"admin-ip-allowlist-2026-10-22"`

  - `"ce-claude-code-managed-settings-2026-10-06"`

  - `"ce-connectors-2026-09-16"`

  - `"ce-project-tags-2026-10-09"`

  - `"efs-2026-10-01"`

  - `"google-managed-data-controls-2026-09-01"`

  - `"mcp-client-2026-11-21"`

  - `"platform-efs-attestation-2026-11-05"`

  - `"resumption-2026-10-08"`

  - `"thinking-display-titles-2026-12-01"`

  - `"user-profiles-billing-2026-10-01"`

#### Returns

- `BetaDeletedClaudeCodeRBACGroupManagedSettings object`

  - `type: "claude_code_rbac_group_managed_settings_deleted"`

    Always `claude_code_rbac_group_managed_settings_deleted`.

    default: claude_code_rbac_group_managed_settings_deleted

  - `rbac_group_id: string`

    The RBAC Group's ID, prefixed `rbac_group_`.

#### Errors

Any method can also return the general [HTTP errors](https://platform.claude.com/docs/en/api/errors?sdk=http).

Each code below is the value of `error.details.error_code` in the response body.

- `cmek_key_disabled` (HTTP status 400)

  The workspace's customer-managed encryption key is disabled or revoked. Re-enable the key, then retry.

- `settings_history_limit_exceeded` (HTTP status 400)

  The organization has reached its settings history limit, a cap on stored versions of its settings documents. Nothing in the API or claude.ai lowers the count, so contact support. Creating or deleting group settings, creating or clearing the default settings, and reordering are refused. Changing the mode still works, unless it would copy the organization settings into a new default.

- `sandbox_egress_restricted` (HTTP status 403)

  The request came from a Claude sandbox with restricted network access, which is not allowed to make this request. Send it from outside the sandbox, or from a sandbox with unrestricted network access.

- `rbac_group_managed_settings_not_found` (HTTP status 404)

  This RBAC Group has no Claude Code managed settings.

#### Example

```bash
curl https://api.anthropic.com/v1/organizations/claude_code/managed_settings/rbac_groups/$RBAC_GROUP_ID \
    -X DELETE \
    -H 'anthropic-version: 2026-10-21' \
    -H 'anthropic-beta: ce-claude-code-managed-settings-2026-10-06' \
    -H "Authorization: Bearer $ANTHROPIC_API_KEY"
```

##### Response (200)

```json
{
  "rbac_group_id": "rbac_group_012rppKaSVsmTo6NqRDXQXNF",
  "type": "claude_code_rbac_group_managed_settings_deleted"
}
```

## Beta › Organization › Claude Code › Managed Settings › RBAC Group Default

### Get RBAC Group Default Claude Code Managed Settings

**GET** `/v1/organizations/claude_code/managed_settings/rbac_group_default`

Retrieve the default Claude Code managed settings, which members who belong to no RBAC Group in `rbac_group_order` receive in `rbac_groups` mode.

**Accepted credentials:** an organization-level Admin API key with the `read:claude_code_managed_settings` scope.

Every request must include the beta header `anthropic-beta: ce-claude-code-managed-settings-2026-10-06`. A request without it, or from an organization not enabled for this beta, returns `404`. The Claude Code Managed Settings API is in beta and is available to Claude Enterprise organizations only.

#### Headers

- `"anthropic-version": optional string`

  The version of the Claude API you want to use.

  Read more about versioning and our version history [here](https://platform.claude.com/docs/en/api/versioning?sdk=http).

- `"anthropic-beta": array of AnthropicBeta`

  This endpoint is in beta: requests must send `ce-claude-code-managed-settings-2026-10-06` in this header.

  - `string`

  - `"computer-use-2024-10-22"`

  - `"computer-use-2025-01-24"`

  - `"output-128k-2025-02-19"`

  - `"mcp-client-2025-04-04"`

  - `"mcp-client-2025-11-20"`

  - `"dev-full-thinking-2025-05-14"`

  - `"interleaved-thinking-2025-05-14"`

  - `"code-execution-2025-05-22"`

  - `"context-1m-2025-08-07"`

  - `"context-management-2025-06-27"`

  - `"model-context-window-exceeded-2025-08-26"`

  - `"fast-mode-2026-02-01"`

  - `"output-300k-2026-03-24"`

  - `"user-profiles-2026-03-24"`

  - `"user-profiles-2026-08-18"`

  - `"user-profiles-2026-09-04"`

  - `"advisor-tool-2026-03-01"`

  - `"managed-agents-2026-04-01"`

  - `"dreaming-2026-04-21"`

  - `"thinking-token-count-2026-05-13"`

  - `"server-side-fallback-2026-06-01"`

  - `"server-side-fallback-2026-07-01"`

  - `"fallback-credit-2026-06-01"`

  - `"fallback-credit-2026-07-01"`

  - `"agent-memory-2026-07-22"`

  - `"mid-conversation-tool-changes-2026-07-01"`

  - `"compact-2026-01-12"`

  - `"computer-use-2025-11-24"`

  - `"mcp-tunnels-2026-06-22"`

  - `"structured-outputs-2025-11-13"`

  - `"task-budgets-2026-03-13"`

  - `"thinking-display-updates-2026-08-18"`

  - `"mid-conversation-output-config-2026-07-01"`

  - `"thinking-binding-controls-2026-08-01"`

  - `"mid-conversation-system-clear-at-2026-08-21"`

  - `"compact-2026-09-04"`

  - `"inline-tools-2026-09-15"`

  - `"mcp-client-2026-09-15"`

  - `"ce-plugins-2026-09-01"`

  - `"spend-limit-reads-2026-09-26"`

  - `"telemetry-destinations-2026-08-11"`

  - `"webhooks-2026-10-07"`

  - `"admin-user-sign-out-2026-10-08"`

  - `"message-threads-2026-08-12"`

  - `"analytics-usage-cost-2026-08-24"`

  - `"experimental-claude-tag-2026-10-21"`

  - `"admin-ip-allowlist-2026-10-22"`

  - `"ce-claude-code-managed-settings-2026-10-06"`

  - `"ce-connectors-2026-09-16"`

  - `"ce-project-tags-2026-10-09"`

  - `"efs-2026-10-01"`

  - `"google-managed-data-controls-2026-09-01"`

  - `"mcp-client-2026-11-21"`

  - `"platform-efs-attestation-2026-11-05"`

  - `"resumption-2026-10-08"`

  - `"thinking-display-titles-2026-12-01"`

  - `"user-profiles-billing-2026-10-01"`

#### Returns

- `BetaClaudeCodeRBACGroupDefaultManagedSettings object`

  - `type: "claude_code_rbac_group_default_managed_settings"`

    Always `claude_code_rbac_group_default_managed_settings`.

    default: claude_code_rbac_group_default_managed_settings

  - `settings: map[unknown] or null`

    The default settings document, or `null` if none are set or the document can no longer be read. To tell these apart, `updated_at` is `null` only when none are set. An unreadable document stays `null` until it is replaced.

  - `updated_at: string or null`

    When the default settings last changed, in RFC 3339 format, or `null` if none are set.

    format: date-time

#### Errors

Any method can also return the general [HTTP errors](https://platform.claude.com/docs/en/api/errors?sdk=http).

Each code below is the value of `error.details.error_code` in the response body.

- `cmek_feature_unsupported` (HTTP status 400)

  This stored settings document currently cannot be read or replaced. Contact support, or, if you no longer need these settings, delete the group's settings or clear the default.

- `cmek_key_disabled` (HTTP status 400)

  The workspace's customer-managed encryption key is disabled or revoked. Re-enable the key, then retry.

#### Example

```bash
curl https://api.anthropic.com/v1/organizations/claude_code/managed_settings/rbac_group_default \
    -H 'anthropic-version: 2026-10-21' \
    -H 'anthropic-beta: ce-claude-code-managed-settings-2026-10-06' \
    -H "Authorization: Bearer $ANTHROPIC_API_KEY"
```

##### Response (200)

```json
{
  "settings": {
    "foo": "bar"
  },
  "type": "claude_code_rbac_group_default_managed_settings",
  "updated_at": "2019-12-27T18:11:19.117Z"
}
```

### Update RBAC Group Default Claude Code Managed Settings

**POST** `/v1/organizations/claude_code/managed_settings/rbac_group_default`

Set or replace the default Claude Code managed settings, or clear them with `null`.

**Accepted credentials:** an organization-level Admin API key with the `write:claude_code_managed_settings` scope.

Every request must include the beta header `anthropic-beta: ce-claude-code-managed-settings-2026-10-06`. A request without it, or from an organization not enabled for this beta, returns `404`. The Claude Code Managed Settings API is in beta and is available to Claude Enterprise organizations only.

A write that returns `503` may have applied. Retrying it is safe.

#### Headers

- `"anthropic-version": optional string`

  The version of the Claude API you want to use.

  Read more about versioning and our version history [here](https://platform.claude.com/docs/en/api/versioning?sdk=http).

- `"anthropic-beta": array of AnthropicBeta`

  This endpoint is in beta: requests must send `ce-claude-code-managed-settings-2026-10-06` in this header.

  - `string`

  - `"computer-use-2024-10-22"`

  - `"computer-use-2025-01-24"`

  - `"output-128k-2025-02-19"`

  - `"mcp-client-2025-04-04"`

  - `"mcp-client-2025-11-20"`

  - `"dev-full-thinking-2025-05-14"`

  - `"interleaved-thinking-2025-05-14"`

  - `"code-execution-2025-05-22"`

  - `"context-1m-2025-08-07"`

  - `"context-management-2025-06-27"`

  - `"model-context-window-exceeded-2025-08-26"`

  - `"fast-mode-2026-02-01"`

  - `"output-300k-2026-03-24"`

  - `"user-profiles-2026-03-24"`

  - `"user-profiles-2026-08-18"`

  - `"user-profiles-2026-09-04"`

  - `"advisor-tool-2026-03-01"`

  - `"managed-agents-2026-04-01"`

  - `"dreaming-2026-04-21"`

  - `"thinking-token-count-2026-05-13"`

  - `"server-side-fallback-2026-06-01"`

  - `"server-side-fallback-2026-07-01"`

  - `"fallback-credit-2026-06-01"`

  - `"fallback-credit-2026-07-01"`

  - `"agent-memory-2026-07-22"`

  - `"mid-conversation-tool-changes-2026-07-01"`

  - `"compact-2026-01-12"`

  - `"computer-use-2025-11-24"`

  - `"mcp-tunnels-2026-06-22"`

  - `"structured-outputs-2025-11-13"`

  - `"task-budgets-2026-03-13"`

  - `"thinking-display-updates-2026-08-18"`

  - `"mid-conversation-output-config-2026-07-01"`

  - `"thinking-binding-controls-2026-08-01"`

  - `"mid-conversation-system-clear-at-2026-08-21"`

  - `"compact-2026-09-04"`

  - `"inline-tools-2026-09-15"`

  - `"mcp-client-2026-09-15"`

  - `"ce-plugins-2026-09-01"`

  - `"spend-limit-reads-2026-09-26"`

  - `"telemetry-destinations-2026-08-11"`

  - `"webhooks-2026-10-07"`

  - `"admin-user-sign-out-2026-10-08"`

  - `"message-threads-2026-08-12"`

  - `"analytics-usage-cost-2026-08-24"`

  - `"experimental-claude-tag-2026-10-21"`

  - `"admin-ip-allowlist-2026-10-22"`

  - `"ce-claude-code-managed-settings-2026-10-06"`

  - `"ce-connectors-2026-09-16"`

  - `"ce-project-tags-2026-10-09"`

  - `"efs-2026-10-01"`

  - `"google-managed-data-controls-2026-09-01"`

  - `"mcp-client-2026-11-21"`

  - `"platform-efs-attestation-2026-11-05"`

  - `"resumption-2026-10-08"`

  - `"thinking-display-titles-2026-12-01"`

  - `"user-profiles-billing-2026-10-01"`

#### Body parameters

- `settings: map[unknown] or null`

  The whole settings document, a JSON object of Claude Code managed settings. It replaces any stored document, or `null` clears the default settings. At most 1 MiB, measured as compact JSON with non-ASCII characters written as Unicode escapes.

#### Returns

- `BetaClaudeCodeRBACGroupDefaultManagedSettings object`

  - `type: "claude_code_rbac_group_default_managed_settings"`

    Always `claude_code_rbac_group_default_managed_settings`.

    default: claude_code_rbac_group_default_managed_settings

  - `settings: map[unknown] or null`

    The default settings document, or `null` if none are set or the document can no longer be read. To tell these apart, `updated_at` is `null` only when none are set. An unreadable document stays `null` until it is replaced.

  - `updated_at: string or null`

    When the default settings last changed, in RFC 3339 format, or `null` if none are set.

    format: date-time

#### Errors

Any method can also return the general [HTTP errors](https://platform.claude.com/docs/en/api/errors?sdk=http).

Each code below is the value of `error.details.error_code` in the response body.

- `cmek_feature_unsupported` (HTTP status 400)

  This stored settings document currently cannot be read or replaced. Contact support, or, if you no longer need these settings, delete the group's settings or clear the default.

- `cmek_key_disabled` (HTTP status 400)

  The workspace's customer-managed encryption key is disabled or revoked. Re-enable the key, then retry.

- `request_body_timeout` (HTTP status 400)

  The request body did not finish arriving in time, so nothing was done. Send a smaller body, or send it over a faster connection.

- `settings_document_limit_exceeded` (HTTP status 400)

  The organization has reached its limit of settings documents, counting unused ones. An owner can remove unused documents in claude.ai. Deleting a group's settings or clearing the default settings also frees a document, if nothing else uses it. None of these works once the organization has also reached its settings history limit.

- `settings_history_limit_exceeded` (HTTP status 400)

  The organization has reached its settings history limit, a cap on stored versions of its settings documents. Nothing in the API or claude.ai lowers the count, so contact support. Creating or deleting group settings, creating or clearing the default settings, and reordering are refused. Changing the mode still works, unless it would copy the organization settings into a new default.

- `sandbox_egress_restricted` (HTTP status 403)

  The request came from a Claude sandbox with restricted network access, which is not allowed to make this request. Send it from outside the sandbox, or from a sandbox with unrestricted network access.

#### Example

```bash
curl https://api.anthropic.com/v1/organizations/claude_code/managed_settings/rbac_group_default \
    -H 'Content-Type: application/json' \
    -H 'anthropic-version: 2026-10-21' \
    -H 'anthropic-beta: ce-claude-code-managed-settings-2026-10-06' \
    -H "Authorization: Bearer $ANTHROPIC_API_KEY" \
    -d '{
          "settings": {
            "permissions": {
              "deny": [
                "Read(./.env)"
              ]
            }
          }
        }'
```

##### Response (200)

```json
{
  "settings": {
    "foo": "bar"
  },
  "type": "claude_code_rbac_group_default_managed_settings",
  "updated_at": "2019-12-27T18:11:19.117Z"
}
```

## Beta › Organization › Claude Tag › Slack Channels

### Set Up Slack Channel

**POST** `/v1/organizations/claude_tag/slack_channels`

Set a Slack channel up for Claude Tag and return it with its identifier. If the channel is already set up, whether in claude.ai, by Claude's first use in it or by an earlier request, the existing channel is returned, so the request can be repeated. `settings`, when sent, is applied as an update applies it. Before a channel is set up, Claude's Slack app confirms with Slack that the channel is in the workspace, is not archived and is visible to the app; a channel that fails the confirmation returns 404. Setting the channel up and applying `settings` are two steps: when the second is refused, the response is the refusal, the channel stays set up with every setting unset, and the error's `details.slack_channel_id` holds the channel's identifier.

#### Headers

- `"anthropic-version": optional string`

  The version of the Claude API you want to use.

  Read more about versioning and our version history [here](https://platform.claude.com/docs/en/api/versioning?sdk=http).

- `"anthropic-beta": optional array of AnthropicBeta`

  This endpoint is in beta: requests must send `experimental-claude-tag-2026-10-21` in this header.

  - `string`

  - `"computer-use-2024-10-22"`

  - `"computer-use-2025-01-24"`

  - `"output-128k-2025-02-19"`

  - `"mcp-client-2025-04-04"`

  - `"mcp-client-2025-11-20"`

  - `"dev-full-thinking-2025-05-14"`

  - `"interleaved-thinking-2025-05-14"`

  - `"code-execution-2025-05-22"`

  - `"context-1m-2025-08-07"`

  - `"context-management-2025-06-27"`

  - `"model-context-window-exceeded-2025-08-26"`

  - `"fast-mode-2026-02-01"`

  - `"output-300k-2026-03-24"`

  - `"user-profiles-2026-03-24"`

  - `"user-profiles-2026-08-18"`

  - `"user-profiles-2026-09-04"`

  - `"advisor-tool-2026-03-01"`

  - `"managed-agents-2026-04-01"`

  - `"dreaming-2026-04-21"`

  - `"thinking-token-count-2026-05-13"`

  - `"server-side-fallback-2026-06-01"`

  - `"server-side-fallback-2026-07-01"`

  - `"fallback-credit-2026-06-01"`

  - `"fallback-credit-2026-07-01"`

  - `"agent-memory-2026-07-22"`

  - `"mid-conversation-tool-changes-2026-07-01"`

  - `"compact-2026-01-12"`

  - `"computer-use-2025-11-24"`

  - `"mcp-tunnels-2026-06-22"`

  - `"structured-outputs-2025-11-13"`

  - `"task-budgets-2026-03-13"`

  - `"thinking-display-updates-2026-08-18"`

  - `"mid-conversation-output-config-2026-07-01"`

  - `"thinking-binding-controls-2026-08-01"`

  - `"mid-conversation-system-clear-at-2026-08-21"`

  - `"compact-2026-09-04"`

  - `"inline-tools-2026-09-15"`

  - `"mcp-client-2026-09-15"`

  - `"ce-plugins-2026-09-01"`

  - `"spend-limit-reads-2026-09-26"`

  - `"telemetry-destinations-2026-08-11"`

  - `"webhooks-2026-10-07"`

  - `"admin-user-sign-out-2026-10-08"`

  - `"message-threads-2026-08-12"`

  - `"analytics-usage-cost-2026-08-24"`

  - `"experimental-claude-tag-2026-10-21"`

  - `"admin-ip-allowlist-2026-10-22"`

  - `"ce-claude-code-managed-settings-2026-10-06"`

  - `"ce-connectors-2026-09-16"`

  - `"ce-project-tags-2026-10-09"`

  - `"efs-2026-10-01"`

  - `"google-managed-data-controls-2026-09-01"`

  - `"mcp-client-2026-11-21"`

  - `"platform-efs-attestation-2026-11-05"`

  - `"resumption-2026-10-08"`

  - `"thinking-display-titles-2026-12-01"`

  - `"user-profiles-billing-2026-10-01"`

#### Body parameters

- `slack: BetaClaudeTagSlackChannelIdentifiers`

  Slack's own identifiers for the channel to set up. The organization must own the workspace.

  - `channel_id: string`

    Slack's identifier for the channel, starting with `C` or `G`, such as `C0456EFGH`.

    minLength: 2, maxLength: 32

  - `workspace_id: string`

    Slack's identifier for the workspace the channel is in, starting with `T`, such as `T0123ABCD`.

    minLength: 2, maxLength: 32

- `settings: optional BetaClaudeTagSettingsCreate`

  Settings to store on the channel, applied as Update Slack Channel applies them.

  - `enabled: optional boolean or null`

    Whether Claude is on. `true` on a channel turns Claude on in it even when its workspace stores `false`. Null clears it.

  - `environment_id: optional string or null`

    The environment Claude's sessions run in: the identifier of an active environment of the organization, starting with `env_`, or of a self-hosted runner pool of the organization that every member may use, starting with `ccpool_`. Null clears it.

    minLength: 1, maxLength: 64

  - `guest_policy: optional BetaClaudeTagGuestPolicy or null`

    What Claude does in a channel while a Slack guest is in it. Null clears it.

    - `BetaClaudeTagGuestPolicyAllow object`

      Claude answers in the channel.

      - `type: "allow"`

    - `BetaClaudeTagGuestPolicyRestrict object`

      Claude does not answer in the channel.

      - `type: "restrict"`

    - `BetaClaudeTagGuestPolicyChannelOnly object`

      Claude answers with only the Bundles attached to the channel itself.

      - `type: "channel_only"`

  - `instructions: optional string or null`

    Instructions for Claude, up to 8,192 characters after leading and trailing white space is trimmed. Null or blank text clears them.

  - `model: optional string or null`

    The model Claude uses: the identifier of a model, or the name of a model line, that the organization is entitled to for Claude Tag. Null clears it.

    minLength: 1, maxLength: 128

  - `reply_mode: optional BetaClaudeTagReplyMode or null`

    How Claude takes part in the channel: `automatic`, `mention_only`, `always_awake` or `thread`. Only a channel takes one: an update of a workspace that sends a value is refused, and one that sends null changes nothing. Null never clears it: sent to a channel that stores none it changes nothing, and sent to a channel that stores one it is refused, because a stored reply mode can be changed but never cleared; a caller that wants Claude's default behavior sends `automatic`.

    - `BetaClaudeTagReplyModeAutomatic object`

      Claude reads along and joins in when it can help, and pauses on its own in quiet or busy channels.

      - `type: "automatic"`

    - `BetaClaudeTagReplyModeMentionOnly object`

      Claude replies only when it is @-mentioned.

      - `type: "mention_only"`

    - `BetaClaudeTagReplyModeAlwaysAwake object`

      Like `automatic`, but Claude never pauses on its own. Available where it is enabled for the channel.

      - `type: "always_awake"`

    - `BetaClaudeTagReplyModeThread object`

      Every new top-level message in the channel gets its own reply from Claude, in a thread under it. Available where it is enabled for the channel, and only once Claude has been used in the channel.

      - `type: "thread"`

#### Returns

- `BetaClaudeTagSlackChannel object`

  A Slack channel set up for Claude Tag, with the settings it stores or, with `include_inherited`, the settings that apply in it.

  - `type: "slack_channel"`

  - `id: string`

    The channel's identifier. Starts with `slch_`. It does not change for as long as the channel is set up, with one exception: a channel that is not configured can get a new one. A channel that is removed and set up again also has a new one. The old one keeps returning 404; look the channel up by its Slack identifiers for the new one.

  - `created_at: string`

    Time the channel was set up, by whichever route. It does not change for as long as `id` does not.

    format: date-time

  - `settings: BetaClaudeTagSettings`

    What the channel itself stores or, with `include_inherited`, what applies in it. `sources` says which.

    - `enabled: boolean or null`

      Whether Claude is on. The nearest settings level that sets it decides.

    - `environment_id: string or null`

      The environment Claude's sessions run in, starting with `env_`, or the identifier of a self-hosted runner pool, starting with `ccpool_`. The nearest settings level that sets it decides.

    - `guest_policy: BetaClaudeTagGuestPolicy or null`

      What Claude does in a channel while a Slack guest is in it. The nearest settings level that sets it decides.

      - `BetaClaudeTagGuestPolicyAllow object`

        Claude answers in the channel.

        - `type: "allow"`

      - `BetaClaudeTagGuestPolicyRestrict object`

        Claude does not answer in the channel.

        - `type: "restrict"`

      - `BetaClaudeTagGuestPolicyChannelOnly object`

        Claude answers with only the Bundles attached to the channel itself.

        - `type: "channel_only"`

    - `instructions: string or null`

      Instructions for Claude. Instructions add up: the text of every settings level that sets it is joined, broadest first.

    - `model: string or null`

      The model Claude uses: a model identifier or the name of a model line. The nearest settings level that sets it decides. When none does, Claude uses the product's default model.

    - `reply_mode: BetaClaudeTagReplyMode or null`

      How Claude takes part in the channel. Only a channel stores one, and no settings level passes one on, so it is always null on a workspace. Null on a channel means the channel stores none yet: Claude then follows the reply mode chosen in Slack, if one was, else `automatic`. A stored reply mode can be changed but never cleared.

      - `BetaClaudeTagReplyModeAutomatic object`

        Claude reads along and joins in when it can help, and pauses on its own in quiet or busy channels.

        - `type: "automatic"`

      - `BetaClaudeTagReplyModeMentionOnly object`

        Claude replies only when it is @-mentioned.

        - `type: "mention_only"`

      - `BetaClaudeTagReplyModeAlwaysAwake object`

        Like `automatic`, but Claude never pauses on its own. Available where it is enabled for the channel.

        - `type: "always_awake"`

      - `BetaClaudeTagReplyModeThread object`

        Every new top-level message in the channel gets its own reply from Claude, in a thread under it. Available where it is enabled for the channel, and only once Claude has been used in the channel.

        - `type: "thread"`

  - `slack: BetaClaudeTagSlackChannelIdentifiers`

    Slack's own identifiers for the channel.

    - `channel_id: string`

      Slack's identifier for the channel, starting with `C` or `G`, such as `C0456EFGH`.

      minLength: 2, maxLength: 32

    - `workspace_id: string`

      Slack's identifier for the workspace the channel is in, starting with `T`, such as `T0123ABCD`.

      minLength: 2, maxLength: 32

  - `sources: BetaClaudeTagSettingSources`

    For each setting, the settings level its value in `settings` comes from.

    - `enabled: BetaClaudeTagSettingSource or null`

      The settings level `enabled` comes from.

      - `BetaClaudeTagSlackChannelSettingSource object`

        The value comes from the addressed Slack channel itself.

        - `type: "slack_channel"`

        - `slack_channel_id: string`

          The channel's identifier, starting with `slch_`.

      - `BetaClaudeTagSlackWorkspaceSettingSource object`

        The value comes from a Slack workspace of the organization.

        - `type: "slack_workspace"`

        - `slack_workspace_id: string`

          The workspace's identifier, starting with `slws_`.

      - `BetaClaudeTagSlackParentChannelSettingSource object`

        The value comes from the channel that a code channel was started from. A parent channel contributes `instructions` and `environment_id` only.

        - `type: "slack_parent_channel"`

        - `slack_channel_id: string`

          The parent channel's identifier, starting with `slch_`.

      - `BetaClaudeTagSlackDefaultSettingSource object`

        The value comes from the organization's Slack defaults, which have no identifier.

        - `type: "slack_default"`

      - `BetaClaudeTagDefaultSettingSource object`

        No settings level sets a value, and the built-in default applies.

        - `type: "default"`

      - `BetaClaudeTagSlackGridChannelSettingSource object`

        The value comes from the addressed channel as it is set up under another workspace of its Enterprise Grid: a channel shared across the Grid keeps one Slack channel identifier in every workspace that sees it.

        - `type: "slack_grid_channel"`

        - `slack: BetaClaudeTagSlackChannelIdentifiers`

          Slack's own identifiers for the channel under that other workspace.

    - `environment_id: BetaClaudeTagSettingSource or null`

      The settings level `environment_id` comes from.

    - `guest_policy: BetaClaudeTagSettingSource or null`

      The settings level `guest_policy` comes from.

    - `instructions: array of BetaClaudeTagSettingSource`

      Every settings level that contributes text to `instructions`, broadest first, in the order their text is joined. Empty when none does.

      - `BetaClaudeTagSlackChannelSettingSource object`

        The value comes from the addressed Slack channel itself.

      - `BetaClaudeTagSlackWorkspaceSettingSource object`

        The value comes from a Slack workspace of the organization.

      - `BetaClaudeTagSlackParentChannelSettingSource object`

        The value comes from the channel that a code channel was started from. A parent channel contributes `instructions` and `environment_id` only.

      - `BetaClaudeTagSlackDefaultSettingSource object`

        The value comes from the organization's Slack defaults, which have no identifier.

      - `BetaClaudeTagDefaultSettingSource object`

        No settings level sets a value, and the built-in default applies.

      - `BetaClaudeTagSlackGridChannelSettingSource object`

        The value comes from the addressed channel as it is set up under another workspace of its Enterprise Grid: a channel shared across the Grid keeps one Slack channel identifier in every workspace that sees it.

    - `model: BetaClaudeTagSettingSource or null`

      The settings level `model` comes from.

    - `reply_mode: BetaClaudeTagSettingSource or null`

      The settings level `reply_mode` comes from: the channel when it stores one. With `include_inherited=true` and no stored mode it is `default`.

  - `updated_at: string`

    Time Claude Tag's record of the channel last changed. It moves on every change to a setting, and can also move when something no response holds changes, so a later value says to read the channel again, not that a setting changed. Attaching or detaching a Bundle does not by itself move it.

    format: date-time

#### Errors

Any method can also return the general [HTTP errors](https://platform.claude.com/docs/en/api/errors?sdk=http).

Each code below is the value of `error.details.error_code` in the response body.

- `slack_channel_set_up_settings_refused` (HTTP status 400)

  The request set the channel up, and `settings` was then refused. The channel stays set up with every setting unset.

- `api_key_scope_missing` (HTTP status 403)

  The API key lacks the scope the request needs: `read:claude_tag` for a read, `write:claude_tag` for a change.

- `claude_tag_writes_not_enabled` (HTTP status 403)

  Changes through the Claude Tag API are not enabled for the organization.

- `compliance_configuration_restricted` (HTTP status 403)

  The organization's compliance configuration does not let Claude Tag store anything new.

- `organization_level_scoped_api_key_required` (HTTP status 403)

  The credential is not a scoped API key that is bound at the organization level.

- `environment_not_found` (HTTP status 404)

  `settings.environment_id` names no Environment within the organization's reach.

- `slack_channel_set_up_environment_not_found` (HTTP status 404)

  `settings.environment_id` names no Environment within the organization's reach, and the request had set the channel up by then. The channel stays set up with every setting unset.

- `slack_channel_set_up_settings_conflict` (HTTP status 409)

  The request set the channel up, and something else then changed the channel or removed it. Nothing of `settings` was stored.

#### Example

```bash
curl https://api.anthropic.com/v1/organizations/claude_tag/slack_channels \
    -H 'Content-Type: application/json' \
    -H 'anthropic-version: 2026-10-21' \
    -H 'anthropic-beta: experimental-claude-tag-2026-10-21' \
    -H "Authorization: Bearer $ANTHROPIC_API_KEY" \
    -d '{
          "slack": {
            "channel_id": "C0456EFGH",
            "workspace_id": "T0123ABCD"
          },
          "settings": {
            "enabled": true,
            "instructions": "Keep replies short."
          }
        }'
```

##### Response (200)

```json
{
  "id": "id",
  "created_at": "2019-12-27T18:11:19.117Z",
  "settings": {
    "enabled": true,
    "environment_id": "environment_id",
    "guest_policy": {
      "type": "allow"
    },
    "instructions": "instructions",
    "model": "model",
    "reply_mode": {
      "type": "automatic"
    }
  },
  "slack": {
    "channel_id": "C0456EFGH",
    "workspace_id": "T0123ABCD"
  },
  "sources": {
    "enabled": {
      "slack_channel_id": "slack_channel_id",
      "type": "slack_channel"
    },
    "environment_id": {
      "slack_channel_id": "slack_channel_id",
      "type": "slack_channel"
    },
    "guest_policy": {
      "slack_channel_id": "slack_channel_id",
      "type": "slack_channel"
    },
    "instructions": [
      {
        "slack_channel_id": "slack_channel_id",
        "type": "slack_channel"
      }
    ],
    "model": {
      "slack_channel_id": "slack_channel_id",
      "type": "slack_channel"
    },
    "reply_mode": {
      "slack_channel_id": "slack_channel_id",
      "type": "slack_channel"
    }
  },
  "type": "slack_channel",
  "updated_at": "2019-12-27T18:11:19.117Z"
}
```

### List Slack Channels

**GET** `/v1/organizations/claude_tag/slack_channels`

List the set-up Slack channels of one Slack workspace, newest first by `created_at`. A channel that is not set up is not listed: Slack holds the full list of a workspace's channels. Pass `slack_channel_id` as well to look one channel up by its Slack identifiers: `data` then holds that channel, or is empty when it is not set up, and `limit` and `page` are ignored. A workspace that the organization owns only through a Slack Enterprise Grid returns 404 until it is set up. With `include_inherited=true` each channel's `settings` holds what applies in it, and the request fails with 503 rather than resolve against a settings level that could not be read. A `page` cursor resumes only a request with the same `include_inherited`.

#### Query parameters

- `slack_workspace_id: string`

  The Slack workspace whose channels to list: Slack's identifier for it, as in the channel object's `slack.workspace_id`, not the workspace object's `id`.

- `include_inherited: optional boolean`

  When `true`, `settings` holds what applies in each channel once the settings levels above it are taken into account, and every member of `sources` names the level a value comes from. When `false` or left out, `settings` holds what each channel itself stores.

- `limit: optional number`

  Number of items to return per page, between 1 and 100. Defaults to 20.

  format: int32, maximum: 100

- `page: optional string`

  Opaque cursor from a previous response's `next_page`.

- `slack_channel_id: optional string`

  Slack's identifier for one channel of that workspace, as in the channel object's `slack.channel_id`. It is not the channel object's `id`. With it `data` holds that channel alone, or nothing when the channel is not set up.

#### Headers

- `"anthropic-version": optional string`

  The version of the Claude API you want to use.

  Read more about versioning and our version history [here](https://platform.claude.com/docs/en/api/versioning?sdk=http).

- `"anthropic-beta": optional array of AnthropicBeta`

  This endpoint is in beta: requests must send `experimental-claude-tag-2026-10-21` in this header.

  - `string`

  - `"computer-use-2024-10-22"`

  - `"computer-use-2025-01-24"`

  - `"output-128k-2025-02-19"`

  - `"mcp-client-2025-04-04"`

  - `"mcp-client-2025-11-20"`

  - `"dev-full-thinking-2025-05-14"`

  - `"interleaved-thinking-2025-05-14"`

  - `"code-execution-2025-05-22"`

  - `"context-1m-2025-08-07"`

  - `"context-management-2025-06-27"`

  - `"model-context-window-exceeded-2025-08-26"`

  - `"fast-mode-2026-02-01"`

  - `"output-300k-2026-03-24"`

  - `"user-profiles-2026-03-24"`

  - `"user-profiles-2026-08-18"`

  - `"user-profiles-2026-09-04"`

  - `"advisor-tool-2026-03-01"`

  - `"managed-agents-2026-04-01"`

  - `"dreaming-2026-04-21"`

  - `"thinking-token-count-2026-05-13"`

  - `"server-side-fallback-2026-06-01"`

  - `"server-side-fallback-2026-07-01"`

  - `"fallback-credit-2026-06-01"`

  - `"fallback-credit-2026-07-01"`

  - `"agent-memory-2026-07-22"`

  - `"mid-conversation-tool-changes-2026-07-01"`

  - `"compact-2026-01-12"`

  - `"computer-use-2025-11-24"`

  - `"mcp-tunnels-2026-06-22"`

  - `"structured-outputs-2025-11-13"`

  - `"task-budgets-2026-03-13"`

  - `"thinking-display-updates-2026-08-18"`

  - `"mid-conversation-output-config-2026-07-01"`

  - `"thinking-binding-controls-2026-08-01"`

  - `"mid-conversation-system-clear-at-2026-08-21"`

  - `"compact-2026-09-04"`

  - `"inline-tools-2026-09-15"`

  - `"mcp-client-2026-09-15"`

  - `"ce-plugins-2026-09-01"`

  - `"spend-limit-reads-2026-09-26"`

  - `"telemetry-destinations-2026-08-11"`

  - `"webhooks-2026-10-07"`

  - `"admin-user-sign-out-2026-10-08"`

  - `"message-threads-2026-08-12"`

  - `"analytics-usage-cost-2026-08-24"`

  - `"experimental-claude-tag-2026-10-21"`

  - `"admin-ip-allowlist-2026-10-22"`

  - `"ce-claude-code-managed-settings-2026-10-06"`

  - `"ce-connectors-2026-09-16"`

  - `"ce-project-tags-2026-10-09"`

  - `"efs-2026-10-01"`

  - `"google-managed-data-controls-2026-09-01"`

  - `"mcp-client-2026-11-21"`

  - `"platform-efs-attestation-2026-11-05"`

  - `"resumption-2026-10-08"`

  - `"thinking-display-titles-2026-12-01"`

  - `"user-profiles-billing-2026-10-01"`

#### Returns

- `data: array of BetaClaudeTagSlackChannel`

  Channels on this page, newest first.

  - `type: "slack_channel"`

  - `id: string`

    The channel's identifier. Starts with `slch_`. It does not change for as long as the channel is set up, with one exception: a channel that is not configured can get a new one. A channel that is removed and set up again also has a new one. The old one keeps returning 404; look the channel up by its Slack identifiers for the new one.

  - `created_at: string`

    Time the channel was set up, by whichever route. It does not change for as long as `id` does not.

    format: date-time

  - `settings: BetaClaudeTagSettings`

    What the channel itself stores or, with `include_inherited`, what applies in it. `sources` says which.

    - `enabled: boolean or null`

      Whether Claude is on. The nearest settings level that sets it decides.

    - `environment_id: string or null`

      The environment Claude's sessions run in, starting with `env_`, or the identifier of a self-hosted runner pool, starting with `ccpool_`. The nearest settings level that sets it decides.

    - `guest_policy: BetaClaudeTagGuestPolicy or null`

      What Claude does in a channel while a Slack guest is in it. The nearest settings level that sets it decides.

      - `BetaClaudeTagGuestPolicyAllow object`

        Claude answers in the channel.

        - `type: "allow"`

      - `BetaClaudeTagGuestPolicyRestrict object`

        Claude does not answer in the channel.

        - `type: "restrict"`

      - `BetaClaudeTagGuestPolicyChannelOnly object`

        Claude answers with only the Bundles attached to the channel itself.

        - `type: "channel_only"`

    - `instructions: string or null`

      Instructions for Claude. Instructions add up: the text of every settings level that sets it is joined, broadest first.

    - `model: string or null`

      The model Claude uses: a model identifier or the name of a model line. The nearest settings level that sets it decides. When none does, Claude uses the product's default model.

    - `reply_mode: BetaClaudeTagReplyMode or null`

      How Claude takes part in the channel. Only a channel stores one, and no settings level passes one on, so it is always null on a workspace. Null on a channel means the channel stores none yet: Claude then follows the reply mode chosen in Slack, if one was, else `automatic`. A stored reply mode can be changed but never cleared.

      - `BetaClaudeTagReplyModeAutomatic object`

        Claude reads along and joins in when it can help, and pauses on its own in quiet or busy channels.

        - `type: "automatic"`

      - `BetaClaudeTagReplyModeMentionOnly object`

        Claude replies only when it is @-mentioned.

        - `type: "mention_only"`

      - `BetaClaudeTagReplyModeAlwaysAwake object`

        Like `automatic`, but Claude never pauses on its own. Available where it is enabled for the channel.

        - `type: "always_awake"`

      - `BetaClaudeTagReplyModeThread object`

        Every new top-level message in the channel gets its own reply from Claude, in a thread under it. Available where it is enabled for the channel, and only once Claude has been used in the channel.

        - `type: "thread"`

  - `slack: BetaClaudeTagSlackChannelIdentifiers`

    Slack's own identifiers for the channel.

    - `channel_id: string`

      Slack's identifier for the channel, starting with `C` or `G`, such as `C0456EFGH`.

      minLength: 2, maxLength: 32

    - `workspace_id: string`

      Slack's identifier for the workspace the channel is in, starting with `T`, such as `T0123ABCD`.

      minLength: 2, maxLength: 32

  - `sources: BetaClaudeTagSettingSources`

    For each setting, the settings level its value in `settings` comes from.

    - `enabled: BetaClaudeTagSettingSource or null`

      The settings level `enabled` comes from.

      - `BetaClaudeTagSlackChannelSettingSource object`

        The value comes from the addressed Slack channel itself.

        - `type: "slack_channel"`

        - `slack_channel_id: string`

          The channel's identifier, starting with `slch_`.

      - `BetaClaudeTagSlackWorkspaceSettingSource object`

        The value comes from a Slack workspace of the organization.

        - `type: "slack_workspace"`

        - `slack_workspace_id: string`

          The workspace's identifier, starting with `slws_`.

      - `BetaClaudeTagSlackParentChannelSettingSource object`

        The value comes from the channel that a code channel was started from. A parent channel contributes `instructions` and `environment_id` only.

        - `type: "slack_parent_channel"`

        - `slack_channel_id: string`

          The parent channel's identifier, starting with `slch_`.

      - `BetaClaudeTagSlackDefaultSettingSource object`

        The value comes from the organization's Slack defaults, which have no identifier.

        - `type: "slack_default"`

      - `BetaClaudeTagDefaultSettingSource object`

        No settings level sets a value, and the built-in default applies.

        - `type: "default"`

      - `BetaClaudeTagSlackGridChannelSettingSource object`

        The value comes from the addressed channel as it is set up under another workspace of its Enterprise Grid: a channel shared across the Grid keeps one Slack channel identifier in every workspace that sees it.

        - `type: "slack_grid_channel"`

        - `slack: BetaClaudeTagSlackChannelIdentifiers`

          Slack's own identifiers for the channel under that other workspace.

    - `environment_id: BetaClaudeTagSettingSource or null`

      The settings level `environment_id` comes from.

    - `guest_policy: BetaClaudeTagSettingSource or null`

      The settings level `guest_policy` comes from.

    - `instructions: array of BetaClaudeTagSettingSource`

      Every settings level that contributes text to `instructions`, broadest first, in the order their text is joined. Empty when none does.

      - `BetaClaudeTagSlackChannelSettingSource object`

        The value comes from the addressed Slack channel itself.

      - `BetaClaudeTagSlackWorkspaceSettingSource object`

        The value comes from a Slack workspace of the organization.

      - `BetaClaudeTagSlackParentChannelSettingSource object`

        The value comes from the channel that a code channel was started from. A parent channel contributes `instructions` and `environment_id` only.

      - `BetaClaudeTagSlackDefaultSettingSource object`

        The value comes from the organization's Slack defaults, which have no identifier.

      - `BetaClaudeTagDefaultSettingSource object`

        No settings level sets a value, and the built-in default applies.

      - `BetaClaudeTagSlackGridChannelSettingSource object`

        The value comes from the addressed channel as it is set up under another workspace of its Enterprise Grid: a channel shared across the Grid keeps one Slack channel identifier in every workspace that sees it.

    - `model: BetaClaudeTagSettingSource or null`

      The settings level `model` comes from.

    - `reply_mode: BetaClaudeTagSettingSource or null`

      The settings level `reply_mode` comes from: the channel when it stores one. With `include_inherited=true` and no stored mode it is `default`.

  - `updated_at: string`

    Time Claude Tag's record of the channel last changed. It moves on every change to a setting, and can also move when something no response holds changes, so a later value says to read the channel again, not that a setting changed. Attaching or detaching a Bundle does not by itself move it.

    format: date-time

- `next_page: string or null`

  Cursor for the next page. Null on the last page.

#### Errors

Any method can also return the general [HTTP errors](https://platform.claude.com/docs/en/api/errors?sdk=http).

Each code below is the value of `error.details.error_code` in the response body.

- `api_key_scope_missing` (HTTP status 403)

  The API key lacks the scope the request needs: `read:claude_tag` for a read, `write:claude_tag` for a change.

- `claude_tag_writes_not_enabled` (HTTP status 403)

  Changes through the Claude Tag API are not enabled for the organization.

- `compliance_configuration_restricted` (HTTP status 403)

  The organization's compliance configuration does not let Claude Tag store anything new.

- `organization_level_scoped_api_key_required` (HTTP status 403)

  The credential is not a scoped API key that is bound at the organization level.

#### Example

```bash
curl -G https://api.anthropic.com/v1/organizations/claude_tag/slack_channels \
    -H 'anthropic-version: 2026-10-21' \
    -H 'anthropic-beta: experimental-claude-tag-2026-10-21' \
    -H "Authorization: Bearer $ANTHROPIC_API_KEY" \
    -d 'slack_workspace_id=slack_workspace_id'
```

##### Response (200)

```json
{
  "data": [
    {
      "id": "id",
      "created_at": "2019-12-27T18:11:19.117Z",
      "settings": {
        "enabled": true,
        "environment_id": "environment_id",
        "guest_policy": {
          "type": "allow"
        },
        "instructions": "instructions",
        "model": "model",
        "reply_mode": {
          "type": "automatic"
        }
      },
      "slack": {
        "channel_id": "C0456EFGH",
        "workspace_id": "T0123ABCD"
      },
      "sources": {
        "enabled": {
          "slack_channel_id": "slack_channel_id",
          "type": "slack_channel"
        },
        "environment_id": {
          "slack_channel_id": "slack_channel_id",
          "type": "slack_channel"
        },
        "guest_policy": {
          "slack_channel_id": "slack_channel_id",
          "type": "slack_channel"
        },
        "instructions": [
          {
            "slack_channel_id": "slack_channel_id",
            "type": "slack_channel"
          }
        ],
        "model": {
          "slack_channel_id": "slack_channel_id",
          "type": "slack_channel"
        },
        "reply_mode": {
          "slack_channel_id": "slack_channel_id",
          "type": "slack_channel"
        }
      },
      "type": "slack_channel",
      "updated_at": "2019-12-27T18:11:19.117Z"
    }
  ],
  "next_page": "next_page"
}
```

### Get Slack Channel

**GET** `/v1/organizations/claude_tag/slack_channels/{id}`

Get one Slack channel and its settings. By default `settings` holds what the channel itself stores: a setting that is null there is not set on the channel and is inherited. With `include_inherited=true`, `settings` holds what applies in the channel once the settings levels above it are taken into account, and the request fails with 503 rather than resolve against a settings level that could not be read. Either way `sources` names the settings level each value comes from, so a caller tells the channel's own value from an inherited one by its source, not by whether it is null.

#### Path parameters

- `id: string`

  The channel's identifier, starting with `slch_`.

#### Query parameters

- `include_inherited: optional boolean`

  When `true`, `settings` holds what applies in the channel once the settings levels above it are taken into account, and every member of `sources` names the level a value comes from. When `false` or left out, `settings` holds what the channel itself stores.

#### Headers

- `"anthropic-version": optional string`

  The version of the Claude API you want to use.

  Read more about versioning and our version history [here](https://platform.claude.com/docs/en/api/versioning?sdk=http).

- `"anthropic-beta": optional array of AnthropicBeta`

  This endpoint is in beta: requests must send `experimental-claude-tag-2026-10-21` in this header.

  - `string`

  - `"computer-use-2024-10-22"`

  - `"computer-use-2025-01-24"`

  - `"output-128k-2025-02-19"`

  - `"mcp-client-2025-04-04"`

  - `"mcp-client-2025-11-20"`

  - `"dev-full-thinking-2025-05-14"`

  - `"interleaved-thinking-2025-05-14"`

  - `"code-execution-2025-05-22"`

  - `"context-1m-2025-08-07"`

  - `"context-management-2025-06-27"`

  - `"model-context-window-exceeded-2025-08-26"`

  - `"fast-mode-2026-02-01"`

  - `"output-300k-2026-03-24"`

  - `"user-profiles-2026-03-24"`

  - `"user-profiles-2026-08-18"`

  - `"user-profiles-2026-09-04"`

  - `"advisor-tool-2026-03-01"`

  - `"managed-agents-2026-04-01"`

  - `"dreaming-2026-04-21"`

  - `"thinking-token-count-2026-05-13"`

  - `"server-side-fallback-2026-06-01"`

  - `"server-side-fallback-2026-07-01"`

  - `"fallback-credit-2026-06-01"`

  - `"fallback-credit-2026-07-01"`

  - `"agent-memory-2026-07-22"`

  - `"mid-conversation-tool-changes-2026-07-01"`

  - `"compact-2026-01-12"`

  - `"computer-use-2025-11-24"`

  - `"mcp-tunnels-2026-06-22"`

  - `"structured-outputs-2025-11-13"`

  - `"task-budgets-2026-03-13"`

  - `"thinking-display-updates-2026-08-18"`

  - `"mid-conversation-output-config-2026-07-01"`

  - `"thinking-binding-controls-2026-08-01"`

  - `"mid-conversation-system-clear-at-2026-08-21"`

  - `"compact-2026-09-04"`

  - `"inline-tools-2026-09-15"`

  - `"mcp-client-2026-09-15"`

  - `"ce-plugins-2026-09-01"`

  - `"spend-limit-reads-2026-09-26"`

  - `"telemetry-destinations-2026-08-11"`

  - `"webhooks-2026-10-07"`

  - `"admin-user-sign-out-2026-10-08"`

  - `"message-threads-2026-08-12"`

  - `"analytics-usage-cost-2026-08-24"`

  - `"experimental-claude-tag-2026-10-21"`

  - `"admin-ip-allowlist-2026-10-22"`

  - `"ce-claude-code-managed-settings-2026-10-06"`

  - `"ce-connectors-2026-09-16"`

  - `"ce-project-tags-2026-10-09"`

  - `"efs-2026-10-01"`

  - `"google-managed-data-controls-2026-09-01"`

  - `"mcp-client-2026-11-21"`

  - `"platform-efs-attestation-2026-11-05"`

  - `"resumption-2026-10-08"`

  - `"thinking-display-titles-2026-12-01"`

  - `"user-profiles-billing-2026-10-01"`

#### Returns

- `BetaClaudeTagSlackChannel object`

  A Slack channel set up for Claude Tag, with the settings it stores or, with `include_inherited`, the settings that apply in it.

  - `type: "slack_channel"`

  - `id: string`

    The channel's identifier. Starts with `slch_`. It does not change for as long as the channel is set up, with one exception: a channel that is not configured can get a new one. A channel that is removed and set up again also has a new one. The old one keeps returning 404; look the channel up by its Slack identifiers for the new one.

  - `created_at: string`

    Time the channel was set up, by whichever route. It does not change for as long as `id` does not.

    format: date-time

  - `settings: BetaClaudeTagSettings`

    What the channel itself stores or, with `include_inherited`, what applies in it. `sources` says which.

    - `enabled: boolean or null`

      Whether Claude is on. The nearest settings level that sets it decides.

    - `environment_id: string or null`

      The environment Claude's sessions run in, starting with `env_`, or the identifier of a self-hosted runner pool, starting with `ccpool_`. The nearest settings level that sets it decides.

    - `guest_policy: BetaClaudeTagGuestPolicy or null`

      What Claude does in a channel while a Slack guest is in it. The nearest settings level that sets it decides.

      - `BetaClaudeTagGuestPolicyAllow object`

        Claude answers in the channel.

        - `type: "allow"`

      - `BetaClaudeTagGuestPolicyRestrict object`

        Claude does not answer in the channel.

        - `type: "restrict"`

      - `BetaClaudeTagGuestPolicyChannelOnly object`

        Claude answers with only the Bundles attached to the channel itself.

        - `type: "channel_only"`

    - `instructions: string or null`

      Instructions for Claude. Instructions add up: the text of every settings level that sets it is joined, broadest first.

    - `model: string or null`

      The model Claude uses: a model identifier or the name of a model line. The nearest settings level that sets it decides. When none does, Claude uses the product's default model.

    - `reply_mode: BetaClaudeTagReplyMode or null`

      How Claude takes part in the channel. Only a channel stores one, and no settings level passes one on, so it is always null on a workspace. Null on a channel means the channel stores none yet: Claude then follows the reply mode chosen in Slack, if one was, else `automatic`. A stored reply mode can be changed but never cleared.

      - `BetaClaudeTagReplyModeAutomatic object`

        Claude reads along and joins in when it can help, and pauses on its own in quiet or busy channels.

        - `type: "automatic"`

      - `BetaClaudeTagReplyModeMentionOnly object`

        Claude replies only when it is @-mentioned.

        - `type: "mention_only"`

      - `BetaClaudeTagReplyModeAlwaysAwake object`

        Like `automatic`, but Claude never pauses on its own. Available where it is enabled for the channel.

        - `type: "always_awake"`

      - `BetaClaudeTagReplyModeThread object`

        Every new top-level message in the channel gets its own reply from Claude, in a thread under it. Available where it is enabled for the channel, and only once Claude has been used in the channel.

        - `type: "thread"`

  - `slack: BetaClaudeTagSlackChannelIdentifiers`

    Slack's own identifiers for the channel.

    - `channel_id: string`

      Slack's identifier for the channel, starting with `C` or `G`, such as `C0456EFGH`.

      minLength: 2, maxLength: 32

    - `workspace_id: string`

      Slack's identifier for the workspace the channel is in, starting with `T`, such as `T0123ABCD`.

      minLength: 2, maxLength: 32

  - `sources: BetaClaudeTagSettingSources`

    For each setting, the settings level its value in `settings` comes from.

    - `enabled: BetaClaudeTagSettingSource or null`

      The settings level `enabled` comes from.

      - `BetaClaudeTagSlackChannelSettingSource object`

        The value comes from the addressed Slack channel itself.

        - `type: "slack_channel"`

        - `slack_channel_id: string`

          The channel's identifier, starting with `slch_`.

      - `BetaClaudeTagSlackWorkspaceSettingSource object`

        The value comes from a Slack workspace of the organization.

        - `type: "slack_workspace"`

        - `slack_workspace_id: string`

          The workspace's identifier, starting with `slws_`.

      - `BetaClaudeTagSlackParentChannelSettingSource object`

        The value comes from the channel that a code channel was started from. A parent channel contributes `instructions` and `environment_id` only.

        - `type: "slack_parent_channel"`

        - `slack_channel_id: string`

          The parent channel's identifier, starting with `slch_`.

      - `BetaClaudeTagSlackDefaultSettingSource object`

        The value comes from the organization's Slack defaults, which have no identifier.

        - `type: "slack_default"`

      - `BetaClaudeTagDefaultSettingSource object`

        No settings level sets a value, and the built-in default applies.

        - `type: "default"`

      - `BetaClaudeTagSlackGridChannelSettingSource object`

        The value comes from the addressed channel as it is set up under another workspace of its Enterprise Grid: a channel shared across the Grid keeps one Slack channel identifier in every workspace that sees it.

        - `type: "slack_grid_channel"`

        - `slack: BetaClaudeTagSlackChannelIdentifiers`

          Slack's own identifiers for the channel under that other workspace.

    - `environment_id: BetaClaudeTagSettingSource or null`

      The settings level `environment_id` comes from.

    - `guest_policy: BetaClaudeTagSettingSource or null`

      The settings level `guest_policy` comes from.

    - `instructions: array of BetaClaudeTagSettingSource`

      Every settings level that contributes text to `instructions`, broadest first, in the order their text is joined. Empty when none does.

      - `BetaClaudeTagSlackChannelSettingSource object`

        The value comes from the addressed Slack channel itself.

      - `BetaClaudeTagSlackWorkspaceSettingSource object`

        The value comes from a Slack workspace of the organization.

      - `BetaClaudeTagSlackParentChannelSettingSource object`

        The value comes from the channel that a code channel was started from. A parent channel contributes `instructions` and `environment_id` only.

      - `BetaClaudeTagSlackDefaultSettingSource object`

        The value comes from the organization's Slack defaults, which have no identifier.

      - `BetaClaudeTagDefaultSettingSource object`

        No settings level sets a value, and the built-in default applies.

      - `BetaClaudeTagSlackGridChannelSettingSource object`

        The value comes from the addressed channel as it is set up under another workspace of its Enterprise Grid: a channel shared across the Grid keeps one Slack channel identifier in every workspace that sees it.

    - `model: BetaClaudeTagSettingSource or null`

      The settings level `model` comes from.

    - `reply_mode: BetaClaudeTagSettingSource or null`

      The settings level `reply_mode` comes from: the channel when it stores one. With `include_inherited=true` and no stored mode it is `default`.

  - `updated_at: string`

    Time Claude Tag's record of the channel last changed. It moves on every change to a setting, and can also move when something no response holds changes, so a later value says to read the channel again, not that a setting changed. Attaching or detaching a Bundle does not by itself move it.

    format: date-time

#### Errors

Any method can also return the general [HTTP errors](https://platform.claude.com/docs/en/api/errors?sdk=http).

Each code below is the value of `error.details.error_code` in the response body.

- `api_key_scope_missing` (HTTP status 403)

  The API key lacks the scope the request needs: `read:claude_tag` for a read, `write:claude_tag` for a change.

- `claude_tag_writes_not_enabled` (HTTP status 403)

  Changes through the Claude Tag API are not enabled for the organization.

- `compliance_configuration_restricted` (HTTP status 403)

  The organization's compliance configuration does not let Claude Tag store anything new.

- `organization_level_scoped_api_key_required` (HTTP status 403)

  The credential is not a scoped API key that is bound at the organization level.

#### Example

```bash
curl https://api.anthropic.com/v1/organizations/claude_tag/slack_channels/$ID \
    -H 'anthropic-version: 2026-10-21' \
    -H 'anthropic-beta: experimental-claude-tag-2026-10-21' \
    -H "Authorization: Bearer $ANTHROPIC_API_KEY"
```

##### Response (200)

```json
{
  "id": "id",
  "created_at": "2019-12-27T18:11:19.117Z",
  "settings": {
    "enabled": true,
    "environment_id": "environment_id",
    "guest_policy": {
      "type": "allow"
    },
    "instructions": "instructions",
    "model": "model",
    "reply_mode": {
      "type": "automatic"
    }
  },
  "slack": {
    "channel_id": "C0456EFGH",
    "workspace_id": "T0123ABCD"
  },
  "sources": {
    "enabled": {
      "slack_channel_id": "slack_channel_id",
      "type": "slack_channel"
    },
    "environment_id": {
      "slack_channel_id": "slack_channel_id",
      "type": "slack_channel"
    },
    "guest_policy": {
      "slack_channel_id": "slack_channel_id",
      "type": "slack_channel"
    },
    "instructions": [
      {
        "slack_channel_id": "slack_channel_id",
        "type": "slack_channel"
      }
    ],
    "model": {
      "slack_channel_id": "slack_channel_id",
      "type": "slack_channel"
    },
    "reply_mode": {
      "slack_channel_id": "slack_channel_id",
      "type": "slack_channel"
    }
  },
  "type": "slack_channel",
  "updated_at": "2019-12-27T18:11:19.117Z"
}
```

### Update Slack Channel

**POST** `/v1/organizations/claude_tag/slack_channels/{id}`

Change the settings a Slack channel stores. The update is partial: a setting left out is unchanged, and a setting sent as null is cleared, so the channel inherits it. If any value is refused, no setting in the request is stored. A group direct message takes no settings and returns 400.

#### Path parameters

- `id: string`

  The channel's identifier, starting with `slch_`.

#### Headers

- `"anthropic-version": optional string`

  The version of the Claude API you want to use.

  Read more about versioning and our version history [here](https://platform.claude.com/docs/en/api/versioning?sdk=http).

- `"anthropic-beta": optional array of AnthropicBeta`

  This endpoint is in beta: requests must send `experimental-claude-tag-2026-10-21` in this header.

  - `string`

  - `"computer-use-2024-10-22"`

  - `"computer-use-2025-01-24"`

  - `"output-128k-2025-02-19"`

  - `"mcp-client-2025-04-04"`

  - `"mcp-client-2025-11-20"`

  - `"dev-full-thinking-2025-05-14"`

  - `"interleaved-thinking-2025-05-14"`

  - `"code-execution-2025-05-22"`

  - `"context-1m-2025-08-07"`

  - `"context-management-2025-06-27"`

  - `"model-context-window-exceeded-2025-08-26"`

  - `"fast-mode-2026-02-01"`

  - `"output-300k-2026-03-24"`

  - `"user-profiles-2026-03-24"`

  - `"user-profiles-2026-08-18"`

  - `"user-profiles-2026-09-04"`

  - `"advisor-tool-2026-03-01"`

  - `"managed-agents-2026-04-01"`

  - `"dreaming-2026-04-21"`

  - `"thinking-token-count-2026-05-13"`

  - `"server-side-fallback-2026-06-01"`

  - `"server-side-fallback-2026-07-01"`

  - `"fallback-credit-2026-06-01"`

  - `"fallback-credit-2026-07-01"`

  - `"agent-memory-2026-07-22"`

  - `"mid-conversation-tool-changes-2026-07-01"`

  - `"compact-2026-01-12"`

  - `"computer-use-2025-11-24"`

  - `"mcp-tunnels-2026-06-22"`

  - `"structured-outputs-2025-11-13"`

  - `"task-budgets-2026-03-13"`

  - `"thinking-display-updates-2026-08-18"`

  - `"mid-conversation-output-config-2026-07-01"`

  - `"thinking-binding-controls-2026-08-01"`

  - `"mid-conversation-system-clear-at-2026-08-21"`

  - `"compact-2026-09-04"`

  - `"inline-tools-2026-09-15"`

  - `"mcp-client-2026-09-15"`

  - `"ce-plugins-2026-09-01"`

  - `"spend-limit-reads-2026-09-26"`

  - `"telemetry-destinations-2026-08-11"`

  - `"webhooks-2026-10-07"`

  - `"admin-user-sign-out-2026-10-08"`

  - `"message-threads-2026-08-12"`

  - `"analytics-usage-cost-2026-08-24"`

  - `"experimental-claude-tag-2026-10-21"`

  - `"admin-ip-allowlist-2026-10-22"`

  - `"ce-claude-code-managed-settings-2026-10-06"`

  - `"ce-connectors-2026-09-16"`

  - `"ce-project-tags-2026-10-09"`

  - `"efs-2026-10-01"`

  - `"google-managed-data-controls-2026-09-01"`

  - `"mcp-client-2026-11-21"`

  - `"platform-efs-attestation-2026-11-05"`

  - `"resumption-2026-10-08"`

  - `"thinking-display-titles-2026-12-01"`

  - `"user-profiles-billing-2026-10-01"`

#### Body parameters

- `settings: BetaClaudeTagSettingsUpdate`

  The settings to change.

  - `enabled: optional boolean or null`

    Whether Claude is on. `true` on a channel turns Claude on in it even when its workspace stores `false`. Null clears it.

  - `environment_id: optional string or null`

    The environment Claude's sessions run in: the identifier of an active environment of the organization, starting with `env_`, or of a self-hosted runner pool of the organization that every member may use, starting with `ccpool_`. Null clears it.

    minLength: 1, maxLength: 64

  - `guest_policy: optional BetaClaudeTagGuestPolicy or null`

    What Claude does in a channel while a Slack guest is in it. Null clears it.

    - `BetaClaudeTagGuestPolicyAllow object`

      Claude answers in the channel.

      - `type: "allow"`

    - `BetaClaudeTagGuestPolicyRestrict object`

      Claude does not answer in the channel.

      - `type: "restrict"`

    - `BetaClaudeTagGuestPolicyChannelOnly object`

      Claude answers with only the Bundles attached to the channel itself.

      - `type: "channel_only"`

  - `instructions: optional string or null`

    Instructions for Claude, up to 8,192 characters after leading and trailing white space is trimmed. Null or blank text clears them.

  - `model: optional string or null`

    The model Claude uses: the identifier of a model, or the name of a model line, that the organization is entitled to for Claude Tag. Null clears it.

    minLength: 1, maxLength: 128

  - `reply_mode: optional BetaClaudeTagReplyMode or null`

    How Claude takes part in the channel: `automatic`, `mention_only`, `always_awake` or `thread`. Only a channel takes one: an update of a workspace that sends a value is refused, and one that sends null changes nothing. Null never clears it: sent to a channel that stores none it changes nothing, and sent to a channel that stores one it is refused, because a stored reply mode can be changed but never cleared; a caller that wants Claude's default behavior sends `automatic`.

    - `BetaClaudeTagReplyModeAutomatic object`

      Claude reads along and joins in when it can help, and pauses on its own in quiet or busy channels.

      - `type: "automatic"`

    - `BetaClaudeTagReplyModeMentionOnly object`

      Claude replies only when it is @-mentioned.

      - `type: "mention_only"`

    - `BetaClaudeTagReplyModeAlwaysAwake object`

      Like `automatic`, but Claude never pauses on its own. Available where it is enabled for the channel.

      - `type: "always_awake"`

    - `BetaClaudeTagReplyModeThread object`

      Every new top-level message in the channel gets its own reply from Claude, in a thread under it. Available where it is enabled for the channel, and only once Claude has been used in the channel.

      - `type: "thread"`

#### Returns

- `BetaClaudeTagSlackChannel object`

  A Slack channel set up for Claude Tag, with the settings it stores or, with `include_inherited`, the settings that apply in it.

  - `type: "slack_channel"`

  - `id: string`

    The channel's identifier. Starts with `slch_`. It does not change for as long as the channel is set up, with one exception: a channel that is not configured can get a new one. A channel that is removed and set up again also has a new one. The old one keeps returning 404; look the channel up by its Slack identifiers for the new one.

  - `created_at: string`

    Time the channel was set up, by whichever route. It does not change for as long as `id` does not.

    format: date-time

  - `settings: BetaClaudeTagSettings`

    What the channel itself stores or, with `include_inherited`, what applies in it. `sources` says which.

    - `enabled: boolean or null`

      Whether Claude is on. The nearest settings level that sets it decides.

    - `environment_id: string or null`

      The environment Claude's sessions run in, starting with `env_`, or the identifier of a self-hosted runner pool, starting with `ccpool_`. The nearest settings level that sets it decides.

    - `guest_policy: BetaClaudeTagGuestPolicy or null`

      What Claude does in a channel while a Slack guest is in it. The nearest settings level that sets it decides.

      - `BetaClaudeTagGuestPolicyAllow object`

        Claude answers in the channel.

        - `type: "allow"`

      - `BetaClaudeTagGuestPolicyRestrict object`

        Claude does not answer in the channel.

        - `type: "restrict"`

      - `BetaClaudeTagGuestPolicyChannelOnly object`

        Claude answers with only the Bundles attached to the channel itself.

        - `type: "channel_only"`

    - `instructions: string or null`

      Instructions for Claude. Instructions add up: the text of every settings level that sets it is joined, broadest first.

    - `model: string or null`

      The model Claude uses: a model identifier or the name of a model line. The nearest settings level that sets it decides. When none does, Claude uses the product's default model.

    - `reply_mode: BetaClaudeTagReplyMode or null`

      How Claude takes part in the channel. Only a channel stores one, and no settings level passes one on, so it is always null on a workspace. Null on a channel means the channel stores none yet: Claude then follows the reply mode chosen in Slack, if one was, else `automatic`. A stored reply mode can be changed but never cleared.

      - `BetaClaudeTagReplyModeAutomatic object`

        Claude reads along and joins in when it can help, and pauses on its own in quiet or busy channels.

        - `type: "automatic"`

      - `BetaClaudeTagReplyModeMentionOnly object`

        Claude replies only when it is @-mentioned.

        - `type: "mention_only"`

      - `BetaClaudeTagReplyModeAlwaysAwake object`

        Like `automatic`, but Claude never pauses on its own. Available where it is enabled for the channel.

        - `type: "always_awake"`

      - `BetaClaudeTagReplyModeThread object`

        Every new top-level message in the channel gets its own reply from Claude, in a thread under it. Available where it is enabled for the channel, and only once Claude has been used in the channel.

        - `type: "thread"`

  - `slack: BetaClaudeTagSlackChannelIdentifiers`

    Slack's own identifiers for the channel.

    - `channel_id: string`

      Slack's identifier for the channel, starting with `C` or `G`, such as `C0456EFGH`.

      minLength: 2, maxLength: 32

    - `workspace_id: string`

      Slack's identifier for the workspace the channel is in, starting with `T`, such as `T0123ABCD`.

      minLength: 2, maxLength: 32

  - `sources: BetaClaudeTagSettingSources`

    For each setting, the settings level its value in `settings` comes from.

    - `enabled: BetaClaudeTagSettingSource or null`

      The settings level `enabled` comes from.

      - `BetaClaudeTagSlackChannelSettingSource object`

        The value comes from the addressed Slack channel itself.

        - `type: "slack_channel"`

        - `slack_channel_id: string`

          The channel's identifier, starting with `slch_`.

      - `BetaClaudeTagSlackWorkspaceSettingSource object`

        The value comes from a Slack workspace of the organization.

        - `type: "slack_workspace"`

        - `slack_workspace_id: string`

          The workspace's identifier, starting with `slws_`.

      - `BetaClaudeTagSlackParentChannelSettingSource object`

        The value comes from the channel that a code channel was started from. A parent channel contributes `instructions` and `environment_id` only.

        - `type: "slack_parent_channel"`

        - `slack_channel_id: string`

          The parent channel's identifier, starting with `slch_`.

      - `BetaClaudeTagSlackDefaultSettingSource object`

        The value comes from the organization's Slack defaults, which have no identifier.

        - `type: "slack_default"`

      - `BetaClaudeTagDefaultSettingSource object`

        No settings level sets a value, and the built-in default applies.

        - `type: "default"`

      - `BetaClaudeTagSlackGridChannelSettingSource object`

        The value comes from the addressed channel as it is set up under another workspace of its Enterprise Grid: a channel shared across the Grid keeps one Slack channel identifier in every workspace that sees it.

        - `type: "slack_grid_channel"`

        - `slack: BetaClaudeTagSlackChannelIdentifiers`

          Slack's own identifiers for the channel under that other workspace.

    - `environment_id: BetaClaudeTagSettingSource or null`

      The settings level `environment_id` comes from.

    - `guest_policy: BetaClaudeTagSettingSource or null`

      The settings level `guest_policy` comes from.

    - `instructions: array of BetaClaudeTagSettingSource`

      Every settings level that contributes text to `instructions`, broadest first, in the order their text is joined. Empty when none does.

      - `BetaClaudeTagSlackChannelSettingSource object`

        The value comes from the addressed Slack channel itself.

      - `BetaClaudeTagSlackWorkspaceSettingSource object`

        The value comes from a Slack workspace of the organization.

      - `BetaClaudeTagSlackParentChannelSettingSource object`

        The value comes from the channel that a code channel was started from. A parent channel contributes `instructions` and `environment_id` only.

      - `BetaClaudeTagSlackDefaultSettingSource object`

        The value comes from the organization's Slack defaults, which have no identifier.

      - `BetaClaudeTagDefaultSettingSource object`

        No settings level sets a value, and the built-in default applies.

      - `BetaClaudeTagSlackGridChannelSettingSource object`

        The value comes from the addressed channel as it is set up under another workspace of its Enterprise Grid: a channel shared across the Grid keeps one Slack channel identifier in every workspace that sees it.

    - `model: BetaClaudeTagSettingSource or null`

      The settings level `model` comes from.

    - `reply_mode: BetaClaudeTagSettingSource or null`

      The settings level `reply_mode` comes from: the channel when it stores one. With `include_inherited=true` and no stored mode it is `default`.

  - `updated_at: string`

    Time Claude Tag's record of the channel last changed. It moves on every change to a setting, and can also move when something no response holds changes, so a later value says to read the channel again, not that a setting changed. Attaching or detaching a Bundle does not by itself move it.

    format: date-time

#### Errors

Any method can also return the general [HTTP errors](https://platform.claude.com/docs/en/api/errors?sdk=http).

Each code below is the value of `error.details.error_code` in the response body.

- `api_key_scope_missing` (HTTP status 403)

  The API key lacks the scope the request needs: `read:claude_tag` for a read, `write:claude_tag` for a change.

- `claude_tag_writes_not_enabled` (HTTP status 403)

  Changes through the Claude Tag API are not enabled for the organization.

- `compliance_configuration_restricted` (HTTP status 403)

  The organization's compliance configuration does not let Claude Tag store anything new.

- `organization_level_scoped_api_key_required` (HTTP status 403)

  The credential is not a scoped API key that is bound at the organization level.

- `environment_not_found` (HTTP status 404)

  `settings.environment_id` names no Environment within the organization's reach.

- `slack_channel_set_up_environment_not_found` (HTTP status 404)

  `settings.environment_id` names no Environment within the organization's reach, and the request had set the channel up by then. The channel stays set up with every setting unset.

- `slack_channel_set_up_settings_conflict` (HTTP status 409)

  The request set the channel up, and something else then changed the channel or removed it. Nothing of `settings` was stored.

#### Example

```bash
curl https://api.anthropic.com/v1/organizations/claude_tag/slack_channels/$ID \
    -H 'Content-Type: application/json' \
    -H 'anthropic-version: 2026-10-21' \
    -H 'anthropic-beta: experimental-claude-tag-2026-10-21' \
    -H "Authorization: Bearer $ANTHROPIC_API_KEY" \
    -d '{
          "settings": {}
        }'
```

##### Response (200)

```json
{
  "id": "id",
  "created_at": "2019-12-27T18:11:19.117Z",
  "settings": {
    "enabled": true,
    "environment_id": "environment_id",
    "guest_policy": {
      "type": "allow"
    },
    "instructions": "instructions",
    "model": "model",
    "reply_mode": {
      "type": "automatic"
    }
  },
  "slack": {
    "channel_id": "C0456EFGH",
    "workspace_id": "T0123ABCD"
  },
  "sources": {
    "enabled": {
      "slack_channel_id": "slack_channel_id",
      "type": "slack_channel"
    },
    "environment_id": {
      "slack_channel_id": "slack_channel_id",
      "type": "slack_channel"
    },
    "guest_policy": {
      "slack_channel_id": "slack_channel_id",
      "type": "slack_channel"
    },
    "instructions": [
      {
        "slack_channel_id": "slack_channel_id",
        "type": "slack_channel"
      }
    ],
    "model": {
      "slack_channel_id": "slack_channel_id",
      "type": "slack_channel"
    },
    "reply_mode": {
      "slack_channel_id": "slack_channel_id",
      "type": "slack_channel"
    }
  },
  "type": "slack_channel",
  "updated_at": "2019-12-27T18:11:19.117Z"
}
```

### Remove Slack Channel

**DELETE** `/v1/organizations/claude_tag/slack_channels/{id}`

Remove a Slack channel from Claude Tag. This deletes the channel's stored settings and its Bundle Targets at once, and then, in the background, the channel's sessions and their transcripts, its memory, its routines and the artifacts published from it. None of it can be restored. The channel in Slack and its messages are unchanged. The request is refused with 400 and `error.details.error_code` `slack_channel_enabled` while `enabled` resolves to `true` for the channel, as a read with `include_inherited=true` returns it: set `enabled` to `false` on the channel first. This guards against removing a channel in use by mistake; it is not a way to keep Claude out, because the removal deletes the channel's own `enabled: false` with its other settings, after which the channel inherits again and Claude's next use of it can set it up anew with a new identifier. The identifier returns 404 as soon as the request returns, so a repeated removal returns 404. A group direct message returns 400, and so does a channel that holds configuration this API does not manage.

#### Path parameters

- `id: string`

  The channel's identifier, starting with `slch_`.

#### Headers

- `"anthropic-version": optional string`

  The version of the Claude API you want to use.

  Read more about versioning and our version history [here](https://platform.claude.com/docs/en/api/versioning?sdk=http).

- `"anthropic-beta": optional array of AnthropicBeta`

  This endpoint is in beta: requests must send `experimental-claude-tag-2026-10-21` in this header.

  - `string`

  - `"computer-use-2024-10-22"`

  - `"computer-use-2025-01-24"`

  - `"output-128k-2025-02-19"`

  - `"mcp-client-2025-04-04"`

  - `"mcp-client-2025-11-20"`

  - `"dev-full-thinking-2025-05-14"`

  - `"interleaved-thinking-2025-05-14"`

  - `"code-execution-2025-05-22"`

  - `"context-1m-2025-08-07"`

  - `"context-management-2025-06-27"`

  - `"model-context-window-exceeded-2025-08-26"`

  - `"fast-mode-2026-02-01"`

  - `"output-300k-2026-03-24"`

  - `"user-profiles-2026-03-24"`

  - `"user-profiles-2026-08-18"`

  - `"user-profiles-2026-09-04"`

  - `"advisor-tool-2026-03-01"`

  - `"managed-agents-2026-04-01"`

  - `"dreaming-2026-04-21"`

  - `"thinking-token-count-2026-05-13"`

  - `"server-side-fallback-2026-06-01"`

  - `"server-side-fallback-2026-07-01"`

  - `"fallback-credit-2026-06-01"`

  - `"fallback-credit-2026-07-01"`

  - `"agent-memory-2026-07-22"`

  - `"mid-conversation-tool-changes-2026-07-01"`

  - `"compact-2026-01-12"`

  - `"computer-use-2025-11-24"`

  - `"mcp-tunnels-2026-06-22"`

  - `"structured-outputs-2025-11-13"`

  - `"task-budgets-2026-03-13"`

  - `"thinking-display-updates-2026-08-18"`

  - `"mid-conversation-output-config-2026-07-01"`

  - `"thinking-binding-controls-2026-08-01"`

  - `"mid-conversation-system-clear-at-2026-08-21"`

  - `"compact-2026-09-04"`

  - `"inline-tools-2026-09-15"`

  - `"mcp-client-2026-09-15"`

  - `"ce-plugins-2026-09-01"`

  - `"spend-limit-reads-2026-09-26"`

  - `"telemetry-destinations-2026-08-11"`

  - `"webhooks-2026-10-07"`

  - `"admin-user-sign-out-2026-10-08"`

  - `"message-threads-2026-08-12"`

  - `"analytics-usage-cost-2026-08-24"`

  - `"experimental-claude-tag-2026-10-21"`

  - `"admin-ip-allowlist-2026-10-22"`

  - `"ce-claude-code-managed-settings-2026-10-06"`

  - `"ce-connectors-2026-09-16"`

  - `"ce-project-tags-2026-10-09"`

  - `"efs-2026-10-01"`

  - `"google-managed-data-controls-2026-09-01"`

  - `"mcp-client-2026-11-21"`

  - `"platform-efs-attestation-2026-11-05"`

  - `"resumption-2026-10-08"`

  - `"thinking-display-titles-2026-12-01"`

  - `"user-profiles-billing-2026-10-01"`

#### Returns

- `BetaClaudeTagDeletedSlackChannel object`

  Confirms that a Slack channel was removed from Claude Tag.

  - `type: "slack_channel_deleted"`

  - `slack_channel_id: string`

    The removed channel's identifier, starting with `slch_`.

  - `id: string`

    **Deprecated**: Use `slack_channel_id` instead. It always has the same value as `id`.

    The removed channel's identifier.

#### Errors

Any method can also return the general [HTTP errors](https://platform.claude.com/docs/en/api/errors?sdk=http).

Each code below is the value of `error.details.error_code` in the response body.

- `api_key_scope_missing` (HTTP status 403)

  The API key lacks the scope the request needs: `read:claude_tag` for a read, `write:claude_tag` for a change.

- `claude_tag_writes_not_enabled` (HTTP status 403)

  Changes through the Claude Tag API are not enabled for the organization.

- `compliance_configuration_restricted` (HTTP status 403)

  The organization's compliance configuration does not let Claude Tag store anything new.

- `organization_level_scoped_api_key_required` (HTTP status 403)

  The credential is not a scoped API key that is bound at the organization level.

- `slack_channel_set_up_settings_conflict` (HTTP status 409)

  The request set the channel up, and something else then changed the channel or removed it. Nothing of `settings` was stored.

#### Example

```bash
curl https://api.anthropic.com/v1/organizations/claude_tag/slack_channels/$ID \
    -X DELETE \
    -H 'anthropic-version: 2026-10-21' \
    -H 'anthropic-beta: experimental-claude-tag-2026-10-21' \
    -H "Authorization: Bearer $ANTHROPIC_API_KEY"
```

##### Response (200)

```json
{
  "id": "id",
  "slack_channel_id": "slack_channel_id",
  "type": "slack_channel_deleted"
}
```

## Beta › Organization › Claude Tag › Slack Workspaces

### List Slack Workspaces

**GET** `/v1/organizations/claude_tag/slack_workspaces`

List the set-up Slack workspaces the organization owns, newest first by `created_at`. Pass `slack_workspace_id` to look one workspace up by its Slack identifier: `data` then holds that workspace, or is empty when it is not set up. A workspace of a Slack Enterprise Grid the organization has connected returns 404 until it is set up. With `include_inherited=true` each workspace's `settings` holds what applies in it, and the request fails with 503 rather than resolve against a settings level that could not be read. A `page` cursor resumes only a request with the same `include_inherited`.

#### Query parameters

- `include_inherited: optional boolean`

  When `true`, `settings` holds what applies in each workspace once the organization's Slack defaults are taken into account, and every member of `sources` names the level a value comes from. When `false` or left out, `settings` holds what each workspace itself stores.

- `limit: optional number`

  Number of items to return per page, between 1 and 100. Defaults to 20.

  format: int32, maximum: 100

- `page: optional string`

  Opaque cursor from a previous response's `next_page`.

- `slack_workspace_id: optional string`

  Slack's identifier for one workspace, as in the workspace object's `slack.workspace_id`, not its `id`. With it `data` holds that workspace alone, or nothing when it is not set up.

#### Headers

- `"anthropic-version": optional string`

  The version of the Claude API you want to use.

  Read more about versioning and our version history [here](https://platform.claude.com/docs/en/api/versioning?sdk=http).

- `"anthropic-beta": optional array of AnthropicBeta`

  This endpoint is in beta: requests must send `experimental-claude-tag-2026-10-21` in this header.

  - `string`

  - `"computer-use-2024-10-22"`

  - `"computer-use-2025-01-24"`

  - `"output-128k-2025-02-19"`

  - `"mcp-client-2025-04-04"`

  - `"mcp-client-2025-11-20"`

  - `"dev-full-thinking-2025-05-14"`

  - `"interleaved-thinking-2025-05-14"`

  - `"code-execution-2025-05-22"`

  - `"context-1m-2025-08-07"`

  - `"context-management-2025-06-27"`

  - `"model-context-window-exceeded-2025-08-26"`

  - `"fast-mode-2026-02-01"`

  - `"output-300k-2026-03-24"`

  - `"user-profiles-2026-03-24"`

  - `"user-profiles-2026-08-18"`

  - `"user-profiles-2026-09-04"`

  - `"advisor-tool-2026-03-01"`

  - `"managed-agents-2026-04-01"`

  - `"dreaming-2026-04-21"`

  - `"thinking-token-count-2026-05-13"`

  - `"server-side-fallback-2026-06-01"`

  - `"server-side-fallback-2026-07-01"`

  - `"fallback-credit-2026-06-01"`

  - `"fallback-credit-2026-07-01"`

  - `"agent-memory-2026-07-22"`

  - `"mid-conversation-tool-changes-2026-07-01"`

  - `"compact-2026-01-12"`

  - `"computer-use-2025-11-24"`

  - `"mcp-tunnels-2026-06-22"`

  - `"structured-outputs-2025-11-13"`

  - `"task-budgets-2026-03-13"`

  - `"thinking-display-updates-2026-08-18"`

  - `"mid-conversation-output-config-2026-07-01"`

  - `"thinking-binding-controls-2026-08-01"`

  - `"mid-conversation-system-clear-at-2026-08-21"`

  - `"compact-2026-09-04"`

  - `"inline-tools-2026-09-15"`

  - `"mcp-client-2026-09-15"`

  - `"ce-plugins-2026-09-01"`

  - `"spend-limit-reads-2026-09-26"`

  - `"telemetry-destinations-2026-08-11"`

  - `"webhooks-2026-10-07"`

  - `"admin-user-sign-out-2026-10-08"`

  - `"message-threads-2026-08-12"`

  - `"analytics-usage-cost-2026-08-24"`

  - `"experimental-claude-tag-2026-10-21"`

  - `"admin-ip-allowlist-2026-10-22"`

  - `"ce-claude-code-managed-settings-2026-10-06"`

  - `"ce-connectors-2026-09-16"`

  - `"ce-project-tags-2026-10-09"`

  - `"efs-2026-10-01"`

  - `"google-managed-data-controls-2026-09-01"`

  - `"mcp-client-2026-11-21"`

  - `"platform-efs-attestation-2026-11-05"`

  - `"resumption-2026-10-08"`

  - `"thinking-display-titles-2026-12-01"`

  - `"user-profiles-billing-2026-10-01"`

#### Returns

- `data: array of BetaClaudeTagSlackWorkspace`

  Workspaces on this page, newest first.

  - `type: "slack_workspace"`

  - `id: string`

    The workspace's identifier. Starts with `slws_`. It does not change for as long as the workspace is set up. A workspace that is removed and set up again has a new one, and the old one keeps returning 404; look the workspace up by its Slack identifier for the new one.

  - `created_at: string`

    Time the workspace was set up, by whichever route. It does not change for as long as `id` does not.

    format: date-time

  - `settings: BetaClaudeTagSettings`

    What the workspace itself stores or, with `include_inherited`, what applies in it. `sources` says which.

    - `enabled: boolean or null`

      Whether Claude is on. The nearest settings level that sets it decides.

    - `environment_id: string or null`

      The environment Claude's sessions run in, starting with `env_`, or the identifier of a self-hosted runner pool, starting with `ccpool_`. The nearest settings level that sets it decides.

    - `guest_policy: BetaClaudeTagGuestPolicy or null`

      What Claude does in a channel while a Slack guest is in it. The nearest settings level that sets it decides.

      - `BetaClaudeTagGuestPolicyAllow object`

        Claude answers in the channel.

        - `type: "allow"`

      - `BetaClaudeTagGuestPolicyRestrict object`

        Claude does not answer in the channel.

        - `type: "restrict"`

      - `BetaClaudeTagGuestPolicyChannelOnly object`

        Claude answers with only the Bundles attached to the channel itself.

        - `type: "channel_only"`

    - `instructions: string or null`

      Instructions for Claude. Instructions add up: the text of every settings level that sets it is joined, broadest first.

    - `model: string or null`

      The model Claude uses: a model identifier or the name of a model line. The nearest settings level that sets it decides. When none does, Claude uses the product's default model.

    - `reply_mode: BetaClaudeTagReplyMode or null`

      How Claude takes part in the channel. Only a channel stores one, and no settings level passes one on, so it is always null on a workspace. Null on a channel means the channel stores none yet: Claude then follows the reply mode chosen in Slack, if one was, else `automatic`. A stored reply mode can be changed but never cleared.

      - `BetaClaudeTagReplyModeAutomatic object`

        Claude reads along and joins in when it can help, and pauses on its own in quiet or busy channels.

        - `type: "automatic"`

      - `BetaClaudeTagReplyModeMentionOnly object`

        Claude replies only when it is @-mentioned.

        - `type: "mention_only"`

      - `BetaClaudeTagReplyModeAlwaysAwake object`

        Like `automatic`, but Claude never pauses on its own. Available where it is enabled for the channel.

        - `type: "always_awake"`

      - `BetaClaudeTagReplyModeThread object`

        Every new top-level message in the channel gets its own reply from Claude, in a thread under it. Available where it is enabled for the channel, and only once Claude has been used in the channel.

        - `type: "thread"`

  - `slack: BetaClaudeTagSlackWorkspaceIdentifiers`

    Slack's own identifier for the workspace.

    - `workspace_id: string`

      Slack's identifier for the workspace, starting with `T`, such as `T0123ABCD`.

  - `sources: BetaClaudeTagSettingSources`

    For each setting, the settings level its value in `settings` comes from.

    - `enabled: BetaClaudeTagSettingSource or null`

      The settings level `enabled` comes from.

      - `BetaClaudeTagSlackChannelSettingSource object`

        The value comes from the addressed Slack channel itself.

        - `type: "slack_channel"`

        - `slack_channel_id: string`

          The channel's identifier, starting with `slch_`.

      - `BetaClaudeTagSlackWorkspaceSettingSource object`

        The value comes from a Slack workspace of the organization.

        - `type: "slack_workspace"`

        - `slack_workspace_id: string`

          The workspace's identifier, starting with `slws_`.

      - `BetaClaudeTagSlackParentChannelSettingSource object`

        The value comes from the channel that a code channel was started from. A parent channel contributes `instructions` and `environment_id` only.

        - `type: "slack_parent_channel"`

        - `slack_channel_id: string`

          The parent channel's identifier, starting with `slch_`.

      - `BetaClaudeTagSlackDefaultSettingSource object`

        The value comes from the organization's Slack defaults, which have no identifier.

        - `type: "slack_default"`

      - `BetaClaudeTagDefaultSettingSource object`

        No settings level sets a value, and the built-in default applies.

        - `type: "default"`

      - `BetaClaudeTagSlackGridChannelSettingSource object`

        The value comes from the addressed channel as it is set up under another workspace of its Enterprise Grid: a channel shared across the Grid keeps one Slack channel identifier in every workspace that sees it.

        - `type: "slack_grid_channel"`

        - `slack: BetaClaudeTagSlackChannelIdentifiers`

          Slack's own identifiers for the channel under that other workspace.

          - `channel_id: string`

            Slack's identifier for the channel, starting with `C` or `G`, such as `C0456EFGH`.

            minLength: 2, maxLength: 32

          - `workspace_id: string`

            Slack's identifier for the workspace the channel is in, starting with `T`, such as `T0123ABCD`.

            minLength: 2, maxLength: 32

    - `environment_id: BetaClaudeTagSettingSource or null`

      The settings level `environment_id` comes from.

    - `guest_policy: BetaClaudeTagSettingSource or null`

      The settings level `guest_policy` comes from.

    - `instructions: array of BetaClaudeTagSettingSource`

      Every settings level that contributes text to `instructions`, broadest first, in the order their text is joined. Empty when none does.

      - `BetaClaudeTagSlackChannelSettingSource object`

        The value comes from the addressed Slack channel itself.

      - `BetaClaudeTagSlackWorkspaceSettingSource object`

        The value comes from a Slack workspace of the organization.

      - `BetaClaudeTagSlackParentChannelSettingSource object`

        The value comes from the channel that a code channel was started from. A parent channel contributes `instructions` and `environment_id` only.

      - `BetaClaudeTagSlackDefaultSettingSource object`

        The value comes from the organization's Slack defaults, which have no identifier.

      - `BetaClaudeTagDefaultSettingSource object`

        No settings level sets a value, and the built-in default applies.

      - `BetaClaudeTagSlackGridChannelSettingSource object`

        The value comes from the addressed channel as it is set up under another workspace of its Enterprise Grid: a channel shared across the Grid keeps one Slack channel identifier in every workspace that sees it.

    - `model: BetaClaudeTagSettingSource or null`

      The settings level `model` comes from.

    - `reply_mode: BetaClaudeTagSettingSource or null`

      The settings level `reply_mode` comes from: the channel when it stores one. With `include_inherited=true` and no stored mode it is `default`.

  - `updated_at: string`

    Time Claude Tag's record of the workspace last changed. It moves on every change to a setting, and can also move when something no response holds changes, so a later value says to read the workspace again, not that a setting changed. Attaching or detaching a Bundle does not by itself move it.

    format: date-time

- `next_page: string or null`

  Cursor for the next page. Null on the last page.

#### Errors

Any method can also return the general [HTTP errors](https://platform.claude.com/docs/en/api/errors?sdk=http).

Each code below is the value of `error.details.error_code` in the response body.

- `api_key_scope_missing` (HTTP status 403)

  The API key lacks the scope the request needs: `read:claude_tag` for a read, `write:claude_tag` for a change.

- `claude_tag_writes_not_enabled` (HTTP status 403)

  Changes through the Claude Tag API are not enabled for the organization.

- `compliance_configuration_restricted` (HTTP status 403)

  The organization's compliance configuration does not let Claude Tag store anything new.

- `organization_level_scoped_api_key_required` (HTTP status 403)

  The credential is not a scoped API key that is bound at the organization level.

#### Example

```bash
curl https://api.anthropic.com/v1/organizations/claude_tag/slack_workspaces \
    -H 'anthropic-version: 2026-10-21' \
    -H 'anthropic-beta: experimental-claude-tag-2026-10-21' \
    -H "Authorization: Bearer $ANTHROPIC_API_KEY"
```

##### Response (200)

```json
{
  "data": [
    {
      "id": "id",
      "created_at": "2019-12-27T18:11:19.117Z",
      "settings": {
        "enabled": true,
        "environment_id": "environment_id",
        "guest_policy": {
          "type": "allow"
        },
        "instructions": "instructions",
        "model": "model",
        "reply_mode": {
          "type": "automatic"
        }
      },
      "slack": {
        "workspace_id": "workspace_id"
      },
      "sources": {
        "enabled": {
          "slack_channel_id": "slack_channel_id",
          "type": "slack_channel"
        },
        "environment_id": {
          "slack_channel_id": "slack_channel_id",
          "type": "slack_channel"
        },
        "guest_policy": {
          "slack_channel_id": "slack_channel_id",
          "type": "slack_channel"
        },
        "instructions": [
          {
            "slack_channel_id": "slack_channel_id",
            "type": "slack_channel"
          }
        ],
        "model": {
          "slack_channel_id": "slack_channel_id",
          "type": "slack_channel"
        },
        "reply_mode": {
          "slack_channel_id": "slack_channel_id",
          "type": "slack_channel"
        }
      },
      "type": "slack_workspace",
      "updated_at": "2019-12-27T18:11:19.117Z"
    }
  ],
  "next_page": "next_page"
}
```

### Get Slack Workspace

**GET** `/v1/organizations/claude_tag/slack_workspaces/{id}`

Get one Slack workspace and its settings. By default `settings` holds what the workspace itself stores: a setting that is null there is not set on the workspace and is inherited. With `include_inherited=true`, `settings` holds what applies in the workspace once the organization's Slack defaults are taken into account, and the request fails with 503 rather than resolve against a settings level that could not be read. Either way `sources` names the settings level each value comes from.

#### Path parameters

- `id: string`

  The workspace's identifier, starting with `slws_`.

#### Query parameters

- `include_inherited: optional boolean`

  When `true`, `settings` holds what applies in the workspace once the organization's Slack defaults are taken into account, and every member of `sources` names the level a value comes from. When `false` or left out, `settings` holds what the workspace itself stores.

#### Headers

- `"anthropic-version": optional string`

  The version of the Claude API you want to use.

  Read more about versioning and our version history [here](https://platform.claude.com/docs/en/api/versioning?sdk=http).

- `"anthropic-beta": optional array of AnthropicBeta`

  This endpoint is in beta: requests must send `experimental-claude-tag-2026-10-21` in this header.

  - `string`

  - `"computer-use-2024-10-22"`

  - `"computer-use-2025-01-24"`

  - `"output-128k-2025-02-19"`

  - `"mcp-client-2025-04-04"`

  - `"mcp-client-2025-11-20"`

  - `"dev-full-thinking-2025-05-14"`

  - `"interleaved-thinking-2025-05-14"`

  - `"code-execution-2025-05-22"`

  - `"context-1m-2025-08-07"`

  - `"context-management-2025-06-27"`

  - `"model-context-window-exceeded-2025-08-26"`

  - `"fast-mode-2026-02-01"`

  - `"output-300k-2026-03-24"`

  - `"user-profiles-2026-03-24"`

  - `"user-profiles-2026-08-18"`

  - `"user-profiles-2026-09-04"`

  - `"advisor-tool-2026-03-01"`

  - `"managed-agents-2026-04-01"`

  - `"dreaming-2026-04-21"`

  - `"thinking-token-count-2026-05-13"`

  - `"server-side-fallback-2026-06-01"`

  - `"server-side-fallback-2026-07-01"`

  - `"fallback-credit-2026-06-01"`

  - `"fallback-credit-2026-07-01"`

  - `"agent-memory-2026-07-22"`

  - `"mid-conversation-tool-changes-2026-07-01"`

  - `"compact-2026-01-12"`

  - `"computer-use-2025-11-24"`

  - `"mcp-tunnels-2026-06-22"`

  - `"structured-outputs-2025-11-13"`

  - `"task-budgets-2026-03-13"`

  - `"thinking-display-updates-2026-08-18"`

  - `"mid-conversation-output-config-2026-07-01"`

  - `"thinking-binding-controls-2026-08-01"`

  - `"mid-conversation-system-clear-at-2026-08-21"`

  - `"compact-2026-09-04"`

  - `"inline-tools-2026-09-15"`

  - `"mcp-client-2026-09-15"`

  - `"ce-plugins-2026-09-01"`

  - `"spend-limit-reads-2026-09-26"`

  - `"telemetry-destinations-2026-08-11"`

  - `"webhooks-2026-10-07"`

  - `"admin-user-sign-out-2026-10-08"`

  - `"message-threads-2026-08-12"`

  - `"analytics-usage-cost-2026-08-24"`

  - `"experimental-claude-tag-2026-10-21"`

  - `"admin-ip-allowlist-2026-10-22"`

  - `"ce-claude-code-managed-settings-2026-10-06"`

  - `"ce-connectors-2026-09-16"`

  - `"ce-project-tags-2026-10-09"`

  - `"efs-2026-10-01"`

  - `"google-managed-data-controls-2026-09-01"`

  - `"mcp-client-2026-11-21"`

  - `"platform-efs-attestation-2026-11-05"`

  - `"resumption-2026-10-08"`

  - `"thinking-display-titles-2026-12-01"`

  - `"user-profiles-billing-2026-10-01"`

#### Returns

- `BetaClaudeTagSlackWorkspace object`

  A Slack workspace the organization has connected, itself or through its Slack Enterprise Grid, with the settings it stores or, with `include_inherited`, the settings that apply in it.

  - `type: "slack_workspace"`

  - `id: string`

    The workspace's identifier. Starts with `slws_`. It does not change for as long as the workspace is set up. A workspace that is removed and set up again has a new one, and the old one keeps returning 404; look the workspace up by its Slack identifier for the new one.

  - `created_at: string`

    Time the workspace was set up, by whichever route. It does not change for as long as `id` does not.

    format: date-time

  - `settings: BetaClaudeTagSettings`

    What the workspace itself stores or, with `include_inherited`, what applies in it. `sources` says which.

    - `enabled: boolean or null`

      Whether Claude is on. The nearest settings level that sets it decides.

    - `environment_id: string or null`

      The environment Claude's sessions run in, starting with `env_`, or the identifier of a self-hosted runner pool, starting with `ccpool_`. The nearest settings level that sets it decides.

    - `guest_policy: BetaClaudeTagGuestPolicy or null`

      What Claude does in a channel while a Slack guest is in it. The nearest settings level that sets it decides.

      - `BetaClaudeTagGuestPolicyAllow object`

        Claude answers in the channel.

        - `type: "allow"`

      - `BetaClaudeTagGuestPolicyRestrict object`

        Claude does not answer in the channel.

        - `type: "restrict"`

      - `BetaClaudeTagGuestPolicyChannelOnly object`

        Claude answers with only the Bundles attached to the channel itself.

        - `type: "channel_only"`

    - `instructions: string or null`

      Instructions for Claude. Instructions add up: the text of every settings level that sets it is joined, broadest first.

    - `model: string or null`

      The model Claude uses: a model identifier or the name of a model line. The nearest settings level that sets it decides. When none does, Claude uses the product's default model.

    - `reply_mode: BetaClaudeTagReplyMode or null`

      How Claude takes part in the channel. Only a channel stores one, and no settings level passes one on, so it is always null on a workspace. Null on a channel means the channel stores none yet: Claude then follows the reply mode chosen in Slack, if one was, else `automatic`. A stored reply mode can be changed but never cleared.

      - `BetaClaudeTagReplyModeAutomatic object`

        Claude reads along and joins in when it can help, and pauses on its own in quiet or busy channels.

        - `type: "automatic"`

      - `BetaClaudeTagReplyModeMentionOnly object`

        Claude replies only when it is @-mentioned.

        - `type: "mention_only"`

      - `BetaClaudeTagReplyModeAlwaysAwake object`

        Like `automatic`, but Claude never pauses on its own. Available where it is enabled for the channel.

        - `type: "always_awake"`

      - `BetaClaudeTagReplyModeThread object`

        Every new top-level message in the channel gets its own reply from Claude, in a thread under it. Available where it is enabled for the channel, and only once Claude has been used in the channel.

        - `type: "thread"`

  - `slack: BetaClaudeTagSlackWorkspaceIdentifiers`

    Slack's own identifier for the workspace.

    - `workspace_id: string`

      Slack's identifier for the workspace, starting with `T`, such as `T0123ABCD`.

  - `sources: BetaClaudeTagSettingSources`

    For each setting, the settings level its value in `settings` comes from.

    - `enabled: BetaClaudeTagSettingSource or null`

      The settings level `enabled` comes from.

      - `BetaClaudeTagSlackChannelSettingSource object`

        The value comes from the addressed Slack channel itself.

        - `type: "slack_channel"`

        - `slack_channel_id: string`

          The channel's identifier, starting with `slch_`.

      - `BetaClaudeTagSlackWorkspaceSettingSource object`

        The value comes from a Slack workspace of the organization.

        - `type: "slack_workspace"`

        - `slack_workspace_id: string`

          The workspace's identifier, starting with `slws_`.

      - `BetaClaudeTagSlackParentChannelSettingSource object`

        The value comes from the channel that a code channel was started from. A parent channel contributes `instructions` and `environment_id` only.

        - `type: "slack_parent_channel"`

        - `slack_channel_id: string`

          The parent channel's identifier, starting with `slch_`.

      - `BetaClaudeTagSlackDefaultSettingSource object`

        The value comes from the organization's Slack defaults, which have no identifier.

        - `type: "slack_default"`

      - `BetaClaudeTagDefaultSettingSource object`

        No settings level sets a value, and the built-in default applies.

        - `type: "default"`

      - `BetaClaudeTagSlackGridChannelSettingSource object`

        The value comes from the addressed channel as it is set up under another workspace of its Enterprise Grid: a channel shared across the Grid keeps one Slack channel identifier in every workspace that sees it.

        - `type: "slack_grid_channel"`

        - `slack: BetaClaudeTagSlackChannelIdentifiers`

          Slack's own identifiers for the channel under that other workspace.

          - `channel_id: string`

            Slack's identifier for the channel, starting with `C` or `G`, such as `C0456EFGH`.

            minLength: 2, maxLength: 32

          - `workspace_id: string`

            Slack's identifier for the workspace the channel is in, starting with `T`, such as `T0123ABCD`.

            minLength: 2, maxLength: 32

    - `environment_id: BetaClaudeTagSettingSource or null`

      The settings level `environment_id` comes from.

    - `guest_policy: BetaClaudeTagSettingSource or null`

      The settings level `guest_policy` comes from.

    - `instructions: array of BetaClaudeTagSettingSource`

      Every settings level that contributes text to `instructions`, broadest first, in the order their text is joined. Empty when none does.

      - `BetaClaudeTagSlackChannelSettingSource object`

        The value comes from the addressed Slack channel itself.

      - `BetaClaudeTagSlackWorkspaceSettingSource object`

        The value comes from a Slack workspace of the organization.

      - `BetaClaudeTagSlackParentChannelSettingSource object`

        The value comes from the channel that a code channel was started from. A parent channel contributes `instructions` and `environment_id` only.

      - `BetaClaudeTagSlackDefaultSettingSource object`

        The value comes from the organization's Slack defaults, which have no identifier.

      - `BetaClaudeTagDefaultSettingSource object`

        No settings level sets a value, and the built-in default applies.

      - `BetaClaudeTagSlackGridChannelSettingSource object`

        The value comes from the addressed channel as it is set up under another workspace of its Enterprise Grid: a channel shared across the Grid keeps one Slack channel identifier in every workspace that sees it.

    - `model: BetaClaudeTagSettingSource or null`

      The settings level `model` comes from.

    - `reply_mode: BetaClaudeTagSettingSource or null`

      The settings level `reply_mode` comes from: the channel when it stores one. With `include_inherited=true` and no stored mode it is `default`.

  - `updated_at: string`

    Time Claude Tag's record of the workspace last changed. It moves on every change to a setting, and can also move when something no response holds changes, so a later value says to read the workspace again, not that a setting changed. Attaching or detaching a Bundle does not by itself move it.

    format: date-time

#### Errors

Any method can also return the general [HTTP errors](https://platform.claude.com/docs/en/api/errors?sdk=http).

Each code below is the value of `error.details.error_code` in the response body.

- `api_key_scope_missing` (HTTP status 403)

  The API key lacks the scope the request needs: `read:claude_tag` for a read, `write:claude_tag` for a change.

- `claude_tag_writes_not_enabled` (HTTP status 403)

  Changes through the Claude Tag API are not enabled for the organization.

- `compliance_configuration_restricted` (HTTP status 403)

  The organization's compliance configuration does not let Claude Tag store anything new.

- `organization_level_scoped_api_key_required` (HTTP status 403)

  The credential is not a scoped API key that is bound at the organization level.

#### Example

```bash
curl https://api.anthropic.com/v1/organizations/claude_tag/slack_workspaces/$ID \
    -H 'anthropic-version: 2026-10-21' \
    -H 'anthropic-beta: experimental-claude-tag-2026-10-21' \
    -H "Authorization: Bearer $ANTHROPIC_API_KEY"
```

##### Response (200)

```json
{
  "id": "id",
  "created_at": "2019-12-27T18:11:19.117Z",
  "settings": {
    "enabled": true,
    "environment_id": "environment_id",
    "guest_policy": {
      "type": "allow"
    },
    "instructions": "instructions",
    "model": "model",
    "reply_mode": {
      "type": "automatic"
    }
  },
  "slack": {
    "workspace_id": "workspace_id"
  },
  "sources": {
    "enabled": {
      "slack_channel_id": "slack_channel_id",
      "type": "slack_channel"
    },
    "environment_id": {
      "slack_channel_id": "slack_channel_id",
      "type": "slack_channel"
    },
    "guest_policy": {
      "slack_channel_id": "slack_channel_id",
      "type": "slack_channel"
    },
    "instructions": [
      {
        "slack_channel_id": "slack_channel_id",
        "type": "slack_channel"
      }
    ],
    "model": {
      "slack_channel_id": "slack_channel_id",
      "type": "slack_channel"
    },
    "reply_mode": {
      "slack_channel_id": "slack_channel_id",
      "type": "slack_channel"
    }
  },
  "type": "slack_workspace",
  "updated_at": "2019-12-27T18:11:19.117Z"
}
```

### Update Slack Workspace

**POST** `/v1/organizations/claude_tag/slack_workspaces/{id}`

Change the settings a Slack workspace stores. The update is partial: a setting left out is unchanged, and a setting sent as null is cleared, so the workspace inherits it. If any value is refused, no setting in the request is stored.

#### Path parameters

- `id: string`

  The workspace's identifier, starting with `slws_`.

#### Headers

- `"anthropic-version": optional string`

  The version of the Claude API you want to use.

  Read more about versioning and our version history [here](https://platform.claude.com/docs/en/api/versioning?sdk=http).

- `"anthropic-beta": optional array of AnthropicBeta`

  This endpoint is in beta: requests must send `experimental-claude-tag-2026-10-21` in this header.

  - `string`

  - `"computer-use-2024-10-22"`

  - `"computer-use-2025-01-24"`

  - `"output-128k-2025-02-19"`

  - `"mcp-client-2025-04-04"`

  - `"mcp-client-2025-11-20"`

  - `"dev-full-thinking-2025-05-14"`

  - `"interleaved-thinking-2025-05-14"`

  - `"code-execution-2025-05-22"`

  - `"context-1m-2025-08-07"`

  - `"context-management-2025-06-27"`

  - `"model-context-window-exceeded-2025-08-26"`

  - `"fast-mode-2026-02-01"`

  - `"output-300k-2026-03-24"`

  - `"user-profiles-2026-03-24"`

  - `"user-profiles-2026-08-18"`

  - `"user-profiles-2026-09-04"`

  - `"advisor-tool-2026-03-01"`

  - `"managed-agents-2026-04-01"`

  - `"dreaming-2026-04-21"`

  - `"thinking-token-count-2026-05-13"`

  - `"server-side-fallback-2026-06-01"`

  - `"server-side-fallback-2026-07-01"`

  - `"fallback-credit-2026-06-01"`

  - `"fallback-credit-2026-07-01"`

  - `"agent-memory-2026-07-22"`

  - `"mid-conversation-tool-changes-2026-07-01"`

  - `"compact-2026-01-12"`

  - `"computer-use-2025-11-24"`

  - `"mcp-tunnels-2026-06-22"`

  - `"structured-outputs-2025-11-13"`

  - `"task-budgets-2026-03-13"`

  - `"thinking-display-updates-2026-08-18"`

  - `"mid-conversation-output-config-2026-07-01"`

  - `"thinking-binding-controls-2026-08-01"`

  - `"mid-conversation-system-clear-at-2026-08-21"`

  - `"compact-2026-09-04"`

  - `"inline-tools-2026-09-15"`

  - `"mcp-client-2026-09-15"`

  - `"ce-plugins-2026-09-01"`

  - `"spend-limit-reads-2026-09-26"`

  - `"telemetry-destinations-2026-08-11"`

  - `"webhooks-2026-10-07"`

  - `"admin-user-sign-out-2026-10-08"`

  - `"message-threads-2026-08-12"`

  - `"analytics-usage-cost-2026-08-24"`

  - `"experimental-claude-tag-2026-10-21"`

  - `"admin-ip-allowlist-2026-10-22"`

  - `"ce-claude-code-managed-settings-2026-10-06"`

  - `"ce-connectors-2026-09-16"`

  - `"ce-project-tags-2026-10-09"`

  - `"efs-2026-10-01"`

  - `"google-managed-data-controls-2026-09-01"`

  - `"mcp-client-2026-11-21"`

  - `"platform-efs-attestation-2026-11-05"`

  - `"resumption-2026-10-08"`

  - `"thinking-display-titles-2026-12-01"`

  - `"user-profiles-billing-2026-10-01"`

#### Body parameters

- `settings: BetaClaudeTagSettingsUpdate`

  The settings to change.

  - `enabled: optional boolean or null`

    Whether Claude is on. `true` on a channel turns Claude on in it even when its workspace stores `false`. Null clears it.

  - `environment_id: optional string or null`

    The environment Claude's sessions run in: the identifier of an active environment of the organization, starting with `env_`, or of a self-hosted runner pool of the organization that every member may use, starting with `ccpool_`. Null clears it.

    minLength: 1, maxLength: 64

  - `guest_policy: optional BetaClaudeTagGuestPolicy or null`

    What Claude does in a channel while a Slack guest is in it. Null clears it.

    - `BetaClaudeTagGuestPolicyAllow object`

      Claude answers in the channel.

      - `type: "allow"`

    - `BetaClaudeTagGuestPolicyRestrict object`

      Claude does not answer in the channel.

      - `type: "restrict"`

    - `BetaClaudeTagGuestPolicyChannelOnly object`

      Claude answers with only the Bundles attached to the channel itself.

      - `type: "channel_only"`

  - `instructions: optional string or null`

    Instructions for Claude, up to 8,192 characters after leading and trailing white space is trimmed. Null or blank text clears them.

  - `model: optional string or null`

    The model Claude uses: the identifier of a model, or the name of a model line, that the organization is entitled to for Claude Tag. Null clears it.

    minLength: 1, maxLength: 128

  - `reply_mode: optional BetaClaudeTagReplyMode or null`

    How Claude takes part in the channel: `automatic`, `mention_only`, `always_awake` or `thread`. Only a channel takes one: an update of a workspace that sends a value is refused, and one that sends null changes nothing. Null never clears it: sent to a channel that stores none it changes nothing, and sent to a channel that stores one it is refused, because a stored reply mode can be changed but never cleared; a caller that wants Claude's default behavior sends `automatic`.

    - `BetaClaudeTagReplyModeAutomatic object`

      Claude reads along and joins in when it can help, and pauses on its own in quiet or busy channels.

      - `type: "automatic"`

    - `BetaClaudeTagReplyModeMentionOnly object`

      Claude replies only when it is @-mentioned.

      - `type: "mention_only"`

    - `BetaClaudeTagReplyModeAlwaysAwake object`

      Like `automatic`, but Claude never pauses on its own. Available where it is enabled for the channel.

      - `type: "always_awake"`

    - `BetaClaudeTagReplyModeThread object`

      Every new top-level message in the channel gets its own reply from Claude, in a thread under it. Available where it is enabled for the channel, and only once Claude has been used in the channel.

      - `type: "thread"`

#### Returns

- `BetaClaudeTagSlackWorkspace object`

  A Slack workspace the organization has connected, itself or through its Slack Enterprise Grid, with the settings it stores or, with `include_inherited`, the settings that apply in it.

  - `type: "slack_workspace"`

  - `id: string`

    The workspace's identifier. Starts with `slws_`. It does not change for as long as the workspace is set up. A workspace that is removed and set up again has a new one, and the old one keeps returning 404; look the workspace up by its Slack identifier for the new one.

  - `created_at: string`

    Time the workspace was set up, by whichever route. It does not change for as long as `id` does not.

    format: date-time

  - `settings: BetaClaudeTagSettings`

    What the workspace itself stores or, with `include_inherited`, what applies in it. `sources` says which.

    - `enabled: boolean or null`

      Whether Claude is on. The nearest settings level that sets it decides.

    - `environment_id: string or null`

      The environment Claude's sessions run in, starting with `env_`, or the identifier of a self-hosted runner pool, starting with `ccpool_`. The nearest settings level that sets it decides.

    - `guest_policy: BetaClaudeTagGuestPolicy or null`

      What Claude does in a channel while a Slack guest is in it. The nearest settings level that sets it decides.

      - `BetaClaudeTagGuestPolicyAllow object`

        Claude answers in the channel.

        - `type: "allow"`

      - `BetaClaudeTagGuestPolicyRestrict object`

        Claude does not answer in the channel.

        - `type: "restrict"`

      - `BetaClaudeTagGuestPolicyChannelOnly object`

        Claude answers with only the Bundles attached to the channel itself.

        - `type: "channel_only"`

    - `instructions: string or null`

      Instructions for Claude. Instructions add up: the text of every settings level that sets it is joined, broadest first.

    - `model: string or null`

      The model Claude uses: a model identifier or the name of a model line. The nearest settings level that sets it decides. When none does, Claude uses the product's default model.

    - `reply_mode: BetaClaudeTagReplyMode or null`

      How Claude takes part in the channel. Only a channel stores one, and no settings level passes one on, so it is always null on a workspace. Null on a channel means the channel stores none yet: Claude then follows the reply mode chosen in Slack, if one was, else `automatic`. A stored reply mode can be changed but never cleared.

      - `BetaClaudeTagReplyModeAutomatic object`

        Claude reads along and joins in when it can help, and pauses on its own in quiet or busy channels.

        - `type: "automatic"`

      - `BetaClaudeTagReplyModeMentionOnly object`

        Claude replies only when it is @-mentioned.

        - `type: "mention_only"`

      - `BetaClaudeTagReplyModeAlwaysAwake object`

        Like `automatic`, but Claude never pauses on its own. Available where it is enabled for the channel.

        - `type: "always_awake"`

      - `BetaClaudeTagReplyModeThread object`

        Every new top-level message in the channel gets its own reply from Claude, in a thread under it. Available where it is enabled for the channel, and only once Claude has been used in the channel.

        - `type: "thread"`

  - `slack: BetaClaudeTagSlackWorkspaceIdentifiers`

    Slack's own identifier for the workspace.

    - `workspace_id: string`

      Slack's identifier for the workspace, starting with `T`, such as `T0123ABCD`.

  - `sources: BetaClaudeTagSettingSources`

    For each setting, the settings level its value in `settings` comes from.

    - `enabled: BetaClaudeTagSettingSource or null`

      The settings level `enabled` comes from.

      - `BetaClaudeTagSlackChannelSettingSource object`

        The value comes from the addressed Slack channel itself.

        - `type: "slack_channel"`

        - `slack_channel_id: string`

          The channel's identifier, starting with `slch_`.

      - `BetaClaudeTagSlackWorkspaceSettingSource object`

        The value comes from a Slack workspace of the organization.

        - `type: "slack_workspace"`

        - `slack_workspace_id: string`

          The workspace's identifier, starting with `slws_`.

      - `BetaClaudeTagSlackParentChannelSettingSource object`

        The value comes from the channel that a code channel was started from. A parent channel contributes `instructions` and `environment_id` only.

        - `type: "slack_parent_channel"`

        - `slack_channel_id: string`

          The parent channel's identifier, starting with `slch_`.

      - `BetaClaudeTagSlackDefaultSettingSource object`

        The value comes from the organization's Slack defaults, which have no identifier.

        - `type: "slack_default"`

      - `BetaClaudeTagDefaultSettingSource object`

        No settings level sets a value, and the built-in default applies.

        - `type: "default"`

      - `BetaClaudeTagSlackGridChannelSettingSource object`

        The value comes from the addressed channel as it is set up under another workspace of its Enterprise Grid: a channel shared across the Grid keeps one Slack channel identifier in every workspace that sees it.

        - `type: "slack_grid_channel"`

        - `slack: BetaClaudeTagSlackChannelIdentifiers`

          Slack's own identifiers for the channel under that other workspace.

          - `channel_id: string`

            Slack's identifier for the channel, starting with `C` or `G`, such as `C0456EFGH`.

            minLength: 2, maxLength: 32

          - `workspace_id: string`

            Slack's identifier for the workspace the channel is in, starting with `T`, such as `T0123ABCD`.

            minLength: 2, maxLength: 32

    - `environment_id: BetaClaudeTagSettingSource or null`

      The settings level `environment_id` comes from.

    - `guest_policy: BetaClaudeTagSettingSource or null`

      The settings level `guest_policy` comes from.

    - `instructions: array of BetaClaudeTagSettingSource`

      Every settings level that contributes text to `instructions`, broadest first, in the order their text is joined. Empty when none does.

      - `BetaClaudeTagSlackChannelSettingSource object`

        The value comes from the addressed Slack channel itself.

      - `BetaClaudeTagSlackWorkspaceSettingSource object`

        The value comes from a Slack workspace of the organization.

      - `BetaClaudeTagSlackParentChannelSettingSource object`

        The value comes from the channel that a code channel was started from. A parent channel contributes `instructions` and `environment_id` only.

      - `BetaClaudeTagSlackDefaultSettingSource object`

        The value comes from the organization's Slack defaults, which have no identifier.

      - `BetaClaudeTagDefaultSettingSource object`

        No settings level sets a value, and the built-in default applies.

      - `BetaClaudeTagSlackGridChannelSettingSource object`

        The value comes from the addressed channel as it is set up under another workspace of its Enterprise Grid: a channel shared across the Grid keeps one Slack channel identifier in every workspace that sees it.

    - `model: BetaClaudeTagSettingSource or null`

      The settings level `model` comes from.

    - `reply_mode: BetaClaudeTagSettingSource or null`

      The settings level `reply_mode` comes from: the channel when it stores one. With `include_inherited=true` and no stored mode it is `default`.

  - `updated_at: string`

    Time Claude Tag's record of the workspace last changed. It moves on every change to a setting, and can also move when something no response holds changes, so a later value says to read the workspace again, not that a setting changed. Attaching or detaching a Bundle does not by itself move it.

    format: date-time

#### Errors

Any method can also return the general [HTTP errors](https://platform.claude.com/docs/en/api/errors?sdk=http).

Each code below is the value of `error.details.error_code` in the response body.

- `api_key_scope_missing` (HTTP status 403)

  The API key lacks the scope the request needs: `read:claude_tag` for a read, `write:claude_tag` for a change.

- `claude_tag_writes_not_enabled` (HTTP status 403)

  Changes through the Claude Tag API are not enabled for the organization.

- `compliance_configuration_restricted` (HTTP status 403)

  The organization's compliance configuration does not let Claude Tag store anything new.

- `organization_level_scoped_api_key_required` (HTTP status 403)

  The credential is not a scoped API key that is bound at the organization level.

- `environment_not_found` (HTTP status 404)

  `settings.environment_id` names no Environment within the organization's reach.

- `slack_channel_set_up_environment_not_found` (HTTP status 404)

  `settings.environment_id` names no Environment within the organization's reach, and the request had set the channel up by then. The channel stays set up with every setting unset.

- `slack_channel_set_up_settings_conflict` (HTTP status 409)

  The request set the channel up, and something else then changed the channel or removed it. Nothing of `settings` was stored.

#### Example

```bash
curl https://api.anthropic.com/v1/organizations/claude_tag/slack_workspaces/$ID \
    -H 'Content-Type: application/json' \
    -H 'anthropic-version: 2026-10-21' \
    -H 'anthropic-beta: experimental-claude-tag-2026-10-21' \
    -H "Authorization: Bearer $ANTHROPIC_API_KEY" \
    -d '{
          "settings": {
            "enabled": true,
            "instructions": "Keep replies short."
          }
        }'
```

##### Response (200)

```json
{
  "id": "id",
  "created_at": "2019-12-27T18:11:19.117Z",
  "settings": {
    "enabled": true,
    "environment_id": "environment_id",
    "guest_policy": {
      "type": "allow"
    },
    "instructions": "instructions",
    "model": "model",
    "reply_mode": {
      "type": "automatic"
    }
  },
  "slack": {
    "workspace_id": "workspace_id"
  },
  "sources": {
    "enabled": {
      "slack_channel_id": "slack_channel_id",
      "type": "slack_channel"
    },
    "environment_id": {
      "slack_channel_id": "slack_channel_id",
      "type": "slack_channel"
    },
    "guest_policy": {
      "slack_channel_id": "slack_channel_id",
      "type": "slack_channel"
    },
    "instructions": [
      {
        "slack_channel_id": "slack_channel_id",
        "type": "slack_channel"
      }
    ],
    "model": {
      "slack_channel_id": "slack_channel_id",
      "type": "slack_channel"
    },
    "reply_mode": {
      "slack_channel_id": "slack_channel_id",
      "type": "slack_channel"
    }
  },
  "type": "slack_workspace",
  "updated_at": "2019-12-27T18:11:19.117Z"
}
```

## Beta › Organization › Claude Tag › Bundles

### List Bundles

**GET** `/v1/organizations/claude_tag/bundles`

List the organization's Bundles, newest first by `created_at`. A Bundle that Claude Tag manages for itself is not listed.

#### Query parameters

- `limit: optional number`

  Number of items to return per page, between 1 and 100. Defaults to 20.

  format: int32, maximum: 100

- `page: optional string`

  Opaque cursor from a previous response's `next_page`.

#### Headers

- `"anthropic-version": optional string`

  The version of the Claude API you want to use.

  Read more about versioning and our version history [here](https://platform.claude.com/docs/en/api/versioning?sdk=http).

- `"anthropic-beta": optional array of AnthropicBeta`

  This endpoint is in beta: requests must send `experimental-claude-tag-2026-10-21` in this header.

  - `string`

  - `"computer-use-2024-10-22"`

  - `"computer-use-2025-01-24"`

  - `"output-128k-2025-02-19"`

  - `"mcp-client-2025-04-04"`

  - `"mcp-client-2025-11-20"`

  - `"dev-full-thinking-2025-05-14"`

  - `"interleaved-thinking-2025-05-14"`

  - `"code-execution-2025-05-22"`

  - `"context-1m-2025-08-07"`

  - `"context-management-2025-06-27"`

  - `"model-context-window-exceeded-2025-08-26"`

  - `"fast-mode-2026-02-01"`

  - `"output-300k-2026-03-24"`

  - `"user-profiles-2026-03-24"`

  - `"user-profiles-2026-08-18"`

  - `"user-profiles-2026-09-04"`

  - `"advisor-tool-2026-03-01"`

  - `"managed-agents-2026-04-01"`

  - `"dreaming-2026-04-21"`

  - `"thinking-token-count-2026-05-13"`

  - `"server-side-fallback-2026-06-01"`

  - `"server-side-fallback-2026-07-01"`

  - `"fallback-credit-2026-06-01"`

  - `"fallback-credit-2026-07-01"`

  - `"agent-memory-2026-07-22"`

  - `"mid-conversation-tool-changes-2026-07-01"`

  - `"compact-2026-01-12"`

  - `"computer-use-2025-11-24"`

  - `"mcp-tunnels-2026-06-22"`

  - `"structured-outputs-2025-11-13"`

  - `"task-budgets-2026-03-13"`

  - `"thinking-display-updates-2026-08-18"`

  - `"mid-conversation-output-config-2026-07-01"`

  - `"thinking-binding-controls-2026-08-01"`

  - `"mid-conversation-system-clear-at-2026-08-21"`

  - `"compact-2026-09-04"`

  - `"inline-tools-2026-09-15"`

  - `"mcp-client-2026-09-15"`

  - `"ce-plugins-2026-09-01"`

  - `"spend-limit-reads-2026-09-26"`

  - `"telemetry-destinations-2026-08-11"`

  - `"webhooks-2026-10-07"`

  - `"admin-user-sign-out-2026-10-08"`

  - `"message-threads-2026-08-12"`

  - `"analytics-usage-cost-2026-08-24"`

  - `"experimental-claude-tag-2026-10-21"`

  - `"admin-ip-allowlist-2026-10-22"`

  - `"ce-claude-code-managed-settings-2026-10-06"`

  - `"ce-connectors-2026-09-16"`

  - `"ce-project-tags-2026-10-09"`

  - `"efs-2026-10-01"`

  - `"google-managed-data-controls-2026-09-01"`

  - `"mcp-client-2026-11-21"`

  - `"platform-efs-attestation-2026-11-05"`

  - `"resumption-2026-10-08"`

  - `"thinking-display-titles-2026-12-01"`

  - `"user-profiles-billing-2026-10-01"`

#### Returns

- `data: array of BetaClaudeTagBundle`

  Bundles on this page, newest first.

  - `type: "bundle"`

  - `id: string`

    The Bundle's identifier. Starts with `capp_`.

  - `created_at: string`

    Time the Bundle was created.

    format: date-time

  - `description: string or null`

    What the Bundle is for. Null when it has none.

  - `display_name: string`

    The Bundle's name. Always set.

  - `instructions: string or null`

    Instructions for Claude, added to the instructions of every session that can use the Bundle. Null when it has none.

  - `updated_at: string`

    Time of the last change to the Bundle.

    format: date-time

- `next_page: string or null`

  Cursor for the next page. Null on the last page.

#### Errors

Any method can also return the general [HTTP errors](https://platform.claude.com/docs/en/api/errors?sdk=http).

Each code below is the value of `error.details.error_code` in the response body.

- `api_key_scope_missing` (HTTP status 403)

  The API key lacks the scope the request needs: `read:claude_tag` for a read, `write:claude_tag` for a change.

- `claude_tag_writes_not_enabled` (HTTP status 403)

  Changes through the Claude Tag API are not enabled for the organization.

- `compliance_configuration_restricted` (HTTP status 403)

  The organization's compliance configuration does not let Claude Tag store anything new.

- `organization_level_scoped_api_key_required` (HTTP status 403)

  The credential is not a scoped API key that is bound at the organization level.

#### Example

```bash
curl https://api.anthropic.com/v1/organizations/claude_tag/bundles \
    -H 'anthropic-version: 2026-10-21' \
    -H 'anthropic-beta: experimental-claude-tag-2026-10-21' \
    -H "Authorization: Bearer $ANTHROPIC_API_KEY"
```

##### Response (200)

```json
{
  "data": [
    {
      "id": "id",
      "created_at": "2019-12-27T18:11:19.117Z",
      "description": "description",
      "display_name": "display_name",
      "instructions": "instructions",
      "type": "bundle",
      "updated_at": "2019-12-27T18:11:19.117Z"
    }
  ],
  "next_page": "next_page"
}
```

### Create Bundle

**POST** `/v1/organizations/claude_tag/bundles`

Create a Bundle. The new Bundle grants nothing and is not attached to anything. Two Bundles can have the same `display_name`, so sending the request again creates a second Bundle. After a timeout or a 5xx error, wait briefly, then list the Bundles before you send the request again. The request returns 400 if the organization already has 400 or more Bundles.

#### Headers

- `"anthropic-version": optional string`

  The version of the Claude API you want to use.

  Read more about versioning and our version history [here](https://platform.claude.com/docs/en/api/versioning?sdk=http).

- `"anthropic-beta": optional array of AnthropicBeta`

  This endpoint is in beta: requests must send `experimental-claude-tag-2026-10-21` in this header.

  - `string`

  - `"computer-use-2024-10-22"`

  - `"computer-use-2025-01-24"`

  - `"output-128k-2025-02-19"`

  - `"mcp-client-2025-04-04"`

  - `"mcp-client-2025-11-20"`

  - `"dev-full-thinking-2025-05-14"`

  - `"interleaved-thinking-2025-05-14"`

  - `"code-execution-2025-05-22"`

  - `"context-1m-2025-08-07"`

  - `"context-management-2025-06-27"`

  - `"model-context-window-exceeded-2025-08-26"`

  - `"fast-mode-2026-02-01"`

  - `"output-300k-2026-03-24"`

  - `"user-profiles-2026-03-24"`

  - `"user-profiles-2026-08-18"`

  - `"user-profiles-2026-09-04"`

  - `"advisor-tool-2026-03-01"`

  - `"managed-agents-2026-04-01"`

  - `"dreaming-2026-04-21"`

  - `"thinking-token-count-2026-05-13"`

  - `"server-side-fallback-2026-06-01"`

  - `"server-side-fallback-2026-07-01"`

  - `"fallback-credit-2026-06-01"`

  - `"fallback-credit-2026-07-01"`

  - `"agent-memory-2026-07-22"`

  - `"mid-conversation-tool-changes-2026-07-01"`

  - `"compact-2026-01-12"`

  - `"computer-use-2025-11-24"`

  - `"mcp-tunnels-2026-06-22"`

  - `"structured-outputs-2025-11-13"`

  - `"task-budgets-2026-03-13"`

  - `"thinking-display-updates-2026-08-18"`

  - `"mid-conversation-output-config-2026-07-01"`

  - `"thinking-binding-controls-2026-08-01"`

  - `"mid-conversation-system-clear-at-2026-08-21"`

  - `"compact-2026-09-04"`

  - `"inline-tools-2026-09-15"`

  - `"mcp-client-2026-09-15"`

  - `"ce-plugins-2026-09-01"`

  - `"spend-limit-reads-2026-09-26"`

  - `"telemetry-destinations-2026-08-11"`

  - `"webhooks-2026-10-07"`

  - `"admin-user-sign-out-2026-10-08"`

  - `"message-threads-2026-08-12"`

  - `"analytics-usage-cost-2026-08-24"`

  - `"experimental-claude-tag-2026-10-21"`

  - `"admin-ip-allowlist-2026-10-22"`

  - `"ce-claude-code-managed-settings-2026-10-06"`

  - `"ce-connectors-2026-09-16"`

  - `"ce-project-tags-2026-10-09"`

  - `"efs-2026-10-01"`

  - `"google-managed-data-controls-2026-09-01"`

  - `"mcp-client-2026-11-21"`

  - `"platform-efs-attestation-2026-11-05"`

  - `"resumption-2026-10-08"`

  - `"thinking-display-titles-2026-12-01"`

  - `"user-profiles-billing-2026-10-01"`

#### Body parameters

- `display_name: string`

  The Bundle's name: a single line of up to 200 bytes (UTF-8) that is not blank. Another Bundle can have the same name.

- `description: optional string or null`

  What the Bundle is for, up to 2,000 bytes (UTF-8). Leading and trailing white space is removed. If null or blank, the Bundle has no description.

- `instructions: optional string or null`

  Instructions for Claude, up to 10,000 bytes (UTF-8), added to the instructions of every session that can use the Bundle. If null or empty, the Bundle has no instructions.

#### Returns

- `BetaClaudeTagBundle object`

  A named set of access that Claude can use in a Slack channel or a Slack workspace: connectors, Plugins, repositories, credentials, and domains. You can create and edit a Bundle in claude.ai or through this API. You can change its connectors or delete the Bundle only in claude.ai.

  - `type: "bundle"`

  - `id: string`

    The Bundle's identifier. Starts with `capp_`.

  - `created_at: string`

    Time the Bundle was created.

    format: date-time

  - `description: string or null`

    What the Bundle is for. Null when it has none.

  - `display_name: string`

    The Bundle's name. Always set.

  - `instructions: string or null`

    Instructions for Claude, added to the instructions of every session that can use the Bundle. Null when it has none.

  - `updated_at: string`

    Time of the last change to the Bundle.

    format: date-time

#### Errors

Any method can also return the general [HTTP errors](https://platform.claude.com/docs/en/api/errors?sdk=http).

Each code below is the value of `error.details.error_code` in the response body.

- `bundle_limit_exceeded` (HTTP status 400)

  The organization has reached the limit on Bundles.

- `cmek_not_ruled_out` (HTTP status 400)

  The request is not supported for an organization that may use customer-managed encryption keys.

- `cmek_operation_unsupported` (HTTP status 400)

  The request is not supported for an organization that uses customer-managed encryption keys.

- `api_key_scope_missing` (HTTP status 403)

  The API key lacks the scope the request needs: `read:claude_tag` for a read, `write:claude_tag` for a change.

- `claude_tag_writes_not_enabled` (HTTP status 403)

  Changes through the Claude Tag API are not enabled for the organization.

- `compliance_configuration_restricted` (HTTP status 403)

  The organization's compliance configuration does not let Claude Tag store anything new.

- `organization_level_scoped_api_key_required` (HTTP status 403)

  The credential is not a scoped API key that is bound at the organization level.

- `remote_sessions_not_enabled` (HTTP status 403)

  Remote sessions are not enabled for the organization.

#### Example

```bash
curl https://api.anthropic.com/v1/organizations/claude_tag/bundles \
    -H 'Content-Type: application/json' \
    -H 'anthropic-version: 2026-10-21' \
    -H 'anthropic-beta: experimental-claude-tag-2026-10-21' \
    -H "Authorization: Bearer $ANTHROPIC_API_KEY" \
    -d '{
          "display_name": "display_name"
        }'
```

##### Response (200)

```json
{
  "id": "id",
  "created_at": "2019-12-27T18:11:19.117Z",
  "description": "description",
  "display_name": "display_name",
  "instructions": "instructions",
  "type": "bundle",
  "updated_at": "2019-12-27T18:11:19.117Z"
}
```

### Get Bundle

**GET** `/v1/organizations/claude_tag/bundles/{bundle_id}`

Get one Bundle. What the Bundle grants is not returned. Get Bundle Plugins, Get Bundle Repositories, List Bundle Credentials, and List Bundle Domains return its Plugins, repositories, credentials (without any secret), and domains.

#### Path parameters

- `bundle_id: string`

  The Bundle's identifier, starting with `capp_`.

#### Headers

- `"anthropic-version": optional string`

  The version of the Claude API you want to use.

  Read more about versioning and our version history [here](https://platform.claude.com/docs/en/api/versioning?sdk=http).

- `"anthropic-beta": optional array of AnthropicBeta`

  This endpoint is in beta: requests must send `experimental-claude-tag-2026-10-21` in this header.

  - `string`

  - `"computer-use-2024-10-22"`

  - `"computer-use-2025-01-24"`

  - `"output-128k-2025-02-19"`

  - `"mcp-client-2025-04-04"`

  - `"mcp-client-2025-11-20"`

  - `"dev-full-thinking-2025-05-14"`

  - `"interleaved-thinking-2025-05-14"`

  - `"code-execution-2025-05-22"`

  - `"context-1m-2025-08-07"`

  - `"context-management-2025-06-27"`

  - `"model-context-window-exceeded-2025-08-26"`

  - `"fast-mode-2026-02-01"`

  - `"output-300k-2026-03-24"`

  - `"user-profiles-2026-03-24"`

  - `"user-profiles-2026-08-18"`

  - `"user-profiles-2026-09-04"`

  - `"advisor-tool-2026-03-01"`

  - `"managed-agents-2026-04-01"`

  - `"dreaming-2026-04-21"`

  - `"thinking-token-count-2026-05-13"`

  - `"server-side-fallback-2026-06-01"`

  - `"server-side-fallback-2026-07-01"`

  - `"fallback-credit-2026-06-01"`

  - `"fallback-credit-2026-07-01"`

  - `"agent-memory-2026-07-22"`

  - `"mid-conversation-tool-changes-2026-07-01"`

  - `"compact-2026-01-12"`

  - `"computer-use-2025-11-24"`

  - `"mcp-tunnels-2026-06-22"`

  - `"structured-outputs-2025-11-13"`

  - `"task-budgets-2026-03-13"`

  - `"thinking-display-updates-2026-08-18"`

  - `"mid-conversation-output-config-2026-07-01"`

  - `"thinking-binding-controls-2026-08-01"`

  - `"mid-conversation-system-clear-at-2026-08-21"`

  - `"compact-2026-09-04"`

  - `"inline-tools-2026-09-15"`

  - `"mcp-client-2026-09-15"`

  - `"ce-plugins-2026-09-01"`

  - `"spend-limit-reads-2026-09-26"`

  - `"telemetry-destinations-2026-08-11"`

  - `"webhooks-2026-10-07"`

  - `"admin-user-sign-out-2026-10-08"`

  - `"message-threads-2026-08-12"`

  - `"analytics-usage-cost-2026-08-24"`

  - `"experimental-claude-tag-2026-10-21"`

  - `"admin-ip-allowlist-2026-10-22"`

  - `"ce-claude-code-managed-settings-2026-10-06"`

  - `"ce-connectors-2026-09-16"`

  - `"ce-project-tags-2026-10-09"`

  - `"efs-2026-10-01"`

  - `"google-managed-data-controls-2026-09-01"`

  - `"mcp-client-2026-11-21"`

  - `"platform-efs-attestation-2026-11-05"`

  - `"resumption-2026-10-08"`

  - `"thinking-display-titles-2026-12-01"`

  - `"user-profiles-billing-2026-10-01"`

#### Returns

- `BetaClaudeTagBundle object`

  A named set of access that Claude can use in a Slack channel or a Slack workspace: connectors, Plugins, repositories, credentials, and domains. You can create and edit a Bundle in claude.ai or through this API. You can change its connectors or delete the Bundle only in claude.ai.

  - `type: "bundle"`

  - `id: string`

    The Bundle's identifier. Starts with `capp_`.

  - `created_at: string`

    Time the Bundle was created.

    format: date-time

  - `description: string or null`

    What the Bundle is for. Null when it has none.

  - `display_name: string`

    The Bundle's name. Always set.

  - `instructions: string or null`

    Instructions for Claude, added to the instructions of every session that can use the Bundle. Null when it has none.

  - `updated_at: string`

    Time of the last change to the Bundle.

    format: date-time

#### Errors

Any method can also return the general [HTTP errors](https://platform.claude.com/docs/en/api/errors?sdk=http).

Each code below is the value of `error.details.error_code` in the response body.

- `api_key_scope_missing` (HTTP status 403)

  The API key lacks the scope the request needs: `read:claude_tag` for a read, `write:claude_tag` for a change.

- `claude_tag_writes_not_enabled` (HTTP status 403)

  Changes through the Claude Tag API are not enabled for the organization.

- `compliance_configuration_restricted` (HTTP status 403)

  The organization's compliance configuration does not let Claude Tag store anything new.

- `organization_level_scoped_api_key_required` (HTTP status 403)

  The credential is not a scoped API key that is bound at the organization level.

#### Example

```bash
curl https://api.anthropic.com/v1/organizations/claude_tag/bundles/$BUNDLE_ID \
    -H 'anthropic-version: 2026-10-21' \
    -H 'anthropic-beta: experimental-claude-tag-2026-10-21' \
    -H "Authorization: Bearer $ANTHROPIC_API_KEY"
```

##### Response (200)

```json
{
  "id": "id",
  "created_at": "2019-12-27T18:11:19.117Z",
  "description": "description",
  "display_name": "display_name",
  "instructions": "instructions",
  "type": "bundle",
  "updated_at": "2019-12-27T18:11:19.117Z"
}
```

### Update Bundle

**POST** `/v1/organizations/claude_tag/bundles/{bundle_id}`

Change a Bundle's name, description, or instructions. The update is partial: a field left out is unchanged. To clear `description` or `instructions`, send null or an empty string. The later of two updates wins. Sessions that start after the change use the new instructions; sessions already running keep the ones they started with. Some Bundles are managed in claude.ai, and an update of one returns 400.

#### Path parameters

- `bundle_id: string`

  The Bundle's identifier, starting with `capp_`.

#### Headers

- `"anthropic-version": optional string`

  The version of the Claude API you want to use.

  Read more about versioning and our version history [here](https://platform.claude.com/docs/en/api/versioning?sdk=http).

- `"anthropic-beta": optional array of AnthropicBeta`

  This endpoint is in beta: requests must send `experimental-claude-tag-2026-10-21` in this header.

  - `string`

  - `"computer-use-2024-10-22"`

  - `"computer-use-2025-01-24"`

  - `"output-128k-2025-02-19"`

  - `"mcp-client-2025-04-04"`

  - `"mcp-client-2025-11-20"`

  - `"dev-full-thinking-2025-05-14"`

  - `"interleaved-thinking-2025-05-14"`

  - `"code-execution-2025-05-22"`

  - `"context-1m-2025-08-07"`

  - `"context-management-2025-06-27"`

  - `"model-context-window-exceeded-2025-08-26"`

  - `"fast-mode-2026-02-01"`

  - `"output-300k-2026-03-24"`

  - `"user-profiles-2026-03-24"`

  - `"user-profiles-2026-08-18"`

  - `"user-profiles-2026-09-04"`

  - `"advisor-tool-2026-03-01"`

  - `"managed-agents-2026-04-01"`

  - `"dreaming-2026-04-21"`

  - `"thinking-token-count-2026-05-13"`

  - `"server-side-fallback-2026-06-01"`

  - `"server-side-fallback-2026-07-01"`

  - `"fallback-credit-2026-06-01"`

  - `"fallback-credit-2026-07-01"`

  - `"agent-memory-2026-07-22"`

  - `"mid-conversation-tool-changes-2026-07-01"`

  - `"compact-2026-01-12"`

  - `"computer-use-2025-11-24"`

  - `"mcp-tunnels-2026-06-22"`

  - `"structured-outputs-2025-11-13"`

  - `"task-budgets-2026-03-13"`

  - `"thinking-display-updates-2026-08-18"`

  - `"mid-conversation-output-config-2026-07-01"`

  - `"thinking-binding-controls-2026-08-01"`

  - `"mid-conversation-system-clear-at-2026-08-21"`

  - `"compact-2026-09-04"`

  - `"inline-tools-2026-09-15"`

  - `"mcp-client-2026-09-15"`

  - `"ce-plugins-2026-09-01"`

  - `"spend-limit-reads-2026-09-26"`

  - `"telemetry-destinations-2026-08-11"`

  - `"webhooks-2026-10-07"`

  - `"admin-user-sign-out-2026-10-08"`

  - `"message-threads-2026-08-12"`

  - `"analytics-usage-cost-2026-08-24"`

  - `"experimental-claude-tag-2026-10-21"`

  - `"admin-ip-allowlist-2026-10-22"`

  - `"ce-claude-code-managed-settings-2026-10-06"`

  - `"ce-connectors-2026-09-16"`

  - `"ce-project-tags-2026-10-09"`

  - `"efs-2026-10-01"`

  - `"google-managed-data-controls-2026-09-01"`

  - `"mcp-client-2026-11-21"`

  - `"platform-efs-attestation-2026-11-05"`

  - `"resumption-2026-10-08"`

  - `"thinking-display-titles-2026-12-01"`

  - `"user-profiles-billing-2026-10-01"`

#### Body parameters

- `description: optional string or null`

  What the Bundle is for, up to 2,000 bytes (UTF-8). Leading and trailing white space is removed. Null or blank clears it.

- `display_name: optional string`

  The Bundle's name: a single line of up to 200 bytes (UTF-8) that is not blank. Another Bundle can have the same name.

- `instructions: optional string or null`

  Instructions for Claude, up to 10,000 bytes (UTF-8), added to the instructions of every session that can use the Bundle. Null or an empty string clears them.

#### Returns

- `BetaClaudeTagBundle object`

  A named set of access that Claude can use in a Slack channel or a Slack workspace: connectors, Plugins, repositories, credentials, and domains. You can create and edit a Bundle in claude.ai or through this API. You can change its connectors or delete the Bundle only in claude.ai.

  - `type: "bundle"`

  - `id: string`

    The Bundle's identifier. Starts with `capp_`.

  - `created_at: string`

    Time the Bundle was created.

    format: date-time

  - `description: string or null`

    What the Bundle is for. Null when it has none.

  - `display_name: string`

    The Bundle's name. Always set.

  - `instructions: string or null`

    Instructions for Claude, added to the instructions of every session that can use the Bundle. Null when it has none.

  - `updated_at: string`

    Time of the last change to the Bundle.

    format: date-time

#### Errors

Any method can also return the general [HTTP errors](https://platform.claude.com/docs/en/api/errors?sdk=http).

Each code below is the value of `error.details.error_code` in the response body.

- `bundle_attachment_not_supported` (HTTP status 400)

  The Bundle has an attachment this API does not support editing, so the Bundle can be changed only in claude.ai.

- `bundle_on_call` (HTTP status 400)

  This Bundle is managed in claude.ai and can't be changed through the API.

- `cmek_not_ruled_out` (HTTP status 400)

  The request is not supported for an organization that may use customer-managed encryption keys.

- `cmek_operation_unsupported` (HTTP status 400)

  The request is not supported for an organization that uses customer-managed encryption keys.

- `api_key_scope_missing` (HTTP status 403)

  The API key lacks the scope the request needs: `read:claude_tag` for a read, `write:claude_tag` for a change.

- `claude_tag_writes_not_enabled` (HTTP status 403)

  Changes through the Claude Tag API are not enabled for the organization.

- `compliance_configuration_restricted` (HTTP status 403)

  The organization's compliance configuration does not let Claude Tag store anything new.

- `organization_level_scoped_api_key_required` (HTTP status 403)

  The credential is not a scoped API key that is bound at the organization level.

- `remote_sessions_not_enabled` (HTTP status 403)

  Remote sessions are not enabled for the organization.

- `slack_channel_set_up_settings_conflict` (HTTP status 409)

  The request set the channel up, and something else then changed the channel or removed it. Nothing of `settings` was stored.

#### Example

```bash
curl https://api.anthropic.com/v1/organizations/claude_tag/bundles/$BUNDLE_ID \
    -H 'Content-Type: application/json' \
    -H 'anthropic-version: 2026-10-21' \
    -H 'anthropic-beta: experimental-claude-tag-2026-10-21' \
    -H "Authorization: Bearer $ANTHROPIC_API_KEY" \
    -d '{}'
```

##### Response (200)

```json
{
  "id": "id",
  "created_at": "2019-12-27T18:11:19.117Z",
  "description": "description",
  "display_name": "display_name",
  "instructions": "instructions",
  "type": "bundle",
  "updated_at": "2019-12-27T18:11:19.117Z"
}
```

## Beta › Organization › Claude Tag › Bundles › Plugins

### Get Bundle Plugins

**GET** `/v1/organizations/claude_tag/bundles/{bundle_id}/plugins`

Get the identifiers of the Plugins a Bundle holds.

#### Path parameters

- `bundle_id: string`

  The Bundle's identifier, starting with `capp_`.

#### Headers

- `"anthropic-version": optional string`

  The version of the Claude API you want to use.

  Read more about versioning and our version history [here](https://platform.claude.com/docs/en/api/versioning?sdk=http).

- `"anthropic-beta": optional array of AnthropicBeta`

  This endpoint is in beta: requests must send `experimental-claude-tag-2026-10-21` in this header.

  - `string`

  - `"computer-use-2024-10-22"`

  - `"computer-use-2025-01-24"`

  - `"output-128k-2025-02-19"`

  - `"mcp-client-2025-04-04"`

  - `"mcp-client-2025-11-20"`

  - `"dev-full-thinking-2025-05-14"`

  - `"interleaved-thinking-2025-05-14"`

  - `"code-execution-2025-05-22"`

  - `"context-1m-2025-08-07"`

  - `"context-management-2025-06-27"`

  - `"model-context-window-exceeded-2025-08-26"`

  - `"fast-mode-2026-02-01"`

  - `"output-300k-2026-03-24"`

  - `"user-profiles-2026-03-24"`

  - `"user-profiles-2026-08-18"`

  - `"user-profiles-2026-09-04"`

  - `"advisor-tool-2026-03-01"`

  - `"managed-agents-2026-04-01"`

  - `"dreaming-2026-04-21"`

  - `"thinking-token-count-2026-05-13"`

  - `"server-side-fallback-2026-06-01"`

  - `"server-side-fallback-2026-07-01"`

  - `"fallback-credit-2026-06-01"`

  - `"fallback-credit-2026-07-01"`

  - `"agent-memory-2026-07-22"`

  - `"mid-conversation-tool-changes-2026-07-01"`

  - `"compact-2026-01-12"`

  - `"computer-use-2025-11-24"`

  - `"mcp-tunnels-2026-06-22"`

  - `"structured-outputs-2025-11-13"`

  - `"task-budgets-2026-03-13"`

  - `"thinking-display-updates-2026-08-18"`

  - `"mid-conversation-output-config-2026-07-01"`

  - `"thinking-binding-controls-2026-08-01"`

  - `"mid-conversation-system-clear-at-2026-08-21"`

  - `"compact-2026-09-04"`

  - `"inline-tools-2026-09-15"`

  - `"mcp-client-2026-09-15"`

  - `"ce-plugins-2026-09-01"`

  - `"spend-limit-reads-2026-09-26"`

  - `"telemetry-destinations-2026-08-11"`

  - `"webhooks-2026-10-07"`

  - `"admin-user-sign-out-2026-10-08"`

  - `"message-threads-2026-08-12"`

  - `"analytics-usage-cost-2026-08-24"`

  - `"experimental-claude-tag-2026-10-21"`

  - `"admin-ip-allowlist-2026-10-22"`

  - `"ce-claude-code-managed-settings-2026-10-06"`

  - `"ce-connectors-2026-09-16"`

  - `"ce-project-tags-2026-10-09"`

  - `"efs-2026-10-01"`

  - `"google-managed-data-controls-2026-09-01"`

  - `"mcp-client-2026-11-21"`

  - `"platform-efs-attestation-2026-11-05"`

  - `"resumption-2026-10-08"`

  - `"thinking-display-titles-2026-12-01"`

  - `"user-profiles-billing-2026-10-01"`

#### Returns

- `BetaClaudeTagBundlePlugins object`

  The Plugins a Bundle holds, which load in the sessions that can use the Bundle.

  - `type: "bundle_plugins"`

  - `bundle_id: string`

    The Bundle's identifier. Starts with `capp_`.

  - `plugin_ids: array of string`

    The Plugins' identifiers, in the order the Bundle holds them. Each starts with `plugin_`, except that an entry added in claude.ai can have another form. Empty when it holds none.

#### Errors

Any method can also return the general [HTTP errors](https://platform.claude.com/docs/en/api/errors?sdk=http).

Each code below is the value of `error.details.error_code` in the response body.

- `api_key_scope_missing` (HTTP status 403)

  The API key lacks the scope the request needs: `read:claude_tag` for a read, `write:claude_tag` for a change.

- `claude_tag_writes_not_enabled` (HTTP status 403)

  Changes through the Claude Tag API are not enabled for the organization.

- `compliance_configuration_restricted` (HTTP status 403)

  The organization's compliance configuration does not let Claude Tag store anything new.

- `organization_level_scoped_api_key_required` (HTTP status 403)

  The credential is not a scoped API key that is bound at the organization level.

#### Example

```bash
curl https://api.anthropic.com/v1/organizations/claude_tag/bundles/$BUNDLE_ID/plugins \
    -H 'anthropic-version: 2026-10-21' \
    -H 'anthropic-beta: experimental-claude-tag-2026-10-21' \
    -H "Authorization: Bearer $ANTHROPIC_API_KEY"
```

##### Response (200)

```json
{
  "bundle_id": "capp_011CZkZjLP1cWxj5EtMmdgbq",
  "plugin_ids": [
    "plugin_01JyHfbRkZvD1gW7oTqXc3Ne"
  ],
  "type": "bundle_plugins"
}
```

### Update Bundle Plugins

**POST** `/v1/organizations/claude_tag/bundles/{bundle_id}/plugins`

Replace the Plugins a Bundle holds. `plugin_ids` replaces the whole list, null or an empty list clears it, and leaving it out changes nothing. Each Plugin the update adds must be available to the organization; one the Bundle already holds can always be kept. The later of two updates wins. Some Bundles are managed in claude.ai, and an update of one returns 400.

#### Path parameters

- `bundle_id: string`

  The Bundle's identifier, starting with `capp_`.

#### Headers

- `"anthropic-version": optional string`

  The version of the Claude API you want to use.

  Read more about versioning and our version history [here](https://platform.claude.com/docs/en/api/versioning?sdk=http).

- `"anthropic-beta": optional array of AnthropicBeta`

  This endpoint is in beta: requests must send `experimental-claude-tag-2026-10-21` in this header.

  - `string`

  - `"computer-use-2024-10-22"`

  - `"computer-use-2025-01-24"`

  - `"output-128k-2025-02-19"`

  - `"mcp-client-2025-04-04"`

  - `"mcp-client-2025-11-20"`

  - `"dev-full-thinking-2025-05-14"`

  - `"interleaved-thinking-2025-05-14"`

  - `"code-execution-2025-05-22"`

  - `"context-1m-2025-08-07"`

  - `"context-management-2025-06-27"`

  - `"model-context-window-exceeded-2025-08-26"`

  - `"fast-mode-2026-02-01"`

  - `"output-300k-2026-03-24"`

  - `"user-profiles-2026-03-24"`

  - `"user-profiles-2026-08-18"`

  - `"user-profiles-2026-09-04"`

  - `"advisor-tool-2026-03-01"`

  - `"managed-agents-2026-04-01"`

  - `"dreaming-2026-04-21"`

  - `"thinking-token-count-2026-05-13"`

  - `"server-side-fallback-2026-06-01"`

  - `"server-side-fallback-2026-07-01"`

  - `"fallback-credit-2026-06-01"`

  - `"fallback-credit-2026-07-01"`

  - `"agent-memory-2026-07-22"`

  - `"mid-conversation-tool-changes-2026-07-01"`

  - `"compact-2026-01-12"`

  - `"computer-use-2025-11-24"`

  - `"mcp-tunnels-2026-06-22"`

  - `"structured-outputs-2025-11-13"`

  - `"task-budgets-2026-03-13"`

  - `"thinking-display-updates-2026-08-18"`

  - `"mid-conversation-output-config-2026-07-01"`

  - `"thinking-binding-controls-2026-08-01"`

  - `"mid-conversation-system-clear-at-2026-08-21"`

  - `"compact-2026-09-04"`

  - `"inline-tools-2026-09-15"`

  - `"mcp-client-2026-09-15"`

  - `"ce-plugins-2026-09-01"`

  - `"spend-limit-reads-2026-09-26"`

  - `"telemetry-destinations-2026-08-11"`

  - `"webhooks-2026-10-07"`

  - `"admin-user-sign-out-2026-10-08"`

  - `"message-threads-2026-08-12"`

  - `"analytics-usage-cost-2026-08-24"`

  - `"experimental-claude-tag-2026-10-21"`

  - `"admin-ip-allowlist-2026-10-22"`

  - `"ce-claude-code-managed-settings-2026-10-06"`

  - `"ce-connectors-2026-09-16"`

  - `"ce-project-tags-2026-10-09"`

  - `"efs-2026-10-01"`

  - `"google-managed-data-controls-2026-09-01"`

  - `"mcp-client-2026-11-21"`

  - `"platform-efs-attestation-2026-11-05"`

  - `"resumption-2026-10-08"`

  - `"thinking-display-titles-2026-12-01"`

  - `"user-profiles-billing-2026-10-01"`

#### Body parameters

- `plugin_ids: optional array of string or null`

  The Plugins the Bundle is to hold, which replace the whole list. Each one the update adds is an identifier starting with `plugin_`, and entries the Bundle already holds can be sent back as they are. At most 200 distinct entries when the update adds one. Null or an empty list clears it.

#### Returns

- `BetaClaudeTagBundlePlugins object`

  The Plugins a Bundle holds, which load in the sessions that can use the Bundle.

  - `type: "bundle_plugins"`

  - `bundle_id: string`

    The Bundle's identifier. Starts with `capp_`.

  - `plugin_ids: array of string`

    The Plugins' identifiers, in the order the Bundle holds them. Each starts with `plugin_`, except that an entry added in claude.ai can have another form. Empty when it holds none.

#### Errors

Any method can also return the general [HTTP errors](https://platform.claude.com/docs/en/api/errors?sdk=http).

Each code below is the value of `error.details.error_code` in the response body.

- `bundle_attachment_not_supported` (HTTP status 400)

  The Bundle has an attachment this API does not support editing, so the Bundle can be changed only in claude.ai.

- `bundle_on_call` (HTTP status 400)

  This Bundle is managed in claude.ai and can't be changed through the API.

- `cmek_not_ruled_out` (HTTP status 400)

  The request is not supported for an organization that may use customer-managed encryption keys.

- `cmek_operation_unsupported` (HTTP status 400)

  The request is not supported for an organization that uses customer-managed encryption keys.

- `plugin_limit_exceeded` (HTTP status 400)

  The update adds an entry, and the list would hold more distinct entries than the limit.

- `plugin_not_available` (HTTP status 400)

  The update adds a Plugin that is not available to the organization.

- `api_key_scope_missing` (HTTP status 403)

  The API key lacks the scope the request needs: `read:claude_tag` for a read, `write:claude_tag` for a change.

- `claude_tag_writes_not_enabled` (HTTP status 403)

  Changes through the Claude Tag API are not enabled for the organization.

- `compliance_configuration_restricted` (HTTP status 403)

  The organization's compliance configuration does not let Claude Tag store anything new.

- `organization_level_scoped_api_key_required` (HTTP status 403)

  The credential is not a scoped API key that is bound at the organization level.

- `remote_sessions_not_enabled` (HTTP status 403)

  Remote sessions are not enabled for the organization.

- `slack_channel_set_up_settings_conflict` (HTTP status 409)

  The request set the channel up, and something else then changed the channel or removed it. Nothing of `settings` was stored.

#### Example

```bash
curl https://api.anthropic.com/v1/organizations/claude_tag/bundles/$BUNDLE_ID/plugins \
    -H 'Content-Type: application/json' \
    -H 'anthropic-version: 2026-10-21' \
    -H 'anthropic-beta: experimental-claude-tag-2026-10-21' \
    -H "Authorization: Bearer $ANTHROPIC_API_KEY" \
    -d '{
          "plugin_ids": [
            "plugin_01JyHfbRkZvD1gW7oTqXc3Ne"
          ]
        }'
```

##### Response (200)

```json
{
  "bundle_id": "capp_011CZkZjLP1cWxj5EtMmdgbq",
  "plugin_ids": [
    "plugin_01JyHfbRkZvD1gW7oTqXc3Ne"
  ],
  "type": "bundle_plugins"
}
```

## Beta › Organization › Claude Tag › Bundles › Repositories

### Get Bundle Repositories

**GET** `/v1/organizations/claude_tag/bundles/{bundle_id}/repositories`

Get the GitHub repositories a Bundle grants Claude write access or read-only access to, by their current names. Access to a personal account's repositories and access that Claude's GitHub App cannot use now are not returned.

#### Path parameters

- `bundle_id: string`

  The Bundle's identifier, starting with `capp_`.

#### Headers

- `"anthropic-version": optional string`

  The version of the Claude API you want to use.

  Read more about versioning and our version history [here](https://platform.claude.com/docs/en/api/versioning?sdk=http).

- `"anthropic-beta": optional array of AnthropicBeta`

  This endpoint is in beta: requests must send `experimental-claude-tag-2026-10-21` in this header.

  - `string`

  - `"computer-use-2024-10-22"`

  - `"computer-use-2025-01-24"`

  - `"output-128k-2025-02-19"`

  - `"mcp-client-2025-04-04"`

  - `"mcp-client-2025-11-20"`

  - `"dev-full-thinking-2025-05-14"`

  - `"interleaved-thinking-2025-05-14"`

  - `"code-execution-2025-05-22"`

  - `"context-1m-2025-08-07"`

  - `"context-management-2025-06-27"`

  - `"model-context-window-exceeded-2025-08-26"`

  - `"fast-mode-2026-02-01"`

  - `"output-300k-2026-03-24"`

  - `"user-profiles-2026-03-24"`

  - `"user-profiles-2026-08-18"`

  - `"user-profiles-2026-09-04"`

  - `"advisor-tool-2026-03-01"`

  - `"managed-agents-2026-04-01"`

  - `"dreaming-2026-04-21"`

  - `"thinking-token-count-2026-05-13"`

  - `"server-side-fallback-2026-06-01"`

  - `"server-side-fallback-2026-07-01"`

  - `"fallback-credit-2026-06-01"`

  - `"fallback-credit-2026-07-01"`

  - `"agent-memory-2026-07-22"`

  - `"mid-conversation-tool-changes-2026-07-01"`

  - `"compact-2026-01-12"`

  - `"computer-use-2025-11-24"`

  - `"mcp-tunnels-2026-06-22"`

  - `"structured-outputs-2025-11-13"`

  - `"task-budgets-2026-03-13"`

  - `"thinking-display-updates-2026-08-18"`

  - `"mid-conversation-output-config-2026-07-01"`

  - `"thinking-binding-controls-2026-08-01"`

  - `"mid-conversation-system-clear-at-2026-08-21"`

  - `"compact-2026-09-04"`

  - `"inline-tools-2026-09-15"`

  - `"mcp-client-2026-09-15"`

  - `"ce-plugins-2026-09-01"`

  - `"spend-limit-reads-2026-09-26"`

  - `"telemetry-destinations-2026-08-11"`

  - `"webhooks-2026-10-07"`

  - `"admin-user-sign-out-2026-10-08"`

  - `"message-threads-2026-08-12"`

  - `"analytics-usage-cost-2026-08-24"`

  - `"experimental-claude-tag-2026-10-21"`

  - `"admin-ip-allowlist-2026-10-22"`

  - `"ce-claude-code-managed-settings-2026-10-06"`

  - `"ce-connectors-2026-09-16"`

  - `"ce-project-tags-2026-10-09"`

  - `"efs-2026-10-01"`

  - `"google-managed-data-controls-2026-09-01"`

  - `"mcp-client-2026-11-21"`

  - `"platform-efs-attestation-2026-11-05"`

  - `"resumption-2026-10-08"`

  - `"thinking-display-titles-2026-12-01"`

  - `"user-profiles-billing-2026-10-01"`

#### Returns

- `BetaClaudeTagBundleRepositories object`

  The GitHub repositories a Bundle grants Claude write access or read-only access to.

  - `type: "bundle_repositories"`

  - `bundle_id: string`

    The Bundle's identifier, starting with `capp_`.

  - `read_only_repositories: array of string`

    The repositories with read-only access, spelled and sorted like `repositories`. A repository with write access is only in `repositories`.

  - `repositories: array of string`

    The repositories with write access. Entries of the form `owner/repo`, or `owner/*` for every repository Claude's GitHub App reaches in that GitHub organization, with `host/` in front on a GitHub Enterprise host. Each is spelled as GitHub spells it now, and the list is sorted by code point after lowercasing.

#### Errors

Any method can also return the general [HTTP errors](https://platform.claude.com/docs/en/api/errors?sdk=http).

Each code below is the value of `error.details.error_code` in the response body.

- `api_key_scope_missing` (HTTP status 403)

  The API key lacks the scope the request needs: `read:claude_tag` for a read, `write:claude_tag` for a change.

- `claude_tag_writes_not_enabled` (HTTP status 403)

  Changes through the Claude Tag API are not enabled for the organization.

- `compliance_configuration_restricted` (HTTP status 403)

  The organization's compliance configuration does not let Claude Tag store anything new.

- `organization_level_scoped_api_key_required` (HTTP status 403)

  The credential is not a scoped API key that is bound at the organization level.

#### Example

```bash
curl https://api.anthropic.com/v1/organizations/claude_tag/bundles/$BUNDLE_ID/repositories \
    -H 'anthropic-version: 2026-10-21' \
    -H 'anthropic-beta: experimental-claude-tag-2026-10-21' \
    -H "Authorization: Bearer $ANTHROPIC_API_KEY"
```

##### Response (200)

```json
{
  "bundle_id": "capp_011CZkZjLP1cWxj5EtMmdgbq",
  "read_only_repositories": [
    "acme/docs"
  ],
  "repositories": [
    "acme/api",
    "acme-labs/*"
  ],
  "type": "bundle_repositories"
}
```

### Update Bundle Repositories

**POST** `/v1/organizations/claude_tag/bundles/{bundle_id}/repositories`

Replace the GitHub repositories a Bundle grants Claude write access or read-only access to. A list left out is unchanged, and null or an empty list clears it. To move a repository from one list to the other, send both lists. An entry the list does not hold must be available to the organization. Access that a read does not return is left as it is, except that adding `owner/*` removes access to a repository that Claude's GitHub App no longer reaches in that GitHub organization. The later of two updates wins. Some Bundles are managed in claude.ai, and an update of one returns 400.

#### Path parameters

- `bundle_id: string`

  The Bundle's identifier, starting with `capp_`.

#### Headers

- `"anthropic-version": optional string`

  The version of the Claude API you want to use.

  Read more about versioning and our version history [here](https://platform.claude.com/docs/en/api/versioning?sdk=http).

- `"anthropic-beta": optional array of AnthropicBeta`

  This endpoint is in beta: requests must send `experimental-claude-tag-2026-10-21` in this header.

  - `string`

  - `"computer-use-2024-10-22"`

  - `"computer-use-2025-01-24"`

  - `"output-128k-2025-02-19"`

  - `"mcp-client-2025-04-04"`

  - `"mcp-client-2025-11-20"`

  - `"dev-full-thinking-2025-05-14"`

  - `"interleaved-thinking-2025-05-14"`

  - `"code-execution-2025-05-22"`

  - `"context-1m-2025-08-07"`

  - `"context-management-2025-06-27"`

  - `"model-context-window-exceeded-2025-08-26"`

  - `"fast-mode-2026-02-01"`

  - `"output-300k-2026-03-24"`

  - `"user-profiles-2026-03-24"`

  - `"user-profiles-2026-08-18"`

  - `"user-profiles-2026-09-04"`

  - `"advisor-tool-2026-03-01"`

  - `"managed-agents-2026-04-01"`

  - `"dreaming-2026-04-21"`

  - `"thinking-token-count-2026-05-13"`

  - `"server-side-fallback-2026-06-01"`

  - `"server-side-fallback-2026-07-01"`

  - `"fallback-credit-2026-06-01"`

  - `"fallback-credit-2026-07-01"`

  - `"agent-memory-2026-07-22"`

  - `"mid-conversation-tool-changes-2026-07-01"`

  - `"compact-2026-01-12"`

  - `"computer-use-2025-11-24"`

  - `"mcp-tunnels-2026-06-22"`

  - `"structured-outputs-2025-11-13"`

  - `"task-budgets-2026-03-13"`

  - `"thinking-display-updates-2026-08-18"`

  - `"mid-conversation-output-config-2026-07-01"`

  - `"thinking-binding-controls-2026-08-01"`

  - `"mid-conversation-system-clear-at-2026-08-21"`

  - `"compact-2026-09-04"`

  - `"inline-tools-2026-09-15"`

  - `"mcp-client-2026-09-15"`

  - `"ce-plugins-2026-09-01"`

  - `"spend-limit-reads-2026-09-26"`

  - `"telemetry-destinations-2026-08-11"`

  - `"webhooks-2026-10-07"`

  - `"admin-user-sign-out-2026-10-08"`

  - `"message-threads-2026-08-12"`

  - `"analytics-usage-cost-2026-08-24"`

  - `"experimental-claude-tag-2026-10-21"`

  - `"admin-ip-allowlist-2026-10-22"`

  - `"ce-claude-code-managed-settings-2026-10-06"`

  - `"ce-connectors-2026-09-16"`

  - `"ce-project-tags-2026-10-09"`

  - `"efs-2026-10-01"`

  - `"google-managed-data-controls-2026-09-01"`

  - `"mcp-client-2026-11-21"`

  - `"platform-efs-attestation-2026-11-05"`

  - `"resumption-2026-10-08"`

  - `"thinking-display-titles-2026-12-01"`

  - `"user-profiles-billing-2026-10-01"`

#### Body parameters

- `read_only_repositories: optional array of string or null`

  The whole list of repositories with read-only access. Each entry the update adds has the form `owner/repo`. Order and letter case are ignored. At most 1,000 distinct entries when the update adds one. Null or an empty list clears it.

- `repositories: optional array of string or null`

  The whole list, in the forms a read returns. Order and letter case are ignored. At most 1,000 distinct entries when the update adds one. Null or an empty list clears it.

#### Returns

- `BetaClaudeTagBundleRepositories object`

  The GitHub repositories a Bundle grants Claude write access or read-only access to.

  - `type: "bundle_repositories"`

  - `bundle_id: string`

    The Bundle's identifier, starting with `capp_`.

  - `read_only_repositories: array of string`

    The repositories with read-only access, spelled and sorted like `repositories`. A repository with write access is only in `repositories`.

  - `repositories: array of string`

    The repositories with write access. Entries of the form `owner/repo`, or `owner/*` for every repository Claude's GitHub App reaches in that GitHub organization, with `host/` in front on a GitHub Enterprise host. Each is spelled as GitHub spells it now, and the list is sorted by code point after lowercasing.

#### Errors

Any method can also return the general [HTTP errors](https://platform.claude.com/docs/en/api/errors?sdk=http).

Each code below is the value of `error.details.error_code` in the response body.

- `bundle_attachment_not_supported` (HTTP status 400)

  The Bundle has an attachment this API does not support editing, so the Bundle can be changed only in claude.ai.

- `bundle_on_call` (HTTP status 400)

  This Bundle is managed in claude.ai and can't be changed through the API.

- `cmek_not_ruled_out` (HTTP status 400)

  The request is not supported for an organization that may use customer-managed encryption keys.

- `cmek_operation_unsupported` (HTTP status 400)

  The request is not supported for an organization that uses customer-managed encryption keys.

- `repository_limit_exceeded` (HTTP status 400)

  The update adds an entry, and the request or the Bundle would hold more than the limit.

- `repository_not_available` (HTTP status 400)

  An added entry names nothing available to the organization.

- `repository_read_only` (HTTP status 400)

  An added entry of `repositories` would raise read-only access that the Bundle grants, and the request leaves `read_only_repositories` out.

- `repository_renamed` (HTTP status 400)

  An added entry is a former name of a repository that is available to the organization.

- `repository_writable` (HTTP status 400)

  An added entry of `read_only_repositories` names a repository that the Bundle grants write access to, and the request leaves `repositories` out.

- `api_key_scope_missing` (HTTP status 403)

  The API key lacks the scope the request needs: `read:claude_tag` for a read, `write:claude_tag` for a change.

- `claude_tag_writes_not_enabled` (HTTP status 403)

  Changes through the Claude Tag API are not enabled for the organization.

- `compliance_configuration_restricted` (HTTP status 403)

  The organization's compliance configuration does not let Claude Tag store anything new.

- `organization_level_scoped_api_key_required` (HTTP status 403)

  The credential is not a scoped API key that is bound at the organization level.

- `remote_sessions_not_enabled` (HTTP status 403)

  Remote sessions are not enabled for the organization.

- `slack_channel_set_up_settings_conflict` (HTTP status 409)

  The request set the channel up, and something else then changed the channel or removed it. Nothing of `settings` was stored.

#### Example

```bash
curl https://api.anthropic.com/v1/organizations/claude_tag/bundles/$BUNDLE_ID/repositories \
    -H 'Content-Type: application/json' \
    -H 'anthropic-version: 2026-10-21' \
    -H 'anthropic-beta: experimental-claude-tag-2026-10-21' \
    -H "Authorization: Bearer $ANTHROPIC_API_KEY" \
    -d '{
          "read_only_repositories": [
            "acme/docs"
          ],
          "repositories": [
            "acme/api",
            "acme-labs/*"
          ]
        }'
```

##### Response (200)

```json
{
  "bundle_id": "capp_011CZkZjLP1cWxj5EtMmdgbq",
  "read_only_repositories": [
    "acme/docs"
  ],
  "repositories": [
    "acme/api",
    "acme-labs/*"
  ],
  "type": "bundle_repositories"
}
```

## Beta › Organization › Claude Tag › Bundles › Credentials

### List Bundle Credentials

**GET** `/v1/organizations/claude_tag/bundles/{bundle_id}/credentials`

List the credentials a Bundle holds, newest first by `created_at`. No secret is returned.

#### Path parameters

- `bundle_id: string`

  The Bundle's identifier, starting with `capp_`.

#### Query parameters

- `limit: optional number`

  Number of items to return per page, between 1 and 100. Defaults to 20.

  format: int32, maximum: 100

- `page: optional string`

  Opaque cursor from a previous response's `next_page`.

#### Headers

- `"anthropic-version": optional string`

  The version of the Claude API you want to use.

  Read more about versioning and our version history [here](https://platform.claude.com/docs/en/api/versioning?sdk=http).

- `"anthropic-beta": optional array of AnthropicBeta`

  This endpoint is in beta: requests must send `experimental-claude-tag-2026-10-21` in this header.

  - `string`

  - `"computer-use-2024-10-22"`

  - `"computer-use-2025-01-24"`

  - `"output-128k-2025-02-19"`

  - `"mcp-client-2025-04-04"`

  - `"mcp-client-2025-11-20"`

  - `"dev-full-thinking-2025-05-14"`

  - `"interleaved-thinking-2025-05-14"`

  - `"code-execution-2025-05-22"`

  - `"context-1m-2025-08-07"`

  - `"context-management-2025-06-27"`

  - `"model-context-window-exceeded-2025-08-26"`

  - `"fast-mode-2026-02-01"`

  - `"output-300k-2026-03-24"`

  - `"user-profiles-2026-03-24"`

  - `"user-profiles-2026-08-18"`

  - `"user-profiles-2026-09-04"`

  - `"advisor-tool-2026-03-01"`

  - `"managed-agents-2026-04-01"`

  - `"dreaming-2026-04-21"`

  - `"thinking-token-count-2026-05-13"`

  - `"server-side-fallback-2026-06-01"`

  - `"server-side-fallback-2026-07-01"`

  - `"fallback-credit-2026-06-01"`

  - `"fallback-credit-2026-07-01"`

  - `"agent-memory-2026-07-22"`

  - `"mid-conversation-tool-changes-2026-07-01"`

  - `"compact-2026-01-12"`

  - `"computer-use-2025-11-24"`

  - `"mcp-tunnels-2026-06-22"`

  - `"structured-outputs-2025-11-13"`

  - `"task-budgets-2026-03-13"`

  - `"thinking-display-updates-2026-08-18"`

  - `"mid-conversation-output-config-2026-07-01"`

  - `"thinking-binding-controls-2026-08-01"`

  - `"mid-conversation-system-clear-at-2026-08-21"`

  - `"compact-2026-09-04"`

  - `"inline-tools-2026-09-15"`

  - `"mcp-client-2026-09-15"`

  - `"ce-plugins-2026-09-01"`

  - `"spend-limit-reads-2026-09-26"`

  - `"telemetry-destinations-2026-08-11"`

  - `"webhooks-2026-10-07"`

  - `"admin-user-sign-out-2026-10-08"`

  - `"message-threads-2026-08-12"`

  - `"analytics-usage-cost-2026-08-24"`

  - `"experimental-claude-tag-2026-10-21"`

  - `"admin-ip-allowlist-2026-10-22"`

  - `"ce-claude-code-managed-settings-2026-10-06"`

  - `"ce-connectors-2026-09-16"`

  - `"ce-project-tags-2026-10-09"`

  - `"efs-2026-10-01"`

  - `"google-managed-data-controls-2026-09-01"`

  - `"mcp-client-2026-11-21"`

  - `"platform-efs-attestation-2026-11-05"`

  - `"resumption-2026-10-08"`

  - `"thinking-display-titles-2026-12-01"`

  - `"user-profiles-billing-2026-10-01"`

#### Returns

- `data: array of BetaClaudeTagBundleCredential`

  Credentials on this page, newest first.

  - `type: "bundle_credential"`

  - `id: string`

    The credential's identifier. Starts with `apc_`.

  - `allowed_hosts: array of string`

    The hosts the credential is sent to. An entry is a hostname, or `*.` followed by a domain, which covers the hosts under that domain and not the domain itself. Never empty.

  - `auth: BetaClaudeTagBundleCredentialAuth`

    How the credential authenticates.

    - `BetaClaudeTagBundleCredentialBearerAuth object`

      The credential sends fixed headers.

      - `type: "bearer"`

      - `headers: array of BetaClaudeTagBundleCredentialHeader`

        The headers it sends. Their values are never returned.

        - `name: string`

          The header's name.

    - `BetaClaudeTagBundleCredentialBasicAuth object`

      The credential sends a username and password by HTTP Basic authentication. Neither is returned.

      - `type: "basic"`

    - `BetaClaudeTagBundleCredentialAnthropicOIDCAuth object`

      A credential of the type `anthropic_oidc`, which is managed in claude.ai.

      - `type: "anthropic_oidc"`

    - `BetaClaudeTagBundleCredentialAWSSigV4Auth object`

      A credential of the type `aws_sigv4`, which is managed in claude.ai.

      - `type: "aws_sigv4"`

    - `BetaClaudeTagBundleCredentialBodyParamAuth object`

      A credential of the type `body_param`, which is managed in claude.ai.

      - `type: "body_param"`

    - `BetaClaudeTagBundleCredentialGCPServiceAccountKeyAuth object`

      An access token that Claude Tag gets with a Google Cloud service-account key.

      - `type: "gcp_service_account_key"`

      - `scope: string`

        The scope of its access tokens.

      - `subject: string or null`

        The email address of the Google Workspace user it acts as. Null when it acts as the service account.

    - `BetaClaudeTagBundleCredentialMCPOAuthAuth object`

      A credential of the type `mcp_oauth`, which is managed in claude.ai.

      - `type: "mcp_oauth"`

    - `BetaClaudeTagBundleCredentialOAuth2AuthorizationCodeAuth object`

      A credential of the type `oauth2_authorization_code`, which is managed in claude.ai.

      - `type: "oauth2_authorization_code"`

    - `BetaClaudeTagBundleCredentialOAuth2ClientCredentialsAuth object`

      A credential of the type `oauth2_client_credentials`, which is managed in claude.ai.

      - `type: "oauth2_client_credentials"`

    - `BetaClaudeTagBundleCredentialOAuth2JWTBearerAuth object`

      An access token that Claude Tag gets with a signed JWT (RFC 7523).

      - `type: "oauth2_jwt_bearer"`

      - `audience: string`

        The JWT's `aud` claim.

      - `issuer: string`

        The JWT's `iss` claim.

      - `jwt_lifetime_seconds: number`

        How many seconds each JWT is valid.

        format: int32

      - `scope: string or null`

        The JWT's `scope` claim. Null when it has none.

      - `subject: string or null`

        The JWT's `sub` claim. Null when it has none.

      - `token_endpoint: string`

        The URL that exchanges the JWT for an access token.

    - `BetaClaudeTagBundleCredentialGCPIAPAuth object`

      A credential of the type `gcp_iap`, which is managed in claude.ai.

      - `type: "gcp_iap"`

  - `bundle_id: string`

    The Bundle's identifier. Starts with `capp_`.

  - `created_at: string`

    Time the credential was created.

    format: date-time

  - `display_name: string`

    The credential's name. Always set.

  - `last_used_at: string or null`

    Time the credential was last sent. Null when it never was. It can trail the last use.

    format: date-time

  - `path_prefixes: array of string or null`

    The starts of the paths the credential is sent to. Empty when every path is allowed. Null when `read_only` is true.

  - `read_only: boolean`

    True when this API cannot update or delete the credential. A person changes it in claude.ai.

  - `updated_at: string`

    Time of the last change to the credential.

    format: date-time

- `next_page: string or null`

  Cursor for the next page. Null on the last page.

#### Errors

Any method can also return the general [HTTP errors](https://platform.claude.com/docs/en/api/errors?sdk=http).

Each code below is the value of `error.details.error_code` in the response body.

- `api_key_scope_missing` (HTTP status 403)

  The API key lacks the scope the request needs: `read:claude_tag` for a read, `write:claude_tag` for a change.

- `claude_tag_writes_not_enabled` (HTTP status 403)

  Changes through the Claude Tag API are not enabled for the organization.

- `compliance_configuration_restricted` (HTTP status 403)

  The organization's compliance configuration does not let Claude Tag store anything new.

- `organization_level_scoped_api_key_required` (HTTP status 403)

  The credential is not a scoped API key that is bound at the organization level.

#### Example

```bash
curl https://api.anthropic.com/v1/organizations/claude_tag/bundles/$BUNDLE_ID/credentials \
    -H 'anthropic-version: 2026-10-21' \
    -H 'anthropic-beta: experimental-claude-tag-2026-10-21' \
    -H "Authorization: Bearer $ANTHROPIC_API_KEY"
```

##### Response (200)

```json
{
  "data": [
    {
      "id": "apc_01SvpyRQK3nN6eH9uhRA7n1q",
      "allowed_hosts": [
        "api.example.com"
      ],
      "auth": {
        "headers": [
          {
            "name": "Authorization"
          }
        ],
        "type": "bearer"
      },
      "bundle_id": "capp_011CZkZjLP1cWxj5EtMmdgbq",
      "created_at": "2026-12-09T18:00:00Z",
      "display_name": "Internal billing API",
      "last_used_at": null,
      "path_prefixes": [
        "/api/v1/"
      ],
      "read_only": false,
      "type": "bundle_credential",
      "updated_at": "2026-12-09T18:00:00Z"
    }
  ],
  "next_page": "next_page"
}
```

### Create Bundle Credential

**POST** `/v1/organizations/claude_tag/bundles/{bundle_id}/credentials`

Add a credential to a Bundle. Sessions that use the Bundle can then reach the credential's hosts and paths with any HTTP method. Claude Tag adds the credential to those requests. In an Anthropic-hosted environment, this does not apply to Claude's fetch tool or to API requests and Git operations on GitHub. The secret is not tried against the service, and no response returns it. The request can be sent again after a timeout or a 5xx: it returns 409 if the credential was stored.

#### Path parameters

- `bundle_id: string`

  The Bundle's identifier, starting with `capp_`.

#### Headers

- `"anthropic-version": optional string`

  The version of the Claude API you want to use.

  Read more about versioning and our version history [here](https://platform.claude.com/docs/en/api/versioning?sdk=http).

- `"anthropic-beta": optional array of AnthropicBeta`

  This endpoint is in beta: requests must send `experimental-claude-tag-2026-10-21` in this header.

  - `string`

  - `"computer-use-2024-10-22"`

  - `"computer-use-2025-01-24"`

  - `"output-128k-2025-02-19"`

  - `"mcp-client-2025-04-04"`

  - `"mcp-client-2025-11-20"`

  - `"dev-full-thinking-2025-05-14"`

  - `"interleaved-thinking-2025-05-14"`

  - `"code-execution-2025-05-22"`

  - `"context-1m-2025-08-07"`

  - `"context-management-2025-06-27"`

  - `"model-context-window-exceeded-2025-08-26"`

  - `"fast-mode-2026-02-01"`

  - `"output-300k-2026-03-24"`

  - `"user-profiles-2026-03-24"`

  - `"user-profiles-2026-08-18"`

  - `"user-profiles-2026-09-04"`

  - `"advisor-tool-2026-03-01"`

  - `"managed-agents-2026-04-01"`

  - `"dreaming-2026-04-21"`

  - `"thinking-token-count-2026-05-13"`

  - `"server-side-fallback-2026-06-01"`

  - `"server-side-fallback-2026-07-01"`

  - `"fallback-credit-2026-06-01"`

  - `"fallback-credit-2026-07-01"`

  - `"agent-memory-2026-07-22"`

  - `"mid-conversation-tool-changes-2026-07-01"`

  - `"compact-2026-01-12"`

  - `"computer-use-2025-11-24"`

  - `"mcp-tunnels-2026-06-22"`

  - `"structured-outputs-2025-11-13"`

  - `"task-budgets-2026-03-13"`

  - `"thinking-display-updates-2026-08-18"`

  - `"mid-conversation-output-config-2026-07-01"`

  - `"thinking-binding-controls-2026-08-01"`

  - `"mid-conversation-system-clear-at-2026-08-21"`

  - `"compact-2026-09-04"`

  - `"inline-tools-2026-09-15"`

  - `"mcp-client-2026-09-15"`

  - `"ce-plugins-2026-09-01"`

  - `"spend-limit-reads-2026-09-26"`

  - `"telemetry-destinations-2026-08-11"`

  - `"webhooks-2026-10-07"`

  - `"admin-user-sign-out-2026-10-08"`

  - `"message-threads-2026-08-12"`

  - `"analytics-usage-cost-2026-08-24"`

  - `"experimental-claude-tag-2026-10-21"`

  - `"admin-ip-allowlist-2026-10-22"`

  - `"ce-claude-code-managed-settings-2026-10-06"`

  - `"ce-connectors-2026-09-16"`

  - `"ce-project-tags-2026-10-09"`

  - `"efs-2026-10-01"`

  - `"google-managed-data-controls-2026-09-01"`

  - `"mcp-client-2026-11-21"`

  - `"platform-efs-attestation-2026-11-05"`

  - `"resumption-2026-10-08"`

  - `"thinking-display-titles-2026-12-01"`

  - `"user-profiles-billing-2026-10-01"`

#### Body parameters

- `allowed_hosts: array of string`

  The hosts to send the credential to. 1 to 100 entries. An entry is a hostname, or `*.` followed by a domain.

- `auth: BetaClaudeTagBundleCredentialAuthParam`

  How the credential authenticates.

  - `BetaClaudeTagBundleCredentialBearerAuthParam object`

    Send fixed headers. Each replaces a header of the same name that the session sent.

    - `type: "bearer"`

    - `headers: array of BetaClaudeTagBundleCredentialHeaderParam`

      The headers to send, 1 to 16.

      - `name: string`

        An HTTP header name, up to 128 bytes.

      - `value: string`

        The header's whole value, with any scheme, as in `Bearer sk_...`. Up to 8,192 bytes. Never returned.

  - `BetaClaudeTagBundleCredentialBasicAuthParam object`

    Send a username and password by HTTP Basic authentication.

    - `type: "basic"`

    - `password: string`

      The password, up to 8,192 bytes. It can be empty. Never returned.

    - `username: string`

      The username, 1 to 512 bytes. Never returned.

  - `BetaClaudeTagBundleCredentialGCPServiceAccountKeyAuthParam object`

    Send an access token that Claude Tag gets with a Google Cloud service-account key.

    - `type: "gcp_service_account_key"`

    - `key: string`

      The JSON key file of a Google Cloud service account. Never returned.

    - `scope: string`

      One or more OAuth scopes, separated by spaces.

    - `subject: optional string or null`

      The email address of the Google Workspace user to act as. Null acts as the service account.

  - `BetaClaudeTagBundleCredentialOAuth2JWTBearerAuthParam object`

    Send an access token that Claude Tag gets with a signed JWT (RFC 7523).

    - `type: "oauth2_jwt_bearer"`

    - `audience: string`

      The JWT's `aud` claim.

    - `issuer: string`

      The JWT's `iss` claim.

    - `private_key: string`

      An unencrypted RSA private key in PEM format. Never returned.

    - `token_endpoint: string`

      The HTTPS URL that exchanges the JWT for an access token.

    - `jwt_lifetime_seconds: optional number or null`

      How many seconds each JWT is valid, 1 to 3,600. Defaults to 300.

      format: int32

    - `scope: optional string or null`

      The JWT's `scope` claim. Null sends none.

    - `subject: optional string or null`

      The JWT's `sub` claim. Null sends none.

- `display_name: string`

  A single-line name, up to 255 characters.

- `path_prefixes: optional array of string or null`

  The starts of the paths to send the credential to. Up to 8 entries of up to 128 bytes, each starting with `/`. Null or an empty list allows every path.

#### Returns

- `BetaClaudeTagBundleCredential object`

  A secret a Bundle holds for an outside service. Claude Tag adds it to the requests that a session sends to that service, and does not give it to the session.

  - `type: "bundle_credential"`

  - `id: string`

    The credential's identifier. Starts with `apc_`.

  - `allowed_hosts: array of string`

    The hosts the credential is sent to. An entry is a hostname, or `*.` followed by a domain, which covers the hosts under that domain and not the domain itself. Never empty.

  - `auth: BetaClaudeTagBundleCredentialAuth`

    How the credential authenticates.

    - `BetaClaudeTagBundleCredentialBearerAuth object`

      The credential sends fixed headers.

      - `type: "bearer"`

      - `headers: array of BetaClaudeTagBundleCredentialHeader`

        The headers it sends. Their values are never returned.

        - `name: string`

          The header's name.

    - `BetaClaudeTagBundleCredentialBasicAuth object`

      The credential sends a username and password by HTTP Basic authentication. Neither is returned.

      - `type: "basic"`

    - `BetaClaudeTagBundleCredentialAnthropicOIDCAuth object`

      A credential of the type `anthropic_oidc`, which is managed in claude.ai.

      - `type: "anthropic_oidc"`

    - `BetaClaudeTagBundleCredentialAWSSigV4Auth object`

      A credential of the type `aws_sigv4`, which is managed in claude.ai.

      - `type: "aws_sigv4"`

    - `BetaClaudeTagBundleCredentialBodyParamAuth object`

      A credential of the type `body_param`, which is managed in claude.ai.

      - `type: "body_param"`

    - `BetaClaudeTagBundleCredentialGCPServiceAccountKeyAuth object`

      An access token that Claude Tag gets with a Google Cloud service-account key.

      - `type: "gcp_service_account_key"`

      - `scope: string`

        The scope of its access tokens.

      - `subject: string or null`

        The email address of the Google Workspace user it acts as. Null when it acts as the service account.

    - `BetaClaudeTagBundleCredentialMCPOAuthAuth object`

      A credential of the type `mcp_oauth`, which is managed in claude.ai.

      - `type: "mcp_oauth"`

    - `BetaClaudeTagBundleCredentialOAuth2AuthorizationCodeAuth object`

      A credential of the type `oauth2_authorization_code`, which is managed in claude.ai.

      - `type: "oauth2_authorization_code"`

    - `BetaClaudeTagBundleCredentialOAuth2ClientCredentialsAuth object`

      A credential of the type `oauth2_client_credentials`, which is managed in claude.ai.

      - `type: "oauth2_client_credentials"`

    - `BetaClaudeTagBundleCredentialOAuth2JWTBearerAuth object`

      An access token that Claude Tag gets with a signed JWT (RFC 7523).

      - `type: "oauth2_jwt_bearer"`

      - `audience: string`

        The JWT's `aud` claim.

      - `issuer: string`

        The JWT's `iss` claim.

      - `jwt_lifetime_seconds: number`

        How many seconds each JWT is valid.

        format: int32

      - `scope: string or null`

        The JWT's `scope` claim. Null when it has none.

      - `subject: string or null`

        The JWT's `sub` claim. Null when it has none.

      - `token_endpoint: string`

        The URL that exchanges the JWT for an access token.

    - `BetaClaudeTagBundleCredentialGCPIAPAuth object`

      A credential of the type `gcp_iap`, which is managed in claude.ai.

      - `type: "gcp_iap"`

  - `bundle_id: string`

    The Bundle's identifier. Starts with `capp_`.

  - `created_at: string`

    Time the credential was created.

    format: date-time

  - `display_name: string`

    The credential's name. Always set.

  - `last_used_at: string or null`

    Time the credential was last sent. Null when it never was. It can trail the last use.

    format: date-time

  - `path_prefixes: array of string or null`

    The starts of the paths the credential is sent to. Empty when every path is allowed. Null when `read_only` is true.

  - `read_only: boolean`

    True when this API cannot update or delete the credential. A person changes it in claude.ai.

  - `updated_at: string`

    Time of the last change to the credential.

    format: date-time

#### Errors

Any method can also return the general [HTTP errors](https://platform.claude.com/docs/en/api/errors?sdk=http).

Each code below is the value of `error.details.error_code` in the response body.

- `bundle_attachment_not_supported` (HTTP status 400)

  The Bundle has an attachment this API does not support editing, so the Bundle can be changed only in claude.ai.

- `bundle_on_call` (HTTP status 400)

  This Bundle is managed in claude.ai and can't be changed through the API.

- `cmek_not_ruled_out` (HTTP status 400)

  The request is not supported for an organization that may use customer-managed encryption keys.

- `cmek_operation_unsupported` (HTTP status 400)

  The request is not supported for an organization that uses customer-managed encryption keys.

- `credential_auth_required` (HTTP status 400)

  The update lets the credential match a request that it did not match before, or changes a setting in `auth`, and leaves the secret out.

- `credential_host_not_allowed` (HTTP status 400)

  The request includes a host that no credential may reach.

- `credential_host_restricted` (HTTP status 400)

  The organization has a network rule that blocks requests to a host in the request or requires approval for them.

- `credential_limit_exceeded` (HTTP status 400)

  The Bundle holds as many credentials as it can. Only a create returns this.

- `api_key_scope_missing` (HTTP status 403)

  The API key lacks the scope the request needs: `read:claude_tag` for a read, `write:claude_tag` for a change.

- `claude_tag_writes_not_enabled` (HTTP status 403)

  Changes through the Claude Tag API are not enabled for the organization.

- `compliance_configuration_restricted` (HTTP status 403)

  The organization's compliance configuration does not let Claude Tag store anything new.

- `organization_level_scoped_api_key_required` (HTTP status 403)

  The credential is not a scoped API key that is bound at the organization level.

- `remote_sessions_not_enabled` (HTTP status 403)

  Remote sessions are not enabled for the organization.

- `credential_already_exists` (HTTP status 409)

  Another credential of the Bundle has the same `allowed_hosts` and `path_prefixes`.

- `credential_host_in_use` (HTTP status 409)

  `allowed_hosts` covers a host that a read-only credential of the Bundle also covers.

#### Example

```bash
curl https://api.anthropic.com/v1/organizations/claude_tag/bundles/$BUNDLE_ID/credentials \
    -H 'Content-Type: application/json' \
    -H 'anthropic-version: 2026-10-21' \
    -H 'anthropic-beta: experimental-claude-tag-2026-10-21' \
    -H "Authorization: Bearer $ANTHROPIC_API_KEY" \
    -d '{
          "allowed_hosts": [
            "api.example.com"
          ],
          "auth": {
            "headers": [
              {
                "name": "Authorization",
                "value": "Bearer YOUR_TOKEN"
              }
            ],
            "type": "bearer"
          },
          "display_name": "Internal billing API"
        }'
```

##### Response (200)

```json
{
  "id": "apc_01SvpyRQK3nN6eH9uhRA7n1q",
  "allowed_hosts": [
    "api.example.com"
  ],
  "auth": {
    "headers": [
      {
        "name": "Authorization"
      }
    ],
    "type": "bearer"
  },
  "bundle_id": "capp_011CZkZjLP1cWxj5EtMmdgbq",
  "created_at": "2026-12-09T18:00:00Z",
  "display_name": "Internal billing API",
  "last_used_at": null,
  "path_prefixes": [
    "/api/v1/"
  ],
  "read_only": false,
  "type": "bundle_credential",
  "updated_at": "2026-12-09T18:00:00Z"
}
```

### Get Bundle Credential

**GET** `/v1/organizations/claude_tag/bundles/{bundle_id}/credentials/{credential_id}`

Get one credential of a Bundle. No secret is returned.

#### Path parameters

- `bundle_id: string`

  The Bundle's identifier, starting with `capp_`.

- `credential_id: string`

  The credential's identifier, starting with `apc_`.

#### Headers

- `"anthropic-version": optional string`

  The version of the Claude API you want to use.

  Read more about versioning and our version history [here](https://platform.claude.com/docs/en/api/versioning?sdk=http).

- `"anthropic-beta": optional array of AnthropicBeta`

  This endpoint is in beta: requests must send `experimental-claude-tag-2026-10-21` in this header.

  - `string`

  - `"computer-use-2024-10-22"`

  - `"computer-use-2025-01-24"`

  - `"output-128k-2025-02-19"`

  - `"mcp-client-2025-04-04"`

  - `"mcp-client-2025-11-20"`

  - `"dev-full-thinking-2025-05-14"`

  - `"interleaved-thinking-2025-05-14"`

  - `"code-execution-2025-05-22"`

  - `"context-1m-2025-08-07"`

  - `"context-management-2025-06-27"`

  - `"model-context-window-exceeded-2025-08-26"`

  - `"fast-mode-2026-02-01"`

  - `"output-300k-2026-03-24"`

  - `"user-profiles-2026-03-24"`

  - `"user-profiles-2026-08-18"`

  - `"user-profiles-2026-09-04"`

  - `"advisor-tool-2026-03-01"`

  - `"managed-agents-2026-04-01"`

  - `"dreaming-2026-04-21"`

  - `"thinking-token-count-2026-05-13"`

  - `"server-side-fallback-2026-06-01"`

  - `"server-side-fallback-2026-07-01"`

  - `"fallback-credit-2026-06-01"`

  - `"fallback-credit-2026-07-01"`

  - `"agent-memory-2026-07-22"`

  - `"mid-conversation-tool-changes-2026-07-01"`

  - `"compact-2026-01-12"`

  - `"computer-use-2025-11-24"`

  - `"mcp-tunnels-2026-06-22"`

  - `"structured-outputs-2025-11-13"`

  - `"task-budgets-2026-03-13"`

  - `"thinking-display-updates-2026-08-18"`

  - `"mid-conversation-output-config-2026-07-01"`

  - `"thinking-binding-controls-2026-08-01"`

  - `"mid-conversation-system-clear-at-2026-08-21"`

  - `"compact-2026-09-04"`

  - `"inline-tools-2026-09-15"`

  - `"mcp-client-2026-09-15"`

  - `"ce-plugins-2026-09-01"`

  - `"spend-limit-reads-2026-09-26"`

  - `"telemetry-destinations-2026-08-11"`

  - `"webhooks-2026-10-07"`

  - `"admin-user-sign-out-2026-10-08"`

  - `"message-threads-2026-08-12"`

  - `"analytics-usage-cost-2026-08-24"`

  - `"experimental-claude-tag-2026-10-21"`

  - `"admin-ip-allowlist-2026-10-22"`

  - `"ce-claude-code-managed-settings-2026-10-06"`

  - `"ce-connectors-2026-09-16"`

  - `"ce-project-tags-2026-10-09"`

  - `"efs-2026-10-01"`

  - `"google-managed-data-controls-2026-09-01"`

  - `"mcp-client-2026-11-21"`

  - `"platform-efs-attestation-2026-11-05"`

  - `"resumption-2026-10-08"`

  - `"thinking-display-titles-2026-12-01"`

  - `"user-profiles-billing-2026-10-01"`

#### Returns

- `BetaClaudeTagBundleCredential object`

  A secret a Bundle holds for an outside service. Claude Tag adds it to the requests that a session sends to that service, and does not give it to the session.

  - `type: "bundle_credential"`

  - `id: string`

    The credential's identifier. Starts with `apc_`.

  - `allowed_hosts: array of string`

    The hosts the credential is sent to. An entry is a hostname, or `*.` followed by a domain, which covers the hosts under that domain and not the domain itself. Never empty.

  - `auth: BetaClaudeTagBundleCredentialAuth`

    How the credential authenticates.

    - `BetaClaudeTagBundleCredentialBearerAuth object`

      The credential sends fixed headers.

      - `type: "bearer"`

      - `headers: array of BetaClaudeTagBundleCredentialHeader`

        The headers it sends. Their values are never returned.

        - `name: string`

          The header's name.

    - `BetaClaudeTagBundleCredentialBasicAuth object`

      The credential sends a username and password by HTTP Basic authentication. Neither is returned.

      - `type: "basic"`

    - `BetaClaudeTagBundleCredentialAnthropicOIDCAuth object`

      A credential of the type `anthropic_oidc`, which is managed in claude.ai.

      - `type: "anthropic_oidc"`

    - `BetaClaudeTagBundleCredentialAWSSigV4Auth object`

      A credential of the type `aws_sigv4`, which is managed in claude.ai.

      - `type: "aws_sigv4"`

    - `BetaClaudeTagBundleCredentialBodyParamAuth object`

      A credential of the type `body_param`, which is managed in claude.ai.

      - `type: "body_param"`

    - `BetaClaudeTagBundleCredentialGCPServiceAccountKeyAuth object`

      An access token that Claude Tag gets with a Google Cloud service-account key.

      - `type: "gcp_service_account_key"`

      - `scope: string`

        The scope of its access tokens.

      - `subject: string or null`

        The email address of the Google Workspace user it acts as. Null when it acts as the service account.

    - `BetaClaudeTagBundleCredentialMCPOAuthAuth object`

      A credential of the type `mcp_oauth`, which is managed in claude.ai.

      - `type: "mcp_oauth"`

    - `BetaClaudeTagBundleCredentialOAuth2AuthorizationCodeAuth object`

      A credential of the type `oauth2_authorization_code`, which is managed in claude.ai.

      - `type: "oauth2_authorization_code"`

    - `BetaClaudeTagBundleCredentialOAuth2ClientCredentialsAuth object`

      A credential of the type `oauth2_client_credentials`, which is managed in claude.ai.

      - `type: "oauth2_client_credentials"`

    - `BetaClaudeTagBundleCredentialOAuth2JWTBearerAuth object`

      An access token that Claude Tag gets with a signed JWT (RFC 7523).

      - `type: "oauth2_jwt_bearer"`

      - `audience: string`

        The JWT's `aud` claim.

      - `issuer: string`

        The JWT's `iss` claim.

      - `jwt_lifetime_seconds: number`

        How many seconds each JWT is valid.

        format: int32

      - `scope: string or null`

        The JWT's `scope` claim. Null when it has none.

      - `subject: string or null`

        The JWT's `sub` claim. Null when it has none.

      - `token_endpoint: string`

        The URL that exchanges the JWT for an access token.

    - `BetaClaudeTagBundleCredentialGCPIAPAuth object`

      A credential of the type `gcp_iap`, which is managed in claude.ai.

      - `type: "gcp_iap"`

  - `bundle_id: string`

    The Bundle's identifier. Starts with `capp_`.

  - `created_at: string`

    Time the credential was created.

    format: date-time

  - `display_name: string`

    The credential's name. Always set.

  - `last_used_at: string or null`

    Time the credential was last sent. Null when it never was. It can trail the last use.

    format: date-time

  - `path_prefixes: array of string or null`

    The starts of the paths the credential is sent to. Empty when every path is allowed. Null when `read_only` is true.

  - `read_only: boolean`

    True when this API cannot update or delete the credential. A person changes it in claude.ai.

  - `updated_at: string`

    Time of the last change to the credential.

    format: date-time

#### Errors

Any method can also return the general [HTTP errors](https://platform.claude.com/docs/en/api/errors?sdk=http).

Each code below is the value of `error.details.error_code` in the response body.

- `api_key_scope_missing` (HTTP status 403)

  The API key lacks the scope the request needs: `read:claude_tag` for a read, `write:claude_tag` for a change.

- `claude_tag_writes_not_enabled` (HTTP status 403)

  Changes through the Claude Tag API are not enabled for the organization.

- `compliance_configuration_restricted` (HTTP status 403)

  The organization's compliance configuration does not let Claude Tag store anything new.

- `organization_level_scoped_api_key_required` (HTTP status 403)

  The credential is not a scoped API key that is bound at the organization level.

#### Example

```bash
curl https://api.anthropic.com/v1/organizations/claude_tag/bundles/$BUNDLE_ID/credentials/$CREDENTIAL_ID \
    -H 'anthropic-version: 2026-10-21' \
    -H 'anthropic-beta: experimental-claude-tag-2026-10-21' \
    -H "Authorization: Bearer $ANTHROPIC_API_KEY"
```

##### Response (200)

```json
{
  "id": "apc_01SvpyRQK3nN6eH9uhRA7n1q",
  "allowed_hosts": [
    "api.example.com"
  ],
  "auth": {
    "headers": [
      {
        "name": "Authorization"
      }
    ],
    "type": "bearer"
  },
  "bundle_id": "capp_011CZkZjLP1cWxj5EtMmdgbq",
  "created_at": "2026-12-09T18:00:00Z",
  "display_name": "Internal billing API",
  "last_used_at": null,
  "path_prefixes": [
    "/api/v1/"
  ],
  "read_only": false,
  "type": "bundle_credential",
  "updated_at": "2026-12-09T18:00:00Z"
}
```

### Update Bundle Credential

**POST** `/v1/organizations/claude_tag/bundles/{bundle_id}/credentials/{credential_id}`

Change a credential of a Bundle. It keeps its identifier. If any field is refused, no field is stored. A field left out is unchanged. You must include the secret if the update lets the credential match requests that it did not match before or changes a setting in `auth`. A credential whose `read_only` is true is changed in claude.ai.

#### Path parameters

- `bundle_id: string`

  The Bundle's identifier, starting with `capp_`.

- `credential_id: string`

  The credential's identifier, starting with `apc_`.

#### Headers

- `"anthropic-version": optional string`

  The version of the Claude API you want to use.

  Read more about versioning and our version history [here](https://platform.claude.com/docs/en/api/versioning?sdk=http).

- `"anthropic-beta": optional array of AnthropicBeta`

  This endpoint is in beta: requests must send `experimental-claude-tag-2026-10-21` in this header.

  - `string`

  - `"computer-use-2024-10-22"`

  - `"computer-use-2025-01-24"`

  - `"output-128k-2025-02-19"`

  - `"mcp-client-2025-04-04"`

  - `"mcp-client-2025-11-20"`

  - `"dev-full-thinking-2025-05-14"`

  - `"interleaved-thinking-2025-05-14"`

  - `"code-execution-2025-05-22"`

  - `"context-1m-2025-08-07"`

  - `"context-management-2025-06-27"`

  - `"model-context-window-exceeded-2025-08-26"`

  - `"fast-mode-2026-02-01"`

  - `"output-300k-2026-03-24"`

  - `"user-profiles-2026-03-24"`

  - `"user-profiles-2026-08-18"`

  - `"user-profiles-2026-09-04"`

  - `"advisor-tool-2026-03-01"`

  - `"managed-agents-2026-04-01"`

  - `"dreaming-2026-04-21"`

  - `"thinking-token-count-2026-05-13"`

  - `"server-side-fallback-2026-06-01"`

  - `"server-side-fallback-2026-07-01"`

  - `"fallback-credit-2026-06-01"`

  - `"fallback-credit-2026-07-01"`

  - `"agent-memory-2026-07-22"`

  - `"mid-conversation-tool-changes-2026-07-01"`

  - `"compact-2026-01-12"`

  - `"computer-use-2025-11-24"`

  - `"mcp-tunnels-2026-06-22"`

  - `"structured-outputs-2025-11-13"`

  - `"task-budgets-2026-03-13"`

  - `"thinking-display-updates-2026-08-18"`

  - `"mid-conversation-output-config-2026-07-01"`

  - `"thinking-binding-controls-2026-08-01"`

  - `"mid-conversation-system-clear-at-2026-08-21"`

  - `"compact-2026-09-04"`

  - `"inline-tools-2026-09-15"`

  - `"mcp-client-2026-09-15"`

  - `"ce-plugins-2026-09-01"`

  - `"spend-limit-reads-2026-09-26"`

  - `"telemetry-destinations-2026-08-11"`

  - `"webhooks-2026-10-07"`

  - `"admin-user-sign-out-2026-10-08"`

  - `"message-threads-2026-08-12"`

  - `"analytics-usage-cost-2026-08-24"`

  - `"experimental-claude-tag-2026-10-21"`

  - `"admin-ip-allowlist-2026-10-22"`

  - `"ce-claude-code-managed-settings-2026-10-06"`

  - `"ce-connectors-2026-09-16"`

  - `"ce-project-tags-2026-10-09"`

  - `"efs-2026-10-01"`

  - `"google-managed-data-controls-2026-09-01"`

  - `"mcp-client-2026-11-21"`

  - `"platform-efs-attestation-2026-11-05"`

  - `"resumption-2026-10-08"`

  - `"thinking-display-titles-2026-12-01"`

  - `"user-profiles-billing-2026-10-01"`

#### Body parameters

- `allowed_hosts: optional array of string`

  The hosts to send the credential to, as the whole list. 1 to 100 entries. An entry is a hostname, or `*.` followed by a domain.

- `auth: optional BetaClaudeTagBundleCredentialAuthUpdate`

  How the credential authenticates. Its `type` must match the credential's. For `bearer` and `basic`, it replaces the whole object. For `gcp_service_account_key` and `oauth2_jwt_bearer`, a field left out is unchanged.

  - `BetaClaudeTagBundleCredentialBearerAuthParam object`

    Send fixed headers. Each replaces a header of the same name that the session sent.

    - `type: "bearer"`

    - `headers: array of BetaClaudeTagBundleCredentialHeaderParam`

      The headers to send, 1 to 16.

      - `name: string`

        An HTTP header name, up to 128 bytes.

      - `value: string`

        The header's whole value, with any scheme, as in `Bearer sk_...`. Up to 8,192 bytes. Never returned.

  - `BetaClaudeTagBundleCredentialBasicAuthParam object`

    Send a username and password by HTTP Basic authentication.

    - `type: "basic"`

    - `password: string`

      The password, up to 8,192 bytes. It can be empty. Never returned.

    - `username: string`

      The username, 1 to 512 bytes. Never returned.

  - `BetaClaudeTagBundleCredentialGCPServiceAccountKeyAuthUpdate object`

    Send an access token that Claude Tag gets with a Google Cloud service-account key. A field left out is unchanged.

    - `type: "gcp_service_account_key"`

    - `key: optional string`

      The JSON key file of a Google Cloud service account. Required when the update changes another field of `auth` or lets the credential match requests that it did not match before. Never returned.

    - `scope: optional string`

      One or more OAuth scopes, separated by spaces.

    - `subject: optional string or null`

      The email address of the Google Workspace user to act as. Null acts as the service account.

  - `BetaClaudeTagBundleCredentialOAuth2JWTBearerAuthUpdate object`

    Send an access token that Claude Tag gets with a signed JWT (RFC 7523). A field left out is unchanged.

    - `type: "oauth2_jwt_bearer"`

    - `audience: optional string`

      The JWT's `aud` claim.

    - `issuer: optional string`

      The JWT's `iss` claim.

    - `jwt_lifetime_seconds: optional number or null`

      How many seconds each JWT is valid, 1 to 3,600. Null resets it to 300.

      format: int32

    - `private_key: optional string`

      An unencrypted RSA private key in PEM format. Required when the update changes another field of `auth` or lets the credential match requests that it did not match before. A new key sent alone keeps the current `token_endpoint`, so check that URL first. Never returned.

    - `scope: optional string or null`

      The JWT's `scope` claim. Null sends none.

    - `subject: optional string or null`

      The JWT's `sub` claim. Null sends none.

    - `token_endpoint: optional string`

      The HTTPS URL that exchanges the JWT for an access token.

- `display_name: optional string`

  A single-line name, up to 255 characters.

- `path_prefixes: optional array of string or null`

  The starts of the paths to send the credential to, as the whole list. Up to 8 entries of up to 128 bytes, each starting with `/`. Null or an empty list allows every path.

#### Returns

- `BetaClaudeTagBundleCredential object`

  A secret a Bundle holds for an outside service. Claude Tag adds it to the requests that a session sends to that service, and does not give it to the session.

  - `type: "bundle_credential"`

  - `id: string`

    The credential's identifier. Starts with `apc_`.

  - `allowed_hosts: array of string`

    The hosts the credential is sent to. An entry is a hostname, or `*.` followed by a domain, which covers the hosts under that domain and not the domain itself. Never empty.

  - `auth: BetaClaudeTagBundleCredentialAuth`

    How the credential authenticates.

    - `BetaClaudeTagBundleCredentialBearerAuth object`

      The credential sends fixed headers.

      - `type: "bearer"`

      - `headers: array of BetaClaudeTagBundleCredentialHeader`

        The headers it sends. Their values are never returned.

        - `name: string`

          The header's name.

    - `BetaClaudeTagBundleCredentialBasicAuth object`

      The credential sends a username and password by HTTP Basic authentication. Neither is returned.

      - `type: "basic"`

    - `BetaClaudeTagBundleCredentialAnthropicOIDCAuth object`

      A credential of the type `anthropic_oidc`, which is managed in claude.ai.

      - `type: "anthropic_oidc"`

    - `BetaClaudeTagBundleCredentialAWSSigV4Auth object`

      A credential of the type `aws_sigv4`, which is managed in claude.ai.

      - `type: "aws_sigv4"`

    - `BetaClaudeTagBundleCredentialBodyParamAuth object`

      A credential of the type `body_param`, which is managed in claude.ai.

      - `type: "body_param"`

    - `BetaClaudeTagBundleCredentialGCPServiceAccountKeyAuth object`

      An access token that Claude Tag gets with a Google Cloud service-account key.

      - `type: "gcp_service_account_key"`

      - `scope: string`

        The scope of its access tokens.

      - `subject: string or null`

        The email address of the Google Workspace user it acts as. Null when it acts as the service account.

    - `BetaClaudeTagBundleCredentialMCPOAuthAuth object`

      A credential of the type `mcp_oauth`, which is managed in claude.ai.

      - `type: "mcp_oauth"`

    - `BetaClaudeTagBundleCredentialOAuth2AuthorizationCodeAuth object`

      A credential of the type `oauth2_authorization_code`, which is managed in claude.ai.

      - `type: "oauth2_authorization_code"`

    - `BetaClaudeTagBundleCredentialOAuth2ClientCredentialsAuth object`

      A credential of the type `oauth2_client_credentials`, which is managed in claude.ai.

      - `type: "oauth2_client_credentials"`

    - `BetaClaudeTagBundleCredentialOAuth2JWTBearerAuth object`

      An access token that Claude Tag gets with a signed JWT (RFC 7523).

      - `type: "oauth2_jwt_bearer"`

      - `audience: string`

        The JWT's `aud` claim.

      - `issuer: string`

        The JWT's `iss` claim.

      - `jwt_lifetime_seconds: number`

        How many seconds each JWT is valid.

        format: int32

      - `scope: string or null`

        The JWT's `scope` claim. Null when it has none.

      - `subject: string or null`

        The JWT's `sub` claim. Null when it has none.

      - `token_endpoint: string`

        The URL that exchanges the JWT for an access token.

    - `BetaClaudeTagBundleCredentialGCPIAPAuth object`

      A credential of the type `gcp_iap`, which is managed in claude.ai.

      - `type: "gcp_iap"`

  - `bundle_id: string`

    The Bundle's identifier. Starts with `capp_`.

  - `created_at: string`

    Time the credential was created.

    format: date-time

  - `display_name: string`

    The credential's name. Always set.

  - `last_used_at: string or null`

    Time the credential was last sent. Null when it never was. It can trail the last use.

    format: date-time

  - `path_prefixes: array of string or null`

    The starts of the paths the credential is sent to. Empty when every path is allowed. Null when `read_only` is true.

  - `read_only: boolean`

    True when this API cannot update or delete the credential. A person changes it in claude.ai.

  - `updated_at: string`

    Time of the last change to the credential.

    format: date-time

#### Errors

Any method can also return the general [HTTP errors](https://platform.claude.com/docs/en/api/errors?sdk=http).

Each code below is the value of `error.details.error_code` in the response body.

- `bundle_attachment_not_supported` (HTTP status 400)

  The Bundle has an attachment this API does not support editing, so the Bundle can be changed only in claude.ai.

- `bundle_on_call` (HTTP status 400)

  This Bundle is managed in claude.ai and can't be changed through the API.

- `cmek_not_ruled_out` (HTTP status 400)

  The request is not supported for an organization that may use customer-managed encryption keys.

- `cmek_operation_unsupported` (HTTP status 400)

  The request is not supported for an organization that uses customer-managed encryption keys.

- `credential_auth_required` (HTTP status 400)

  The update lets the credential match a request that it did not match before, or changes a setting in `auth`, and leaves the secret out.

- `credential_host_not_allowed` (HTTP status 400)

  The request includes a host that no credential may reach.

- `credential_host_restricted` (HTTP status 400)

  The organization has a network rule that blocks requests to a host in the request or requires approval for them.

- `credential_limit_exceeded` (HTTP status 400)

  The Bundle holds as many credentials as it can. Only a create returns this.

- `credential_read_only` (HTTP status 400)

  The credential is read-only: it is changed in claude.ai.

- `api_key_scope_missing` (HTTP status 403)

  The API key lacks the scope the request needs: `read:claude_tag` for a read, `write:claude_tag` for a change.

- `claude_tag_writes_not_enabled` (HTTP status 403)

  Changes through the Claude Tag API are not enabled for the organization.

- `compliance_configuration_restricted` (HTTP status 403)

  The organization's compliance configuration does not let Claude Tag store anything new.

- `organization_level_scoped_api_key_required` (HTTP status 403)

  The credential is not a scoped API key that is bound at the organization level.

- `remote_sessions_not_enabled` (HTTP status 403)

  Remote sessions are not enabled for the organization.

- `credential_already_exists` (HTTP status 409)

  Another credential of the Bundle has the same `allowed_hosts` and `path_prefixes`.

- `credential_host_in_use` (HTTP status 409)

  `allowed_hosts` covers a host that a read-only credential of the Bundle also covers.

- `slack_channel_set_up_settings_conflict` (HTTP status 409)

  The request set the channel up, and something else then changed the channel or removed it. Nothing of `settings` was stored.

#### Example

```bash
curl https://api.anthropic.com/v1/organizations/claude_tag/bundles/$BUNDLE_ID/credentials/$CREDENTIAL_ID \
    -H 'Content-Type: application/json' \
    -H 'anthropic-version: 2026-10-21' \
    -H 'anthropic-beta: experimental-claude-tag-2026-10-21' \
    -H "Authorization: Bearer $ANTHROPIC_API_KEY" \
    -d '{
          "display_name": "Internal billing API"
        }'
```

##### Response (200)

```json
{
  "id": "apc_01SvpyRQK3nN6eH9uhRA7n1q",
  "allowed_hosts": [
    "api.example.com"
  ],
  "auth": {
    "headers": [
      {
        "name": "Authorization"
      }
    ],
    "type": "bearer"
  },
  "bundle_id": "capp_011CZkZjLP1cWxj5EtMmdgbq",
  "created_at": "2026-12-09T18:00:00Z",
  "display_name": "Internal billing API",
  "last_used_at": null,
  "path_prefixes": [
    "/api/v1/"
  ],
  "read_only": false,
  "type": "bundle_credential",
  "updated_at": "2026-12-09T18:00:00Z"
}
```

### Delete Bundle Credential

**DELETE** `/v1/organizations/claude_tag/bundles/{bundle_id}/credentials/{credential_id}`

Delete a credential and the access to hosts that it gave. Claude Tag stops sending it within about a minute. This does not revoke the secret at the service. You cannot undo a deletion.

#### Path parameters

- `bundle_id: string`

  The Bundle's identifier, starting with `capp_`.

- `credential_id: string`

  The credential's identifier, starting with `apc_`.

#### Headers

- `"anthropic-version": optional string`

  The version of the Claude API you want to use.

  Read more about versioning and our version history [here](https://platform.claude.com/docs/en/api/versioning?sdk=http).

- `"anthropic-beta": optional array of AnthropicBeta`

  This endpoint is in beta: requests must send `experimental-claude-tag-2026-10-21` in this header.

  - `string`

  - `"computer-use-2024-10-22"`

  - `"computer-use-2025-01-24"`

  - `"output-128k-2025-02-19"`

  - `"mcp-client-2025-04-04"`

  - `"mcp-client-2025-11-20"`

  - `"dev-full-thinking-2025-05-14"`

  - `"interleaved-thinking-2025-05-14"`

  - `"code-execution-2025-05-22"`

  - `"context-1m-2025-08-07"`

  - `"context-management-2025-06-27"`

  - `"model-context-window-exceeded-2025-08-26"`

  - `"fast-mode-2026-02-01"`

  - `"output-300k-2026-03-24"`

  - `"user-profiles-2026-03-24"`

  - `"user-profiles-2026-08-18"`

  - `"user-profiles-2026-09-04"`

  - `"advisor-tool-2026-03-01"`

  - `"managed-agents-2026-04-01"`

  - `"dreaming-2026-04-21"`

  - `"thinking-token-count-2026-05-13"`

  - `"server-side-fallback-2026-06-01"`

  - `"server-side-fallback-2026-07-01"`

  - `"fallback-credit-2026-06-01"`

  - `"fallback-credit-2026-07-01"`

  - `"agent-memory-2026-07-22"`

  - `"mid-conversation-tool-changes-2026-07-01"`

  - `"compact-2026-01-12"`

  - `"computer-use-2025-11-24"`

  - `"mcp-tunnels-2026-06-22"`

  - `"structured-outputs-2025-11-13"`

  - `"task-budgets-2026-03-13"`

  - `"thinking-display-updates-2026-08-18"`

  - `"mid-conversation-output-config-2026-07-01"`

  - `"thinking-binding-controls-2026-08-01"`

  - `"mid-conversation-system-clear-at-2026-08-21"`

  - `"compact-2026-09-04"`

  - `"inline-tools-2026-09-15"`

  - `"mcp-client-2026-09-15"`

  - `"ce-plugins-2026-09-01"`

  - `"spend-limit-reads-2026-09-26"`

  - `"telemetry-destinations-2026-08-11"`

  - `"webhooks-2026-10-07"`

  - `"admin-user-sign-out-2026-10-08"`

  - `"message-threads-2026-08-12"`

  - `"analytics-usage-cost-2026-08-24"`

  - `"experimental-claude-tag-2026-10-21"`

  - `"admin-ip-allowlist-2026-10-22"`

  - `"ce-claude-code-managed-settings-2026-10-06"`

  - `"ce-connectors-2026-09-16"`

  - `"ce-project-tags-2026-10-09"`

  - `"efs-2026-10-01"`

  - `"google-managed-data-controls-2026-09-01"`

  - `"mcp-client-2026-11-21"`

  - `"platform-efs-attestation-2026-11-05"`

  - `"resumption-2026-10-08"`

  - `"thinking-display-titles-2026-12-01"`

  - `"user-profiles-billing-2026-10-01"`

#### Returns

- `BetaClaudeTagDeletedBundleCredential object`

  Confirms that a credential was deleted.

  - `type: "bundle_credential_deleted"`

  - `bundle_credential_id: string`

    The identifier the credential had.

#### Errors

Any method can also return the general [HTTP errors](https://platform.claude.com/docs/en/api/errors?sdk=http).

Each code below is the value of `error.details.error_code` in the response body.

- `bundle_attachment_not_supported` (HTTP status 400)

  The Bundle has an attachment this API does not support editing, so the Bundle can be changed only in claude.ai.

- `bundle_on_call` (HTTP status 400)

  This Bundle is managed in claude.ai and can't be changed through the API.

- `credential_read_only` (HTTP status 400)

  The credential is read-only: it is changed in claude.ai.

- `api_key_scope_missing` (HTTP status 403)

  The API key lacks the scope the request needs: `read:claude_tag` for a read, `write:claude_tag` for a change.

- `claude_tag_credentials_not_enabled` (HTTP status 403)

  Bundle Credentials are not enabled for the organization. An organization owner can delete the credential in claude.ai.

- `claude_tag_writes_not_enabled` (HTTP status 403)

  Changes through the Claude Tag API are not enabled for the organization.

- `compliance_configuration_restricted` (HTTP status 403)

  The organization's compliance configuration does not let Claude Tag store anything new.

- `organization_level_scoped_api_key_required` (HTTP status 403)

  The credential is not a scoped API key that is bound at the organization level.

- `slack_channel_set_up_settings_conflict` (HTTP status 409)

  The request set the channel up, and something else then changed the channel or removed it. Nothing of `settings` was stored.

#### Example

```bash
curl https://api.anthropic.com/v1/organizations/claude_tag/bundles/$BUNDLE_ID/credentials/$CREDENTIAL_ID \
    -X DELETE \
    -H 'anthropic-version: 2026-10-21' \
    -H 'anthropic-beta: experimental-claude-tag-2026-10-21' \
    -H "Authorization: Bearer $ANTHROPIC_API_KEY"
```

##### Response (200)

```json
{
  "bundle_credential_id": "bundle_credential_id",
  "type": "bundle_credential_deleted"
}
```

## Beta › Organization › Claude Tag › Bundles › Domains

### List Bundle Domains

**GET** `/v1/organizations/claude_tag/bundles/{bundle_id}/domains`

List the hosts that a Bundle allows or blocks, newest first by `created_at`.

#### Path parameters

- `bundle_id: string`

  The Bundle's identifier, starting with `capp_`.

#### Query parameters

- `limit: optional number`

  Number of items to return per page, between 1 and 100. Defaults to 20.

  format: int32, maximum: 100

- `page: optional string`

  Opaque cursor from a previous response's `next_page`.

#### Headers

- `"anthropic-version": optional string`

  The version of the Claude API you want to use.

  Read more about versioning and our version history [here](https://platform.claude.com/docs/en/api/versioning?sdk=http).

- `"anthropic-beta": optional array of AnthropicBeta`

  This endpoint is in beta: requests must send `experimental-claude-tag-2026-10-21` in this header.

  - `string`

  - `"computer-use-2024-10-22"`

  - `"computer-use-2025-01-24"`

  - `"output-128k-2025-02-19"`

  - `"mcp-client-2025-04-04"`

  - `"mcp-client-2025-11-20"`

  - `"dev-full-thinking-2025-05-14"`

  - `"interleaved-thinking-2025-05-14"`

  - `"code-execution-2025-05-22"`

  - `"context-1m-2025-08-07"`

  - `"context-management-2025-06-27"`

  - `"model-context-window-exceeded-2025-08-26"`

  - `"fast-mode-2026-02-01"`

  - `"output-300k-2026-03-24"`

  - `"user-profiles-2026-03-24"`

  - `"user-profiles-2026-08-18"`

  - `"user-profiles-2026-09-04"`

  - `"advisor-tool-2026-03-01"`

  - `"managed-agents-2026-04-01"`

  - `"dreaming-2026-04-21"`

  - `"thinking-token-count-2026-05-13"`

  - `"server-side-fallback-2026-06-01"`

  - `"server-side-fallback-2026-07-01"`

  - `"fallback-credit-2026-06-01"`

  - `"fallback-credit-2026-07-01"`

  - `"agent-memory-2026-07-22"`

  - `"mid-conversation-tool-changes-2026-07-01"`

  - `"compact-2026-01-12"`

  - `"computer-use-2025-11-24"`

  - `"mcp-tunnels-2026-06-22"`

  - `"structured-outputs-2025-11-13"`

  - `"task-budgets-2026-03-13"`

  - `"thinking-display-updates-2026-08-18"`

  - `"mid-conversation-output-config-2026-07-01"`

  - `"thinking-binding-controls-2026-08-01"`

  - `"mid-conversation-system-clear-at-2026-08-21"`

  - `"compact-2026-09-04"`

  - `"inline-tools-2026-09-15"`

  - `"mcp-client-2026-09-15"`

  - `"ce-plugins-2026-09-01"`

  - `"spend-limit-reads-2026-09-26"`

  - `"telemetry-destinations-2026-08-11"`

  - `"webhooks-2026-10-07"`

  - `"admin-user-sign-out-2026-10-08"`

  - `"message-threads-2026-08-12"`

  - `"analytics-usage-cost-2026-08-24"`

  - `"experimental-claude-tag-2026-10-21"`

  - `"admin-ip-allowlist-2026-10-22"`

  - `"ce-claude-code-managed-settings-2026-10-06"`

  - `"ce-connectors-2026-09-16"`

  - `"ce-project-tags-2026-10-09"`

  - `"efs-2026-10-01"`

  - `"google-managed-data-controls-2026-09-01"`

  - `"mcp-client-2026-11-21"`

  - `"platform-efs-attestation-2026-11-05"`

  - `"resumption-2026-10-08"`

  - `"thinking-display-titles-2026-12-01"`

  - `"user-profiles-billing-2026-10-01"`

#### Returns

- `data: array of BetaClaudeTagBundleDomain`

  Bundle Domains on this page, newest first.

  - `type: "bundle_domain"`

  - `id: string`

    The Bundle Domain's identifier. Starts with `apr_`.

  - `action: BetaClaudeTagBundleDomainAction`

    What happens to those requests.

    - `BetaClaudeTagBundleDomainAllow object`

      Let the requests through.

      - `type: "allow"`

    - `BetaClaudeTagBundleDomainBlock object`

      Refuse the requests.

      - `type: "block"`

  - `bundle_id: string`

    The Bundle's identifier. Starts with `capp_`.

  - `created_at: string`

    Time the Bundle Domain was created.

    format: date-time

  - `match: BetaClaudeTagBundleDomainMatch`

    The requests it covers.

    - `condition: string or null`

      A CEL expression that the requests also fit. Null when there is none. This API cannot set it.

    - `hosts: array of string`

      The hosts. An entry is a hostname, or `*.` followed by a domain, which covers the hosts under that domain and not the domain itself. `["*"]` covers every host. Never empty.

    - `methods: array of BetaClaudeTagBundleDomainMethod or null`

      The HTTP methods. Null for every method.

      - `"GET"`

      - `"HEAD"`

      - `"POST"`

      - `"PUT"`

      - `"PATCH"`

      - `"DELETE"`

      - `"OPTIONS"`

    - `path_patterns: array of string or null`

      RE2 regular expressions for the paths. Null for every path.

    - `ports: array of number or null`

      The ports. Null for every port.

  - `read_only: boolean`

    True when this API cannot update or delete the Bundle Domain.

  - `updated_at: string`

    Time of the last change to the Bundle Domain.

    format: date-time

- `next_page: string or null`

  Cursor for the next page. Null on the last page.

#### Errors

Any method can also return the general [HTTP errors](https://platform.claude.com/docs/en/api/errors?sdk=http).

Each code below is the value of `error.details.error_code` in the response body.

- `api_key_scope_missing` (HTTP status 403)

  The API key lacks the scope the request needs: `read:claude_tag` for a read, `write:claude_tag` for a change.

- `claude_tag_writes_not_enabled` (HTTP status 403)

  Changes through the Claude Tag API are not enabled for the organization.

- `compliance_configuration_restricted` (HTTP status 403)

  The organization's compliance configuration does not let Claude Tag store anything new.

- `organization_level_scoped_api_key_required` (HTTP status 403)

  The credential is not a scoped API key that is bound at the organization level.

#### Example

```bash
curl https://api.anthropic.com/v1/organizations/claude_tag/bundles/$BUNDLE_ID/domains \
    -H 'anthropic-version: 2026-10-21' \
    -H 'anthropic-beta: experimental-claude-tag-2026-10-21' \
    -H "Authorization: Bearer $ANTHROPIC_API_KEY"
```

##### Response (200)

```json
{
  "data": [
    {
      "id": "apr_01SvpyRQK3nN6eH9uhRA7n1q",
      "action": {
        "type": "allow"
      },
      "bundle_id": "capp_011CZkZjLP1cWxj5EtMmdgbq",
      "created_at": "2026-12-01T17:00:00Z",
      "match": {
        "condition": null,
        "hosts": [
          "example.com"
        ],
        "methods": [
          "GET",
          "HEAD",
          "OPTIONS"
        ],
        "path_patterns": [
          "^/docs(/|$)"
        ],
        "ports": [
          443
        ]
      },
      "read_only": false,
      "type": "bundle_domain",
      "updated_at": "2026-12-01T17:00:00Z"
    }
  ],
  "next_page": "next_page"
}
```

### Create Bundle Domain

**POST** `/v1/organizations/claude_tag/bundles/{bundle_id}/domains`

Allow or block requests in the sessions that can use a Bundle. In an Anthropic-hosted environment, this does not apply to Claude's fetch tool or to API requests and Git operations on GitHub. A Bundle attached closer to the channel can override a block. Allowing a named host covers only `GET`, `HEAD`, and `OPTIONS` by default and stops other methods that only the environment allowed. The request can be sent again after a timeout or a 5xx: it returns 409 if the Bundle Domain was stored.

#### Path parameters

- `bundle_id: string`

  The Bundle's identifier, starting with `capp_`.

#### Headers

- `"anthropic-version": optional string`

  The version of the Claude API you want to use.

  Read more about versioning and our version history [here](https://platform.claude.com/docs/en/api/versioning?sdk=http).

- `"anthropic-beta": optional array of AnthropicBeta`

  This endpoint is in beta: requests must send `experimental-claude-tag-2026-10-21` in this header.

  - `string`

  - `"computer-use-2024-10-22"`

  - `"computer-use-2025-01-24"`

  - `"output-128k-2025-02-19"`

  - `"mcp-client-2025-04-04"`

  - `"mcp-client-2025-11-20"`

  - `"dev-full-thinking-2025-05-14"`

  - `"interleaved-thinking-2025-05-14"`

  - `"code-execution-2025-05-22"`

  - `"context-1m-2025-08-07"`

  - `"context-management-2025-06-27"`

  - `"model-context-window-exceeded-2025-08-26"`

  - `"fast-mode-2026-02-01"`

  - `"output-300k-2026-03-24"`

  - `"user-profiles-2026-03-24"`

  - `"user-profiles-2026-08-18"`

  - `"user-profiles-2026-09-04"`

  - `"advisor-tool-2026-03-01"`

  - `"managed-agents-2026-04-01"`

  - `"dreaming-2026-04-21"`

  - `"thinking-token-count-2026-05-13"`

  - `"server-side-fallback-2026-06-01"`

  - `"server-side-fallback-2026-07-01"`

  - `"fallback-credit-2026-06-01"`

  - `"fallback-credit-2026-07-01"`

  - `"agent-memory-2026-07-22"`

  - `"mid-conversation-tool-changes-2026-07-01"`

  - `"compact-2026-01-12"`

  - `"computer-use-2025-11-24"`

  - `"mcp-tunnels-2026-06-22"`

  - `"structured-outputs-2025-11-13"`

  - `"task-budgets-2026-03-13"`

  - `"thinking-display-updates-2026-08-18"`

  - `"mid-conversation-output-config-2026-07-01"`

  - `"thinking-binding-controls-2026-08-01"`

  - `"mid-conversation-system-clear-at-2026-08-21"`

  - `"compact-2026-09-04"`

  - `"inline-tools-2026-09-15"`

  - `"mcp-client-2026-09-15"`

  - `"ce-plugins-2026-09-01"`

  - `"spend-limit-reads-2026-09-26"`

  - `"telemetry-destinations-2026-08-11"`

  - `"webhooks-2026-10-07"`

  - `"admin-user-sign-out-2026-10-08"`

  - `"message-threads-2026-08-12"`

  - `"analytics-usage-cost-2026-08-24"`

  - `"experimental-claude-tag-2026-10-21"`

  - `"admin-ip-allowlist-2026-10-22"`

  - `"ce-claude-code-managed-settings-2026-10-06"`

  - `"ce-connectors-2026-09-16"`

  - `"ce-project-tags-2026-10-09"`

  - `"efs-2026-10-01"`

  - `"google-managed-data-controls-2026-09-01"`

  - `"mcp-client-2026-11-21"`

  - `"platform-efs-attestation-2026-11-05"`

  - `"resumption-2026-10-08"`

  - `"thinking-display-titles-2026-12-01"`

  - `"user-profiles-billing-2026-10-01"`

#### Body parameters

- `action: BetaClaudeTagBundleDomainAction`

  What happens to those requests.

  - `BetaClaudeTagBundleDomainAllow object`

    Let the requests through.

    - `type: "allow"`

  - `BetaClaudeTagBundleDomainBlock object`

    Refuse the requests.

    - `type: "block"`

- `match: BetaClaudeTagBundleDomainMatchParam`

  The requests to cover.

  - `hosts: array of string`

    The hosts. An entry is a hostname, or `*.` followed by a domain. `*.example.com` does not cover `example.com` itself. To allow every host, send `["*"]`. You cannot use `*` in a block or with other hosts.

  - `methods: optional array of BetaClaudeTagBundleDomainMethod or null`

    The HTTP methods. Null covers every method, including `POST` and `DELETE`. Defaults to `GET`, `HEAD`, and `OPTIONS` for an allow and to every method for a block.

    - `"GET"`

    - `"HEAD"`

    - `"POST"`

    - `"PUT"`

    - `"PATCH"`

    - `"DELETE"`

    - `"OPTIONS"`

  - `path_patterns: optional array of string or null`

    RE2 regular expressions for the paths. A pattern can match anywhere in the path. Null, the default, covers every path.

  - `ports: optional array of number or null`

    The port numbers. Defaults to `[443]` for an allow, and to null, which covers every port, for a block. It cannot be null for an allow.

#### Returns

- `BetaClaudeTagBundleDomain object`

  A network rule of a Bundle. It allows or blocks requests in the sessions that can use the Bundle.

  - `type: "bundle_domain"`

  - `id: string`

    The Bundle Domain's identifier. Starts with `apr_`.

  - `action: BetaClaudeTagBundleDomainAction`

    What happens to those requests.

    - `BetaClaudeTagBundleDomainAllow object`

      Let the requests through.

      - `type: "allow"`

    - `BetaClaudeTagBundleDomainBlock object`

      Refuse the requests.

      - `type: "block"`

  - `bundle_id: string`

    The Bundle's identifier. Starts with `capp_`.

  - `created_at: string`

    Time the Bundle Domain was created.

    format: date-time

  - `match: BetaClaudeTagBundleDomainMatch`

    The requests it covers.

    - `condition: string or null`

      A CEL expression that the requests also fit. Null when there is none. This API cannot set it.

    - `hosts: array of string`

      The hosts. An entry is a hostname, or `*.` followed by a domain, which covers the hosts under that domain and not the domain itself. `["*"]` covers every host. Never empty.

    - `methods: array of BetaClaudeTagBundleDomainMethod or null`

      The HTTP methods. Null for every method.

      - `"GET"`

      - `"HEAD"`

      - `"POST"`

      - `"PUT"`

      - `"PATCH"`

      - `"DELETE"`

      - `"OPTIONS"`

    - `path_patterns: array of string or null`

      RE2 regular expressions for the paths. Null for every path.

    - `ports: array of number or null`

      The ports. Null for every port.

  - `read_only: boolean`

    True when this API cannot update or delete the Bundle Domain.

  - `updated_at: string`

    Time of the last change to the Bundle Domain.

    format: date-time

#### Errors

Any method can also return the general [HTTP errors](https://platform.claude.com/docs/en/api/errors?sdk=http).

Each code below is the value of `error.details.error_code` in the response body.

- `bundle_attachment_not_supported` (HTTP status 400)

  The Bundle has an attachment this API does not support editing, so the Bundle can be changed only in claude.ai.

- `bundle_on_call` (HTTP status 400)

  This Bundle is managed in claude.ai and can't be changed through the API.

- `cmek_not_ruled_out` (HTTP status 400)

  The request is not supported for an organization that may use customer-managed encryption keys.

- `cmek_operation_unsupported` (HTTP status 400)

  The request is not supported for an organization that uses customer-managed encryption keys.

- `credential_host_restricted` (HTTP status 400)

  The organization has a network rule that blocks requests to a host in the request or requires approval for them.

- `domain_limit_exceeded` (HTTP status 400)

  The Bundle holds as many Bundle Domains as it can. Only a create returns this.

- `api_key_scope_missing` (HTTP status 403)

  The API key lacks the scope the request needs: `read:claude_tag` for a read, `write:claude_tag` for a change.

- `claude_tag_writes_not_enabled` (HTTP status 403)

  Changes through the Claude Tag API are not enabled for the organization.

- `compliance_configuration_restricted` (HTTP status 403)

  The organization's compliance configuration does not let Claude Tag store anything new.

- `organization_level_scoped_api_key_required` (HTTP status 403)

  The credential is not a scoped API key that is bound at the organization level.

- `remote_sessions_not_enabled` (HTTP status 403)

  Remote sessions are not enabled for the organization.

- `domain_already_exists` (HTTP status 409)

  Another Bundle Domain of the Bundle has the same `match` and `action`.

#### Example

```bash
curl https://api.anthropic.com/v1/organizations/claude_tag/bundles/$BUNDLE_ID/domains \
    -H 'Content-Type: application/json' \
    -H 'anthropic-version: 2026-10-21' \
    -H 'anthropic-beta: experimental-claude-tag-2026-10-21' \
    -H "Authorization: Bearer $ANTHROPIC_API_KEY" \
    -d '{
          "action": {
            "type": "allow"
          },
          "match": {
            "hosts": [
              "example.com"
            ]
          }
        }'
```

##### Response (200)

```json
{
  "id": "apr_01SvpyRQK3nN6eH9uhRA7n1q",
  "action": {
    "type": "allow"
  },
  "bundle_id": "capp_011CZkZjLP1cWxj5EtMmdgbq",
  "created_at": "2026-12-01T17:00:00Z",
  "match": {
    "condition": null,
    "hosts": [
      "example.com"
    ],
    "methods": [
      "GET",
      "HEAD",
      "OPTIONS"
    ],
    "path_patterns": [
      "^/docs(/|$)"
    ],
    "ports": [
      443
    ]
  },
  "read_only": false,
  "type": "bundle_domain",
  "updated_at": "2026-12-01T17:00:00Z"
}
```

### Get Bundle Domain

**GET** `/v1/organizations/claude_tag/bundles/{bundle_id}/domains/{domain_id}`

Get one Bundle Domain.

#### Path parameters

- `bundle_id: string`

  The Bundle's identifier, starting with `capp_`.

- `domain_id: string`

  The Bundle Domain's identifier, starting with `apr_`.

#### Headers

- `"anthropic-version": optional string`

  The version of the Claude API you want to use.

  Read more about versioning and our version history [here](https://platform.claude.com/docs/en/api/versioning?sdk=http).

- `"anthropic-beta": optional array of AnthropicBeta`

  This endpoint is in beta: requests must send `experimental-claude-tag-2026-10-21` in this header.

  - `string`

  - `"computer-use-2024-10-22"`

  - `"computer-use-2025-01-24"`

  - `"output-128k-2025-02-19"`

  - `"mcp-client-2025-04-04"`

  - `"mcp-client-2025-11-20"`

  - `"dev-full-thinking-2025-05-14"`

  - `"interleaved-thinking-2025-05-14"`

  - `"code-execution-2025-05-22"`

  - `"context-1m-2025-08-07"`

  - `"context-management-2025-06-27"`

  - `"model-context-window-exceeded-2025-08-26"`

  - `"fast-mode-2026-02-01"`

  - `"output-300k-2026-03-24"`

  - `"user-profiles-2026-03-24"`

  - `"user-profiles-2026-08-18"`

  - `"user-profiles-2026-09-04"`

  - `"advisor-tool-2026-03-01"`

  - `"managed-agents-2026-04-01"`

  - `"dreaming-2026-04-21"`

  - `"thinking-token-count-2026-05-13"`

  - `"server-side-fallback-2026-06-01"`

  - `"server-side-fallback-2026-07-01"`

  - `"fallback-credit-2026-06-01"`

  - `"fallback-credit-2026-07-01"`

  - `"agent-memory-2026-07-22"`

  - `"mid-conversation-tool-changes-2026-07-01"`

  - `"compact-2026-01-12"`

  - `"computer-use-2025-11-24"`

  - `"mcp-tunnels-2026-06-22"`

  - `"structured-outputs-2025-11-13"`

  - `"task-budgets-2026-03-13"`

  - `"thinking-display-updates-2026-08-18"`

  - `"mid-conversation-output-config-2026-07-01"`

  - `"thinking-binding-controls-2026-08-01"`

  - `"mid-conversation-system-clear-at-2026-08-21"`

  - `"compact-2026-09-04"`

  - `"inline-tools-2026-09-15"`

  - `"mcp-client-2026-09-15"`

  - `"ce-plugins-2026-09-01"`

  - `"spend-limit-reads-2026-09-26"`

  - `"telemetry-destinations-2026-08-11"`

  - `"webhooks-2026-10-07"`

  - `"admin-user-sign-out-2026-10-08"`

  - `"message-threads-2026-08-12"`

  - `"analytics-usage-cost-2026-08-24"`

  - `"experimental-claude-tag-2026-10-21"`

  - `"admin-ip-allowlist-2026-10-22"`

  - `"ce-claude-code-managed-settings-2026-10-06"`

  - `"ce-connectors-2026-09-16"`

  - `"ce-project-tags-2026-10-09"`

  - `"efs-2026-10-01"`

  - `"google-managed-data-controls-2026-09-01"`

  - `"mcp-client-2026-11-21"`

  - `"platform-efs-attestation-2026-11-05"`

  - `"resumption-2026-10-08"`

  - `"thinking-display-titles-2026-12-01"`

  - `"user-profiles-billing-2026-10-01"`

#### Returns

- `BetaClaudeTagBundleDomain object`

  A network rule of a Bundle. It allows or blocks requests in the sessions that can use the Bundle.

  - `type: "bundle_domain"`

  - `id: string`

    The Bundle Domain's identifier. Starts with `apr_`.

  - `action: BetaClaudeTagBundleDomainAction`

    What happens to those requests.

    - `BetaClaudeTagBundleDomainAllow object`

      Let the requests through.

      - `type: "allow"`

    - `BetaClaudeTagBundleDomainBlock object`

      Refuse the requests.

      - `type: "block"`

  - `bundle_id: string`

    The Bundle's identifier. Starts with `capp_`.

  - `created_at: string`

    Time the Bundle Domain was created.

    format: date-time

  - `match: BetaClaudeTagBundleDomainMatch`

    The requests it covers.

    - `condition: string or null`

      A CEL expression that the requests also fit. Null when there is none. This API cannot set it.

    - `hosts: array of string`

      The hosts. An entry is a hostname, or `*.` followed by a domain, which covers the hosts under that domain and not the domain itself. `["*"]` covers every host. Never empty.

    - `methods: array of BetaClaudeTagBundleDomainMethod or null`

      The HTTP methods. Null for every method.

      - `"GET"`

      - `"HEAD"`

      - `"POST"`

      - `"PUT"`

      - `"PATCH"`

      - `"DELETE"`

      - `"OPTIONS"`

    - `path_patterns: array of string or null`

      RE2 regular expressions for the paths. Null for every path.

    - `ports: array of number or null`

      The ports. Null for every port.

  - `read_only: boolean`

    True when this API cannot update or delete the Bundle Domain.

  - `updated_at: string`

    Time of the last change to the Bundle Domain.

    format: date-time

#### Errors

Any method can also return the general [HTTP errors](https://platform.claude.com/docs/en/api/errors?sdk=http).

Each code below is the value of `error.details.error_code` in the response body.

- `api_key_scope_missing` (HTTP status 403)

  The API key lacks the scope the request needs: `read:claude_tag` for a read, `write:claude_tag` for a change.

- `claude_tag_writes_not_enabled` (HTTP status 403)

  Changes through the Claude Tag API are not enabled for the organization.

- `compliance_configuration_restricted` (HTTP status 403)

  The organization's compliance configuration does not let Claude Tag store anything new.

- `organization_level_scoped_api_key_required` (HTTP status 403)

  The credential is not a scoped API key that is bound at the organization level.

#### Example

```bash
curl https://api.anthropic.com/v1/organizations/claude_tag/bundles/$BUNDLE_ID/domains/$DOMAIN_ID \
    -H 'anthropic-version: 2026-10-21' \
    -H 'anthropic-beta: experimental-claude-tag-2026-10-21' \
    -H "Authorization: Bearer $ANTHROPIC_API_KEY"
```

##### Response (200)

```json
{
  "id": "apr_01SvpyRQK3nN6eH9uhRA7n1q",
  "action": {
    "type": "allow"
  },
  "bundle_id": "capp_011CZkZjLP1cWxj5EtMmdgbq",
  "created_at": "2026-12-01T17:00:00Z",
  "match": {
    "condition": null,
    "hosts": [
      "example.com"
    ],
    "methods": [
      "GET",
      "HEAD",
      "OPTIONS"
    ],
    "path_patterns": [
      "^/docs(/|$)"
    ],
    "ports": [
      443
    ]
  },
  "read_only": false,
  "type": "bundle_domain",
  "updated_at": "2026-12-01T17:00:00Z"
}
```

### Update Bundle Domain

**POST** `/v1/organizations/claude_tag/bundles/{bundle_id}/domains/{domain_id}`

Change a Bundle Domain. It keeps its identifier. A field left out is unchanged, also inside `match`. A change of `action` must also send `ports`, `methods`, and `path_patterns`.

#### Path parameters

- `bundle_id: string`

  The Bundle's identifier, starting with `capp_`.

- `domain_id: string`

  The Bundle Domain's identifier, starting with `apr_`.

#### Headers

- `"anthropic-version": optional string`

  The version of the Claude API you want to use.

  Read more about versioning and our version history [here](https://platform.claude.com/docs/en/api/versioning?sdk=http).

- `"anthropic-beta": optional array of AnthropicBeta`

  This endpoint is in beta: requests must send `experimental-claude-tag-2026-10-21` in this header.

  - `string`

  - `"computer-use-2024-10-22"`

  - `"computer-use-2025-01-24"`

  - `"output-128k-2025-02-19"`

  - `"mcp-client-2025-04-04"`

  - `"mcp-client-2025-11-20"`

  - `"dev-full-thinking-2025-05-14"`

  - `"interleaved-thinking-2025-05-14"`

  - `"code-execution-2025-05-22"`

  - `"context-1m-2025-08-07"`

  - `"context-management-2025-06-27"`

  - `"model-context-window-exceeded-2025-08-26"`

  - `"fast-mode-2026-02-01"`

  - `"output-300k-2026-03-24"`

  - `"user-profiles-2026-03-24"`

  - `"user-profiles-2026-08-18"`

  - `"user-profiles-2026-09-04"`

  - `"advisor-tool-2026-03-01"`

  - `"managed-agents-2026-04-01"`

  - `"dreaming-2026-04-21"`

  - `"thinking-token-count-2026-05-13"`

  - `"server-side-fallback-2026-06-01"`

  - `"server-side-fallback-2026-07-01"`

  - `"fallback-credit-2026-06-01"`

  - `"fallback-credit-2026-07-01"`

  - `"agent-memory-2026-07-22"`

  - `"mid-conversation-tool-changes-2026-07-01"`

  - `"compact-2026-01-12"`

  - `"computer-use-2025-11-24"`

  - `"mcp-tunnels-2026-06-22"`

  - `"structured-outputs-2025-11-13"`

  - `"task-budgets-2026-03-13"`

  - `"thinking-display-updates-2026-08-18"`

  - `"mid-conversation-output-config-2026-07-01"`

  - `"thinking-binding-controls-2026-08-01"`

  - `"mid-conversation-system-clear-at-2026-08-21"`

  - `"compact-2026-09-04"`

  - `"inline-tools-2026-09-15"`

  - `"mcp-client-2026-09-15"`

  - `"ce-plugins-2026-09-01"`

  - `"spend-limit-reads-2026-09-26"`

  - `"telemetry-destinations-2026-08-11"`

  - `"webhooks-2026-10-07"`

  - `"admin-user-sign-out-2026-10-08"`

  - `"message-threads-2026-08-12"`

  - `"analytics-usage-cost-2026-08-24"`

  - `"experimental-claude-tag-2026-10-21"`

  - `"admin-ip-allowlist-2026-10-22"`

  - `"ce-claude-code-managed-settings-2026-10-06"`

  - `"ce-connectors-2026-09-16"`

  - `"ce-project-tags-2026-10-09"`

  - `"efs-2026-10-01"`

  - `"google-managed-data-controls-2026-09-01"`

  - `"mcp-client-2026-11-21"`

  - `"platform-efs-attestation-2026-11-05"`

  - `"resumption-2026-10-08"`

  - `"thinking-display-titles-2026-12-01"`

  - `"user-profiles-billing-2026-10-01"`

#### Body parameters

- `action: optional BetaClaudeTagBundleDomainAction`

  What happens to those requests.

  - `BetaClaudeTagBundleDomainAllow object`

    Let the requests through.

    - `type: "allow"`

  - `BetaClaudeTagBundleDomainBlock object`

    Refuse the requests.

    - `type: "block"`

- `match: optional BetaClaudeTagBundleDomainMatchUpdate`

  The requests to cover.

  - `hosts: optional array of string`

    The hosts, as the whole list. An entry is a hostname, or `*.` followed by a domain. `*.example.com` does not cover `example.com` itself. To allow every host, send `["*"]`. You cannot use `*` in a block or with other hosts.

  - `methods: optional array of BetaClaudeTagBundleDomainMethod or null`

    The HTTP methods, as the whole list. Null covers every method, including `POST` and `DELETE`.

    - `"GET"`

    - `"HEAD"`

    - `"POST"`

    - `"PUT"`

    - `"PATCH"`

    - `"DELETE"`

    - `"OPTIONS"`

  - `path_patterns: optional array of string or null`

    RE2 regular expressions for the paths, as the whole list. A pattern can match anywhere in the path. Null covers every path.

  - `ports: optional array of number or null`

    The port numbers, as the whole list. Null covers every port. It cannot be null for an allow.

#### Returns

- `BetaClaudeTagBundleDomain object`

  A network rule of a Bundle. It allows or blocks requests in the sessions that can use the Bundle.

  - `type: "bundle_domain"`

  - `id: string`

    The Bundle Domain's identifier. Starts with `apr_`.

  - `action: BetaClaudeTagBundleDomainAction`

    What happens to those requests.

    - `BetaClaudeTagBundleDomainAllow object`

      Let the requests through.

      - `type: "allow"`

    - `BetaClaudeTagBundleDomainBlock object`

      Refuse the requests.

      - `type: "block"`

  - `bundle_id: string`

    The Bundle's identifier. Starts with `capp_`.

  - `created_at: string`

    Time the Bundle Domain was created.

    format: date-time

  - `match: BetaClaudeTagBundleDomainMatch`

    The requests it covers.

    - `condition: string or null`

      A CEL expression that the requests also fit. Null when there is none. This API cannot set it.

    - `hosts: array of string`

      The hosts. An entry is a hostname, or `*.` followed by a domain, which covers the hosts under that domain and not the domain itself. `["*"]` covers every host. Never empty.

    - `methods: array of BetaClaudeTagBundleDomainMethod or null`

      The HTTP methods. Null for every method.

      - `"GET"`

      - `"HEAD"`

      - `"POST"`

      - `"PUT"`

      - `"PATCH"`

      - `"DELETE"`

      - `"OPTIONS"`

    - `path_patterns: array of string or null`

      RE2 regular expressions for the paths. Null for every path.

    - `ports: array of number or null`

      The ports. Null for every port.

  - `read_only: boolean`

    True when this API cannot update or delete the Bundle Domain.

  - `updated_at: string`

    Time of the last change to the Bundle Domain.

    format: date-time

#### Errors

Any method can also return the general [HTTP errors](https://platform.claude.com/docs/en/api/errors?sdk=http).

Each code below is the value of `error.details.error_code` in the response body.

- `bundle_attachment_not_supported` (HTTP status 400)

  The Bundle has an attachment this API does not support editing, so the Bundle can be changed only in claude.ai.

- `bundle_on_call` (HTTP status 400)

  This Bundle is managed in claude.ai and can't be changed through the API.

- `cmek_not_ruled_out` (HTTP status 400)

  The request is not supported for an organization that may use customer-managed encryption keys.

- `cmek_operation_unsupported` (HTTP status 400)

  The request is not supported for an organization that uses customer-managed encryption keys.

- `credential_host_restricted` (HTTP status 400)

  The organization has a network rule that blocks requests to a host in the request or requires approval for them.

- `domain_limit_exceeded` (HTTP status 400)

  The Bundle holds as many Bundle Domains as it can. Only a create returns this.

- `domain_read_only` (HTTP status 400)

  The Bundle Domain is read-only.

- `api_key_scope_missing` (HTTP status 403)

  The API key lacks the scope the request needs: `read:claude_tag` for a read, `write:claude_tag` for a change.

- `claude_tag_writes_not_enabled` (HTTP status 403)

  Changes through the Claude Tag API are not enabled for the organization.

- `compliance_configuration_restricted` (HTTP status 403)

  The organization's compliance configuration does not let Claude Tag store anything new.

- `organization_level_scoped_api_key_required` (HTTP status 403)

  The credential is not a scoped API key that is bound at the organization level.

- `remote_sessions_not_enabled` (HTTP status 403)

  Remote sessions are not enabled for the organization.

- `domain_already_exists` (HTTP status 409)

  Another Bundle Domain of the Bundle has the same `match` and `action`.

- `slack_channel_set_up_settings_conflict` (HTTP status 409)

  The request set the channel up, and something else then changed the channel or removed it. Nothing of `settings` was stored.

#### Example

```bash
curl https://api.anthropic.com/v1/organizations/claude_tag/bundles/$BUNDLE_ID/domains/$DOMAIN_ID \
    -H 'Content-Type: application/json' \
    -H 'anthropic-version: 2026-10-21' \
    -H 'anthropic-beta: experimental-claude-tag-2026-10-21' \
    -H "Authorization: Bearer $ANTHROPIC_API_KEY" \
    -d '{
          "match": {
            "hosts": [
              "example.com",
              "*.example.com"
            ]
          }
        }'
```

##### Response (200)

```json
{
  "id": "apr_01SvpyRQK3nN6eH9uhRA7n1q",
  "action": {
    "type": "allow"
  },
  "bundle_id": "capp_011CZkZjLP1cWxj5EtMmdgbq",
  "created_at": "2026-12-01T17:00:00Z",
  "match": {
    "condition": null,
    "hosts": [
      "example.com"
    ],
    "methods": [
      "GET",
      "HEAD",
      "OPTIONS"
    ],
    "path_patterns": [
      "^/docs(/|$)"
    ],
    "ports": [
      443
    ]
  },
  "read_only": false,
  "type": "bundle_domain",
  "updated_at": "2026-12-01T17:00:00Z"
}
```

### Delete Bundle Domain

**DELETE** `/v1/organizations/claude_tag/bundles/{bundle_id}/domains/{domain_id}`

Delete a Bundle Domain. Requests that it allowed or blocked are then decided by what else covers them.

#### Path parameters

- `bundle_id: string`

  The Bundle's identifier, starting with `capp_`.

- `domain_id: string`

  The Bundle Domain's identifier, starting with `apr_`.

#### Headers

- `"anthropic-version": optional string`

  The version of the Claude API you want to use.

  Read more about versioning and our version history [here](https://platform.claude.com/docs/en/api/versioning?sdk=http).

- `"anthropic-beta": optional array of AnthropicBeta`

  This endpoint is in beta: requests must send `experimental-claude-tag-2026-10-21` in this header.

  - `string`

  - `"computer-use-2024-10-22"`

  - `"computer-use-2025-01-24"`

  - `"output-128k-2025-02-19"`

  - `"mcp-client-2025-04-04"`

  - `"mcp-client-2025-11-20"`

  - `"dev-full-thinking-2025-05-14"`

  - `"interleaved-thinking-2025-05-14"`

  - `"code-execution-2025-05-22"`

  - `"context-1m-2025-08-07"`

  - `"context-management-2025-06-27"`

  - `"model-context-window-exceeded-2025-08-26"`

  - `"fast-mode-2026-02-01"`

  - `"output-300k-2026-03-24"`

  - `"user-profiles-2026-03-24"`

  - `"user-profiles-2026-08-18"`

  - `"user-profiles-2026-09-04"`

  - `"advisor-tool-2026-03-01"`

  - `"managed-agents-2026-04-01"`

  - `"dreaming-2026-04-21"`

  - `"thinking-token-count-2026-05-13"`

  - `"server-side-fallback-2026-06-01"`

  - `"server-side-fallback-2026-07-01"`

  - `"fallback-credit-2026-06-01"`

  - `"fallback-credit-2026-07-01"`

  - `"agent-memory-2026-07-22"`

  - `"mid-conversation-tool-changes-2026-07-01"`

  - `"compact-2026-01-12"`

  - `"computer-use-2025-11-24"`

  - `"mcp-tunnels-2026-06-22"`

  - `"structured-outputs-2025-11-13"`

  - `"task-budgets-2026-03-13"`

  - `"thinking-display-updates-2026-08-18"`

  - `"mid-conversation-output-config-2026-07-01"`

  - `"thinking-binding-controls-2026-08-01"`

  - `"mid-conversation-system-clear-at-2026-08-21"`

  - `"compact-2026-09-04"`

  - `"inline-tools-2026-09-15"`

  - `"mcp-client-2026-09-15"`

  - `"ce-plugins-2026-09-01"`

  - `"spend-limit-reads-2026-09-26"`

  - `"telemetry-destinations-2026-08-11"`

  - `"webhooks-2026-10-07"`

  - `"admin-user-sign-out-2026-10-08"`

  - `"message-threads-2026-08-12"`

  - `"analytics-usage-cost-2026-08-24"`

  - `"experimental-claude-tag-2026-10-21"`

  - `"admin-ip-allowlist-2026-10-22"`

  - `"ce-claude-code-managed-settings-2026-10-06"`

  - `"ce-connectors-2026-09-16"`

  - `"ce-project-tags-2026-10-09"`

  - `"efs-2026-10-01"`

  - `"google-managed-data-controls-2026-09-01"`

  - `"mcp-client-2026-11-21"`

  - `"platform-efs-attestation-2026-11-05"`

  - `"resumption-2026-10-08"`

  - `"thinking-display-titles-2026-12-01"`

  - `"user-profiles-billing-2026-10-01"`

#### Returns

- `BetaClaudeTagDeletedBundleDomain object`

  Confirms that a Bundle Domain was deleted.

  - `type: "bundle_domain_deleted"`

  - `bundle_domain_id: string`

    The identifier the Bundle Domain had.

#### Errors

Any method can also return the general [HTTP errors](https://platform.claude.com/docs/en/api/errors?sdk=http).

Each code below is the value of `error.details.error_code` in the response body.

- `bundle_attachment_not_supported` (HTTP status 400)

  The Bundle has an attachment this API does not support editing, so the Bundle can be changed only in claude.ai.

- `bundle_on_call` (HTTP status 400)

  This Bundle is managed in claude.ai and can't be changed through the API.

- `domain_read_only` (HTTP status 400)

  The Bundle Domain is read-only.

- `api_key_scope_missing` (HTTP status 403)

  The API key lacks the scope the request needs: `read:claude_tag` for a read, `write:claude_tag` for a change.

- `claude_tag_writes_not_enabled` (HTTP status 403)

  Changes through the Claude Tag API are not enabled for the organization.

- `compliance_configuration_restricted` (HTTP status 403)

  The organization's compliance configuration does not let Claude Tag store anything new.

- `organization_level_scoped_api_key_required` (HTTP status 403)

  The credential is not a scoped API key that is bound at the organization level.

- `slack_channel_set_up_settings_conflict` (HTTP status 409)

  The request set the channel up, and something else then changed the channel or removed it. Nothing of `settings` was stored.

#### Example

```bash
curl https://api.anthropic.com/v1/organizations/claude_tag/bundles/$BUNDLE_ID/domains/$DOMAIN_ID \
    -X DELETE \
    -H 'anthropic-version: 2026-10-21' \
    -H 'anthropic-beta: experimental-claude-tag-2026-10-21' \
    -H "Authorization: Bearer $ANTHROPIC_API_KEY"
```

##### Response (200)

```json
{
  "bundle_domain_id": "bundle_domain_id",
  "type": "bundle_domain_deleted"
}
```

## Beta › Organization › Claude Tag › Bundles › Targets

### List Bundle Targets

**GET** `/v1/organizations/claude_tag/bundles/{bundle_id}/targets`

List the Slack channels and Slack workspaces a Bundle is attached to, newest first by `created_at`. Only channels and workspaces the organization owns are listed; a Bundle that is attached to anything else has no Bundle Target for it.

#### Path parameters

- `bundle_id: string`

  The Bundle's identifier, starting with `capp_`.

#### Query parameters

- `limit: optional number`

  Number of items to return per page, between 1 and 100. Defaults to 20.

  format: int32, maximum: 100

- `page: optional string`

  Opaque cursor from a previous response's `next_page`.

#### Headers

- `"anthropic-version": optional string`

  The version of the Claude API you want to use.

  Read more about versioning and our version history [here](https://platform.claude.com/docs/en/api/versioning?sdk=http).

- `"anthropic-beta": optional array of AnthropicBeta`

  This endpoint is in beta: requests must send `experimental-claude-tag-2026-10-21` in this header.

  - `string`

  - `"computer-use-2024-10-22"`

  - `"computer-use-2025-01-24"`

  - `"output-128k-2025-02-19"`

  - `"mcp-client-2025-04-04"`

  - `"mcp-client-2025-11-20"`

  - `"dev-full-thinking-2025-05-14"`

  - `"interleaved-thinking-2025-05-14"`

  - `"code-execution-2025-05-22"`

  - `"context-1m-2025-08-07"`

  - `"context-management-2025-06-27"`

  - `"model-context-window-exceeded-2025-08-26"`

  - `"fast-mode-2026-02-01"`

  - `"output-300k-2026-03-24"`

  - `"user-profiles-2026-03-24"`

  - `"user-profiles-2026-08-18"`

  - `"user-profiles-2026-09-04"`

  - `"advisor-tool-2026-03-01"`

  - `"managed-agents-2026-04-01"`

  - `"dreaming-2026-04-21"`

  - `"thinking-token-count-2026-05-13"`

  - `"server-side-fallback-2026-06-01"`

  - `"server-side-fallback-2026-07-01"`

  - `"fallback-credit-2026-06-01"`

  - `"fallback-credit-2026-07-01"`

  - `"agent-memory-2026-07-22"`

  - `"mid-conversation-tool-changes-2026-07-01"`

  - `"compact-2026-01-12"`

  - `"computer-use-2025-11-24"`

  - `"mcp-tunnels-2026-06-22"`

  - `"structured-outputs-2025-11-13"`

  - `"task-budgets-2026-03-13"`

  - `"thinking-display-updates-2026-08-18"`

  - `"mid-conversation-output-config-2026-07-01"`

  - `"thinking-binding-controls-2026-08-01"`

  - `"mid-conversation-system-clear-at-2026-08-21"`

  - `"compact-2026-09-04"`

  - `"inline-tools-2026-09-15"`

  - `"mcp-client-2026-09-15"`

  - `"ce-plugins-2026-09-01"`

  - `"spend-limit-reads-2026-09-26"`

  - `"telemetry-destinations-2026-08-11"`

  - `"webhooks-2026-10-07"`

  - `"admin-user-sign-out-2026-10-08"`

  - `"message-threads-2026-08-12"`

  - `"analytics-usage-cost-2026-08-24"`

  - `"experimental-claude-tag-2026-10-21"`

  - `"admin-ip-allowlist-2026-10-22"`

  - `"ce-claude-code-managed-settings-2026-10-06"`

  - `"ce-connectors-2026-09-16"`

  - `"ce-project-tags-2026-10-09"`

  - `"efs-2026-10-01"`

  - `"google-managed-data-controls-2026-09-01"`

  - `"mcp-client-2026-11-21"`

  - `"platform-efs-attestation-2026-11-05"`

  - `"resumption-2026-10-08"`

  - `"thinking-display-titles-2026-12-01"`

  - `"user-profiles-billing-2026-10-01"`

#### Returns

- `data: array of BetaClaudeTagBundleTarget`

  Bundle Targets on this page, newest first.

  - `BetaClaudeTagSlackChannelBundleTarget object`

    One Bundle attached to one Slack channel. The Bundle can be used in that channel only.

    - `type: "slack_channel"`

    - `id: string`

      The Bundle Target's identifier. Starts with `btgt_`. No two Bundle Targets have the same one, and the same Bundle and target always give the same one, also after a detach and a new attach. It is opaque.

    - `created_at: string`

      Time the Bundle was attached.

      format: date-time

    - `slack_channel_id: string`

      The identifier of the Slack channel the Bundle is attached to, starting with `slch_`. It is the channel object's `id`, not Slack's `channel_id`.

  - `BetaClaudeTagSlackWorkspaceBundleTarget object`

    One Bundle attached to one Slack workspace. The Bundle can be used in the workspace and in every channel in it.

    - `type: "slack_workspace"`

    - `id: string`

      The Bundle Target's identifier. Starts with `btgt_`. No two Bundle Targets have the same one, and the same Bundle and target always give the same one, also after a detach and a new attach. It is opaque.

    - `created_at: string`

      Time the Bundle was attached.

      format: date-time

    - `slack_workspace_id: string`

      The identifier of the Slack workspace the Bundle is attached to, starting with `slws_`.

- `next_page: string or null`

  Cursor for the next page. Null on the last page.

#### Errors

Any method can also return the general [HTTP errors](https://platform.claude.com/docs/en/api/errors?sdk=http).

Each code below is the value of `error.details.error_code` in the response body.

- `api_key_scope_missing` (HTTP status 403)

  The API key lacks the scope the request needs: `read:claude_tag` for a read, `write:claude_tag` for a change.

- `claude_tag_writes_not_enabled` (HTTP status 403)

  Changes through the Claude Tag API are not enabled for the organization.

- `compliance_configuration_restricted` (HTTP status 403)

  The organization's compliance configuration does not let Claude Tag store anything new.

- `organization_level_scoped_api_key_required` (HTTP status 403)

  The credential is not a scoped API key that is bound at the organization level.

#### Example

```bash
curl https://api.anthropic.com/v1/organizations/claude_tag/bundles/$BUNDLE_ID/targets \
    -H 'anthropic-version: 2026-10-21' \
    -H 'anthropic-beta: experimental-claude-tag-2026-10-21' \
    -H "Authorization: Bearer $ANTHROPIC_API_KEY"
```

##### Response (200)

```json
{
  "data": [
    {
      "id": "id",
      "created_at": "2019-12-27T18:11:19.117Z",
      "slack_channel_id": "slack_channel_id",
      "type": "slack_channel"
    }
  ],
  "next_page": "next_page"
}
```

### Attach Bundle

**POST** `/v1/organizations/claude_tag/bundles/{bundle_id}/targets`

Attach a Bundle to a Slack channel or a Slack workspace. A Bundle attached to a workspace can be used in the workspace and in every channel in it. Attaching a Bundle to a channel or workspace it is already attached to returns the existing Bundle Target. The channel or workspace must be set up: attaching never sets a channel up. A group direct message takes no Bundle and returns 400.

#### Path parameters

- `bundle_id: string`

  The Bundle's identifier, starting with `capp_`.

#### Headers

- `"anthropic-version": optional string`

  The version of the Claude API you want to use.

  Read more about versioning and our version history [here](https://platform.claude.com/docs/en/api/versioning?sdk=http).

- `"anthropic-beta": optional array of AnthropicBeta`

  This endpoint is in beta: requests must send `experimental-claude-tag-2026-10-21` in this header.

  - `string`

  - `"computer-use-2024-10-22"`

  - `"computer-use-2025-01-24"`

  - `"output-128k-2025-02-19"`

  - `"mcp-client-2025-04-04"`

  - `"mcp-client-2025-11-20"`

  - `"dev-full-thinking-2025-05-14"`

  - `"interleaved-thinking-2025-05-14"`

  - `"code-execution-2025-05-22"`

  - `"context-1m-2025-08-07"`

  - `"context-management-2025-06-27"`

  - `"model-context-window-exceeded-2025-08-26"`

  - `"fast-mode-2026-02-01"`

  - `"output-300k-2026-03-24"`

  - `"user-profiles-2026-03-24"`

  - `"user-profiles-2026-08-18"`

  - `"user-profiles-2026-09-04"`

  - `"advisor-tool-2026-03-01"`

  - `"managed-agents-2026-04-01"`

  - `"dreaming-2026-04-21"`

  - `"thinking-token-count-2026-05-13"`

  - `"server-side-fallback-2026-06-01"`

  - `"server-side-fallback-2026-07-01"`

  - `"fallback-credit-2026-06-01"`

  - `"fallback-credit-2026-07-01"`

  - `"agent-memory-2026-07-22"`

  - `"mid-conversation-tool-changes-2026-07-01"`

  - `"compact-2026-01-12"`

  - `"computer-use-2025-11-24"`

  - `"mcp-tunnels-2026-06-22"`

  - `"structured-outputs-2025-11-13"`

  - `"task-budgets-2026-03-13"`

  - `"thinking-display-updates-2026-08-18"`

  - `"mid-conversation-output-config-2026-07-01"`

  - `"thinking-binding-controls-2026-08-01"`

  - `"mid-conversation-system-clear-at-2026-08-21"`

  - `"compact-2026-09-04"`

  - `"inline-tools-2026-09-15"`

  - `"mcp-client-2026-09-15"`

  - `"ce-plugins-2026-09-01"`

  - `"spend-limit-reads-2026-09-26"`

  - `"telemetry-destinations-2026-08-11"`

  - `"webhooks-2026-10-07"`

  - `"admin-user-sign-out-2026-10-08"`

  - `"message-threads-2026-08-12"`

  - `"analytics-usage-cost-2026-08-24"`

  - `"experimental-claude-tag-2026-10-21"`

  - `"admin-ip-allowlist-2026-10-22"`

  - `"ce-claude-code-managed-settings-2026-10-06"`

  - `"ce-connectors-2026-09-16"`

  - `"ce-project-tags-2026-10-09"`

  - `"efs-2026-10-01"`

  - `"google-managed-data-controls-2026-09-01"`

  - `"mcp-client-2026-11-21"`

  - `"platform-efs-attestation-2026-11-05"`

  - `"resumption-2026-10-08"`

  - `"thinking-display-titles-2026-12-01"`

  - `"user-profiles-billing-2026-10-01"`

#### Body parameters

- `target: BetaClaudeTagBundleTargetCreate`

  - `BetaClaudeTagSlackChannelBundleTargetCreate object`

    Attach the Bundle to a Slack channel.

    - `type: "slack_channel"`

    - `slack_channel_id: string`

      The identifier of the Slack channel to attach the Bundle to, starting with `slch_`. It is the channel object's `id`, not Slack's `channel_id`.

      minLength: 8, maxLength: 64

  - `BetaClaudeTagSlackWorkspaceBundleTargetCreate object`

    Attach the Bundle to a Slack workspace.

    - `type: "slack_workspace"`

    - `slack_workspace_id: string`

      The identifier of the Slack workspace to attach the Bundle to, starting with `slws_`.

      minLength: 8, maxLength: 64

#### Returns

- `BetaClaudeTagBundleTarget = BetaClaudeTagSlackChannelBundleTarget or BetaClaudeTagSlackWorkspaceBundleTarget`

  One Bundle attached to one Slack channel or one Slack workspace. More types of target can be added.

  - `BetaClaudeTagSlackChannelBundleTarget object`

    One Bundle attached to one Slack channel. The Bundle can be used in that channel only.

    - `type: "slack_channel"`

    - `id: string`

      The Bundle Target's identifier. Starts with `btgt_`. No two Bundle Targets have the same one, and the same Bundle and target always give the same one, also after a detach and a new attach. It is opaque.

    - `created_at: string`

      Time the Bundle was attached.

      format: date-time

    - `slack_channel_id: string`

      The identifier of the Slack channel the Bundle is attached to, starting with `slch_`. It is the channel object's `id`, not Slack's `channel_id`.

  - `BetaClaudeTagSlackWorkspaceBundleTarget object`

    One Bundle attached to one Slack workspace. The Bundle can be used in the workspace and in every channel in it.

    - `type: "slack_workspace"`

    - `id: string`

      The Bundle Target's identifier. Starts with `btgt_`. No two Bundle Targets have the same one, and the same Bundle and target always give the same one, also after a detach and a new attach. It is opaque.

    - `created_at: string`

      Time the Bundle was attached.

      format: date-time

    - `slack_workspace_id: string`

      The identifier of the Slack workspace the Bundle is attached to, starting with `slws_`.

#### Errors

Any method can also return the general [HTTP errors](https://platform.claude.com/docs/en/api/errors?sdk=http).

Each code below is the value of `error.details.error_code` in the response body.

- `api_key_scope_missing` (HTTP status 403)

  The API key lacks the scope the request needs: `read:claude_tag` for a read, `write:claude_tag` for a change.

- `claude_tag_writes_not_enabled` (HTTP status 403)

  Changes through the Claude Tag API are not enabled for the organization.

- `compliance_configuration_restricted` (HTTP status 403)

  The organization's compliance configuration does not let Claude Tag store anything new.

- `organization_level_scoped_api_key_required` (HTTP status 403)

  The credential is not a scoped API key that is bound at the organization level.

#### Example

```bash
curl https://api.anthropic.com/v1/organizations/claude_tag/bundles/$BUNDLE_ID/targets \
    -H 'Content-Type: application/json' \
    -H 'anthropic-version: 2026-10-21' \
    -H 'anthropic-beta: experimental-claude-tag-2026-10-21' \
    -H "Authorization: Bearer $ANTHROPIC_API_KEY" \
    -d '{
          "slack_channel_id": "slch_01SvpyRQK3nN6eH9uhRA7n1q",
          "type": "slack_channel"
        }'
```

##### Response (200)

```json
{
  "id": "id",
  "created_at": "2019-12-27T18:11:19.117Z",
  "slack_channel_id": "slack_channel_id",
  "type": "slack_channel"
}
```

### Get Bundle Target

**GET** `/v1/organizations/claude_tag/bundles/{bundle_id}/targets/{target_id}`

Get one Bundle Target. Returns 404 when `target_id` is the identifier of another Bundle's Bundle Target, or the Bundle Target was detached.

#### Path parameters

- `bundle_id: string`

  The Bundle's identifier, starting with `capp_`.

- `target_id: string`

  The Bundle Target's identifier, starting with `btgt_`. Attach Bundle and List Bundle Targets return it. It is never the identifier of the channel or workspace.

#### Headers

- `"anthropic-version": optional string`

  The version of the Claude API you want to use.

  Read more about versioning and our version history [here](https://platform.claude.com/docs/en/api/versioning?sdk=http).

- `"anthropic-beta": optional array of AnthropicBeta`

  This endpoint is in beta: requests must send `experimental-claude-tag-2026-10-21` in this header.

  - `string`

  - `"computer-use-2024-10-22"`

  - `"computer-use-2025-01-24"`

  - `"output-128k-2025-02-19"`

  - `"mcp-client-2025-04-04"`

  - `"mcp-client-2025-11-20"`

  - `"dev-full-thinking-2025-05-14"`

  - `"interleaved-thinking-2025-05-14"`

  - `"code-execution-2025-05-22"`

  - `"context-1m-2025-08-07"`

  - `"context-management-2025-06-27"`

  - `"model-context-window-exceeded-2025-08-26"`

  - `"fast-mode-2026-02-01"`

  - `"output-300k-2026-03-24"`

  - `"user-profiles-2026-03-24"`

  - `"user-profiles-2026-08-18"`

  - `"user-profiles-2026-09-04"`

  - `"advisor-tool-2026-03-01"`

  - `"managed-agents-2026-04-01"`

  - `"dreaming-2026-04-21"`

  - `"thinking-token-count-2026-05-13"`

  - `"server-side-fallback-2026-06-01"`

  - `"server-side-fallback-2026-07-01"`

  - `"fallback-credit-2026-06-01"`

  - `"fallback-credit-2026-07-01"`

  - `"agent-memory-2026-07-22"`

  - `"mid-conversation-tool-changes-2026-07-01"`

  - `"compact-2026-01-12"`

  - `"computer-use-2025-11-24"`

  - `"mcp-tunnels-2026-06-22"`

  - `"structured-outputs-2025-11-13"`

  - `"task-budgets-2026-03-13"`

  - `"thinking-display-updates-2026-08-18"`

  - `"mid-conversation-output-config-2026-07-01"`

  - `"thinking-binding-controls-2026-08-01"`

  - `"mid-conversation-system-clear-at-2026-08-21"`

  - `"compact-2026-09-04"`

  - `"inline-tools-2026-09-15"`

  - `"mcp-client-2026-09-15"`

  - `"ce-plugins-2026-09-01"`

  - `"spend-limit-reads-2026-09-26"`

  - `"telemetry-destinations-2026-08-11"`

  - `"webhooks-2026-10-07"`

  - `"admin-user-sign-out-2026-10-08"`

  - `"message-threads-2026-08-12"`

  - `"analytics-usage-cost-2026-08-24"`

  - `"experimental-claude-tag-2026-10-21"`

  - `"admin-ip-allowlist-2026-10-22"`

  - `"ce-claude-code-managed-settings-2026-10-06"`

  - `"ce-connectors-2026-09-16"`

  - `"ce-project-tags-2026-10-09"`

  - `"efs-2026-10-01"`

  - `"google-managed-data-controls-2026-09-01"`

  - `"mcp-client-2026-11-21"`

  - `"platform-efs-attestation-2026-11-05"`

  - `"resumption-2026-10-08"`

  - `"thinking-display-titles-2026-12-01"`

  - `"user-profiles-billing-2026-10-01"`

#### Returns

- `BetaClaudeTagBundleTarget = BetaClaudeTagSlackChannelBundleTarget or BetaClaudeTagSlackWorkspaceBundleTarget`

  One Bundle attached to one Slack channel or one Slack workspace. More types of target can be added.

  - `BetaClaudeTagSlackChannelBundleTarget object`

    One Bundle attached to one Slack channel. The Bundle can be used in that channel only.

    - `type: "slack_channel"`

    - `id: string`

      The Bundle Target's identifier. Starts with `btgt_`. No two Bundle Targets have the same one, and the same Bundle and target always give the same one, also after a detach and a new attach. It is opaque.

    - `created_at: string`

      Time the Bundle was attached.

      format: date-time

    - `slack_channel_id: string`

      The identifier of the Slack channel the Bundle is attached to, starting with `slch_`. It is the channel object's `id`, not Slack's `channel_id`.

  - `BetaClaudeTagSlackWorkspaceBundleTarget object`

    One Bundle attached to one Slack workspace. The Bundle can be used in the workspace and in every channel in it.

    - `type: "slack_workspace"`

    - `id: string`

      The Bundle Target's identifier. Starts with `btgt_`. No two Bundle Targets have the same one, and the same Bundle and target always give the same one, also after a detach and a new attach. It is opaque.

    - `created_at: string`

      Time the Bundle was attached.

      format: date-time

    - `slack_workspace_id: string`

      The identifier of the Slack workspace the Bundle is attached to, starting with `slws_`.

#### Errors

Any method can also return the general [HTTP errors](https://platform.claude.com/docs/en/api/errors?sdk=http).

Each code below is the value of `error.details.error_code` in the response body.

- `api_key_scope_missing` (HTTP status 403)

  The API key lacks the scope the request needs: `read:claude_tag` for a read, `write:claude_tag` for a change.

- `claude_tag_writes_not_enabled` (HTTP status 403)

  Changes through the Claude Tag API are not enabled for the organization.

- `compliance_configuration_restricted` (HTTP status 403)

  The organization's compliance configuration does not let Claude Tag store anything new.

- `organization_level_scoped_api_key_required` (HTTP status 403)

  The credential is not a scoped API key that is bound at the organization level.

#### Example

```bash
curl https://api.anthropic.com/v1/organizations/claude_tag/bundles/$BUNDLE_ID/targets/$TARGET_ID \
    -H 'anthropic-version: 2026-10-21' \
    -H 'anthropic-beta: experimental-claude-tag-2026-10-21' \
    -H "Authorization: Bearer $ANTHROPIC_API_KEY"
```

##### Response (200)

```json
{
  "id": "id",
  "created_at": "2019-12-27T18:11:19.117Z",
  "slack_channel_id": "slack_channel_id",
  "type": "slack_channel"
}
```

### Detach Bundle

**DELETE** `/v1/organizations/claude_tag/bundles/{bundle_id}/targets/{target_id}`

Detach a Bundle from a Slack channel or a Slack workspace. A repeated detach returns 404.

#### Path parameters

- `bundle_id: string`

  The Bundle's identifier, starting with `capp_`.

- `target_id: string`

  The Bundle Target's identifier, starting with `btgt_`. Attach Bundle and List Bundle Targets return it. It is never the identifier of the channel or workspace.

#### Headers

- `"anthropic-version": optional string`

  The version of the Claude API you want to use.

  Read more about versioning and our version history [here](https://platform.claude.com/docs/en/api/versioning?sdk=http).

- `"anthropic-beta": optional array of AnthropicBeta`

  This endpoint is in beta: requests must send `experimental-claude-tag-2026-10-21` in this header.

  - `string`

  - `"computer-use-2024-10-22"`

  - `"computer-use-2025-01-24"`

  - `"output-128k-2025-02-19"`

  - `"mcp-client-2025-04-04"`

  - `"mcp-client-2025-11-20"`

  - `"dev-full-thinking-2025-05-14"`

  - `"interleaved-thinking-2025-05-14"`

  - `"code-execution-2025-05-22"`

  - `"context-1m-2025-08-07"`

  - `"context-management-2025-06-27"`

  - `"model-context-window-exceeded-2025-08-26"`

  - `"fast-mode-2026-02-01"`

  - `"output-300k-2026-03-24"`

  - `"user-profiles-2026-03-24"`

  - `"user-profiles-2026-08-18"`

  - `"user-profiles-2026-09-04"`

  - `"advisor-tool-2026-03-01"`

  - `"managed-agents-2026-04-01"`

  - `"dreaming-2026-04-21"`

  - `"thinking-token-count-2026-05-13"`

  - `"server-side-fallback-2026-06-01"`

  - `"server-side-fallback-2026-07-01"`

  - `"fallback-credit-2026-06-01"`

  - `"fallback-credit-2026-07-01"`

  - `"agent-memory-2026-07-22"`

  - `"mid-conversation-tool-changes-2026-07-01"`

  - `"compact-2026-01-12"`

  - `"computer-use-2025-11-24"`

  - `"mcp-tunnels-2026-06-22"`

  - `"structured-outputs-2025-11-13"`

  - `"task-budgets-2026-03-13"`

  - `"thinking-display-updates-2026-08-18"`

  - `"mid-conversation-output-config-2026-07-01"`

  - `"thinking-binding-controls-2026-08-01"`

  - `"mid-conversation-system-clear-at-2026-08-21"`

  - `"compact-2026-09-04"`

  - `"inline-tools-2026-09-15"`

  - `"mcp-client-2026-09-15"`

  - `"ce-plugins-2026-09-01"`

  - `"spend-limit-reads-2026-09-26"`

  - `"telemetry-destinations-2026-08-11"`

  - `"webhooks-2026-10-07"`

  - `"admin-user-sign-out-2026-10-08"`

  - `"message-threads-2026-08-12"`

  - `"analytics-usage-cost-2026-08-24"`

  - `"experimental-claude-tag-2026-10-21"`

  - `"admin-ip-allowlist-2026-10-22"`

  - `"ce-claude-code-managed-settings-2026-10-06"`

  - `"ce-connectors-2026-09-16"`

  - `"ce-project-tags-2026-10-09"`

  - `"efs-2026-10-01"`

  - `"google-managed-data-controls-2026-09-01"`

  - `"mcp-client-2026-11-21"`

  - `"platform-efs-attestation-2026-11-05"`

  - `"resumption-2026-10-08"`

  - `"thinking-display-titles-2026-12-01"`

  - `"user-profiles-billing-2026-10-01"`

#### Returns

- `BetaClaudeTagDeletedBundleTarget object`

  Confirms that a Bundle was detached.

  - `type: "bundle_target_deleted"`

  - `bundle_target_id: string`

    The identifier the Bundle Target had.

  - `id: string`

    **Deprecated**: Use `bundle_target_id` instead. It always has the same value as `id`.

    The identifier the Bundle Target had.

#### Errors

Any method can also return the general [HTTP errors](https://platform.claude.com/docs/en/api/errors?sdk=http).

Each code below is the value of `error.details.error_code` in the response body.

- `api_key_scope_missing` (HTTP status 403)

  The API key lacks the scope the request needs: `read:claude_tag` for a read, `write:claude_tag` for a change.

- `claude_tag_writes_not_enabled` (HTTP status 403)

  Changes through the Claude Tag API are not enabled for the organization.

- `compliance_configuration_restricted` (HTTP status 403)

  The organization's compliance configuration does not let Claude Tag store anything new.

- `organization_level_scoped_api_key_required` (HTTP status 403)

  The credential is not a scoped API key that is bound at the organization level.

#### Example

```bash
curl https://api.anthropic.com/v1/organizations/claude_tag/bundles/$BUNDLE_ID/targets/$TARGET_ID \
    -X DELETE \
    -H 'anthropic-version: 2026-10-21' \
    -H 'anthropic-beta: experimental-claude-tag-2026-10-21' \
    -H "Authorization: Bearer $ANTHROPIC_API_KEY"
```

##### Response (200)

```json
{
  "id": "id",
  "bundle_target_id": "bundle_target_id",
  "type": "bundle_target_deleted"
}
```

## Beta › Bedrock › Agents

To set up the client, see [Claude Managed Agents for Amazon Bedrock](https://platform.claude.com/docs/en/managed-agents/amazon-bedrock?sdk=http).

### Create Agent

**POST** `/anthropic/v1/agents`

Create Agent

#### Headers

- `"anthropic-version": optional string`

  The version of the Claude API you want to use.

  Read more about versioning and our version history [here](https://platform.claude.com/docs/en/api/versioning?sdk=http).

- `"anthropic-beta": optional array of AnthropicBeta`

  This endpoint is in beta: requests must send `managed-agents-2026-04-01` in this header.

  - `string`

  - `"computer-use-2024-10-22"`

  - `"computer-use-2025-01-24"`

  - `"output-128k-2025-02-19"`

  - `"mcp-client-2025-04-04"`

  - `"mcp-client-2025-11-20"`

  - `"dev-full-thinking-2025-05-14"`

  - `"interleaved-thinking-2025-05-14"`

  - `"code-execution-2025-05-22"`

  - `"context-1m-2025-08-07"`

  - `"context-management-2025-06-27"`

  - `"model-context-window-exceeded-2025-08-26"`

  - `"fast-mode-2026-02-01"`

  - `"output-300k-2026-03-24"`

  - `"user-profiles-2026-03-24"`

  - `"user-profiles-2026-08-18"`

  - `"user-profiles-2026-09-04"`

  - `"advisor-tool-2026-03-01"`

  - `"managed-agents-2026-04-01"`

  - `"dreaming-2026-04-21"`

  - `"thinking-token-count-2026-05-13"`

  - `"server-side-fallback-2026-06-01"`

  - `"server-side-fallback-2026-07-01"`

  - `"fallback-credit-2026-06-01"`

  - `"fallback-credit-2026-07-01"`

  - `"agent-memory-2026-07-22"`

  - `"mid-conversation-tool-changes-2026-07-01"`

  - `"compact-2026-01-12"`

  - `"computer-use-2025-11-24"`

  - `"mcp-tunnels-2026-06-22"`

  - `"structured-outputs-2025-11-13"`

  - `"task-budgets-2026-03-13"`

  - `"thinking-display-updates-2026-08-18"`

  - `"mid-conversation-output-config-2026-07-01"`

  - `"thinking-binding-controls-2026-08-01"`

  - `"mid-conversation-system-clear-at-2026-08-21"`

  - `"compact-2026-09-04"`

  - `"inline-tools-2026-09-15"`

  - `"mcp-client-2026-09-15"`

  - `"ce-plugins-2026-09-01"`

  - `"spend-limit-reads-2026-09-26"`

  - `"telemetry-destinations-2026-08-11"`

  - `"webhooks-2026-10-07"`

  - `"admin-user-sign-out-2026-10-08"`

  - `"message-threads-2026-08-12"`

  - `"analytics-usage-cost-2026-08-24"`

  - `"experimental-claude-tag-2026-10-21"`

  - `"admin-ip-allowlist-2026-10-22"`

  - `"ce-claude-code-managed-settings-2026-10-06"`

  - `"ce-connectors-2026-09-16"`

  - `"ce-project-tags-2026-10-09"`

  - `"efs-2026-10-01"`

  - `"google-managed-data-controls-2026-09-01"`

  - `"mcp-client-2026-11-21"`

  - `"platform-efs-attestation-2026-11-05"`

  - `"resumption-2026-10-08"`

  - `"thinking-display-titles-2026-12-01"`

  - `"user-profiles-billing-2026-10-01"`

#### Body parameters

- `execution_identity: BetaManagedAgentsBedrockExecutionIdentityParams`

  The IAM role, in your account, that a session of this agent can take when its create-session request names no role (see the text of `execution_identity` on create session), as an object: `{"type": "aws_role", "role_arn": "<role ARN>"}`. This field is required: if a create-agent request names no role, or an empty one, Amazon Bedrock refuses it with a 400 error. This field does not limit the roles of the agent's sessions: a create-session request can name another role. It is not the execution role of the session's sandbox. Only a caller that signs in as an IAM role can send a role, so only such a caller can create an agent.

  - `BetaManagedAgentsAWSRoleExecutionIdentityParams object`

    An AWS IAM role principal.

    - `type: "aws_role"`

    - `role_arn: string`

      The IAM role's ARN, e.g. "arn:aws:iam::123456789012:role/my-agent-runner". Maximum 2048 characters.

      maxLength: 2048, pattern: ^arn:aws(-[a-z]+)*:iam::[0-9]{12}:role/[\w+=,.@/-]+$

- `model: string or BetaManagedAgentsBedrockModelConfigParams`

  Model identifier. Amazon Bedrock takes an inference profile ID, such as `us.anthropic.claude-sonnet-5-5`. The prefix of the ID, such as `us.`, `eu.` or `global.`, decides where the model runs. Amazon Bedrock refuses these with a 400 error: a Claude model name (`claude-sonnet-5-5`), an ID with no geography prefix (`anthropic.claude-sonnet-5-5`) and an inference profile ARN. Send the inference profile ID as a string, or as `id` in an object.

  - `string`

  - `BetaManagedAgentsBedrockModelConfigParams object`

    An object that defines additional configuration control over model use

    - `id: string`

      The inference profile ID of the model, such as `us.anthropic.claude-sonnet-5-5`.

      minLength: 1, maxLength: 256

    - `effort: optional "low" or "medium" or "high" or 2 more or BetaManagedAgentsEffortLow or BetaManagedAgentsEffortMedium or 3 more or null`

      How hard Claude works on each inference call. Accepts a bare level string (`"high"`) or `{"type": "high"}`. When omitted, the model's default level applies, if the model has one. An agent update that omits it and sends the stored model ID keeps the stored level, if the model still accepts that level.

      - `"low"`

        Low effort. Favors latency over reasoning depth.

      - `"medium"`

        Medium effort. Balances latency and reasoning depth.

      - `"high"`

        High effort. Favors reasoning depth.

      - `"xhigh"`

        Extra-high effort. Not all models accept this level.

      - `"max"`

        Maximum effort. Favors reasoning depth over latency.

      - `BetaManagedAgentsEffortLow object`

        Low effort. Favors latency over reasoning depth.

        - `type: "low"`

      - `BetaManagedAgentsEffortMedium object`

        Medium effort. Balances latency and reasoning depth.

        - `type: "medium"`

      - `BetaManagedAgentsEffortHigh object`

        High effort. Favors reasoning depth.

        - `type: "high"`

      - `BetaManagedAgentsEffortXHigh object`

        Extra-high effort. Not all models accept this level.

        - `type: "xhigh"`

      - `BetaManagedAgentsEffortMax object`

        Maximum effort. Favors reasoning depth over latency.

        - `type: "max"`

- `name: string`

  Human-readable name for the agent.

  minLength: 1, maxLength: 256

- `description: optional string or null`

  Description of what the agent does.

  maxLength: 2048

- `mcp_servers: optional array of BetaManagedAgentsGatewayMCPServerParams or null`

  MCP servers this agent connects to. Maximum 20. Names must be unique within the array. Every server must be referenced by an `mcp_toolset` in `tools`; unreferenced servers are rejected. Null is treated as an empty array.

  - `BetaManagedAgentsAWSAgentCoreGatewayMCPServerParams object`

    MCP server connection through an Amazon Bedrock AgentCore gateway.

    - `type: "aws_agentcore_gateway"`

    - `gateway_arn: string`

      ARN of the gateway. Each server of an agent names a different gateway.

      minLength: 1, maxLength: 2048, pattern: ^arn:aws:bedrock-agentcore:[a-z]{2}(-[a-z]+)+-[0-9]:[0-9]{12}:gateway/([0-9a-z]-?){1,48}-[0-9a-z]{10}$

    - `name: string`

      Unique name for this server, referenced by mcp_toolset configurations. 1-255 characters.

      minLength: 1, maxLength: 255

- `metadata: optional map[string]`

  Arbitrary key-value metadata. Maximum 16 pairs, keys up to 64 chars, values up to 512 chars.

- `multiagent: optional BetaManagedAgentsBedrockMultiagentParams or null`

  Multiagent orchestration configuration. Amazon Bedrock supports only the `coordinator` type: a request with any other type fails with a 400 error.

  - `BetaManagedAgentsBedrockMultiagentCoordinatorParams object`

    A coordinator topology: the session's primary thread orchestrates work by spawning session threads, each running an agent drawn from the `agents` roster.

    - `type: "coordinator"`

    - `agents: array of BetaManagedAgentsBedrockMultiagentRosterEntryParams`

      Agents the coordinator may spawn as session threads. 1–20 entries. Each entry is an agent ID string, a versioned `{"type":"agent","id","version"}` reference, or `{"type":"self"}` to allow recursive self-invocation. Entries must reference distinct agents (after resolving `self` and string forms); at most one `self`. No two entries can name agents with the same name, in any letter case. Referenced agents must exist, must not be archived, and must not themselves have `multiagent` set (depth limit 1).

      - `string`

      - `BetaManagedAgentsAgentParams object`

        Specification for an Agent. Provide a specific `version` or use the short-form `agent="agent_id"` for the most recent version

        - `type: "agent"`

        - `id: string`

          The `agent` ID.

          minLength: 1, maxLength: 128

        - `version: optional number`

          The specific `agent` version to use. Omit to use the latest version. Must be at least 1 if specified.

          format: int32

      - `BetaManagedAgentsMultiagentSelfParams object`

        Sentinel roster entry meaning "the agent that owns this configuration". Resolved server-side to a concrete agent reference.

        - `type: "self"`

- `skills: optional array of BetaManagedAgentsSandboxSkillParams or null`

  Folders of skills available to the agent. Maximum 20. Null is treated as an empty array.

  - `BetaManagedAgentsSandboxPathSkillParams object`

    A folder in the session's sandbox that contains skills. The session's agent must have the `read` tool enabled.

    - `type: "sandbox_path"`

    - `path: string`

      Absolute path of the folder. Up to 1024 printable ASCII characters, with no ".." segment and no template variable. Not `/mnt/memory` or anything under it, because sessions write there.

      minLength: 1, maxLength: 1024, pattern: ^/[\x20-\x7E]*$

  - `BetaManagedAgentsS3MountSkillParams object`

    An S3 folder that contains skills. It is mounted read-only at `mount_path` each time the session's sandbox starts. If S3 folders and files are not turned on for your account, any request that names this entry fails with a 400 error: ask your AWS contact. The session's `environment_id` must name an AgentCore Runtime on platform version V2, or an endpoint of one, and that runtime's image must be able to mount S3 folders (the Claude Managed Agents for Amazon Bedrock guide shows how to build one). Otherwise the create-session request fails with a 400 error, or every start of the sandbox fails with `s3_mount_error`. The session's agent must have the `read` tool enabled. The sandbox's execution role must be able to list and read the folder. That role is not the one in `execution_identity`.

    - `type: "s3_mount"`

    - `mount_path: string`

      Where the folder is mounted in the sandbox: a path under `/mnt/` of letters, digits, `.`, `_`, `-` and `/`, with no empty, "." or ".." segment and no trailing `/`. Up to 1024 characters, and up to 255 characters in each segment. A segment is the text between two `/`, or the text after the last `/`. Not `/mnt/workspace`, `/mnt/memory`, or anything under either.

      maxLength: 1024, pattern: ^/mnt(/[A-Za-z0-9._-]+)+$

    - `region: string`

      AWS Region of the bucket, such as `us-east-1`.

      minLength: 1, maxLength: 32, pattern: ^[a-z]{2}(-[a-z]+)+-[0-9]+$

    - `s3_uri: string`

      The S3 folder, as `s3://bucket/folder/` with one or more folder names. Up to 1024 characters, with any `{session_id}` filled in. The bucket must be a general purpose bucket. Use the bucket's name, not an access point alias. A folder name can be the template variable `{session_id}`. Send those characters as written: the service replaces them with each session's own ID when that session is created.

      maxLength: 1024, pattern: ^s3://[a-z0-9][a-z0-9.-]{1,61}[a-z0-9](/(\{session_id\}|[A-Za-z0-9][A-Za-z0-9._-]{0,254}))+/?$

- `system: optional string or null`

  System prompt for the agent.

  maxLength: 100000

- `tools: optional array of BetaManagedAgentsBedrockAgentToolParams or null`

  Tool configurations available to the agent. Maximum 256. Null is treated as an empty array. `web_fetch` and `web_search` are not supported on Amazon Bedrock: a `configs` entry that names either fails with a 400 error.

  - `BetaManagedAgentsAgentToolset20260401Params object`

    Configuration for built-in agent tools. Use this to enable or disable groups of tools available to the agent.

    - `type: "agent_toolset_20260401"`

    - `configs: optional array of BetaManagedAgentsAgentToolConfigParams`

      Per-tool configuration overrides.

      - `BetaManagedAgentsBashToolConfigParams object`

        Configuration override for the bash tool.

        - `type: optional "bash"`

        - `name: "bash"`

          Must be "bash".

        - `enabled: optional boolean or null`

          Whether this tool is enabled and available to Claude. Overrides the default_config setting.

        - `permission_policy: optional BetaManagedAgentsAlwaysAllowPolicy or BetaManagedAgentsAlwaysAskPolicy or BetaManagedAgentsAutoPolicy or null`

          Permission policy for this tool. Controls whether tool calls are auto-approved or require confirmation.

          - `BetaManagedAgentsAlwaysAllowPolicy object`

            Tool calls are automatically approved without user confirmation.

            - `type: "always_allow"`

          - `BetaManagedAgentsAlwaysAskPolicy object`

            Tool calls require user confirmation before execution.

            - `type: "always_ask"`

          - `BetaManagedAgentsAutoPolicy object`

            The server decides each tool call individually: it judges, from the tool, its input, and the session content so far, whether the call is safe to execute or high-risk, and evaluates it to allow when judged safe and to deny when judged high-risk. A call the server cannot reach a judgement on evaluates to ask, or for some causes to deny, for example when the organization is out of credits or has reached a spend limit.

            - `type: "auto"`

      - `BetaManagedAgentsEditToolConfigParams object`

        Configuration override for the edit tool.

        - `type: optional "edit"`

        - `name: "edit"`

          Must be "edit".

        - `enabled: optional boolean or null`

          Whether this tool is enabled and available to Claude. Overrides the default_config setting.

        - `permission_policy: optional BetaManagedAgentsAlwaysAllowPolicy or BetaManagedAgentsAlwaysAskPolicy or BetaManagedAgentsAutoPolicy or null`

          Permission policy for this tool. Controls whether tool calls are auto-approved or require confirmation.

          - `BetaManagedAgentsAlwaysAllowPolicy object`

            Tool calls are automatically approved without user confirmation.

          - `BetaManagedAgentsAlwaysAskPolicy object`

            Tool calls require user confirmation before execution.

          - `BetaManagedAgentsAutoPolicy object`

            The server decides each tool call individually: it judges, from the tool, its input, and the session content so far, whether the call is safe to execute or high-risk, and evaluates it to allow when judged safe and to deny when judged high-risk. A call the server cannot reach a judgement on evaluates to ask, or for some causes to deny, for example when the organization is out of credits or has reached a spend limit.

      - `BetaManagedAgentsReadToolConfigParams object`

        Configuration override for the read tool.

        - `type: optional "read"`

        - `name: "read"`

          Must be "read".

        - `enabled: optional boolean or null`

          Whether this tool is enabled and available to Claude. Overrides the default_config setting.

        - `permission_policy: optional BetaManagedAgentsAlwaysAllowPolicy or BetaManagedAgentsAlwaysAskPolicy or BetaManagedAgentsAutoPolicy or null`

          Permission policy for this tool. Controls whether tool calls are auto-approved or require confirmation.

          - `BetaManagedAgentsAlwaysAllowPolicy object`

            Tool calls are automatically approved without user confirmation.

          - `BetaManagedAgentsAlwaysAskPolicy object`

            Tool calls require user confirmation before execution.

          - `BetaManagedAgentsAutoPolicy object`

            The server decides each tool call individually: it judges, from the tool, its input, and the session content so far, whether the call is safe to execute or high-risk, and evaluates it to allow when judged safe and to deny when judged high-risk. A call the server cannot reach a judgement on evaluates to ask, or for some causes to deny, for example when the organization is out of credits or has reached a spend limit.

      - `BetaManagedAgentsWriteToolConfigParams object`

        Configuration override for the write tool.

        - `type: optional "write"`

        - `name: "write"`

          Must be "write".

        - `enabled: optional boolean or null`

          Whether this tool is enabled and available to Claude. Overrides the default_config setting.

        - `permission_policy: optional BetaManagedAgentsAlwaysAllowPolicy or BetaManagedAgentsAlwaysAskPolicy or BetaManagedAgentsAutoPolicy or null`

          Permission policy for this tool. Controls whether tool calls are auto-approved or require confirmation.

          - `BetaManagedAgentsAlwaysAllowPolicy object`

            Tool calls are automatically approved without user confirmation.

          - `BetaManagedAgentsAlwaysAskPolicy object`

            Tool calls require user confirmation before execution.

          - `BetaManagedAgentsAutoPolicy object`

            The server decides each tool call individually: it judges, from the tool, its input, and the session content so far, whether the call is safe to execute or high-risk, and evaluates it to allow when judged safe and to deny when judged high-risk. A call the server cannot reach a judgement on evaluates to ask, or for some causes to deny, for example when the organization is out of credits or has reached a spend limit.

      - `BetaManagedAgentsGlobToolConfigParams object`

        Configuration override for the glob tool.

        - `type: optional "glob"`

        - `name: "glob"`

          Must be "glob".

        - `enabled: optional boolean or null`

          Whether this tool is enabled and available to Claude. Overrides the default_config setting.

        - `permission_policy: optional BetaManagedAgentsAlwaysAllowPolicy or BetaManagedAgentsAlwaysAskPolicy or BetaManagedAgentsAutoPolicy or null`

          Permission policy for this tool. Controls whether tool calls are auto-approved or require confirmation.

          - `BetaManagedAgentsAlwaysAllowPolicy object`

            Tool calls are automatically approved without user confirmation.

          - `BetaManagedAgentsAlwaysAskPolicy object`

            Tool calls require user confirmation before execution.

          - `BetaManagedAgentsAutoPolicy object`

            The server decides each tool call individually: it judges, from the tool, its input, and the session content so far, whether the call is safe to execute or high-risk, and evaluates it to allow when judged safe and to deny when judged high-risk. A call the server cannot reach a judgement on evaluates to ask, or for some causes to deny, for example when the organization is out of credits or has reached a spend limit.

      - `BetaManagedAgentsGrepToolConfigParams object`

        Configuration override for the grep tool.

        - `type: optional "grep"`

        - `name: "grep"`

          Must be "grep".

        - `enabled: optional boolean or null`

          Whether this tool is enabled and available to Claude. Overrides the default_config setting.

        - `permission_policy: optional BetaManagedAgentsAlwaysAllowPolicy or BetaManagedAgentsAlwaysAskPolicy or BetaManagedAgentsAutoPolicy or null`

          Permission policy for this tool. Controls whether tool calls are auto-approved or require confirmation.

          - `BetaManagedAgentsAlwaysAllowPolicy object`

            Tool calls are automatically approved without user confirmation.

          - `BetaManagedAgentsAlwaysAskPolicy object`

            Tool calls require user confirmation before execution.

          - `BetaManagedAgentsAutoPolicy object`

            The server decides each tool call individually: it judges, from the tool, its input, and the session content so far, whether the call is safe to execute or high-risk, and evaluates it to allow when judged safe and to deny when judged high-risk. A call the server cannot reach a judgement on evaluates to ask, or for some causes to deny, for example when the organization is out of credits or has reached a spend limit.

      - `BetaManagedAgentsWebFetchToolConfigParams object`

        Configuration override for the web_fetch tool.

        - `type: optional "web_fetch"`

        - `name: "web_fetch"`

          Must be "web_fetch".

        - `allowed_domains: optional array of string`

          Only fetch URLs whose host is one of these domains or a subdomain of one. Each entry is a plain hostname like "docs.example.com" (no scheme, port, or path). At most 64 entries; an empty list is rejected (omit the field instead). Cannot be combined with blocked_domains.

        - `blocked_domains: optional array of string`

          Never fetch URLs whose host is one of these domains or a subdomain of one. Each entry is a plain hostname like "ads.example.com" (no scheme, port, or path). At most 64 entries; an empty list is rejected (omit the field instead). Cannot be combined with allowed_domains.

        - `enabled: optional boolean or null`

          Whether this tool is enabled and available to Claude. Overrides the default_config setting.

        - `max_content_tokens: optional number or null`

          Maximum number of tokens of fetched text content to include in context per call. Does not apply to binary content such as PDFs.

          format: int32

        - `permission_policy: optional BetaManagedAgentsAlwaysAllowPolicy or BetaManagedAgentsAlwaysAskPolicy or BetaManagedAgentsAutoPolicy or null`

          Permission policy for this tool. Controls whether tool calls are auto-approved or require confirmation.

          - `BetaManagedAgentsAlwaysAllowPolicy object`

            Tool calls are automatically approved without user confirmation.

          - `BetaManagedAgentsAlwaysAskPolicy object`

            Tool calls require user confirmation before execution.

          - `BetaManagedAgentsAutoPolicy object`

            The server decides each tool call individually: it judges, from the tool, its input, and the session content so far, whether the call is safe to execute or high-risk, and evaluates it to allow when judged safe and to deny when judged high-risk. A call the server cannot reach a judgement on evaluates to ask, or for some causes to deny, for example when the organization is out of credits or has reached a spend limit.

        - `url_sources: optional BetaManagedAgentsWebFetchURLSourcesParams or null`

          Which sources contribute URLs the tool may fetch. Omit to allow every source.

          - `client_tool_results: optional BetaManagedAgentsWebFetchURLSourceToolFilterParams or null`

            Which custom tools' results contribute URLs that may be fetched: "all" (the default), "none", or an only or except list. Each name in a list must be a custom tool in the same tools array.

            - `BetaManagedAgentsWebFetchURLSourceShorthand = "all" or "none"`

              String form of a url_sources value that has no field other than its type: "all" means {"type": "all"} and "none" means {"type": "none"}.

              - `"all"`

              - `"none"`

            - `BetaManagedAgentsWebFetchURLSourceToolFilter = BetaManagedAgentsWebFetchURLSourceAll or BetaManagedAgentsWebFetchURLSourceNone or BetaManagedAgentsWebFetchURLSourceOnly or BetaManagedAgentsWebFetchURLSourceExcept`

              Which tools' results contribute URLs that may be fetched.

              - `BetaManagedAgentsWebFetchURLSourceAll object`

                Every URL from this source may be fetched. This is the default.

                - `type: "all"`

              - `BetaManagedAgentsWebFetchURLSourceNone object`

                This source contributes no URLs that may be fetched.

                - `type: "none"`

              - `BetaManagedAgentsWebFetchURLSourceOnly object`

                Only the named tools' results contribute URLs that may be fetched.

                - `type: "only"`

                - `tools: array of BetaManagedAgentsWebFetchURLSourceToolReference`

                  The tools whose results contribute. Between 1 and 128 entries, each with a different name. An empty list is rejected; use "none" to allow no tool's results.

                  - `type: "tool_reference"`

                    Must be "tool_reference".

                  - `name: string`

                    Name of the tool. Compared exactly, so upper and lower case letters are different.

                    minLength: 1, maxLength: 128

              - `BetaManagedAgentsWebFetchURLSourceExcept object`

                Every tool's results contribute URLs that may be fetched, except the named tools' results.

                - `type: "except"`

                - `tools: array of BetaManagedAgentsWebFetchURLSourceToolReference`

                  The tools whose results do not contribute. Between 1 and 128 entries, each with a different name. An empty list is rejected; use "all" to leave out no tool's results.

                  - `type: "tool_reference"`

                    Must be "tool_reference".

                  - `name: string`

                    Name of the tool. Compared exactly, so upper and lower case letters are different.

                    minLength: 1, maxLength: 128

          - `server_tool_results: optional BetaManagedAgentsWebFetchURLSourceToolFilterParams or null`

            Which of the web_search and web_fetch tools' results contribute URLs that may be fetched: "all" (the default), "none", or an only or except list. Each name in a list must be "web_search" or "web_fetch".

          - `user_input: optional BetaManagedAgentsWebFetchURLSourceUserInputParams or null`

            Whether URLs in the text of user messages may be fetched: "all" (the default) or "none".

            - `BetaManagedAgentsWebFetchURLSourceShorthand = "all" or "none"`

              String form of a url_sources value that has no field other than its type: "all" means {"type": "all"} and "none" means {"type": "none"}.

            - `BetaManagedAgentsWebFetchURLSourceUserInput = BetaManagedAgentsWebFetchURLSourceAll or BetaManagedAgentsWebFetchURLSourceNone`

              Whether URLs in the text of user messages may be fetched.

              - `BetaManagedAgentsWebFetchURLSourceAll object`

                Every URL from this source may be fetched. This is the default.

              - `BetaManagedAgentsWebFetchURLSourceNone object`

                This source contributes no URLs that may be fetched.

      - `BetaManagedAgentsWebSearchToolConfigParams object`

        Configuration override for the web_search tool.

        - `type: optional "web_search"`

        - `name: "web_search"`

          Must be "web_search".

        - `allowed_domains: optional array of string`

          Only return search results whose host is one of these domains or a subdomain of one. Each entry is a plain hostname like "docs.example.com" (no scheme or port; an optional path suffix is accepted). At most 64 entries; an empty list is rejected (omit the field instead). Cannot be combined with blocked_domains.

        - `blocked_domains: optional array of string`

          Never return search results whose host is one of these domains or a subdomain of one. Each entry is a plain hostname like "ads.example.com" (no scheme or port; an optional path suffix is accepted). At most 64 entries; an empty list is rejected (omit the field instead). Cannot be combined with allowed_domains.

        - `enabled: optional boolean or null`

          Whether this tool is enabled and available to Claude. Overrides the default_config setting.

        - `permission_policy: optional BetaManagedAgentsAlwaysAllowPolicy or BetaManagedAgentsAlwaysAskPolicy or BetaManagedAgentsAutoPolicy or null`

          Permission policy for this tool. Controls whether tool calls are auto-approved or require confirmation.

          - `BetaManagedAgentsAlwaysAllowPolicy object`

            Tool calls are automatically approved without user confirmation.

          - `BetaManagedAgentsAlwaysAskPolicy object`

            Tool calls require user confirmation before execution.

          - `BetaManagedAgentsAutoPolicy object`

            The server decides each tool call individually: it judges, from the tool, its input, and the session content so far, whether the call is safe to execute or high-risk, and evaluates it to allow when judged safe and to deny when judged high-risk. A call the server cannot reach a judgement on evaluates to ask, or for some causes to deny, for example when the organization is out of credits or has reached a spend limit.

        - `user_location: optional BetaManagedAgentsUserLocation or null`

          Approximate user location for search result localization.

          - `type: "approximate"`

            Location precision. Only "approximate" is supported.

          - `city: optional string or null`

            City name.

            minLength: 1, maxLength: 255

          - `country: optional string or null`

            Two-letter ISO 3166-1 country code, uppercase.

            pattern: ^[A-Z]{2}$

          - `region: optional string or null`

            Region or state name.

            minLength: 1, maxLength: 255

          - `timezone: optional string or null`

            IANA timezone identifier, e.g. "America/Los_Angeles".

            minLength: 1, maxLength: 255

    - `default_config: optional BetaManagedAgentsAgentToolsetDefaultConfigParams or null`

      Default configuration applied to all tools in this set.

      - `enabled: optional boolean or null`

        Whether tools are enabled and available to Claude by default. Defaults to true if not specified.

      - `permission_policy: optional BetaManagedAgentsAlwaysAllowPolicy or BetaManagedAgentsAlwaysAskPolicy or BetaManagedAgentsAutoPolicy or null`

        Default permission policy for tools. Controls whether tool calls are auto-approved or require confirmation.

        - `BetaManagedAgentsAlwaysAllowPolicy object`

          Tool calls are automatically approved without user confirmation.

        - `BetaManagedAgentsAlwaysAskPolicy object`

          Tool calls require user confirmation before execution.

        - `BetaManagedAgentsAutoPolicy object`

          The server decides each tool call individually: it judges, from the tool, its input, and the session content so far, whether the call is safe to execute or high-risk, and evaluates it to allow when judged safe and to deny when judged high-risk. A call the server cannot reach a judgement on evaluates to ask, or for some causes to deny, for example when the organization is out of credits or has reached a spend limit.

  - `BetaManagedAgentsMCPToolsetParams object`

    Configuration for tools from an MCP server defined in `mcp_servers`.

    - `type: "mcp_toolset"`

    - `mcp_server_name: string`

      Name of the MCP server. Must match a server name from the mcp_servers array. 1-255 characters.

      minLength: 1, maxLength: 255

    - `configs: optional array of BetaManagedAgentsMCPToolConfigParams`

      Per-tool configuration overrides.

      - `name: string`

        Name of the MCP tool to configure. 1-128 characters.

        minLength: 1, maxLength: 128

      - `enabled: optional boolean or null`

        Whether this tool is enabled. Overrides the `default_config` setting.

      - `permission_policy: optional BetaManagedAgentsAlwaysAllowPolicy or BetaManagedAgentsAlwaysAskPolicy or BetaManagedAgentsAutoPolicy or null`

        Permission policy for this tool. Overrides the `default_config` setting.

        - `BetaManagedAgentsAlwaysAllowPolicy object`

          Tool calls are automatically approved without user confirmation.

        - `BetaManagedAgentsAlwaysAskPolicy object`

          Tool calls require user confirmation before execution.

        - `BetaManagedAgentsAutoPolicy object`

          The server decides each tool call individually: it judges, from the tool, its input, and the session content so far, whether the call is safe to execute or high-risk, and evaluates it to allow when judged safe and to deny when judged high-risk. A call the server cannot reach a judgement on evaluates to ask, or for some causes to deny, for example when the organization is out of credits or has reached a spend limit.

    - `default_config: optional BetaManagedAgentsMCPToolsetDefaultConfigParams or null`

      Default configuration for all tools from this server.

      - `enabled: optional boolean or null`

        Whether tools are enabled by default. Defaults to true if not specified.

      - `permission_policy: optional BetaManagedAgentsAlwaysAllowPolicy or BetaManagedAgentsAlwaysAskPolicy or BetaManagedAgentsAutoPolicy or null`

        Default permission policy for tools from this server.

        - `BetaManagedAgentsAlwaysAllowPolicy object`

          Tool calls are automatically approved without user confirmation.

        - `BetaManagedAgentsAlwaysAskPolicy object`

          Tool calls require user confirmation before execution.

        - `BetaManagedAgentsAutoPolicy object`

          The server decides each tool call individually: it judges, from the tool, its input, and the session content so far, whether the call is safe to execute or high-risk, and evaluates it to allow when judged safe and to deny when judged high-risk. A call the server cannot reach a judgement on evaluates to ask, or for some causes to deny, for example when the organization is out of credits or has reached a spend limit.

  - `BetaManagedAgentsCustomToolParams object`

    A custom tool that the API client runs rather than the agent. Calls reach the client as `agent.custom_tool_use` events, and each event says what the client does next. The tool's `permission_policy` sets how the server decides each call: it allows the call (`always_allow`), asks for a `user.tool_confirmation` first (`always_ask`), or judges each call and can allow it, ask or refuse it (`auto`).

    - `type: "custom"`

    - `description: string`

      Description of what the tool does, shown to the agent to help it decide when to use the tool.

      minLength: 1

    - `input_schema: BetaManagedAgentsCustomToolInputSchema`

      JSON Schema defining the expected input parameters for the tool.

      - `type: "object"`

      - `properties: optional map[unknown] or null`

      - `required: optional array of string or null`

    - `name: string`

      Unique name for the tool. 1-128 characters; letters, digits, underscores, and hyphens.

      minLength: 1, maxLength: 128, pattern: ^[a-zA-Z0-9_-]{1,128}$

    - `permission_policy: optional BetaManagedAgentsAlwaysAllowPolicy or BetaManagedAgentsAlwaysAskPolicy or BetaManagedAgentsAutoPolicy or null`

      Permission policy for this tool, evaluated by the server for each call. The decision is in `evaluated_permission` on the call's `agent.custom_tool_use` event. On allow the client runs the tool and sends `user.custom_tool_result`. On ask the client first answers with `user.tool_confirmation` naming the event id and, if it allowed the call, runs the tool and sends `user.custom_tool_result` for the same id. On deny the client does not run the tool: the server closes the call with an error result itself, any result the client sends for that id has no effect, and the agent continues. Defaults to always_allow.

      - `BetaManagedAgentsAlwaysAllowPolicy object`

        Tool calls are automatically approved without user confirmation.

      - `BetaManagedAgentsAlwaysAskPolicy object`

        Tool calls require user confirmation before execution.

      - `BetaManagedAgentsAutoPolicy object`

        The server decides each tool call individually: it judges, from the tool, its input, and the session content so far, whether the call is safe to execute or high-risk, and evaluates it to allow when judged safe and to deny when judged high-risk. A call the server cannot reach a judgement on evaluates to ask, or for some causes to deny, for example when the organization is out of credits or has reached a spend limit.

  - `BetaManagedAgentsMemoryToolset20261030Params object`

    Gives an agent the memory tools, through which it reads and writes the memory stores attached to its session. An entry with `type` alone enables every memory tool with `always_allow`.

    A thread is offered a memory tool only if its own agent's entry enables it and the session has a `memory_store` resource. A writing tool also needs a store attached `read_write`.

    - `type: "memory_toolset_20261030"`

    - `configs: optional array of BetaManagedAgentsMemoryToolConfigParams or null`

      Per-tool configuration overrides. Null is treated as an empty array.

      - `type: optional BetaManagedAgentsMemoryToolName`

        Optional. Must equal `name`.

        - `"memory_list"`

        - `"memory_read"`

        - `"memory_search"`

        - `"memory_write"`

        - `"memory_str_replace"`

        - `"memory_append"`

        - `"memory_delete"`

      - `name: BetaManagedAgentsMemoryToolName`

        The memory tool this entry configures. At most one entry per tool.

      - `enabled: optional boolean or null`

        Whether this tool is enabled and available to Claude. Overrides the default_config setting.

      - `permission_policy: optional BetaManagedAgentsAlwaysAllowPolicy or BetaManagedAgentsAlwaysAskPolicy or BetaManagedAgentsAutoPolicy or null`

        Permission policy for this tool. Overrides the default_config setting.

        - `BetaManagedAgentsAlwaysAllowPolicy object`

          Tool calls are automatically approved without user confirmation.

        - `BetaManagedAgentsAlwaysAskPolicy object`

          Tool calls require user confirmation before execution.

        - `BetaManagedAgentsAutoPolicy object`

          The server decides each tool call individually: it judges, from the tool, its input, and the session content so far, whether the call is safe to execute or high-risk, and evaluates it to allow when judged safe and to deny when judged high-risk. A call the server cannot reach a judgement on evaluates to ask, or for some causes to deny, for example when the organization is out of credits or has reached a spend limit.

    - `default_config: optional BetaManagedAgentsAgentToolsetDefaultConfigParams or null`

      Default configuration applied to all tools in this set. Defaults: `enabled` true, `permission_policy` `always_allow`.

#### Returns

- `BetaManagedAgentsBedrockAgent object`

  A Managed Agents `agent` on Amazon Bedrock.

  - `type: "agent"`

  - `id: string`

    Unique identifier of the agent.

    pattern: ^agent_(local_)?01[1-9A-HJ-NP-Za-km-z]{22}$

  - `archived_at: string or null`

    When the agent was archived. Null if not archived.

    format: date-time

  - `created_at: string`

    When version 1 was created. The same on every version.

    format: date-time

  - `created_by: BetaManagedAgentsCallerIdentity or null`

    The caller that created the agent. The same on every version. Null when no creator was recorded.

    - `BetaManagedAgentsPersonActor object`

      A person who signed in through an identity provider.

      - `type: "person_actor"`

      - `issuer: string`

        The person's identity provider.

        maxLength: 512

      - `subject: string`

        The person's subject at that identity provider.

        maxLength: 1024

    - `BetaManagedAgentsRoleActor object`

      An IAM role.

      - `type: "role_actor"`

      - `arn: string`

        The IAM role's ARN.

        maxLength: 768

      - `role_id: string`

        The IAM role's unique ID.

        maxLength: 128

    - `BetaManagedAgentsIAMUserActor object`

      An IAM user.

      - `type: "iam_user_actor"`

      - `arn: string`

        The IAM user's ARN at the time of the request. Renaming the user changes its ARN and not its ID.

        maxLength: 768

      - `iam_user_id: string`

        The IAM user's unique ID.

        maxLength: 128

    - `BetaManagedAgentsRootUserActor object`

      The root user of an AWS account.

      - `type: "root_user_actor"`

      - `arn: string`

        The root user's ARN.

        maxLength: 768

  - `description: string or null`

    Description of what the agent does. Null until set.

  - `mcp_servers: array of BetaManagedAgentsGatewayMCPServer`

    MCP servers the agent connects to.

    - `BetaManagedAgentsAWSAgentCoreGatewayMCPServer object`

      MCP server connection through an Amazon Bedrock AgentCore gateway as returned in API responses.

      - `type: "aws_agentcore_gateway"`

      - `gateway_arn: string`

        ARN of the gateway.

      - `name: string`

        Unique name of this server, referenced by mcp_toolset configurations.

  - `metadata: map[string]`

    Arbitrary key-value metadata.

  - `model: BetaManagedAgentsModelConfig`

    Model the agent uses.

    - `id: BetaManagedAgentsModel`

      The model that will power your agent.

      See [models](https://docs.anthropic.com/en/docs/models-overview) for additional details and options.

      - `"claude-opus-5-6"`

        Powerful intelligence for coding, knowledge work, and long-running agents

      - `"claude-sonnet-5-6"`

        Efficient model for coding and agents

      - `"claude-fable-5-2"`

        Built for the most ambitious work in coding, enterprise workflows, and the sciences

      - `"claude-haiku-5-5"`

        Fastest model for high-volume, real-time tasks

      - `"claude-sonnet-5-5"`

        Efficient model for coding and agents

      - `"claude-opus-5-5"`

        Powerful intelligence for coding, knowledge work, and long-running agents

      - `"claude-fable-5-1"`

        Frontier intelligence for ambitious tasks across coding, scientific discovery, and enterprise workflows

      - `"claude-sonnet-5"`

        Efficient model for coding and agents

      - `"claude-fable-5"`

        Next generation of intelligence for the hardest knowledge work and coding problems

      - `"claude-opus-5"`

        Powerful intelligence for long-running agents and coding

      - `"claude-opus-4-8"`

        Powerful intelligence for long-running agents and coding

      - `"claude-opus-4-7"`

        Powerful intelligence for long-running agents and coding

      - `"claude-opus-4-6"`

        Powerful intelligence for long-running agents and coding

      - `"claude-sonnet-4-6"`

        Best combination of speed and intelligence

      - `"claude-haiku-4-5"`

      - `"claude-haiku-4-5-20251001"`

      - `"claude-opus-4-5"`

        **Deprecated**: Will reach end-of-life on January 22, 2027. Please migrate to claude-opus-5-5. Visit https://docs.anthropic.com/en/docs/resources/model-deprecations for more information.

        Powerful intelligence for long-running agents and coding

      - `"claude-opus-4-5-20251101"`

        **Deprecated**: Will reach end-of-life on January 22, 2027. Please migrate to claude-opus-5-5. Visit https://docs.anthropic.com/en/docs/resources/model-deprecations for more information.

        Powerful intelligence for long-running agents and coding

      - `string`

    - `effort: optional BetaManagedAgentsEffortLow or BetaManagedAgentsEffortMedium or BetaManagedAgentsEffortHigh or 2 more`

      How hard Claude works on each inference call. One of `low`, `medium`, `high`, `xhigh`, `max`. Always present; resolved to the per-model default at save time when not supplied.

      - `BetaManagedAgentsEffortLow object`

        Low effort. Favors latency over reasoning depth.

        - `type: "low"`

      - `BetaManagedAgentsEffortMedium object`

        Medium effort. Balances latency and reasoning depth.

        - `type: "medium"`

      - `BetaManagedAgentsEffortHigh object`

        High effort. Favors reasoning depth.

        - `type: "high"`

      - `BetaManagedAgentsEffortXHigh object`

        Extra-high effort. Not all models accept this level.

        - `type: "xhigh"`

      - `BetaManagedAgentsEffortMax object`

        Maximum effort. Favors reasoning depth over latency.

        - `type: "max"`

    - `inference_geo: optional string`

      Geographic region for model inference. When unset, requests fall through to the workspace's default_inference_geo.

    - `speed: optional "standard" or "fast"`

      Inference speed mode. `fast` provides significantly faster output token generation at premium pricing. Defaults to `standard`. Not all models support `fast`; invalid combinations are rejected at create time.

      - `"standard"`

      - `"fast"`

  - `multiagent: BetaManagedAgentsBedrockMultiagent or null`

    Multiagent orchestration configuration. Null when the agent is single-threaded.

    - `BetaManagedAgentsBedrockMultiagentCoordinator object`

      Resolved coordinator topology with a concrete agent roster.

      - `type: "coordinator"`

      - `agents: array of BetaManagedAgentsBedrockMultiagentRosterEntry`

        Agents the coordinator may spawn as session threads, each resolved to a specific version.

        - `BetaManagedAgentsAgentReference object`

          A resolved agent reference with a concrete version.

          - `type: "agent"`

          - `id: string`

          - `version: number`

            format: int32

  - `name: string`

    Human-readable name of the agent.

  - `resource_arn: string or null`

    ARN of the agent itself, not of an IAM role. It never changes. Null for an agent that was created without one.

    maxLength: 512

  - `skills: array of BetaManagedAgentsSandboxSkill`

    Folders of skills available to the agent.

    - `BetaManagedAgentsSandboxPathSkill object`

      A folder in the session's sandbox that contains skills, as returned in API responses.

      - `type: "sandbox_path"`

      - `path: string`

        Absolute path of the folder.

    - `BetaManagedAgentsS3MountSkill object`

      An S3 folder that contains skills, as returned in API responses.

      - `type: "s3_mount"`

      - `mount_path: string`

        Where the folder is mounted in the sandbox.

      - `region: string`

        AWS Region of the bucket.

      - `s3_uri: string`

        The S3 folder, with exactly one trailing `/`. `{session_id}` is returned as written.

  - `system: string or null`

    System prompt. Null until set.

  - `tools: array of BetaManagedAgentsBedrockAgentTool`

    Tool configurations available to the agent, with every default filled in.

    - `BetaManagedAgentsAgentToolset20260401 object`

      - `type: "agent_toolset_20260401"`

      - `configs: array of BetaManagedAgentsAgentToolConfig`

        - `BetaManagedAgentsBashToolConfig object`

          Configuration for the bash tool.

          - `type: "bash"`

          - `enabled: boolean`

          - `name: "bash"`

          - `permission_policy: BetaManagedAgentsAlwaysAllowPolicy or BetaManagedAgentsAlwaysAskPolicy or BetaManagedAgentsAutoPolicy`

            Permission policy for tool execution.

            - `BetaManagedAgentsAlwaysAllowPolicy object`

              Tool calls are automatically approved without user confirmation.

              - `type: "always_allow"`

            - `BetaManagedAgentsAlwaysAskPolicy object`

              Tool calls require user confirmation before execution.

              - `type: "always_ask"`

            - `BetaManagedAgentsAutoPolicy object`

              The server decides each tool call individually: it judges, from the tool, its input, and the session content so far, whether the call is safe to execute or high-risk, and evaluates it to allow when judged safe and to deny when judged high-risk. A call the server cannot reach a judgement on evaluates to ask, or for some causes to deny, for example when the organization is out of credits or has reached a spend limit.

              - `type: "auto"`

        - `BetaManagedAgentsEditToolConfig object`

          Configuration for the edit tool.

          - `type: "edit"`

          - `enabled: boolean`

          - `name: "edit"`

          - `permission_policy: BetaManagedAgentsAlwaysAllowPolicy or BetaManagedAgentsAlwaysAskPolicy or BetaManagedAgentsAutoPolicy`

            Permission policy for tool execution.

            - `BetaManagedAgentsAlwaysAllowPolicy object`

              Tool calls are automatically approved without user confirmation.

            - `BetaManagedAgentsAlwaysAskPolicy object`

              Tool calls require user confirmation before execution.

            - `BetaManagedAgentsAutoPolicy object`

              The server decides each tool call individually: it judges, from the tool, its input, and the session content so far, whether the call is safe to execute or high-risk, and evaluates it to allow when judged safe and to deny when judged high-risk. A call the server cannot reach a judgement on evaluates to ask, or for some causes to deny, for example when the organization is out of credits or has reached a spend limit.

        - `BetaManagedAgentsReadToolConfig object`

          Configuration for the read tool.

          - `type: "read"`

          - `enabled: boolean`

          - `name: "read"`

          - `permission_policy: BetaManagedAgentsAlwaysAllowPolicy or BetaManagedAgentsAlwaysAskPolicy or BetaManagedAgentsAutoPolicy`

            Permission policy for tool execution.

            - `BetaManagedAgentsAlwaysAllowPolicy object`

              Tool calls are automatically approved without user confirmation.

            - `BetaManagedAgentsAlwaysAskPolicy object`

              Tool calls require user confirmation before execution.

            - `BetaManagedAgentsAutoPolicy object`

              The server decides each tool call individually: it judges, from the tool, its input, and the session content so far, whether the call is safe to execute or high-risk, and evaluates it to allow when judged safe and to deny when judged high-risk. A call the server cannot reach a judgement on evaluates to ask, or for some causes to deny, for example when the organization is out of credits or has reached a spend limit.

        - `BetaManagedAgentsWriteToolConfig object`

          Configuration for the write tool.

          - `type: "write"`

          - `enabled: boolean`

          - `name: "write"`

          - `permission_policy: BetaManagedAgentsAlwaysAllowPolicy or BetaManagedAgentsAlwaysAskPolicy or BetaManagedAgentsAutoPolicy`

            Permission policy for tool execution.

            - `BetaManagedAgentsAlwaysAllowPolicy object`

              Tool calls are automatically approved without user confirmation.

            - `BetaManagedAgentsAlwaysAskPolicy object`

              Tool calls require user confirmation before execution.

            - `BetaManagedAgentsAutoPolicy object`

              The server decides each tool call individually: it judges, from the tool, its input, and the session content so far, whether the call is safe to execute or high-risk, and evaluates it to allow when judged safe and to deny when judged high-risk. A call the server cannot reach a judgement on evaluates to ask, or for some causes to deny, for example when the organization is out of credits or has reached a spend limit.

        - `BetaManagedAgentsGlobToolConfig object`

          Configuration for the glob tool.

          - `type: "glob"`

          - `enabled: boolean`

          - `name: "glob"`

          - `permission_policy: BetaManagedAgentsAlwaysAllowPolicy or BetaManagedAgentsAlwaysAskPolicy or BetaManagedAgentsAutoPolicy`

            Permission policy for tool execution.

            - `BetaManagedAgentsAlwaysAllowPolicy object`

              Tool calls are automatically approved without user confirmation.

            - `BetaManagedAgentsAlwaysAskPolicy object`

              Tool calls require user confirmation before execution.

            - `BetaManagedAgentsAutoPolicy object`

              The server decides each tool call individually: it judges, from the tool, its input, and the session content so far, whether the call is safe to execute or high-risk, and evaluates it to allow when judged safe and to deny when judged high-risk. A call the server cannot reach a judgement on evaluates to ask, or for some causes to deny, for example when the organization is out of credits or has reached a spend limit.

        - `BetaManagedAgentsGrepToolConfig object`

          Configuration for the grep tool.

          - `type: "grep"`

          - `enabled: boolean`

          - `name: "grep"`

          - `permission_policy: BetaManagedAgentsAlwaysAllowPolicy or BetaManagedAgentsAlwaysAskPolicy or BetaManagedAgentsAutoPolicy`

            Permission policy for tool execution.

            - `BetaManagedAgentsAlwaysAllowPolicy object`

              Tool calls are automatically approved without user confirmation.

            - `BetaManagedAgentsAlwaysAskPolicy object`

              Tool calls require user confirmation before execution.

            - `BetaManagedAgentsAutoPolicy object`

              The server decides each tool call individually: it judges, from the tool, its input, and the session content so far, whether the call is safe to execute or high-risk, and evaluates it to allow when judged safe and to deny when judged high-risk. A call the server cannot reach a judgement on evaluates to ask, or for some causes to deny, for example when the organization is out of credits or has reached a spend limit.

        - `BetaManagedAgentsWebFetchToolConfig object`

          Configuration for the web_fetch tool.

          - `type: "web_fetch"`

          - `enabled: boolean`

          - `name: "web_fetch"`

          - `permission_policy: BetaManagedAgentsAlwaysAllowPolicy or BetaManagedAgentsAlwaysAskPolicy or BetaManagedAgentsAutoPolicy`

            Permission policy for tool execution.

            - `BetaManagedAgentsAlwaysAllowPolicy object`

              Tool calls are automatically approved without user confirmation.

            - `BetaManagedAgentsAlwaysAskPolicy object`

              Tool calls require user confirmation before execution.

            - `BetaManagedAgentsAutoPolicy object`

              The server decides each tool call individually: it judges, from the tool, its input, and the session content so far, whether the call is safe to execute or high-risk, and evaluates it to allow when judged safe and to deny when judged high-risk. A call the server cannot reach a judgement on evaluates to ask, or for some causes to deny, for example when the organization is out of credits or has reached a spend limit.

          - `url_sources: BetaManagedAgentsWebFetchURLSources or null`

            Which sources contribute URLs the tool may fetch, always in the object form. Null when not set, which allows every source.

            - `client_tool_results: BetaManagedAgentsWebFetchURLSourceToolFilter or null`

              Which custom tools' results contribute URLs that may be fetched. Null when not set, which allows every custom tool's results.

              - `BetaManagedAgentsWebFetchURLSourceAll object`

                Every URL from this source may be fetched. This is the default.

                - `type: "all"`

              - `BetaManagedAgentsWebFetchURLSourceNone object`

                This source contributes no URLs that may be fetched.

                - `type: "none"`

              - `BetaManagedAgentsWebFetchURLSourceOnly object`

                Only the named tools' results contribute URLs that may be fetched.

                - `type: "only"`

                - `tools: array of BetaManagedAgentsWebFetchURLSourceToolReference`

                  The tools whose results contribute. Between 1 and 128 entries, each with a different name. An empty list is rejected; use "none" to allow no tool's results.

                  - `type: "tool_reference"`

                    Must be "tool_reference".

                  - `name: string`

                    Name of the tool. Compared exactly, so upper and lower case letters are different.

                    minLength: 1, maxLength: 128

              - `BetaManagedAgentsWebFetchURLSourceExcept object`

                Every tool's results contribute URLs that may be fetched, except the named tools' results.

                - `type: "except"`

                - `tools: array of BetaManagedAgentsWebFetchURLSourceToolReference`

                  The tools whose results do not contribute. Between 1 and 128 entries, each with a different name. An empty list is rejected; use "all" to leave out no tool's results.

                  - `type: "tool_reference"`

                    Must be "tool_reference".

                  - `name: string`

                    Name of the tool. Compared exactly, so upper and lower case letters are different.

                    minLength: 1, maxLength: 128

            - `server_tool_results: BetaManagedAgentsWebFetchURLSourceToolFilter or null`

              Which of the web_search and web_fetch tools' results contribute URLs that may be fetched. Null when not set, which allows both.

            - `user_input: BetaManagedAgentsWebFetchURLSourceUserInput or null`

              Whether URLs in the text of user messages may be fetched. Null when not set, which allows them.

              - `BetaManagedAgentsWebFetchURLSourceAll object`

                Every URL from this source may be fetched. This is the default.

              - `BetaManagedAgentsWebFetchURLSourceNone object`

                This source contributes no URLs that may be fetched.

          - `allowed_domains: optional array of string`

          - `blocked_domains: optional array of string`

          - `max_content_tokens: optional number or null`

            format: int32

        - `BetaManagedAgentsWebSearchToolConfig object`

          Configuration for the web_search tool.

          - `type: "web_search"`

          - `enabled: boolean`

          - `name: "web_search"`

          - `permission_policy: BetaManagedAgentsAlwaysAllowPolicy or BetaManagedAgentsAlwaysAskPolicy or BetaManagedAgentsAutoPolicy`

            Permission policy for tool execution.

            - `BetaManagedAgentsAlwaysAllowPolicy object`

              Tool calls are automatically approved without user confirmation.

            - `BetaManagedAgentsAlwaysAskPolicy object`

              Tool calls require user confirmation before execution.

            - `BetaManagedAgentsAutoPolicy object`

              The server decides each tool call individually: it judges, from the tool, its input, and the session content so far, whether the call is safe to execute or high-risk, and evaluates it to allow when judged safe and to deny when judged high-risk. A call the server cannot reach a judgement on evaluates to ask, or for some causes to deny, for example when the organization is out of credits or has reached a spend limit.

          - `allowed_domains: optional array of string`

          - `blocked_domains: optional array of string`

          - `user_location: optional BetaManagedAgentsUserLocation or null`

            Approximate user location for search result localization.

            - `type: "approximate"`

              Location precision. Only "approximate" is supported.

            - `city: optional string or null`

              City name.

              minLength: 1, maxLength: 255

            - `country: optional string or null`

              Two-letter ISO 3166-1 country code, uppercase.

              pattern: ^[A-Z]{2}$

            - `region: optional string or null`

              Region or state name.

              minLength: 1, maxLength: 255

            - `timezone: optional string or null`

              IANA timezone identifier, e.g. "America/Los_Angeles".

              minLength: 1, maxLength: 255

      - `default_config: BetaManagedAgentsAgentToolsetDefaultConfig`

        Resolved default configuration for agent tools.

        - `enabled: boolean`

        - `permission_policy: BetaManagedAgentsAlwaysAllowPolicy or BetaManagedAgentsAlwaysAskPolicy or BetaManagedAgentsAutoPolicy`

          Permission policy for tool execution.

          - `BetaManagedAgentsAlwaysAllowPolicy object`

            Tool calls are automatically approved without user confirmation.

          - `BetaManagedAgentsAlwaysAskPolicy object`

            Tool calls require user confirmation before execution.

          - `BetaManagedAgentsAutoPolicy object`

            The server decides each tool call individually: it judges, from the tool, its input, and the session content so far, whether the call is safe to execute or high-risk, and evaluates it to allow when judged safe and to deny when judged high-risk. A call the server cannot reach a judgement on evaluates to ask, or for some causes to deny, for example when the organization is out of credits or has reached a spend limit.

    - `BetaManagedAgentsMCPToolset object`

      - `type: "mcp_toolset"`

      - `configs: array of BetaManagedAgentsMCPToolConfig`

        - `enabled: boolean`

        - `name: string`

        - `permission_policy: BetaManagedAgentsAlwaysAllowPolicy or BetaManagedAgentsAlwaysAskPolicy or BetaManagedAgentsAutoPolicy`

          Permission policy for tool execution.

          - `BetaManagedAgentsAlwaysAllowPolicy object`

            Tool calls are automatically approved without user confirmation.

          - `BetaManagedAgentsAlwaysAskPolicy object`

            Tool calls require user confirmation before execution.

          - `BetaManagedAgentsAutoPolicy object`

            The server decides each tool call individually: it judges, from the tool, its input, and the session content so far, whether the call is safe to execute or high-risk, and evaluates it to allow when judged safe and to deny when judged high-risk. A call the server cannot reach a judgement on evaluates to ask, or for some causes to deny, for example when the organization is out of credits or has reached a spend limit.

      - `default_config: BetaManagedAgentsMCPToolsetDefaultConfig`

        Resolved default configuration for all tools from an MCP server.

        - `enabled: boolean`

        - `permission_policy: BetaManagedAgentsAlwaysAllowPolicy or BetaManagedAgentsAlwaysAskPolicy or BetaManagedAgentsAutoPolicy`

          Permission policy for tool execution.

          - `BetaManagedAgentsAlwaysAllowPolicy object`

            Tool calls are automatically approved without user confirmation.

          - `BetaManagedAgentsAlwaysAskPolicy object`

            Tool calls require user confirmation before execution.

          - `BetaManagedAgentsAutoPolicy object`

            The server decides each tool call individually: it judges, from the tool, its input, and the session content so far, whether the call is safe to execute or high-risk, and evaluates it to allow when judged safe and to deny when judged high-risk. A call the server cannot reach a judgement on evaluates to ask, or for some causes to deny, for example when the organization is out of credits or has reached a spend limit.

      - `mcp_server_name: string`

    - `BetaManagedAgentsCustomTool object`

      A custom tool as returned in API responses.

      - `type: "custom"`

      - `description: string`

      - `input_schema: BetaManagedAgentsCustomToolInputSchema`

        JSON Schema for custom tool input parameters.

        - `type: "object"`

        - `properties: optional map[unknown] or null`

        - `required: optional array of string or null`

      - `name: string`

      - `permission_policy: optional BetaManagedAgentsAlwaysAllowPolicy or BetaManagedAgentsAlwaysAskPolicy or BetaManagedAgentsAutoPolicy`

        Permission policy for this tool. Can be absent when none was set, which means always_allow.

        - `BetaManagedAgentsAlwaysAllowPolicy object`

          Tool calls are automatically approved without user confirmation.

        - `BetaManagedAgentsAlwaysAskPolicy object`

          Tool calls require user confirmation before execution.

        - `BetaManagedAgentsAutoPolicy object`

          The server decides each tool call individually: it judges, from the tool, its input, and the session content so far, whether the call is safe to execute or high-risk, and evaluates it to allow when judged safe and to deny when judged high-risk. A call the server cannot reach a judgement on evaluates to ask, or for some causes to deny, for example when the organization is out of credits or has reached a spend limit.

    - `BetaManagedAgentsMemoryToolset20261030 object`

      The memory toolset of an agent, with every default filled in.

      - `type: "memory_toolset_20261030"`

      - `configs: array of BetaManagedAgentsMemoryToolConfig`

        The entries the request sent, in its order. Empty if it sent none.

        - `type: BetaManagedAgentsMemoryToolName`

          The same value as `name`.

          - `"memory_list"`

          - `"memory_read"`

          - `"memory_search"`

          - `"memory_write"`

          - `"memory_str_replace"`

          - `"memory_append"`

          - `"memory_delete"`

        - `enabled: boolean`

        - `name: BetaManagedAgentsMemoryToolName`

          Memory tool identifier. `memory_list`, `memory_read` and `memory_search` read. `memory_write`, `memory_str_replace`, `memory_append` and `memory_delete` write.

        - `permission_policy: BetaManagedAgentsAlwaysAllowPolicy or BetaManagedAgentsAlwaysAskPolicy or BetaManagedAgentsAutoPolicy`

          Permission policy for tool execution.

          - `BetaManagedAgentsAlwaysAllowPolicy object`

            Tool calls are automatically approved without user confirmation.

          - `BetaManagedAgentsAlwaysAskPolicy object`

            Tool calls require user confirmation before execution.

          - `BetaManagedAgentsAutoPolicy object`

            The server decides each tool call individually: it judges, from the tool, its input, and the session content so far, whether the call is safe to execute or high-risk, and evaluates it to allow when judged safe and to deny when judged high-risk. A call the server cannot reach a judgement on evaluates to ask, or for some causes to deny, for example when the organization is out of credits or has reached a spend limit.

      - `default_config: BetaManagedAgentsAgentToolsetDefaultConfig`

        Resolved default configuration for agent tools.

  - `updated_at: string`

    When this version was written.

    format: date-time

  - `version: number`

    The agent's current version. Starts at 1 and increments when an update changes the agent.

    format: int32

  - `execution_identity: optional BetaManagedAgentsBedrockExecutionIdentity or null`

    The IAM role that a session of this agent can take when its create-session request names no role (see the text of `execution_identity` on create session), as an object: `{"type": "aws_role", "role_arn": "<role ARN>"}`. This field does not limit the roles of the agent's sessions: a create-session request can name another role. It is not the execution role of the session's sandbox. This field is null only for an agent that was stored with no role, which no request can create.

    - `BetaManagedAgentsAWSRoleExecutionIdentity object`

      An AWS IAM role principal as returned in API responses.

      - `type: "aws_role"`

      - `role_arn: string`

        The IAM role's ARN.

#### Example

```bash
curl https://bedrock.$AWS_REGION.amazonaws.com/anthropic/v1/agents \
    -H 'Content-Type: application/json' \
    -H 'anthropic-version: 2026-10-21' \
    -H 'anthropic-beta: managed-agents-2026-04-01' \
    --aws-sigv4 "aws:amz:$AWS_REGION:bedrock" \
    --user "$AWS_ACCESS_KEY_ID:$AWS_SECRET_ACCESS_KEY" \
    -H "x-amz-security-token: $AWS_SESSION_TOKEN" \
    -d '{
          "execution_identity": {
            "role_arn": "arn:aws:iam::111122223333:role/ExampleAgentRole",
            "type": "aws_role"
          },
          "model": "us.anthropic.claude-sonnet-5-5",
          "name": "My First Agent",
          "description": "A general-purpose starter agent.",
          "metadata": {
            "foo": "bar"
          },
          "skills": [
            {
              "path": "/workspace/skills",
              "type": "sandbox_path"
            }
          ],
          "system": "You are a general-purpose agent that can research, write code, run commands, and use connected tools to complete the user'\''s task end to end.",
          "tools": [
            {
              "type": "agent_toolset_20260401"
            }
          ]
        }'
```

##### Response (200)

```json
{
  "id": "agent_011CZkYpogX7uDKUyvBTophP",
  "archived_at": null,
  "created_at": "2026-03-15T10:00:00Z",
  "created_by": {
    "arn": "arn:aws:iam::111122223333:role/ExampleRole",
    "role_id": "AROAEXAMPLEID",
    "type": "role_actor"
  },
  "description": "A general-purpose starter agent.",
  "mcp_servers": [
    {
      "gateway_arn": "arn:aws:bedrock-agentcore:us-east-1:111122223333:gateway/example-gateway-a1b2c3d4e5",
      "name": "example-mcp",
      "type": "aws_agentcore_gateway"
    }
  ],
  "metadata": {
    "foo": "bar"
  },
  "model": {
    "id": "us.anthropic.claude-sonnet-5-5",
    "effort": {
      "type": "low"
    },
    "inference_geo": "inference_geo",
    "speed": "standard"
  },
  "multiagent": null,
  "name": "My First Agent",
  "resource_arn": null,
  "skills": [
    {
      "path": "/workspace/skills",
      "type": "sandbox_path"
    }
  ],
  "system": "You are a general-purpose agent that can research, write code, run commands, and use connected tools to complete the user's task end to end.",
  "tools": [
    {
      "configs": [],
      "default_config": {
        "enabled": true,
        "permission_policy": {
          "type": "always_ask"
        }
      },
      "type": "agent_toolset_20260401"
    },
    {
      "configs": [],
      "default_config": {
        "enabled": true,
        "permission_policy": {
          "type": "always_ask"
        }
      },
      "mcp_server_name": "example-mcp",
      "type": "mcp_toolset"
    }
  ],
  "type": "agent",
  "updated_at": "2026-03-15T10:00:00Z",
  "version": 1,
  "execution_identity": {
    "role_arn": "arn:aws:iam::111122223333:role/ExampleAgentRole",
    "type": "aws_role"
  }
}
```

### List Agents

**GET** `/anthropic/v1/agents`

List Agents

#### Query parameters

- `"created_at[gte]": optional string`

  Return agents created at or after this time (inclusive).

  format: date-time

- `"created_at[lte]": optional string`

  Return agents created at or before this time (inclusive).

  format: date-time

- `include_archived: optional boolean`

  Include archived agents in results. Defaults to false.

- `limit: optional number`

  Maximum results per page. Default 20, maximum 100.

  format: int32, maximum: 100

- `page: optional string`

  Opaque pagination cursor from a previous response.

#### Headers

- `"anthropic-version": optional string`

  The version of the Claude API you want to use.

  Read more about versioning and our version history [here](https://platform.claude.com/docs/en/api/versioning?sdk=http).

- `"anthropic-beta": optional array of AnthropicBeta`

  This endpoint is in beta: requests must send `managed-agents-2026-04-01` in this header.

  - `string`

  - `"computer-use-2024-10-22"`

  - `"computer-use-2025-01-24"`

  - `"output-128k-2025-02-19"`

  - `"mcp-client-2025-04-04"`

  - `"mcp-client-2025-11-20"`

  - `"dev-full-thinking-2025-05-14"`

  - `"interleaved-thinking-2025-05-14"`

  - `"code-execution-2025-05-22"`

  - `"context-1m-2025-08-07"`

  - `"context-management-2025-06-27"`

  - `"model-context-window-exceeded-2025-08-26"`

  - `"fast-mode-2026-02-01"`

  - `"output-300k-2026-03-24"`

  - `"user-profiles-2026-03-24"`

  - `"user-profiles-2026-08-18"`

  - `"user-profiles-2026-09-04"`

  - `"advisor-tool-2026-03-01"`

  - `"managed-agents-2026-04-01"`

  - `"dreaming-2026-04-21"`

  - `"thinking-token-count-2026-05-13"`

  - `"server-side-fallback-2026-06-01"`

  - `"server-side-fallback-2026-07-01"`

  - `"fallback-credit-2026-06-01"`

  - `"fallback-credit-2026-07-01"`

  - `"agent-memory-2026-07-22"`

  - `"mid-conversation-tool-changes-2026-07-01"`

  - `"compact-2026-01-12"`

  - `"computer-use-2025-11-24"`

  - `"mcp-tunnels-2026-06-22"`

  - `"structured-outputs-2025-11-13"`

  - `"task-budgets-2026-03-13"`

  - `"thinking-display-updates-2026-08-18"`

  - `"mid-conversation-output-config-2026-07-01"`

  - `"thinking-binding-controls-2026-08-01"`

  - `"mid-conversation-system-clear-at-2026-08-21"`

  - `"compact-2026-09-04"`

  - `"inline-tools-2026-09-15"`

  - `"mcp-client-2026-09-15"`

  - `"ce-plugins-2026-09-01"`

  - `"spend-limit-reads-2026-09-26"`

  - `"telemetry-destinations-2026-08-11"`

  - `"webhooks-2026-10-07"`

  - `"admin-user-sign-out-2026-10-08"`

  - `"message-threads-2026-08-12"`

  - `"analytics-usage-cost-2026-08-24"`

  - `"experimental-claude-tag-2026-10-21"`

  - `"admin-ip-allowlist-2026-10-22"`

  - `"ce-claude-code-managed-settings-2026-10-06"`

  - `"ce-connectors-2026-09-16"`

  - `"ce-project-tags-2026-10-09"`

  - `"efs-2026-10-01"`

  - `"google-managed-data-controls-2026-09-01"`

  - `"mcp-client-2026-11-21"`

  - `"platform-efs-attestation-2026-11-05"`

  - `"resumption-2026-10-08"`

  - `"thinking-display-titles-2026-12-01"`

  - `"user-profiles-billing-2026-10-01"`

#### Returns

- `data: array of BetaManagedAgentsBedrockAgentListItem`

  List of agents.

  - `type: "agent"`

  - `id: string`

    Unique identifier of the agent.

    pattern: ^agent_(local_)?01[1-9A-HJ-NP-Za-km-z]{22}$

  - `archived_at: string or null`

    When the agent was archived. Null if not archived.

    format: date-time

  - `created_at: string`

    When version 1 was created. The same on every version.

    format: date-time

  - `model: BetaManagedAgentsBedrockAgentListItemModel`

    Model the agent uses. A list returns only the model's `id`.

    - `id: BetaManagedAgentsModel`

      The model that will power your agent.

      See [models](https://docs.anthropic.com/en/docs/models-overview) for additional details and options.

      - `"claude-opus-5-6"`

        Powerful intelligence for coding, knowledge work, and long-running agents

      - `"claude-sonnet-5-6"`

        Efficient model for coding and agents

      - `"claude-fable-5-2"`

        Built for the most ambitious work in coding, enterprise workflows, and the sciences

      - `"claude-haiku-5-5"`

        Fastest model for high-volume, real-time tasks

      - `"claude-sonnet-5-5"`

        Efficient model for coding and agents

      - `"claude-opus-5-5"`

        Powerful intelligence for coding, knowledge work, and long-running agents

      - `"claude-fable-5-1"`

        Frontier intelligence for ambitious tasks across coding, scientific discovery, and enterprise workflows

      - `"claude-sonnet-5"`

        Efficient model for coding and agents

      - `"claude-fable-5"`

        Next generation of intelligence for the hardest knowledge work and coding problems

      - `"claude-opus-5"`

        Powerful intelligence for long-running agents and coding

      - `"claude-opus-4-8"`

        Powerful intelligence for long-running agents and coding

      - `"claude-opus-4-7"`

        Powerful intelligence for long-running agents and coding

      - `"claude-opus-4-6"`

        Powerful intelligence for long-running agents and coding

      - `"claude-sonnet-4-6"`

        Best combination of speed and intelligence

      - `"claude-haiku-4-5"`

      - `"claude-haiku-4-5-20251001"`

      - `"claude-opus-4-5"`

        **Deprecated**: Will reach end-of-life on January 22, 2027. Please migrate to claude-opus-5-5. Visit https://docs.anthropic.com/en/docs/resources/model-deprecations for more information.

        Powerful intelligence for long-running agents and coding

      - `"claude-opus-4-5-20251101"`

        **Deprecated**: Will reach end-of-life on January 22, 2027. Please migrate to claude-opus-5-5. Visit https://docs.anthropic.com/en/docs/resources/model-deprecations for more information.

        Powerful intelligence for long-running agents and coding

      - `string`

  - `name: string`

    Human-readable name of the agent.

  - `resource_arn: string or null`

    ARN of the agent itself, not of an IAM role. It never changes. Null for an agent that was created without one.

    maxLength: 512

  - `updated_at: string`

    When this version was written.

    format: date-time

  - `version: number`

    The version of the agent that this item shows. In the list of agents, it is the agent's current version. In the list of an agent's versions, each item shows a different version. Starts at 1 and increments when an update changes the agent.

    format: int32

- `next_page: optional string or null`

  Opaque cursor for the next page. Null or omitted when there are no more results.

  pattern: ^page_[A-Za-z0-9_-]+$

#### Example

```bash
curl https://bedrock.$AWS_REGION.amazonaws.com/anthropic/v1/agents \
    -H 'anthropic-version: 2026-10-21' \
    -H 'anthropic-beta: managed-agents-2026-04-01' \
    --aws-sigv4 "aws:amz:$AWS_REGION:bedrock" \
    --user "$AWS_ACCESS_KEY_ID:$AWS_SECRET_ACCESS_KEY" \
    -H "x-amz-security-token: $AWS_SESSION_TOKEN"
```

##### Response (200)

```json
{
  "data": [
    {
      "id": "agent_011CZkYpogX7uDKUyvBTophP",
      "archived_at": null,
      "created_at": "2026-03-15T10:00:00Z",
      "model": {
        "id": "us.anthropic.claude-sonnet-5-5"
      },
      "name": "My First Agent",
      "resource_arn": null,
      "type": "agent",
      "updated_at": "2026-03-15T10:00:00Z",
      "version": 1
    }
  ],
  "next_page": "page_N"
}
```

### Get Agent

**GET** `/anthropic/v1/agents/{agent_id}`

Get Agent

#### Path parameters

- `agent_id: string`

  Unique identifier of the agent to retrieve.

#### Query parameters

- `version: optional number`

  Agent version. Omit for the most recent version. Must be at least 1 if specified.

  format: int32

#### Headers

- `"anthropic-version": optional string`

  The version of the Claude API you want to use.

  Read more about versioning and our version history [here](https://platform.claude.com/docs/en/api/versioning?sdk=http).

- `"anthropic-beta": optional array of AnthropicBeta`

  This endpoint is in beta: requests must send `managed-agents-2026-04-01` in this header.

  - `string`

  - `"computer-use-2024-10-22"`

  - `"computer-use-2025-01-24"`

  - `"output-128k-2025-02-19"`

  - `"mcp-client-2025-04-04"`

  - `"mcp-client-2025-11-20"`

  - `"dev-full-thinking-2025-05-14"`

  - `"interleaved-thinking-2025-05-14"`

  - `"code-execution-2025-05-22"`

  - `"context-1m-2025-08-07"`

  - `"context-management-2025-06-27"`

  - `"model-context-window-exceeded-2025-08-26"`

  - `"fast-mode-2026-02-01"`

  - `"output-300k-2026-03-24"`

  - `"user-profiles-2026-03-24"`

  - `"user-profiles-2026-08-18"`

  - `"user-profiles-2026-09-04"`

  - `"advisor-tool-2026-03-01"`

  - `"managed-agents-2026-04-01"`

  - `"dreaming-2026-04-21"`

  - `"thinking-token-count-2026-05-13"`

  - `"server-side-fallback-2026-06-01"`

  - `"server-side-fallback-2026-07-01"`

  - `"fallback-credit-2026-06-01"`

  - `"fallback-credit-2026-07-01"`

  - `"agent-memory-2026-07-22"`

  - `"mid-conversation-tool-changes-2026-07-01"`

  - `"compact-2026-01-12"`

  - `"computer-use-2025-11-24"`

  - `"mcp-tunnels-2026-06-22"`

  - `"structured-outputs-2025-11-13"`

  - `"task-budgets-2026-03-13"`

  - `"thinking-display-updates-2026-08-18"`

  - `"mid-conversation-output-config-2026-07-01"`

  - `"thinking-binding-controls-2026-08-01"`

  - `"mid-conversation-system-clear-at-2026-08-21"`

  - `"compact-2026-09-04"`

  - `"inline-tools-2026-09-15"`

  - `"mcp-client-2026-09-15"`

  - `"ce-plugins-2026-09-01"`

  - `"spend-limit-reads-2026-09-26"`

  - `"telemetry-destinations-2026-08-11"`

  - `"webhooks-2026-10-07"`

  - `"admin-user-sign-out-2026-10-08"`

  - `"message-threads-2026-08-12"`

  - `"analytics-usage-cost-2026-08-24"`

  - `"experimental-claude-tag-2026-10-21"`

  - `"admin-ip-allowlist-2026-10-22"`

  - `"ce-claude-code-managed-settings-2026-10-06"`

  - `"ce-connectors-2026-09-16"`

  - `"ce-project-tags-2026-10-09"`

  - `"efs-2026-10-01"`

  - `"google-managed-data-controls-2026-09-01"`

  - `"mcp-client-2026-11-21"`

  - `"platform-efs-attestation-2026-11-05"`

  - `"resumption-2026-10-08"`

  - `"thinking-display-titles-2026-12-01"`

  - `"user-profiles-billing-2026-10-01"`

#### Returns

- `BetaManagedAgentsBedrockAgent object`

  A Managed Agents `agent` on Amazon Bedrock.

  - `type: "agent"`

  - `id: string`

    Unique identifier of the agent.

    pattern: ^agent_(local_)?01[1-9A-HJ-NP-Za-km-z]{22}$

  - `archived_at: string or null`

    When the agent was archived. Null if not archived.

    format: date-time

  - `created_at: string`

    When version 1 was created. The same on every version.

    format: date-time

  - `created_by: BetaManagedAgentsCallerIdentity or null`

    The caller that created the agent. The same on every version. Null when no creator was recorded.

    - `BetaManagedAgentsPersonActor object`

      A person who signed in through an identity provider.

      - `type: "person_actor"`

      - `issuer: string`

        The person's identity provider.

        maxLength: 512

      - `subject: string`

        The person's subject at that identity provider.

        maxLength: 1024

    - `BetaManagedAgentsRoleActor object`

      An IAM role.

      - `type: "role_actor"`

      - `arn: string`

        The IAM role's ARN.

        maxLength: 768

      - `role_id: string`

        The IAM role's unique ID.

        maxLength: 128

    - `BetaManagedAgentsIAMUserActor object`

      An IAM user.

      - `type: "iam_user_actor"`

      - `arn: string`

        The IAM user's ARN at the time of the request. Renaming the user changes its ARN and not its ID.

        maxLength: 768

      - `iam_user_id: string`

        The IAM user's unique ID.

        maxLength: 128

    - `BetaManagedAgentsRootUserActor object`

      The root user of an AWS account.

      - `type: "root_user_actor"`

      - `arn: string`

        The root user's ARN.

        maxLength: 768

  - `description: string or null`

    Description of what the agent does. Null until set.

  - `mcp_servers: array of BetaManagedAgentsGatewayMCPServer`

    MCP servers the agent connects to.

    - `BetaManagedAgentsAWSAgentCoreGatewayMCPServer object`

      MCP server connection through an Amazon Bedrock AgentCore gateway as returned in API responses.

      - `type: "aws_agentcore_gateway"`

      - `gateway_arn: string`

        ARN of the gateway.

      - `name: string`

        Unique name of this server, referenced by mcp_toolset configurations.

  - `metadata: map[string]`

    Arbitrary key-value metadata.

  - `model: BetaManagedAgentsModelConfig`

    Model the agent uses.

    - `id: BetaManagedAgentsModel`

      The model that will power your agent.

      See [models](https://docs.anthropic.com/en/docs/models-overview) for additional details and options.

      - `"claude-opus-5-6"`

        Powerful intelligence for coding, knowledge work, and long-running agents

      - `"claude-sonnet-5-6"`

        Efficient model for coding and agents

      - `"claude-fable-5-2"`

        Built for the most ambitious work in coding, enterprise workflows, and the sciences

      - `"claude-haiku-5-5"`

        Fastest model for high-volume, real-time tasks

      - `"claude-sonnet-5-5"`

        Efficient model for coding and agents

      - `"claude-opus-5-5"`

        Powerful intelligence for coding, knowledge work, and long-running agents

      - `"claude-fable-5-1"`

        Frontier intelligence for ambitious tasks across coding, scientific discovery, and enterprise workflows

      - `"claude-sonnet-5"`

        Efficient model for coding and agents

      - `"claude-fable-5"`

        Next generation of intelligence for the hardest knowledge work and coding problems

      - `"claude-opus-5"`

        Powerful intelligence for long-running agents and coding

      - `"claude-opus-4-8"`

        Powerful intelligence for long-running agents and coding

      - `"claude-opus-4-7"`

        Powerful intelligence for long-running agents and coding

      - `"claude-opus-4-6"`

        Powerful intelligence for long-running agents and coding

      - `"claude-sonnet-4-6"`

        Best combination of speed and intelligence

      - `"claude-haiku-4-5"`

      - `"claude-haiku-4-5-20251001"`

      - `"claude-opus-4-5"`

        **Deprecated**: Will reach end-of-life on January 22, 2027. Please migrate to claude-opus-5-5. Visit https://docs.anthropic.com/en/docs/resources/model-deprecations for more information.

        Powerful intelligence for long-running agents and coding

      - `"claude-opus-4-5-20251101"`

        **Deprecated**: Will reach end-of-life on January 22, 2027. Please migrate to claude-opus-5-5. Visit https://docs.anthropic.com/en/docs/resources/model-deprecations for more information.

        Powerful intelligence for long-running agents and coding

      - `string`

    - `effort: optional BetaManagedAgentsEffortLow or BetaManagedAgentsEffortMedium or BetaManagedAgentsEffortHigh or 2 more`

      How hard Claude works on each inference call. One of `low`, `medium`, `high`, `xhigh`, `max`. Always present; resolved to the per-model default at save time when not supplied.

      - `BetaManagedAgentsEffortLow object`

        Low effort. Favors latency over reasoning depth.

        - `type: "low"`

      - `BetaManagedAgentsEffortMedium object`

        Medium effort. Balances latency and reasoning depth.

        - `type: "medium"`

      - `BetaManagedAgentsEffortHigh object`

        High effort. Favors reasoning depth.

        - `type: "high"`

      - `BetaManagedAgentsEffortXHigh object`

        Extra-high effort. Not all models accept this level.

        - `type: "xhigh"`

      - `BetaManagedAgentsEffortMax object`

        Maximum effort. Favors reasoning depth over latency.

        - `type: "max"`

    - `inference_geo: optional string`

      Geographic region for model inference. When unset, requests fall through to the workspace's default_inference_geo.

    - `speed: optional "standard" or "fast"`

      Inference speed mode. `fast` provides significantly faster output token generation at premium pricing. Defaults to `standard`. Not all models support `fast`; invalid combinations are rejected at create time.

      - `"standard"`

      - `"fast"`

  - `multiagent: BetaManagedAgentsBedrockMultiagent or null`

    Multiagent orchestration configuration. Null when the agent is single-threaded.

    - `BetaManagedAgentsBedrockMultiagentCoordinator object`

      Resolved coordinator topology with a concrete agent roster.

      - `type: "coordinator"`

      - `agents: array of BetaManagedAgentsBedrockMultiagentRosterEntry`

        Agents the coordinator may spawn as session threads, each resolved to a specific version.

        - `BetaManagedAgentsAgentReference object`

          A resolved agent reference with a concrete version.

          - `type: "agent"`

          - `id: string`

          - `version: number`

            format: int32

  - `name: string`

    Human-readable name of the agent.

  - `resource_arn: string or null`

    ARN of the agent itself, not of an IAM role. It never changes. Null for an agent that was created without one.

    maxLength: 512

  - `skills: array of BetaManagedAgentsSandboxSkill`

    Folders of skills available to the agent.

    - `BetaManagedAgentsSandboxPathSkill object`

      A folder in the session's sandbox that contains skills, as returned in API responses.

      - `type: "sandbox_path"`

      - `path: string`

        Absolute path of the folder.

    - `BetaManagedAgentsS3MountSkill object`

      An S3 folder that contains skills, as returned in API responses.

      - `type: "s3_mount"`

      - `mount_path: string`

        Where the folder is mounted in the sandbox.

      - `region: string`

        AWS Region of the bucket.

      - `s3_uri: string`

        The S3 folder, with exactly one trailing `/`. `{session_id}` is returned as written.

  - `system: string or null`

    System prompt. Null until set.

  - `tools: array of BetaManagedAgentsBedrockAgentTool`

    Tool configurations available to the agent, with every default filled in.

    - `BetaManagedAgentsAgentToolset20260401 object`

      - `type: "agent_toolset_20260401"`

      - `configs: array of BetaManagedAgentsAgentToolConfig`

        - `BetaManagedAgentsBashToolConfig object`

          Configuration for the bash tool.

          - `type: "bash"`

          - `enabled: boolean`

          - `name: "bash"`

          - `permission_policy: BetaManagedAgentsAlwaysAllowPolicy or BetaManagedAgentsAlwaysAskPolicy or BetaManagedAgentsAutoPolicy`

            Permission policy for tool execution.

            - `BetaManagedAgentsAlwaysAllowPolicy object`

              Tool calls are automatically approved without user confirmation.

              - `type: "always_allow"`

            - `BetaManagedAgentsAlwaysAskPolicy object`

              Tool calls require user confirmation before execution.

              - `type: "always_ask"`

            - `BetaManagedAgentsAutoPolicy object`

              The server decides each tool call individually: it judges, from the tool, its input, and the session content so far, whether the call is safe to execute or high-risk, and evaluates it to allow when judged safe and to deny when judged high-risk. A call the server cannot reach a judgement on evaluates to ask, or for some causes to deny, for example when the organization is out of credits or has reached a spend limit.

              - `type: "auto"`

        - `BetaManagedAgentsEditToolConfig object`

          Configuration for the edit tool.

          - `type: "edit"`

          - `enabled: boolean`

          - `name: "edit"`

          - `permission_policy: BetaManagedAgentsAlwaysAllowPolicy or BetaManagedAgentsAlwaysAskPolicy or BetaManagedAgentsAutoPolicy`

            Permission policy for tool execution.

            - `BetaManagedAgentsAlwaysAllowPolicy object`

              Tool calls are automatically approved without user confirmation.

            - `BetaManagedAgentsAlwaysAskPolicy object`

              Tool calls require user confirmation before execution.

            - `BetaManagedAgentsAutoPolicy object`

              The server decides each tool call individually: it judges, from the tool, its input, and the session content so far, whether the call is safe to execute or high-risk, and evaluates it to allow when judged safe and to deny when judged high-risk. A call the server cannot reach a judgement on evaluates to ask, or for some causes to deny, for example when the organization is out of credits or has reached a spend limit.

        - `BetaManagedAgentsReadToolConfig object`

          Configuration for the read tool.

          - `type: "read"`

          - `enabled: boolean`

          - `name: "read"`

          - `permission_policy: BetaManagedAgentsAlwaysAllowPolicy or BetaManagedAgentsAlwaysAskPolicy or BetaManagedAgentsAutoPolicy`

            Permission policy for tool execution.

            - `BetaManagedAgentsAlwaysAllowPolicy object`

              Tool calls are automatically approved without user confirmation.

            - `BetaManagedAgentsAlwaysAskPolicy object`

              Tool calls require user confirmation before execution.

            - `BetaManagedAgentsAutoPolicy object`

              The server decides each tool call individually: it judges, from the tool, its input, and the session content so far, whether the call is safe to execute or high-risk, and evaluates it to allow when judged safe and to deny when judged high-risk. A call the server cannot reach a judgement on evaluates to ask, or for some causes to deny, for example when the organization is out of credits or has reached a spend limit.

        - `BetaManagedAgentsWriteToolConfig object`

          Configuration for the write tool.

          - `type: "write"`

          - `enabled: boolean`

          - `name: "write"`

          - `permission_policy: BetaManagedAgentsAlwaysAllowPolicy or BetaManagedAgentsAlwaysAskPolicy or BetaManagedAgentsAutoPolicy`

            Permission policy for tool execution.

            - `BetaManagedAgentsAlwaysAllowPolicy object`

              Tool calls are automatically approved without user confirmation.

            - `BetaManagedAgentsAlwaysAskPolicy object`

              Tool calls require user confirmation before execution.

            - `BetaManagedAgentsAutoPolicy object`

              The server decides each tool call individually: it judges, from the tool, its input, and the session content so far, whether the call is safe to execute or high-risk, and evaluates it to allow when judged safe and to deny when judged high-risk. A call the server cannot reach a judgement on evaluates to ask, or for some causes to deny, for example when the organization is out of credits or has reached a spend limit.

        - `BetaManagedAgentsGlobToolConfig object`

          Configuration for the glob tool.

          - `type: "glob"`

          - `enabled: boolean`

          - `name: "glob"`

          - `permission_policy: BetaManagedAgentsAlwaysAllowPolicy or BetaManagedAgentsAlwaysAskPolicy or BetaManagedAgentsAutoPolicy`

            Permission policy for tool execution.

            - `BetaManagedAgentsAlwaysAllowPolicy object`

              Tool calls are automatically approved without user confirmation.

            - `BetaManagedAgentsAlwaysAskPolicy object`

              Tool calls require user confirmation before execution.

            - `BetaManagedAgentsAutoPolicy object`

              The server decides each tool call individually: it judges, from the tool, its input, and the session content so far, whether the call is safe to execute or high-risk, and evaluates it to allow when judged safe and to deny when judged high-risk. A call the server cannot reach a judgement on evaluates to ask, or for some causes to deny, for example when the organization is out of credits or has reached a spend limit.

        - `BetaManagedAgentsGrepToolConfig object`

          Configuration for the grep tool.

          - `type: "grep"`

          - `enabled: boolean`

          - `name: "grep"`

          - `permission_policy: BetaManagedAgentsAlwaysAllowPolicy or BetaManagedAgentsAlwaysAskPolicy or BetaManagedAgentsAutoPolicy`

            Permission policy for tool execution.

            - `BetaManagedAgentsAlwaysAllowPolicy object`

              Tool calls are automatically approved without user confirmation.

            - `BetaManagedAgentsAlwaysAskPolicy object`

              Tool calls require user confirmation before execution.

            - `BetaManagedAgentsAutoPolicy object`

              The server decides each tool call individually: it judges, from the tool, its input, and the session content so far, whether the call is safe to execute or high-risk, and evaluates it to allow when judged safe and to deny when judged high-risk. A call the server cannot reach a judgement on evaluates to ask, or for some causes to deny, for example when the organization is out of credits or has reached a spend limit.

        - `BetaManagedAgentsWebFetchToolConfig object`

          Configuration for the web_fetch tool.

          - `type: "web_fetch"`

          - `enabled: boolean`

          - `name: "web_fetch"`

          - `permission_policy: BetaManagedAgentsAlwaysAllowPolicy or BetaManagedAgentsAlwaysAskPolicy or BetaManagedAgentsAutoPolicy`

            Permission policy for tool execution.

            - `BetaManagedAgentsAlwaysAllowPolicy object`

              Tool calls are automatically approved without user confirmation.

            - `BetaManagedAgentsAlwaysAskPolicy object`

              Tool calls require user confirmation before execution.

            - `BetaManagedAgentsAutoPolicy object`

              The server decides each tool call individually: it judges, from the tool, its input, and the session content so far, whether the call is safe to execute or high-risk, and evaluates it to allow when judged safe and to deny when judged high-risk. A call the server cannot reach a judgement on evaluates to ask, or for some causes to deny, for example when the organization is out of credits or has reached a spend limit.

          - `url_sources: BetaManagedAgentsWebFetchURLSources or null`

            Which sources contribute URLs the tool may fetch, always in the object form. Null when not set, which allows every source.

            - `client_tool_results: BetaManagedAgentsWebFetchURLSourceToolFilter or null`

              Which custom tools' results contribute URLs that may be fetched. Null when not set, which allows every custom tool's results.

              - `BetaManagedAgentsWebFetchURLSourceAll object`

                Every URL from this source may be fetched. This is the default.

                - `type: "all"`

              - `BetaManagedAgentsWebFetchURLSourceNone object`

                This source contributes no URLs that may be fetched.

                - `type: "none"`

              - `BetaManagedAgentsWebFetchURLSourceOnly object`

                Only the named tools' results contribute URLs that may be fetched.

                - `type: "only"`

                - `tools: array of BetaManagedAgentsWebFetchURLSourceToolReference`

                  The tools whose results contribute. Between 1 and 128 entries, each with a different name. An empty list is rejected; use "none" to allow no tool's results.

                  - `type: "tool_reference"`

                    Must be "tool_reference".

                  - `name: string`

                    Name of the tool. Compared exactly, so upper and lower case letters are different.

                    minLength: 1, maxLength: 128

              - `BetaManagedAgentsWebFetchURLSourceExcept object`

                Every tool's results contribute URLs that may be fetched, except the named tools' results.

                - `type: "except"`

                - `tools: array of BetaManagedAgentsWebFetchURLSourceToolReference`

                  The tools whose results do not contribute. Between 1 and 128 entries, each with a different name. An empty list is rejected; use "all" to leave out no tool's results.

                  - `type: "tool_reference"`

                    Must be "tool_reference".

                  - `name: string`

                    Name of the tool. Compared exactly, so upper and lower case letters are different.

                    minLength: 1, maxLength: 128

            - `server_tool_results: BetaManagedAgentsWebFetchURLSourceToolFilter or null`

              Which of the web_search and web_fetch tools' results contribute URLs that may be fetched. Null when not set, which allows both.

            - `user_input: BetaManagedAgentsWebFetchURLSourceUserInput or null`

              Whether URLs in the text of user messages may be fetched. Null when not set, which allows them.

              - `BetaManagedAgentsWebFetchURLSourceAll object`

                Every URL from this source may be fetched. This is the default.

              - `BetaManagedAgentsWebFetchURLSourceNone object`

                This source contributes no URLs that may be fetched.

          - `allowed_domains: optional array of string`

          - `blocked_domains: optional array of string`

          - `max_content_tokens: optional number or null`

            format: int32

        - `BetaManagedAgentsWebSearchToolConfig object`

          Configuration for the web_search tool.

          - `type: "web_search"`

          - `enabled: boolean`

          - `name: "web_search"`

          - `permission_policy: BetaManagedAgentsAlwaysAllowPolicy or BetaManagedAgentsAlwaysAskPolicy or BetaManagedAgentsAutoPolicy`

            Permission policy for tool execution.

            - `BetaManagedAgentsAlwaysAllowPolicy object`

              Tool calls are automatically approved without user confirmation.

            - `BetaManagedAgentsAlwaysAskPolicy object`

              Tool calls require user confirmation before execution.

            - `BetaManagedAgentsAutoPolicy object`

              The server decides each tool call individually: it judges, from the tool, its input, and the session content so far, whether the call is safe to execute or high-risk, and evaluates it to allow when judged safe and to deny when judged high-risk. A call the server cannot reach a judgement on evaluates to ask, or for some causes to deny, for example when the organization is out of credits or has reached a spend limit.

          - `allowed_domains: optional array of string`

          - `blocked_domains: optional array of string`

          - `user_location: optional BetaManagedAgentsUserLocation or null`

            Approximate user location for search result localization.

            - `type: "approximate"`

              Location precision. Only "approximate" is supported.

            - `city: optional string or null`

              City name.

              minLength: 1, maxLength: 255

            - `country: optional string or null`

              Two-letter ISO 3166-1 country code, uppercase.

              pattern: ^[A-Z]{2}$

            - `region: optional string or null`

              Region or state name.

              minLength: 1, maxLength: 255

            - `timezone: optional string or null`

              IANA timezone identifier, e.g. "America/Los_Angeles".

              minLength: 1, maxLength: 255

      - `default_config: BetaManagedAgentsAgentToolsetDefaultConfig`

        Resolved default configuration for agent tools.

        - `enabled: boolean`

        - `permission_policy: BetaManagedAgentsAlwaysAllowPolicy or BetaManagedAgentsAlwaysAskPolicy or BetaManagedAgentsAutoPolicy`

          Permission policy for tool execution.

          - `BetaManagedAgentsAlwaysAllowPolicy object`

            Tool calls are automatically approved without user confirmation.

          - `BetaManagedAgentsAlwaysAskPolicy object`

            Tool calls require user confirmation before execution.

          - `BetaManagedAgentsAutoPolicy object`

            The server decides each tool call individually: it judges, from the tool, its input, and the session content so far, whether the call is safe to execute or high-risk, and evaluates it to allow when judged safe and to deny when judged high-risk. A call the server cannot reach a judgement on evaluates to ask, or for some causes to deny, for example when the organization is out of credits or has reached a spend limit.

    - `BetaManagedAgentsMCPToolset object`

      - `type: "mcp_toolset"`

      - `configs: array of BetaManagedAgentsMCPToolConfig`

        - `enabled: boolean`

        - `name: string`

        - `permission_policy: BetaManagedAgentsAlwaysAllowPolicy or BetaManagedAgentsAlwaysAskPolicy or BetaManagedAgentsAutoPolicy`

          Permission policy for tool execution.

          - `BetaManagedAgentsAlwaysAllowPolicy object`

            Tool calls are automatically approved without user confirmation.

          - `BetaManagedAgentsAlwaysAskPolicy object`

            Tool calls require user confirmation before execution.

          - `BetaManagedAgentsAutoPolicy object`

            The server decides each tool call individually: it judges, from the tool, its input, and the session content so far, whether the call is safe to execute or high-risk, and evaluates it to allow when judged safe and to deny when judged high-risk. A call the server cannot reach a judgement on evaluates to ask, or for some causes to deny, for example when the organization is out of credits or has reached a spend limit.

      - `default_config: BetaManagedAgentsMCPToolsetDefaultConfig`

        Resolved default configuration for all tools from an MCP server.

        - `enabled: boolean`

        - `permission_policy: BetaManagedAgentsAlwaysAllowPolicy or BetaManagedAgentsAlwaysAskPolicy or BetaManagedAgentsAutoPolicy`

          Permission policy for tool execution.

          - `BetaManagedAgentsAlwaysAllowPolicy object`

            Tool calls are automatically approved without user confirmation.

          - `BetaManagedAgentsAlwaysAskPolicy object`

            Tool calls require user confirmation before execution.

          - `BetaManagedAgentsAutoPolicy object`

            The server decides each tool call individually: it judges, from the tool, its input, and the session content so far, whether the call is safe to execute or high-risk, and evaluates it to allow when judged safe and to deny when judged high-risk. A call the server cannot reach a judgement on evaluates to ask, or for some causes to deny, for example when the organization is out of credits or has reached a spend limit.

      - `mcp_server_name: string`

    - `BetaManagedAgentsCustomTool object`

      A custom tool as returned in API responses.

      - `type: "custom"`

      - `description: string`

      - `input_schema: BetaManagedAgentsCustomToolInputSchema`

        JSON Schema for custom tool input parameters.

        - `type: "object"`

        - `properties: optional map[unknown] or null`

        - `required: optional array of string or null`

      - `name: string`

      - `permission_policy: optional BetaManagedAgentsAlwaysAllowPolicy or BetaManagedAgentsAlwaysAskPolicy or BetaManagedAgentsAutoPolicy`

        Permission policy for this tool. Can be absent when none was set, which means always_allow.

        - `BetaManagedAgentsAlwaysAllowPolicy object`

          Tool calls are automatically approved without user confirmation.

        - `BetaManagedAgentsAlwaysAskPolicy object`

          Tool calls require user confirmation before execution.

        - `BetaManagedAgentsAutoPolicy object`

          The server decides each tool call individually: it judges, from the tool, its input, and the session content so far, whether the call is safe to execute or high-risk, and evaluates it to allow when judged safe and to deny when judged high-risk. A call the server cannot reach a judgement on evaluates to ask, or for some causes to deny, for example when the organization is out of credits or has reached a spend limit.

    - `BetaManagedAgentsMemoryToolset20261030 object`

      The memory toolset of an agent, with every default filled in.

      - `type: "memory_toolset_20261030"`

      - `configs: array of BetaManagedAgentsMemoryToolConfig`

        The entries the request sent, in its order. Empty if it sent none.

        - `type: BetaManagedAgentsMemoryToolName`

          The same value as `name`.

          - `"memory_list"`

          - `"memory_read"`

          - `"memory_search"`

          - `"memory_write"`

          - `"memory_str_replace"`

          - `"memory_append"`

          - `"memory_delete"`

        - `enabled: boolean`

        - `name: BetaManagedAgentsMemoryToolName`

          Memory tool identifier. `memory_list`, `memory_read` and `memory_search` read. `memory_write`, `memory_str_replace`, `memory_append` and `memory_delete` write.

        - `permission_policy: BetaManagedAgentsAlwaysAllowPolicy or BetaManagedAgentsAlwaysAskPolicy or BetaManagedAgentsAutoPolicy`

          Permission policy for tool execution.

          - `BetaManagedAgentsAlwaysAllowPolicy object`

            Tool calls are automatically approved without user confirmation.

          - `BetaManagedAgentsAlwaysAskPolicy object`

            Tool calls require user confirmation before execution.

          - `BetaManagedAgentsAutoPolicy object`

            The server decides each tool call individually: it judges, from the tool, its input, and the session content so far, whether the call is safe to execute or high-risk, and evaluates it to allow when judged safe and to deny when judged high-risk. A call the server cannot reach a judgement on evaluates to ask, or for some causes to deny, for example when the organization is out of credits or has reached a spend limit.

      - `default_config: BetaManagedAgentsAgentToolsetDefaultConfig`

        Resolved default configuration for agent tools.

  - `updated_at: string`

    When this version was written.

    format: date-time

  - `version: number`

    The agent's current version. Starts at 1 and increments when an update changes the agent.

    format: int32

  - `execution_identity: optional BetaManagedAgentsBedrockExecutionIdentity or null`

    The IAM role that a session of this agent can take when its create-session request names no role (see the text of `execution_identity` on create session), as an object: `{"type": "aws_role", "role_arn": "<role ARN>"}`. This field does not limit the roles of the agent's sessions: a create-session request can name another role. It is not the execution role of the session's sandbox. This field is null only for an agent that was stored with no role, which no request can create.

    - `BetaManagedAgentsAWSRoleExecutionIdentity object`

      An AWS IAM role principal as returned in API responses.

      - `type: "aws_role"`

      - `role_arn: string`

        The IAM role's ARN.

#### Example

```bash
curl https://bedrock.$AWS_REGION.amazonaws.com/anthropic/v1/agents/$AGENT_ID \
    -H 'anthropic-version: 2026-10-21' \
    -H 'anthropic-beta: managed-agents-2026-04-01' \
    --aws-sigv4 "aws:amz:$AWS_REGION:bedrock" \
    --user "$AWS_ACCESS_KEY_ID:$AWS_SECRET_ACCESS_KEY" \
    -H "x-amz-security-token: $AWS_SESSION_TOKEN"
```

##### Response (200)

```json
{
  "id": "agent_011CZkYpogX7uDKUyvBTophP",
  "archived_at": null,
  "created_at": "2026-03-15T10:00:00Z",
  "created_by": {
    "arn": "arn:aws:iam::111122223333:role/ExampleRole",
    "role_id": "AROAEXAMPLEID",
    "type": "role_actor"
  },
  "description": "A general-purpose starter agent.",
  "mcp_servers": [
    {
      "gateway_arn": "arn:aws:bedrock-agentcore:us-east-1:111122223333:gateway/example-gateway-a1b2c3d4e5",
      "name": "example-mcp",
      "type": "aws_agentcore_gateway"
    }
  ],
  "metadata": {
    "foo": "bar"
  },
  "model": {
    "id": "us.anthropic.claude-sonnet-5-5",
    "effort": {
      "type": "low"
    },
    "inference_geo": "inference_geo",
    "speed": "standard"
  },
  "multiagent": null,
  "name": "My First Agent",
  "resource_arn": null,
  "skills": [
    {
      "path": "/workspace/skills",
      "type": "sandbox_path"
    }
  ],
  "system": "You are a general-purpose agent that can research, write code, run commands, and use connected tools to complete the user's task end to end.",
  "tools": [
    {
      "configs": [],
      "default_config": {
        "enabled": true,
        "permission_policy": {
          "type": "always_ask"
        }
      },
      "type": "agent_toolset_20260401"
    },
    {
      "configs": [],
      "default_config": {
        "enabled": true,
        "permission_policy": {
          "type": "always_ask"
        }
      },
      "mcp_server_name": "example-mcp",
      "type": "mcp_toolset"
    }
  ],
  "type": "agent",
  "updated_at": "2026-03-15T10:00:00Z",
  "version": 1,
  "execution_identity": {
    "role_arn": "arn:aws:iam::111122223333:role/ExampleAgentRole",
    "type": "aws_role"
  }
}
```

### Update Agent

**POST** `/anthropic/v1/agents/{agent_id}`

Update Agent

#### Path parameters

- `agent_id: string`

  Unique identifier of the agent to update.

#### Headers

- `"anthropic-version": optional string`

  The version of the Claude API you want to use.

  Read more about versioning and our version history [here](https://platform.claude.com/docs/en/api/versioning?sdk=http).

- `"anthropic-beta": optional array of AnthropicBeta`

  This endpoint is in beta: requests must send `managed-agents-2026-04-01` in this header.

  - `string`

  - `"computer-use-2024-10-22"`

  - `"computer-use-2025-01-24"`

  - `"output-128k-2025-02-19"`

  - `"mcp-client-2025-04-04"`

  - `"mcp-client-2025-11-20"`

  - `"dev-full-thinking-2025-05-14"`

  - `"interleaved-thinking-2025-05-14"`

  - `"code-execution-2025-05-22"`

  - `"context-1m-2025-08-07"`

  - `"context-management-2025-06-27"`

  - `"model-context-window-exceeded-2025-08-26"`

  - `"fast-mode-2026-02-01"`

  - `"output-300k-2026-03-24"`

  - `"user-profiles-2026-03-24"`

  - `"user-profiles-2026-08-18"`

  - `"user-profiles-2026-09-04"`

  - `"advisor-tool-2026-03-01"`

  - `"managed-agents-2026-04-01"`

  - `"dreaming-2026-04-21"`

  - `"thinking-token-count-2026-05-13"`

  - `"server-side-fallback-2026-06-01"`

  - `"server-side-fallback-2026-07-01"`

  - `"fallback-credit-2026-06-01"`

  - `"fallback-credit-2026-07-01"`

  - `"agent-memory-2026-07-22"`

  - `"mid-conversation-tool-changes-2026-07-01"`

  - `"compact-2026-01-12"`

  - `"computer-use-2025-11-24"`

  - `"mcp-tunnels-2026-06-22"`

  - `"structured-outputs-2025-11-13"`

  - `"task-budgets-2026-03-13"`

  - `"thinking-display-updates-2026-08-18"`

  - `"mid-conversation-output-config-2026-07-01"`

  - `"thinking-binding-controls-2026-08-01"`

  - `"mid-conversation-system-clear-at-2026-08-21"`

  - `"compact-2026-09-04"`

  - `"inline-tools-2026-09-15"`

  - `"mcp-client-2026-09-15"`

  - `"ce-plugins-2026-09-01"`

  - `"spend-limit-reads-2026-09-26"`

  - `"telemetry-destinations-2026-08-11"`

  - `"webhooks-2026-10-07"`

  - `"admin-user-sign-out-2026-10-08"`

  - `"message-threads-2026-08-12"`

  - `"analytics-usage-cost-2026-08-24"`

  - `"experimental-claude-tag-2026-10-21"`

  - `"admin-ip-allowlist-2026-10-22"`

  - `"ce-claude-code-managed-settings-2026-10-06"`

  - `"ce-connectors-2026-09-16"`

  - `"ce-project-tags-2026-10-09"`

  - `"efs-2026-10-01"`

  - `"google-managed-data-controls-2026-09-01"`

  - `"mcp-client-2026-11-21"`

  - `"platform-efs-attestation-2026-11-05"`

  - `"resumption-2026-10-08"`

  - `"thinking-display-titles-2026-12-01"`

  - `"user-profiles-billing-2026-10-01"`

#### Body parameters

- `description: optional string or null`

  Description. Omit to preserve; send null to clear.

  maxLength: 2048

- `mcp_servers: optional array of BetaManagedAgentsGatewayMCPServerParams or null`

  MCP servers. Full replacement. Omit to preserve; send empty array or `null` to clear. Names must be unique. Maximum 20. Every server must be referenced by an `mcp_toolset` in the agent's resulting `tools`; unreferenced servers are rejected.

  - `BetaManagedAgentsAWSAgentCoreGatewayMCPServerParams object`

    MCP server connection through an Amazon Bedrock AgentCore gateway.

    - `type: "aws_agentcore_gateway"`

    - `gateway_arn: string`

      ARN of the gateway. Each server of an agent names a different gateway.

      minLength: 1, maxLength: 2048, pattern: ^arn:aws:bedrock-agentcore:[a-z]{2}(-[a-z]+)+-[0-9]:[0-9]{12}:gateway/([0-9a-z]-?){1,48}-[0-9a-z]{10}$

    - `name: string`

      Unique name for this server, referenced by mcp_toolset configurations. 1-255 characters.

      minLength: 1, maxLength: 255

- `metadata: optional map[string] or null`

  Changes to the metadata. Set a key to a string to add or replace it, or to null to delete it. Omit this field to keep the metadata as it is. Do not set the whole field to null. It does not clear the metadata: the service either ignores the null or fails the request with a 400 error and saves nothing. To clear the metadata, set each key to null. The stored metadata is limited to 16 keys (up to 64 characters each) with values up to 512 characters.

- `model: optional string or BetaManagedAgentsBedrockModelConfigParams`

  Model identifier. Amazon Bedrock takes an inference profile ID, such as `us.anthropic.claude-sonnet-5-5`. The prefix of the ID, such as `us.`, `eu.` or `global.`, decides where the model runs. Amazon Bedrock refuses these with a 400 error: a Claude model name (`claude-sonnet-5-5`), an ID with no geography prefix (`anthropic.claude-sonnet-5-5`) and an inference profile ARN. Send the inference profile ID as a string, or as `id` in an object. Full replacement. Omit to preserve. Cannot be cleared.

  - `string`

  - `BetaManagedAgentsBedrockModelConfigParams object`

    An object that defines additional configuration control over model use

    - `id: string`

      The inference profile ID of the model, such as `us.anthropic.claude-sonnet-5-5`.

      minLength: 1, maxLength: 256

    - `effort: optional "low" or "medium" or "high" or 2 more or BetaManagedAgentsEffortLow or BetaManagedAgentsEffortMedium or 3 more or null`

      How hard Claude works on each inference call. Accepts a bare level string (`"high"`) or `{"type": "high"}`. When omitted, the model's default level applies, if the model has one. An agent update that omits it and sends the stored model ID keeps the stored level, if the model still accepts that level.

      - `"low"`

        Low effort. Favors latency over reasoning depth.

      - `"medium"`

        Medium effort. Balances latency and reasoning depth.

      - `"high"`

        High effort. Favors reasoning depth.

      - `"xhigh"`

        Extra-high effort. Not all models accept this level.

      - `"max"`

        Maximum effort. Favors reasoning depth over latency.

      - `BetaManagedAgentsEffortLow object`

        Low effort. Favors latency over reasoning depth.

        - `type: "low"`

      - `BetaManagedAgentsEffortMedium object`

        Medium effort. Balances latency and reasoning depth.

        - `type: "medium"`

      - `BetaManagedAgentsEffortHigh object`

        High effort. Favors reasoning depth.

        - `type: "high"`

      - `BetaManagedAgentsEffortXHigh object`

        Extra-high effort. Not all models accept this level.

        - `type: "xhigh"`

      - `BetaManagedAgentsEffortMax object`

        Maximum effort. Favors reasoning depth over latency.

        - `type: "max"`

- `multiagent: optional BetaManagedAgentsBedrockMultiagentParams or null`

  Multiagent orchestration configuration. Amazon Bedrock supports only the `coordinator` type: a request with any other type fails with a 400 error. Full replacement. Omit to preserve; send null to clear.

  - `BetaManagedAgentsBedrockMultiagentCoordinatorParams object`

    A coordinator topology: the session's primary thread orchestrates work by spawning session threads, each running an agent drawn from the `agents` roster.

    - `type: "coordinator"`

    - `agents: array of BetaManagedAgentsBedrockMultiagentRosterEntryParams`

      Agents the coordinator may spawn as session threads. 1–20 entries. Each entry is an agent ID string, a versioned `{"type":"agent","id","version"}` reference, or `{"type":"self"}` to allow recursive self-invocation. Entries must reference distinct agents (after resolving `self` and string forms); at most one `self`. No two entries can name agents with the same name, in any letter case. Referenced agents must exist, must not be archived, and must not themselves have `multiagent` set (depth limit 1).

      - `string`

      - `BetaManagedAgentsAgentParams object`

        Specification for an Agent. Provide a specific `version` or use the short-form `agent="agent_id"` for the most recent version

        - `type: "agent"`

        - `id: string`

          The `agent` ID.

          minLength: 1, maxLength: 128

        - `version: optional number`

          The specific `agent` version to use. Omit to use the latest version. Must be at least 1 if specified.

          format: int32

      - `BetaManagedAgentsMultiagentSelfParams object`

        Sentinel roster entry meaning "the agent that owns this configuration". Resolved server-side to a concrete agent reference.

        - `type: "self"`

- `name: optional string`

  Human-readable name. Must be non-empty. Omit to preserve. Cannot be cleared.

  minLength: 1, maxLength: 256

- `skills: optional array of BetaManagedAgentsSandboxSkillParams or null`

  Folders of skills. Full replacement. Omit to preserve; send empty array or null to clear. Maximum 20.

  - `BetaManagedAgentsSandboxPathSkillParams object`

    A folder in the session's sandbox that contains skills. The session's agent must have the `read` tool enabled.

    - `type: "sandbox_path"`

    - `path: string`

      Absolute path of the folder. Up to 1024 printable ASCII characters, with no ".." segment and no template variable. Not `/mnt/memory` or anything under it, because sessions write there.

      minLength: 1, maxLength: 1024, pattern: ^/[\x20-\x7E]*$

  - `BetaManagedAgentsS3MountSkillParams object`

    An S3 folder that contains skills. It is mounted read-only at `mount_path` each time the session's sandbox starts. If S3 folders and files are not turned on for your account, any request that names this entry fails with a 400 error: ask your AWS contact. The session's `environment_id` must name an AgentCore Runtime on platform version V2, or an endpoint of one, and that runtime's image must be able to mount S3 folders (the Claude Managed Agents for Amazon Bedrock guide shows how to build one). Otherwise the create-session request fails with a 400 error, or every start of the sandbox fails with `s3_mount_error`. The session's agent must have the `read` tool enabled. The sandbox's execution role must be able to list and read the folder. That role is not the one in `execution_identity`.

    - `type: "s3_mount"`

    - `mount_path: string`

      Where the folder is mounted in the sandbox: a path under `/mnt/` of letters, digits, `.`, `_`, `-` and `/`, with no empty, "." or ".." segment and no trailing `/`. Up to 1024 characters, and up to 255 characters in each segment. A segment is the text between two `/`, or the text after the last `/`. Not `/mnt/workspace`, `/mnt/memory`, or anything under either.

      maxLength: 1024, pattern: ^/mnt(/[A-Za-z0-9._-]+)+$

    - `region: string`

      AWS Region of the bucket, such as `us-east-1`.

      minLength: 1, maxLength: 32, pattern: ^[a-z]{2}(-[a-z]+)+-[0-9]+$

    - `s3_uri: string`

      The S3 folder, as `s3://bucket/folder/` with one or more folder names. Up to 1024 characters, with any `{session_id}` filled in. The bucket must be a general purpose bucket. Use the bucket's name, not an access point alias. A folder name can be the template variable `{session_id}`. Send those characters as written: the service replaces them with each session's own ID when that session is created.

      maxLength: 1024, pattern: ^s3://[a-z0-9][a-z0-9.-]{1,61}[a-z0-9](/(\{session_id\}|[A-Za-z0-9][A-Za-z0-9._-]{0,254}))+/?$

- `system: optional string or null`

  System prompt. Omit to preserve; send null to clear.

  maxLength: 100000

- `tools: optional array of BetaManagedAgentsBedrockAgentToolParams or null`

  Tool configurations available to the agent. Full replacement. Omit to preserve; send empty array or null to clear. Maximum 256. `web_fetch` and `web_search` are not supported on Amazon Bedrock: a `configs` entry that names either fails with a 400 error.

  - `BetaManagedAgentsAgentToolset20260401Params object`

    Configuration for built-in agent tools. Use this to enable or disable groups of tools available to the agent.

    - `type: "agent_toolset_20260401"`

    - `configs: optional array of BetaManagedAgentsAgentToolConfigParams`

      Per-tool configuration overrides.

      - `BetaManagedAgentsBashToolConfigParams object`

        Configuration override for the bash tool.

        - `type: optional "bash"`

        - `name: "bash"`

          Must be "bash".

        - `enabled: optional boolean or null`

          Whether this tool is enabled and available to Claude. Overrides the default_config setting.

        - `permission_policy: optional BetaManagedAgentsAlwaysAllowPolicy or BetaManagedAgentsAlwaysAskPolicy or BetaManagedAgentsAutoPolicy or null`

          Permission policy for this tool. Controls whether tool calls are auto-approved or require confirmation.

          - `BetaManagedAgentsAlwaysAllowPolicy object`

            Tool calls are automatically approved without user confirmation.

            - `type: "always_allow"`

          - `BetaManagedAgentsAlwaysAskPolicy object`

            Tool calls require user confirmation before execution.

            - `type: "always_ask"`

          - `BetaManagedAgentsAutoPolicy object`

            The server decides each tool call individually: it judges, from the tool, its input, and the session content so far, whether the call is safe to execute or high-risk, and evaluates it to allow when judged safe and to deny when judged high-risk. A call the server cannot reach a judgement on evaluates to ask, or for some causes to deny, for example when the organization is out of credits or has reached a spend limit.

            - `type: "auto"`

      - `BetaManagedAgentsEditToolConfigParams object`

        Configuration override for the edit tool.

        - `type: optional "edit"`

        - `name: "edit"`

          Must be "edit".

        - `enabled: optional boolean or null`

          Whether this tool is enabled and available to Claude. Overrides the default_config setting.

        - `permission_policy: optional BetaManagedAgentsAlwaysAllowPolicy or BetaManagedAgentsAlwaysAskPolicy or BetaManagedAgentsAutoPolicy or null`

          Permission policy for this tool. Controls whether tool calls are auto-approved or require confirmation.

          - `BetaManagedAgentsAlwaysAllowPolicy object`

            Tool calls are automatically approved without user confirmation.

          - `BetaManagedAgentsAlwaysAskPolicy object`

            Tool calls require user confirmation before execution.

          - `BetaManagedAgentsAutoPolicy object`

            The server decides each tool call individually: it judges, from the tool, its input, and the session content so far, whether the call is safe to execute or high-risk, and evaluates it to allow when judged safe and to deny when judged high-risk. A call the server cannot reach a judgement on evaluates to ask, or for some causes to deny, for example when the organization is out of credits or has reached a spend limit.

      - `BetaManagedAgentsReadToolConfigParams object`

        Configuration override for the read tool.

        - `type: optional "read"`

        - `name: "read"`

          Must be "read".

        - `enabled: optional boolean or null`

          Whether this tool is enabled and available to Claude. Overrides the default_config setting.

        - `permission_policy: optional BetaManagedAgentsAlwaysAllowPolicy or BetaManagedAgentsAlwaysAskPolicy or BetaManagedAgentsAutoPolicy or null`

          Permission policy for this tool. Controls whether tool calls are auto-approved or require confirmation.

          - `BetaManagedAgentsAlwaysAllowPolicy object`

            Tool calls are automatically approved without user confirmation.

          - `BetaManagedAgentsAlwaysAskPolicy object`

            Tool calls require user confirmation before execution.

          - `BetaManagedAgentsAutoPolicy object`

            The server decides each tool call individually: it judges, from the tool, its input, and the session content so far, whether the call is safe to execute or high-risk, and evaluates it to allow when judged safe and to deny when judged high-risk. A call the server cannot reach a judgement on evaluates to ask, or for some causes to deny, for example when the organization is out of credits or has reached a spend limit.

      - `BetaManagedAgentsWriteToolConfigParams object`

        Configuration override for the write tool.

        - `type: optional "write"`

        - `name: "write"`

          Must be "write".

        - `enabled: optional boolean or null`

          Whether this tool is enabled and available to Claude. Overrides the default_config setting.

        - `permission_policy: optional BetaManagedAgentsAlwaysAllowPolicy or BetaManagedAgentsAlwaysAskPolicy or BetaManagedAgentsAutoPolicy or null`

          Permission policy for this tool. Controls whether tool calls are auto-approved or require confirmation.

          - `BetaManagedAgentsAlwaysAllowPolicy object`

            Tool calls are automatically approved without user confirmation.

          - `BetaManagedAgentsAlwaysAskPolicy object`

            Tool calls require user confirmation before execution.

          - `BetaManagedAgentsAutoPolicy object`

            The server decides each tool call individually: it judges, from the tool, its input, and the session content so far, whether the call is safe to execute or high-risk, and evaluates it to allow when judged safe and to deny when judged high-risk. A call the server cannot reach a judgement on evaluates to ask, or for some causes to deny, for example when the organization is out of credits or has reached a spend limit.

      - `BetaManagedAgentsGlobToolConfigParams object`

        Configuration override for the glob tool.

        - `type: optional "glob"`

        - `name: "glob"`

          Must be "glob".

        - `enabled: optional boolean or null`

          Whether this tool is enabled and available to Claude. Overrides the default_config setting.

        - `permission_policy: optional BetaManagedAgentsAlwaysAllowPolicy or BetaManagedAgentsAlwaysAskPolicy or BetaManagedAgentsAutoPolicy or null`

          Permission policy for this tool. Controls whether tool calls are auto-approved or require confirmation.

          - `BetaManagedAgentsAlwaysAllowPolicy object`

            Tool calls are automatically approved without user confirmation.

          - `BetaManagedAgentsAlwaysAskPolicy object`

            Tool calls require user confirmation before execution.

          - `BetaManagedAgentsAutoPolicy object`

            The server decides each tool call individually: it judges, from the tool, its input, and the session content so far, whether the call is safe to execute or high-risk, and evaluates it to allow when judged safe and to deny when judged high-risk. A call the server cannot reach a judgement on evaluates to ask, or for some causes to deny, for example when the organization is out of credits or has reached a spend limit.

      - `BetaManagedAgentsGrepToolConfigParams object`

        Configuration override for the grep tool.

        - `type: optional "grep"`

        - `name: "grep"`

          Must be "grep".

        - `enabled: optional boolean or null`

          Whether this tool is enabled and available to Claude. Overrides the default_config setting.

        - `permission_policy: optional BetaManagedAgentsAlwaysAllowPolicy or BetaManagedAgentsAlwaysAskPolicy or BetaManagedAgentsAutoPolicy or null`

          Permission policy for this tool. Controls whether tool calls are auto-approved or require confirmation.

          - `BetaManagedAgentsAlwaysAllowPolicy object`

            Tool calls are automatically approved without user confirmation.

          - `BetaManagedAgentsAlwaysAskPolicy object`

            Tool calls require user confirmation before execution.

          - `BetaManagedAgentsAutoPolicy object`

            The server decides each tool call individually: it judges, from the tool, its input, and the session content so far, whether the call is safe to execute or high-risk, and evaluates it to allow when judged safe and to deny when judged high-risk. A call the server cannot reach a judgement on evaluates to ask, or for some causes to deny, for example when the organization is out of credits or has reached a spend limit.

      - `BetaManagedAgentsWebFetchToolConfigParams object`

        Configuration override for the web_fetch tool.

        - `type: optional "web_fetch"`

        - `name: "web_fetch"`

          Must be "web_fetch".

        - `allowed_domains: optional array of string`

          Only fetch URLs whose host is one of these domains or a subdomain of one. Each entry is a plain hostname like "docs.example.com" (no scheme, port, or path). At most 64 entries; an empty list is rejected (omit the field instead). Cannot be combined with blocked_domains.

        - `blocked_domains: optional array of string`

          Never fetch URLs whose host is one of these domains or a subdomain of one. Each entry is a plain hostname like "ads.example.com" (no scheme, port, or path). At most 64 entries; an empty list is rejected (omit the field instead). Cannot be combined with allowed_domains.

        - `enabled: optional boolean or null`

          Whether this tool is enabled and available to Claude. Overrides the default_config setting.

        - `max_content_tokens: optional number or null`

          Maximum number of tokens of fetched text content to include in context per call. Does not apply to binary content such as PDFs.

          format: int32

        - `permission_policy: optional BetaManagedAgentsAlwaysAllowPolicy or BetaManagedAgentsAlwaysAskPolicy or BetaManagedAgentsAutoPolicy or null`

          Permission policy for this tool. Controls whether tool calls are auto-approved or require confirmation.

          - `BetaManagedAgentsAlwaysAllowPolicy object`

            Tool calls are automatically approved without user confirmation.

          - `BetaManagedAgentsAlwaysAskPolicy object`

            Tool calls require user confirmation before execution.

          - `BetaManagedAgentsAutoPolicy object`

            The server decides each tool call individually: it judges, from the tool, its input, and the session content so far, whether the call is safe to execute or high-risk, and evaluates it to allow when judged safe and to deny when judged high-risk. A call the server cannot reach a judgement on evaluates to ask, or for some causes to deny, for example when the organization is out of credits or has reached a spend limit.

        - `url_sources: optional BetaManagedAgentsWebFetchURLSourcesParams or null`

          Which sources contribute URLs the tool may fetch. Omit to allow every source.

          - `client_tool_results: optional BetaManagedAgentsWebFetchURLSourceToolFilterParams or null`

            Which custom tools' results contribute URLs that may be fetched: "all" (the default), "none", or an only or except list. Each name in a list must be a custom tool in the same tools array.

            - `BetaManagedAgentsWebFetchURLSourceShorthand = "all" or "none"`

              String form of a url_sources value that has no field other than its type: "all" means {"type": "all"} and "none" means {"type": "none"}.

              - `"all"`

              - `"none"`

            - `BetaManagedAgentsWebFetchURLSourceToolFilter = BetaManagedAgentsWebFetchURLSourceAll or BetaManagedAgentsWebFetchURLSourceNone or BetaManagedAgentsWebFetchURLSourceOnly or BetaManagedAgentsWebFetchURLSourceExcept`

              Which tools' results contribute URLs that may be fetched.

              - `BetaManagedAgentsWebFetchURLSourceAll object`

                Every URL from this source may be fetched. This is the default.

                - `type: "all"`

              - `BetaManagedAgentsWebFetchURLSourceNone object`

                This source contributes no URLs that may be fetched.

                - `type: "none"`

              - `BetaManagedAgentsWebFetchURLSourceOnly object`

                Only the named tools' results contribute URLs that may be fetched.

                - `type: "only"`

                - `tools: array of BetaManagedAgentsWebFetchURLSourceToolReference`

                  The tools whose results contribute. Between 1 and 128 entries, each with a different name. An empty list is rejected; use "none" to allow no tool's results.

                  - `type: "tool_reference"`

                    Must be "tool_reference".

                  - `name: string`

                    Name of the tool. Compared exactly, so upper and lower case letters are different.

                    minLength: 1, maxLength: 128

              - `BetaManagedAgentsWebFetchURLSourceExcept object`

                Every tool's results contribute URLs that may be fetched, except the named tools' results.

                - `type: "except"`

                - `tools: array of BetaManagedAgentsWebFetchURLSourceToolReference`

                  The tools whose results do not contribute. Between 1 and 128 entries, each with a different name. An empty list is rejected; use "all" to leave out no tool's results.

                  - `type: "tool_reference"`

                    Must be "tool_reference".

                  - `name: string`

                    Name of the tool. Compared exactly, so upper and lower case letters are different.

                    minLength: 1, maxLength: 128

          - `server_tool_results: optional BetaManagedAgentsWebFetchURLSourceToolFilterParams or null`

            Which of the web_search and web_fetch tools' results contribute URLs that may be fetched: "all" (the default), "none", or an only or except list. Each name in a list must be "web_search" or "web_fetch".

          - `user_input: optional BetaManagedAgentsWebFetchURLSourceUserInputParams or null`

            Whether URLs in the text of user messages may be fetched: "all" (the default) or "none".

            - `BetaManagedAgentsWebFetchURLSourceShorthand = "all" or "none"`

              String form of a url_sources value that has no field other than its type: "all" means {"type": "all"} and "none" means {"type": "none"}.

            - `BetaManagedAgentsWebFetchURLSourceUserInput = BetaManagedAgentsWebFetchURLSourceAll or BetaManagedAgentsWebFetchURLSourceNone`

              Whether URLs in the text of user messages may be fetched.

              - `BetaManagedAgentsWebFetchURLSourceAll object`

                Every URL from this source may be fetched. This is the default.

              - `BetaManagedAgentsWebFetchURLSourceNone object`

                This source contributes no URLs that may be fetched.

      - `BetaManagedAgentsWebSearchToolConfigParams object`

        Configuration override for the web_search tool.

        - `type: optional "web_search"`

        - `name: "web_search"`

          Must be "web_search".

        - `allowed_domains: optional array of string`

          Only return search results whose host is one of these domains or a subdomain of one. Each entry is a plain hostname like "docs.example.com" (no scheme or port; an optional path suffix is accepted). At most 64 entries; an empty list is rejected (omit the field instead). Cannot be combined with blocked_domains.

        - `blocked_domains: optional array of string`

          Never return search results whose host is one of these domains or a subdomain of one. Each entry is a plain hostname like "ads.example.com" (no scheme or port; an optional path suffix is accepted). At most 64 entries; an empty list is rejected (omit the field instead). Cannot be combined with allowed_domains.

        - `enabled: optional boolean or null`

          Whether this tool is enabled and available to Claude. Overrides the default_config setting.

        - `permission_policy: optional BetaManagedAgentsAlwaysAllowPolicy or BetaManagedAgentsAlwaysAskPolicy or BetaManagedAgentsAutoPolicy or null`

          Permission policy for this tool. Controls whether tool calls are auto-approved or require confirmation.

          - `BetaManagedAgentsAlwaysAllowPolicy object`

            Tool calls are automatically approved without user confirmation.

          - `BetaManagedAgentsAlwaysAskPolicy object`

            Tool calls require user confirmation before execution.

          - `BetaManagedAgentsAutoPolicy object`

            The server decides each tool call individually: it judges, from the tool, its input, and the session content so far, whether the call is safe to execute or high-risk, and evaluates it to allow when judged safe and to deny when judged high-risk. A call the server cannot reach a judgement on evaluates to ask, or for some causes to deny, for example when the organization is out of credits or has reached a spend limit.

        - `user_location: optional BetaManagedAgentsUserLocation or null`

          Approximate user location for search result localization.

          - `type: "approximate"`

            Location precision. Only "approximate" is supported.

          - `city: optional string or null`

            City name.

            minLength: 1, maxLength: 255

          - `country: optional string or null`

            Two-letter ISO 3166-1 country code, uppercase.

            pattern: ^[A-Z]{2}$

          - `region: optional string or null`

            Region or state name.

            minLength: 1, maxLength: 255

          - `timezone: optional string or null`

            IANA timezone identifier, e.g. "America/Los_Angeles".

            minLength: 1, maxLength: 255

    - `default_config: optional BetaManagedAgentsAgentToolsetDefaultConfigParams or null`

      Default configuration applied to all tools in this set.

      - `enabled: optional boolean or null`

        Whether tools are enabled and available to Claude by default. Defaults to true if not specified.

      - `permission_policy: optional BetaManagedAgentsAlwaysAllowPolicy or BetaManagedAgentsAlwaysAskPolicy or BetaManagedAgentsAutoPolicy or null`

        Default permission policy for tools. Controls whether tool calls are auto-approved or require confirmation.

        - `BetaManagedAgentsAlwaysAllowPolicy object`

          Tool calls are automatically approved without user confirmation.

        - `BetaManagedAgentsAlwaysAskPolicy object`

          Tool calls require user confirmation before execution.

        - `BetaManagedAgentsAutoPolicy object`

          The server decides each tool call individually: it judges, from the tool, its input, and the session content so far, whether the call is safe to execute or high-risk, and evaluates it to allow when judged safe and to deny when judged high-risk. A call the server cannot reach a judgement on evaluates to ask, or for some causes to deny, for example when the organization is out of credits or has reached a spend limit.

  - `BetaManagedAgentsMCPToolsetParams object`

    Configuration for tools from an MCP server defined in `mcp_servers`.

    - `type: "mcp_toolset"`

    - `mcp_server_name: string`

      Name of the MCP server. Must match a server name from the mcp_servers array. 1-255 characters.

      minLength: 1, maxLength: 255

    - `configs: optional array of BetaManagedAgentsMCPToolConfigParams`

      Per-tool configuration overrides.

      - `name: string`

        Name of the MCP tool to configure. 1-128 characters.

        minLength: 1, maxLength: 128

      - `enabled: optional boolean or null`

        Whether this tool is enabled. Overrides the `default_config` setting.

      - `permission_policy: optional BetaManagedAgentsAlwaysAllowPolicy or BetaManagedAgentsAlwaysAskPolicy or BetaManagedAgentsAutoPolicy or null`

        Permission policy for this tool. Overrides the `default_config` setting.

        - `BetaManagedAgentsAlwaysAllowPolicy object`

          Tool calls are automatically approved without user confirmation.

        - `BetaManagedAgentsAlwaysAskPolicy object`

          Tool calls require user confirmation before execution.

        - `BetaManagedAgentsAutoPolicy object`

          The server decides each tool call individually: it judges, from the tool, its input, and the session content so far, whether the call is safe to execute or high-risk, and evaluates it to allow when judged safe and to deny when judged high-risk. A call the server cannot reach a judgement on evaluates to ask, or for some causes to deny, for example when the organization is out of credits or has reached a spend limit.

    - `default_config: optional BetaManagedAgentsMCPToolsetDefaultConfigParams or null`

      Default configuration for all tools from this server.

      - `enabled: optional boolean or null`

        Whether tools are enabled by default. Defaults to true if not specified.

      - `permission_policy: optional BetaManagedAgentsAlwaysAllowPolicy or BetaManagedAgentsAlwaysAskPolicy or BetaManagedAgentsAutoPolicy or null`

        Default permission policy for tools from this server.

        - `BetaManagedAgentsAlwaysAllowPolicy object`

          Tool calls are automatically approved without user confirmation.

        - `BetaManagedAgentsAlwaysAskPolicy object`

          Tool calls require user confirmation before execution.

        - `BetaManagedAgentsAutoPolicy object`

          The server decides each tool call individually: it judges, from the tool, its input, and the session content so far, whether the call is safe to execute or high-risk, and evaluates it to allow when judged safe and to deny when judged high-risk. A call the server cannot reach a judgement on evaluates to ask, or for some causes to deny, for example when the organization is out of credits or has reached a spend limit.

  - `BetaManagedAgentsCustomToolParams object`

    A custom tool that the API client runs rather than the agent. Calls reach the client as `agent.custom_tool_use` events, and each event says what the client does next. The tool's `permission_policy` sets how the server decides each call: it allows the call (`always_allow`), asks for a `user.tool_confirmation` first (`always_ask`), or judges each call and can allow it, ask or refuse it (`auto`).

    - `type: "custom"`

    - `description: string`

      Description of what the tool does, shown to the agent to help it decide when to use the tool.

      minLength: 1

    - `input_schema: BetaManagedAgentsCustomToolInputSchema`

      JSON Schema defining the expected input parameters for the tool.

      - `type: "object"`

      - `properties: optional map[unknown] or null`

      - `required: optional array of string or null`

    - `name: string`

      Unique name for the tool. 1-128 characters; letters, digits, underscores, and hyphens.

      minLength: 1, maxLength: 128, pattern: ^[a-zA-Z0-9_-]{1,128}$

    - `permission_policy: optional BetaManagedAgentsAlwaysAllowPolicy or BetaManagedAgentsAlwaysAskPolicy or BetaManagedAgentsAutoPolicy or null`

      Permission policy for this tool, evaluated by the server for each call. The decision is in `evaluated_permission` on the call's `agent.custom_tool_use` event. On allow the client runs the tool and sends `user.custom_tool_result`. On ask the client first answers with `user.tool_confirmation` naming the event id and, if it allowed the call, runs the tool and sends `user.custom_tool_result` for the same id. On deny the client does not run the tool: the server closes the call with an error result itself, any result the client sends for that id has no effect, and the agent continues. Defaults to always_allow.

      - `BetaManagedAgentsAlwaysAllowPolicy object`

        Tool calls are automatically approved without user confirmation.

      - `BetaManagedAgentsAlwaysAskPolicy object`

        Tool calls require user confirmation before execution.

      - `BetaManagedAgentsAutoPolicy object`

        The server decides each tool call individually: it judges, from the tool, its input, and the session content so far, whether the call is safe to execute or high-risk, and evaluates it to allow when judged safe and to deny when judged high-risk. A call the server cannot reach a judgement on evaluates to ask, or for some causes to deny, for example when the organization is out of credits or has reached a spend limit.

  - `BetaManagedAgentsMemoryToolset20261030Params object`

    Gives an agent the memory tools, through which it reads and writes the memory stores attached to its session. An entry with `type` alone enables every memory tool with `always_allow`.

    A thread is offered a memory tool only if its own agent's entry enables it and the session has a `memory_store` resource. A writing tool also needs a store attached `read_write`.

    - `type: "memory_toolset_20261030"`

    - `configs: optional array of BetaManagedAgentsMemoryToolConfigParams or null`

      Per-tool configuration overrides. Null is treated as an empty array.

      - `type: optional BetaManagedAgentsMemoryToolName`

        Optional. Must equal `name`.

        - `"memory_list"`

        - `"memory_read"`

        - `"memory_search"`

        - `"memory_write"`

        - `"memory_str_replace"`

        - `"memory_append"`

        - `"memory_delete"`

      - `name: BetaManagedAgentsMemoryToolName`

        The memory tool this entry configures. At most one entry per tool.

      - `enabled: optional boolean or null`

        Whether this tool is enabled and available to Claude. Overrides the default_config setting.

      - `permission_policy: optional BetaManagedAgentsAlwaysAllowPolicy or BetaManagedAgentsAlwaysAskPolicy or BetaManagedAgentsAutoPolicy or null`

        Permission policy for this tool. Overrides the default_config setting.

        - `BetaManagedAgentsAlwaysAllowPolicy object`

          Tool calls are automatically approved without user confirmation.

        - `BetaManagedAgentsAlwaysAskPolicy object`

          Tool calls require user confirmation before execution.

        - `BetaManagedAgentsAutoPolicy object`

          The server decides each tool call individually: it judges, from the tool, its input, and the session content so far, whether the call is safe to execute or high-risk, and evaluates it to allow when judged safe and to deny when judged high-risk. A call the server cannot reach a judgement on evaluates to ask, or for some causes to deny, for example when the organization is out of credits or has reached a spend limit.

    - `default_config: optional BetaManagedAgentsAgentToolsetDefaultConfigParams or null`

      Default configuration applied to all tools in this set. Defaults: `enabled` true, `permission_policy` `always_allow`.

- `version: optional number or null`

  The agent's current version, used to prevent concurrent overwrites. Obtain this value from a create or retrieve response. Must be at least 1 if specified. When supplied, the request fails if it does not match the server's current version; omit, or send null, to apply the update unconditionally.

  format: int32

#### Returns

- `BetaManagedAgentsBedrockAgent object`

  A Managed Agents `agent` on Amazon Bedrock.

  - `type: "agent"`

  - `id: string`

    Unique identifier of the agent.

    pattern: ^agent_(local_)?01[1-9A-HJ-NP-Za-km-z]{22}$

  - `archived_at: string or null`

    When the agent was archived. Null if not archived.

    format: date-time

  - `created_at: string`

    When version 1 was created. The same on every version.

    format: date-time

  - `created_by: BetaManagedAgentsCallerIdentity or null`

    The caller that created the agent. The same on every version. Null when no creator was recorded.

    - `BetaManagedAgentsPersonActor object`

      A person who signed in through an identity provider.

      - `type: "person_actor"`

      - `issuer: string`

        The person's identity provider.

        maxLength: 512

      - `subject: string`

        The person's subject at that identity provider.

        maxLength: 1024

    - `BetaManagedAgentsRoleActor object`

      An IAM role.

      - `type: "role_actor"`

      - `arn: string`

        The IAM role's ARN.

        maxLength: 768

      - `role_id: string`

        The IAM role's unique ID.

        maxLength: 128

    - `BetaManagedAgentsIAMUserActor object`

      An IAM user.

      - `type: "iam_user_actor"`

      - `arn: string`

        The IAM user's ARN at the time of the request. Renaming the user changes its ARN and not its ID.

        maxLength: 768

      - `iam_user_id: string`

        The IAM user's unique ID.

        maxLength: 128

    - `BetaManagedAgentsRootUserActor object`

      The root user of an AWS account.

      - `type: "root_user_actor"`

      - `arn: string`

        The root user's ARN.

        maxLength: 768

  - `description: string or null`

    Description of what the agent does. Null until set.

  - `mcp_servers: array of BetaManagedAgentsGatewayMCPServer`

    MCP servers the agent connects to.

    - `BetaManagedAgentsAWSAgentCoreGatewayMCPServer object`

      MCP server connection through an Amazon Bedrock AgentCore gateway as returned in API responses.

      - `type: "aws_agentcore_gateway"`

      - `gateway_arn: string`

        ARN of the gateway.

      - `name: string`

        Unique name of this server, referenced by mcp_toolset configurations.

  - `metadata: map[string]`

    Arbitrary key-value metadata.

  - `model: BetaManagedAgentsModelConfig`

    Model the agent uses.

    - `id: BetaManagedAgentsModel`

      The model that will power your agent.

      See [models](https://docs.anthropic.com/en/docs/models-overview) for additional details and options.

      - `"claude-opus-5-6"`

        Powerful intelligence for coding, knowledge work, and long-running agents

      - `"claude-sonnet-5-6"`

        Efficient model for coding and agents

      - `"claude-fable-5-2"`

        Built for the most ambitious work in coding, enterprise workflows, and the sciences

      - `"claude-haiku-5-5"`

        Fastest model for high-volume, real-time tasks

      - `"claude-sonnet-5-5"`

        Efficient model for coding and agents

      - `"claude-opus-5-5"`

        Powerful intelligence for coding, knowledge work, and long-running agents

      - `"claude-fable-5-1"`

        Frontier intelligence for ambitious tasks across coding, scientific discovery, and enterprise workflows

      - `"claude-sonnet-5"`

        Efficient model for coding and agents

      - `"claude-fable-5"`

        Next generation of intelligence for the hardest knowledge work and coding problems

      - `"claude-opus-5"`

        Powerful intelligence for long-running agents and coding

      - `"claude-opus-4-8"`

        Powerful intelligence for long-running agents and coding

      - `"claude-opus-4-7"`

        Powerful intelligence for long-running agents and coding

      - `"claude-opus-4-6"`

        Powerful intelligence for long-running agents and coding

      - `"claude-sonnet-4-6"`

        Best combination of speed and intelligence

      - `"claude-haiku-4-5"`

      - `"claude-haiku-4-5-20251001"`

      - `"claude-opus-4-5"`

        **Deprecated**: Will reach end-of-life on January 22, 2027. Please migrate to claude-opus-5-5. Visit https://docs.anthropic.com/en/docs/resources/model-deprecations for more information.

        Powerful intelligence for long-running agents and coding

      - `"claude-opus-4-5-20251101"`

        **Deprecated**: Will reach end-of-life on January 22, 2027. Please migrate to claude-opus-5-5. Visit https://docs.anthropic.com/en/docs/resources/model-deprecations for more information.

        Powerful intelligence for long-running agents and coding

      - `string`

    - `effort: optional BetaManagedAgentsEffortLow or BetaManagedAgentsEffortMedium or BetaManagedAgentsEffortHigh or 2 more`

      How hard Claude works on each inference call. One of `low`, `medium`, `high`, `xhigh`, `max`. Always present; resolved to the per-model default at save time when not supplied.

      - `BetaManagedAgentsEffortLow object`

        Low effort. Favors latency over reasoning depth.

        - `type: "low"`

      - `BetaManagedAgentsEffortMedium object`

        Medium effort. Balances latency and reasoning depth.

        - `type: "medium"`

      - `BetaManagedAgentsEffortHigh object`

        High effort. Favors reasoning depth.

        - `type: "high"`

      - `BetaManagedAgentsEffortXHigh object`

        Extra-high effort. Not all models accept this level.

        - `type: "xhigh"`

      - `BetaManagedAgentsEffortMax object`

        Maximum effort. Favors reasoning depth over latency.

        - `type: "max"`

    - `inference_geo: optional string`

      Geographic region for model inference. When unset, requests fall through to the workspace's default_inference_geo.

    - `speed: optional "standard" or "fast"`

      Inference speed mode. `fast` provides significantly faster output token generation at premium pricing. Defaults to `standard`. Not all models support `fast`; invalid combinations are rejected at create time.

      - `"standard"`

      - `"fast"`

  - `multiagent: BetaManagedAgentsBedrockMultiagent or null`

    Multiagent orchestration configuration. Null when the agent is single-threaded.

    - `BetaManagedAgentsBedrockMultiagentCoordinator object`

      Resolved coordinator topology with a concrete agent roster.

      - `type: "coordinator"`

      - `agents: array of BetaManagedAgentsBedrockMultiagentRosterEntry`

        Agents the coordinator may spawn as session threads, each resolved to a specific version.

        - `BetaManagedAgentsAgentReference object`

          A resolved agent reference with a concrete version.

          - `type: "agent"`

          - `id: string`

          - `version: number`

            format: int32

  - `name: string`

    Human-readable name of the agent.

  - `resource_arn: string or null`

    ARN of the agent itself, not of an IAM role. It never changes. Null for an agent that was created without one.

    maxLength: 512

  - `skills: array of BetaManagedAgentsSandboxSkill`

    Folders of skills available to the agent.

    - `BetaManagedAgentsSandboxPathSkill object`

      A folder in the session's sandbox that contains skills, as returned in API responses.

      - `type: "sandbox_path"`

      - `path: string`

        Absolute path of the folder.

    - `BetaManagedAgentsS3MountSkill object`

      An S3 folder that contains skills, as returned in API responses.

      - `type: "s3_mount"`

      - `mount_path: string`

        Where the folder is mounted in the sandbox.

      - `region: string`

        AWS Region of the bucket.

      - `s3_uri: string`

        The S3 folder, with exactly one trailing `/`. `{session_id}` is returned as written.

  - `system: string or null`

    System prompt. Null until set.

  - `tools: array of BetaManagedAgentsBedrockAgentTool`

    Tool configurations available to the agent, with every default filled in.

    - `BetaManagedAgentsAgentToolset20260401 object`

      - `type: "agent_toolset_20260401"`

      - `configs: array of BetaManagedAgentsAgentToolConfig`

        - `BetaManagedAgentsBashToolConfig object`

          Configuration for the bash tool.

          - `type: "bash"`

          - `enabled: boolean`

          - `name: "bash"`

          - `permission_policy: BetaManagedAgentsAlwaysAllowPolicy or BetaManagedAgentsAlwaysAskPolicy or BetaManagedAgentsAutoPolicy`

            Permission policy for tool execution.

            - `BetaManagedAgentsAlwaysAllowPolicy object`

              Tool calls are automatically approved without user confirmation.

              - `type: "always_allow"`

            - `BetaManagedAgentsAlwaysAskPolicy object`

              Tool calls require user confirmation before execution.

              - `type: "always_ask"`

            - `BetaManagedAgentsAutoPolicy object`

              The server decides each tool call individually: it judges, from the tool, its input, and the session content so far, whether the call is safe to execute or high-risk, and evaluates it to allow when judged safe and to deny when judged high-risk. A call the server cannot reach a judgement on evaluates to ask, or for some causes to deny, for example when the organization is out of credits or has reached a spend limit.

              - `type: "auto"`

        - `BetaManagedAgentsEditToolConfig object`

          Configuration for the edit tool.

          - `type: "edit"`

          - `enabled: boolean`

          - `name: "edit"`

          - `permission_policy: BetaManagedAgentsAlwaysAllowPolicy or BetaManagedAgentsAlwaysAskPolicy or BetaManagedAgentsAutoPolicy`

            Permission policy for tool execution.

            - `BetaManagedAgentsAlwaysAllowPolicy object`

              Tool calls are automatically approved without user confirmation.

            - `BetaManagedAgentsAlwaysAskPolicy object`

              Tool calls require user confirmation before execution.

            - `BetaManagedAgentsAutoPolicy object`

              The server decides each tool call individually: it judges, from the tool, its input, and the session content so far, whether the call is safe to execute or high-risk, and evaluates it to allow when judged safe and to deny when judged high-risk. A call the server cannot reach a judgement on evaluates to ask, or for some causes to deny, for example when the organization is out of credits or has reached a spend limit.

        - `BetaManagedAgentsReadToolConfig object`

          Configuration for the read tool.

          - `type: "read"`

          - `enabled: boolean`

          - `name: "read"`

          - `permission_policy: BetaManagedAgentsAlwaysAllowPolicy or BetaManagedAgentsAlwaysAskPolicy or BetaManagedAgentsAutoPolicy`

            Permission policy for tool execution.

            - `BetaManagedAgentsAlwaysAllowPolicy object`

              Tool calls are automatically approved without user confirmation.

            - `BetaManagedAgentsAlwaysAskPolicy object`

              Tool calls require user confirmation before execution.

            - `BetaManagedAgentsAutoPolicy object`

              The server decides each tool call individually: it judges, from the tool, its input, and the session content so far, whether the call is safe to execute or high-risk, and evaluates it to allow when judged safe and to deny when judged high-risk. A call the server cannot reach a judgement on evaluates to ask, or for some causes to deny, for example when the organization is out of credits or has reached a spend limit.

        - `BetaManagedAgentsWriteToolConfig object`

          Configuration for the write tool.

          - `type: "write"`

          - `enabled: boolean`

          - `name: "write"`

          - `permission_policy: BetaManagedAgentsAlwaysAllowPolicy or BetaManagedAgentsAlwaysAskPolicy or BetaManagedAgentsAutoPolicy`

            Permission policy for tool execution.

            - `BetaManagedAgentsAlwaysAllowPolicy object`

              Tool calls are automatically approved without user confirmation.

            - `BetaManagedAgentsAlwaysAskPolicy object`

              Tool calls require user confirmation before execution.

            - `BetaManagedAgentsAutoPolicy object`

              The server decides each tool call individually: it judges, from the tool, its input, and the session content so far, whether the call is safe to execute or high-risk, and evaluates it to allow when judged safe and to deny when judged high-risk. A call the server cannot reach a judgement on evaluates to ask, or for some causes to deny, for example when the organization is out of credits or has reached a spend limit.

        - `BetaManagedAgentsGlobToolConfig object`

          Configuration for the glob tool.

          - `type: "glob"`

          - `enabled: boolean`

          - `name: "glob"`

          - `permission_policy: BetaManagedAgentsAlwaysAllowPolicy or BetaManagedAgentsAlwaysAskPolicy or BetaManagedAgentsAutoPolicy`

            Permission policy for tool execution.

            - `BetaManagedAgentsAlwaysAllowPolicy object`

              Tool calls are automatically approved without user confirmation.

            - `BetaManagedAgentsAlwaysAskPolicy object`

              Tool calls require user confirmation before execution.

            - `BetaManagedAgentsAutoPolicy object`

              The server decides each tool call individually: it judges, from the tool, its input, and the session content so far, whether the call is safe to execute or high-risk, and evaluates it to allow when judged safe and to deny when judged high-risk. A call the server cannot reach a judgement on evaluates to ask, or for some causes to deny, for example when the organization is out of credits or has reached a spend limit.

        - `BetaManagedAgentsGrepToolConfig object`

          Configuration for the grep tool.

          - `type: "grep"`

          - `enabled: boolean`

          - `name: "grep"`

          - `permission_policy: BetaManagedAgentsAlwaysAllowPolicy or BetaManagedAgentsAlwaysAskPolicy or BetaManagedAgentsAutoPolicy`

            Permission policy for tool execution.

            - `BetaManagedAgentsAlwaysAllowPolicy object`

              Tool calls are automatically approved without user confirmation.

            - `BetaManagedAgentsAlwaysAskPolicy object`

              Tool calls require user confirmation before execution.

            - `BetaManagedAgentsAutoPolicy object`

              The server decides each tool call individually: it judges, from the tool, its input, and the session content so far, whether the call is safe to execute or high-risk, and evaluates it to allow when judged safe and to deny when judged high-risk. A call the server cannot reach a judgement on evaluates to ask, or for some causes to deny, for example when the organization is out of credits or has reached a spend limit.

        - `BetaManagedAgentsWebFetchToolConfig object`

          Configuration for the web_fetch tool.

          - `type: "web_fetch"`

          - `enabled: boolean`

          - `name: "web_fetch"`

          - `permission_policy: BetaManagedAgentsAlwaysAllowPolicy or BetaManagedAgentsAlwaysAskPolicy or BetaManagedAgentsAutoPolicy`

            Permission policy for tool execution.

            - `BetaManagedAgentsAlwaysAllowPolicy object`

              Tool calls are automatically approved without user confirmation.

            - `BetaManagedAgentsAlwaysAskPolicy object`

              Tool calls require user confirmation before execution.

            - `BetaManagedAgentsAutoPolicy object`

              The server decides each tool call individually: it judges, from the tool, its input, and the session content so far, whether the call is safe to execute or high-risk, and evaluates it to allow when judged safe and to deny when judged high-risk. A call the server cannot reach a judgement on evaluates to ask, or for some causes to deny, for example when the organization is out of credits or has reached a spend limit.

          - `url_sources: BetaManagedAgentsWebFetchURLSources or null`

            Which sources contribute URLs the tool may fetch, always in the object form. Null when not set, which allows every source.

            - `client_tool_results: BetaManagedAgentsWebFetchURLSourceToolFilter or null`

              Which custom tools' results contribute URLs that may be fetched. Null when not set, which allows every custom tool's results.

              - `BetaManagedAgentsWebFetchURLSourceAll object`

                Every URL from this source may be fetched. This is the default.

                - `type: "all"`

              - `BetaManagedAgentsWebFetchURLSourceNone object`

                This source contributes no URLs that may be fetched.

                - `type: "none"`

              - `BetaManagedAgentsWebFetchURLSourceOnly object`

                Only the named tools' results contribute URLs that may be fetched.

                - `type: "only"`

                - `tools: array of BetaManagedAgentsWebFetchURLSourceToolReference`

                  The tools whose results contribute. Between 1 and 128 entries, each with a different name. An empty list is rejected; use "none" to allow no tool's results.

                  - `type: "tool_reference"`

                    Must be "tool_reference".

                  - `name: string`

                    Name of the tool. Compared exactly, so upper and lower case letters are different.

                    minLength: 1, maxLength: 128

              - `BetaManagedAgentsWebFetchURLSourceExcept object`

                Every tool's results contribute URLs that may be fetched, except the named tools' results.

                - `type: "except"`

                - `tools: array of BetaManagedAgentsWebFetchURLSourceToolReference`

                  The tools whose results do not contribute. Between 1 and 128 entries, each with a different name. An empty list is rejected; use "all" to leave out no tool's results.

                  - `type: "tool_reference"`

                    Must be "tool_reference".

                  - `name: string`

                    Name of the tool. Compared exactly, so upper and lower case letters are different.

                    minLength: 1, maxLength: 128

            - `server_tool_results: BetaManagedAgentsWebFetchURLSourceToolFilter or null`

              Which of the web_search and web_fetch tools' results contribute URLs that may be fetched. Null when not set, which allows both.

            - `user_input: BetaManagedAgentsWebFetchURLSourceUserInput or null`

              Whether URLs in the text of user messages may be fetched. Null when not set, which allows them.

              - `BetaManagedAgentsWebFetchURLSourceAll object`

                Every URL from this source may be fetched. This is the default.

              - `BetaManagedAgentsWebFetchURLSourceNone object`

                This source contributes no URLs that may be fetched.

          - `allowed_domains: optional array of string`

          - `blocked_domains: optional array of string`

          - `max_content_tokens: optional number or null`

            format: int32

        - `BetaManagedAgentsWebSearchToolConfig object`

          Configuration for the web_search tool.

          - `type: "web_search"`

          - `enabled: boolean`

          - `name: "web_search"`

          - `permission_policy: BetaManagedAgentsAlwaysAllowPolicy or BetaManagedAgentsAlwaysAskPolicy or BetaManagedAgentsAutoPolicy`

            Permission policy for tool execution.

            - `BetaManagedAgentsAlwaysAllowPolicy object`

              Tool calls are automatically approved without user confirmation.

            - `BetaManagedAgentsAlwaysAskPolicy object`

              Tool calls require user confirmation before execution.

            - `BetaManagedAgentsAutoPolicy object`

              The server decides each tool call individually: it judges, from the tool, its input, and the session content so far, whether the call is safe to execute or high-risk, and evaluates it to allow when judged safe and to deny when judged high-risk. A call the server cannot reach a judgement on evaluates to ask, or for some causes to deny, for example when the organization is out of credits or has reached a spend limit.

          - `allowed_domains: optional array of string`

          - `blocked_domains: optional array of string`

          - `user_location: optional BetaManagedAgentsUserLocation or null`

            Approximate user location for search result localization.

            - `type: "approximate"`

              Location precision. Only "approximate" is supported.

            - `city: optional string or null`

              City name.

              minLength: 1, maxLength: 255

            - `country: optional string or null`

              Two-letter ISO 3166-1 country code, uppercase.

              pattern: ^[A-Z]{2}$

            - `region: optional string or null`

              Region or state name.

              minLength: 1, maxLength: 255

            - `timezone: optional string or null`

              IANA timezone identifier, e.g. "America/Los_Angeles".

              minLength: 1, maxLength: 255

      - `default_config: BetaManagedAgentsAgentToolsetDefaultConfig`

        Resolved default configuration for agent tools.

        - `enabled: boolean`

        - `permission_policy: BetaManagedAgentsAlwaysAllowPolicy or BetaManagedAgentsAlwaysAskPolicy or BetaManagedAgentsAutoPolicy`

          Permission policy for tool execution.

          - `BetaManagedAgentsAlwaysAllowPolicy object`

            Tool calls are automatically approved without user confirmation.

          - `BetaManagedAgentsAlwaysAskPolicy object`

            Tool calls require user confirmation before execution.

          - `BetaManagedAgentsAutoPolicy object`

            The server decides each tool call individually: it judges, from the tool, its input, and the session content so far, whether the call is safe to execute or high-risk, and evaluates it to allow when judged safe and to deny when judged high-risk. A call the server cannot reach a judgement on evaluates to ask, or for some causes to deny, for example when the organization is out of credits or has reached a spend limit.

    - `BetaManagedAgentsMCPToolset object`

      - `type: "mcp_toolset"`

      - `configs: array of BetaManagedAgentsMCPToolConfig`

        - `enabled: boolean`

        - `name: string`

        - `permission_policy: BetaManagedAgentsAlwaysAllowPolicy or BetaManagedAgentsAlwaysAskPolicy or BetaManagedAgentsAutoPolicy`

          Permission policy for tool execution.

          - `BetaManagedAgentsAlwaysAllowPolicy object`

            Tool calls are automatically approved without user confirmation.

          - `BetaManagedAgentsAlwaysAskPolicy object`

            Tool calls require user confirmation before execution.

          - `BetaManagedAgentsAutoPolicy object`

            The server decides each tool call individually: it judges, from the tool, its input, and the session content so far, whether the call is safe to execute or high-risk, and evaluates it to allow when judged safe and to deny when judged high-risk. A call the server cannot reach a judgement on evaluates to ask, or for some causes to deny, for example when the organization is out of credits or has reached a spend limit.

      - `default_config: BetaManagedAgentsMCPToolsetDefaultConfig`

        Resolved default configuration for all tools from an MCP server.

        - `enabled: boolean`

        - `permission_policy: BetaManagedAgentsAlwaysAllowPolicy or BetaManagedAgentsAlwaysAskPolicy or BetaManagedAgentsAutoPolicy`

          Permission policy for tool execution.

          - `BetaManagedAgentsAlwaysAllowPolicy object`

            Tool calls are automatically approved without user confirmation.

          - `BetaManagedAgentsAlwaysAskPolicy object`

            Tool calls require user confirmation before execution.

          - `BetaManagedAgentsAutoPolicy object`

            The server decides each tool call individually: it judges, from the tool, its input, and the session content so far, whether the call is safe to execute or high-risk, and evaluates it to allow when judged safe and to deny when judged high-risk. A call the server cannot reach a judgement on evaluates to ask, or for some causes to deny, for example when the organization is out of credits or has reached a spend limit.

      - `mcp_server_name: string`

    - `BetaManagedAgentsCustomTool object`

      A custom tool as returned in API responses.

      - `type: "custom"`

      - `description: string`

      - `input_schema: BetaManagedAgentsCustomToolInputSchema`

        JSON Schema for custom tool input parameters.

        - `type: "object"`

        - `properties: optional map[unknown] or null`

        - `required: optional array of string or null`

      - `name: string`

      - `permission_policy: optional BetaManagedAgentsAlwaysAllowPolicy or BetaManagedAgentsAlwaysAskPolicy or BetaManagedAgentsAutoPolicy`

        Permission policy for this tool. Can be absent when none was set, which means always_allow.

        - `BetaManagedAgentsAlwaysAllowPolicy object`

          Tool calls are automatically approved without user confirmation.

        - `BetaManagedAgentsAlwaysAskPolicy object`

          Tool calls require user confirmation before execution.

        - `BetaManagedAgentsAutoPolicy object`

          The server decides each tool call individually: it judges, from the tool, its input, and the session content so far, whether the call is safe to execute or high-risk, and evaluates it to allow when judged safe and to deny when judged high-risk. A call the server cannot reach a judgement on evaluates to ask, or for some causes to deny, for example when the organization is out of credits or has reached a spend limit.

    - `BetaManagedAgentsMemoryToolset20261030 object`

      The memory toolset of an agent, with every default filled in.

      - `type: "memory_toolset_20261030"`

      - `configs: array of BetaManagedAgentsMemoryToolConfig`

        The entries the request sent, in its order. Empty if it sent none.

        - `type: BetaManagedAgentsMemoryToolName`

          The same value as `name`.

          - `"memory_list"`

          - `"memory_read"`

          - `"memory_search"`

          - `"memory_write"`

          - `"memory_str_replace"`

          - `"memory_append"`

          - `"memory_delete"`

        - `enabled: boolean`

        - `name: BetaManagedAgentsMemoryToolName`

          Memory tool identifier. `memory_list`, `memory_read` and `memory_search` read. `memory_write`, `memory_str_replace`, `memory_append` and `memory_delete` write.

        - `permission_policy: BetaManagedAgentsAlwaysAllowPolicy or BetaManagedAgentsAlwaysAskPolicy or BetaManagedAgentsAutoPolicy`

          Permission policy for tool execution.

          - `BetaManagedAgentsAlwaysAllowPolicy object`

            Tool calls are automatically approved without user confirmation.

          - `BetaManagedAgentsAlwaysAskPolicy object`

            Tool calls require user confirmation before execution.

          - `BetaManagedAgentsAutoPolicy object`

            The server decides each tool call individually: it judges, from the tool, its input, and the session content so far, whether the call is safe to execute or high-risk, and evaluates it to allow when judged safe and to deny when judged high-risk. A call the server cannot reach a judgement on evaluates to ask, or for some causes to deny, for example when the organization is out of credits or has reached a spend limit.

      - `default_config: BetaManagedAgentsAgentToolsetDefaultConfig`

        Resolved default configuration for agent tools.

  - `updated_at: string`

    When this version was written.

    format: date-time

  - `version: number`

    The agent's current version. Starts at 1 and increments when an update changes the agent.

    format: int32

  - `execution_identity: optional BetaManagedAgentsBedrockExecutionIdentity or null`

    The IAM role that a session of this agent can take when its create-session request names no role (see the text of `execution_identity` on create session), as an object: `{"type": "aws_role", "role_arn": "<role ARN>"}`. This field does not limit the roles of the agent's sessions: a create-session request can name another role. It is not the execution role of the session's sandbox. This field is null only for an agent that was stored with no role, which no request can create.

    - `BetaManagedAgentsAWSRoleExecutionIdentity object`

      An AWS IAM role principal as returned in API responses.

      - `type: "aws_role"`

      - `role_arn: string`

        The IAM role's ARN.

#### Example

```bash
curl https://bedrock.$AWS_REGION.amazonaws.com/anthropic/v1/agents/$AGENT_ID \
    -H 'Content-Type: application/json' \
    -H 'anthropic-version: 2026-10-21' \
    -H 'anthropic-beta: managed-agents-2026-04-01' \
    --aws-sigv4 "aws:amz:$AWS_REGION:bedrock" \
    --user "$AWS_ACCESS_KEY_ID:$AWS_SECRET_ACCESS_KEY" \
    -H "x-amz-security-token: $AWS_SESSION_TOKEN" \
    -d '{
          "system": "You are a general-purpose agent that can research, write code, run commands, and use connected tools to complete the user'\''s task end to end.",
          "version": 1
        }'
```

##### Response (200)

```json
{
  "id": "agent_011CZkYpogX7uDKUyvBTophP",
  "archived_at": null,
  "created_at": "2026-03-15T10:00:00Z",
  "created_by": {
    "arn": "arn:aws:iam::111122223333:role/ExampleRole",
    "role_id": "AROAEXAMPLEID",
    "type": "role_actor"
  },
  "description": "A general-purpose starter agent.",
  "mcp_servers": [
    {
      "gateway_arn": "arn:aws:bedrock-agentcore:us-east-1:111122223333:gateway/example-gateway-a1b2c3d4e5",
      "name": "example-mcp",
      "type": "aws_agentcore_gateway"
    }
  ],
  "metadata": {
    "foo": "bar"
  },
  "model": {
    "id": "us.anthropic.claude-sonnet-5-5",
    "effort": {
      "type": "low"
    },
    "inference_geo": "inference_geo",
    "speed": "standard"
  },
  "multiagent": null,
  "name": "My First Agent",
  "resource_arn": null,
  "skills": [
    {
      "path": "/workspace/skills",
      "type": "sandbox_path"
    }
  ],
  "system": "You are a general-purpose agent that can research, write code, run commands, and use connected tools to complete the user's task end to end.",
  "tools": [
    {
      "configs": [],
      "default_config": {
        "enabled": true,
        "permission_policy": {
          "type": "always_ask"
        }
      },
      "type": "agent_toolset_20260401"
    },
    {
      "configs": [],
      "default_config": {
        "enabled": true,
        "permission_policy": {
          "type": "always_ask"
        }
      },
      "mcp_server_name": "example-mcp",
      "type": "mcp_toolset"
    }
  ],
  "type": "agent",
  "updated_at": "2026-03-15T10:00:00Z",
  "version": 1,
  "execution_identity": {
    "role_arn": "arn:aws:iam::111122223333:role/ExampleAgentRole",
    "type": "aws_role"
  }
}
```

### Archive Agent

**POST** `/anthropic/v1/agents/{agent_id}/archive`

Archive Agent

#### Path parameters

- `agent_id: string`

  Unique identifier of the agent to archive.

#### Headers

- `"anthropic-version": optional string`

  The version of the Claude API you want to use.

  Read more about versioning and our version history [here](https://platform.claude.com/docs/en/api/versioning?sdk=http).

- `"anthropic-beta": optional array of AnthropicBeta`

  This endpoint is in beta: requests must send `managed-agents-2026-04-01` in this header.

  - `string`

  - `"computer-use-2024-10-22"`

  - `"computer-use-2025-01-24"`

  - `"output-128k-2025-02-19"`

  - `"mcp-client-2025-04-04"`

  - `"mcp-client-2025-11-20"`

  - `"dev-full-thinking-2025-05-14"`

  - `"interleaved-thinking-2025-05-14"`

  - `"code-execution-2025-05-22"`

  - `"context-1m-2025-08-07"`

  - `"context-management-2025-06-27"`

  - `"model-context-window-exceeded-2025-08-26"`

  - `"fast-mode-2026-02-01"`

  - `"output-300k-2026-03-24"`

  - `"user-profiles-2026-03-24"`

  - `"user-profiles-2026-08-18"`

  - `"user-profiles-2026-09-04"`

  - `"advisor-tool-2026-03-01"`

  - `"managed-agents-2026-04-01"`

  - `"dreaming-2026-04-21"`

  - `"thinking-token-count-2026-05-13"`

  - `"server-side-fallback-2026-06-01"`

  - `"server-side-fallback-2026-07-01"`

  - `"fallback-credit-2026-06-01"`

  - `"fallback-credit-2026-07-01"`

  - `"agent-memory-2026-07-22"`

  - `"mid-conversation-tool-changes-2026-07-01"`

  - `"compact-2026-01-12"`

  - `"computer-use-2025-11-24"`

  - `"mcp-tunnels-2026-06-22"`

  - `"structured-outputs-2025-11-13"`

  - `"task-budgets-2026-03-13"`

  - `"thinking-display-updates-2026-08-18"`

  - `"mid-conversation-output-config-2026-07-01"`

  - `"thinking-binding-controls-2026-08-01"`

  - `"mid-conversation-system-clear-at-2026-08-21"`

  - `"compact-2026-09-04"`

  - `"inline-tools-2026-09-15"`

  - `"mcp-client-2026-09-15"`

  - `"ce-plugins-2026-09-01"`

  - `"spend-limit-reads-2026-09-26"`

  - `"telemetry-destinations-2026-08-11"`

  - `"webhooks-2026-10-07"`

  - `"admin-user-sign-out-2026-10-08"`

  - `"message-threads-2026-08-12"`

  - `"analytics-usage-cost-2026-08-24"`

  - `"experimental-claude-tag-2026-10-21"`

  - `"admin-ip-allowlist-2026-10-22"`

  - `"ce-claude-code-managed-settings-2026-10-06"`

  - `"ce-connectors-2026-09-16"`

  - `"ce-project-tags-2026-10-09"`

  - `"efs-2026-10-01"`

  - `"google-managed-data-controls-2026-09-01"`

  - `"mcp-client-2026-11-21"`

  - `"platform-efs-attestation-2026-11-05"`

  - `"resumption-2026-10-08"`

  - `"thinking-display-titles-2026-12-01"`

  - `"user-profiles-billing-2026-10-01"`

#### Returns

- `BetaManagedAgentsBedrockAgent object`

  A Managed Agents `agent` on Amazon Bedrock.

  - `type: "agent"`

  - `id: string`

    Unique identifier of the agent.

    pattern: ^agent_(local_)?01[1-9A-HJ-NP-Za-km-z]{22}$

  - `archived_at: string or null`

    When the agent was archived. Null if not archived.

    format: date-time

  - `created_at: string`

    When version 1 was created. The same on every version.

    format: date-time

  - `created_by: BetaManagedAgentsCallerIdentity or null`

    The caller that created the agent. The same on every version. Null when no creator was recorded.

    - `BetaManagedAgentsPersonActor object`

      A person who signed in through an identity provider.

      - `type: "person_actor"`

      - `issuer: string`

        The person's identity provider.

        maxLength: 512

      - `subject: string`

        The person's subject at that identity provider.

        maxLength: 1024

    - `BetaManagedAgentsRoleActor object`

      An IAM role.

      - `type: "role_actor"`

      - `arn: string`

        The IAM role's ARN.

        maxLength: 768

      - `role_id: string`

        The IAM role's unique ID.

        maxLength: 128

    - `BetaManagedAgentsIAMUserActor object`

      An IAM user.

      - `type: "iam_user_actor"`

      - `arn: string`

        The IAM user's ARN at the time of the request. Renaming the user changes its ARN and not its ID.

        maxLength: 768

      - `iam_user_id: string`

        The IAM user's unique ID.

        maxLength: 128

    - `BetaManagedAgentsRootUserActor object`

      The root user of an AWS account.

      - `type: "root_user_actor"`

      - `arn: string`

        The root user's ARN.

        maxLength: 768

  - `description: string or null`

    Description of what the agent does. Null until set.

  - `mcp_servers: array of BetaManagedAgentsGatewayMCPServer`

    MCP servers the agent connects to.

    - `BetaManagedAgentsAWSAgentCoreGatewayMCPServer object`

      MCP server connection through an Amazon Bedrock AgentCore gateway as returned in API responses.

      - `type: "aws_agentcore_gateway"`

      - `gateway_arn: string`

        ARN of the gateway.

      - `name: string`

        Unique name of this server, referenced by mcp_toolset configurations.

  - `metadata: map[string]`

    Arbitrary key-value metadata.

  - `model: BetaManagedAgentsModelConfig`

    Model the agent uses.

    - `id: BetaManagedAgentsModel`

      The model that will power your agent.

      See [models](https://docs.anthropic.com/en/docs/models-overview) for additional details and options.

      - `"claude-opus-5-6"`

        Powerful intelligence for coding, knowledge work, and long-running agents

      - `"claude-sonnet-5-6"`

        Efficient model for coding and agents

      - `"claude-fable-5-2"`

        Built for the most ambitious work in coding, enterprise workflows, and the sciences

      - `"claude-haiku-5-5"`

        Fastest model for high-volume, real-time tasks

      - `"claude-sonnet-5-5"`

        Efficient model for coding and agents

      - `"claude-opus-5-5"`

        Powerful intelligence for coding, knowledge work, and long-running agents

      - `"claude-fable-5-1"`

        Frontier intelligence for ambitious tasks across coding, scientific discovery, and enterprise workflows

      - `"claude-sonnet-5"`

        Efficient model for coding and agents

      - `"claude-fable-5"`

        Next generation of intelligence for the hardest knowledge work and coding problems

      - `"claude-opus-5"`

        Powerful intelligence for long-running agents and coding

      - `"claude-opus-4-8"`

        Powerful intelligence for long-running agents and coding

      - `"claude-opus-4-7"`

        Powerful intelligence for long-running agents and coding

      - `"claude-opus-4-6"`

        Powerful intelligence for long-running agents and coding

      - `"claude-sonnet-4-6"`

        Best combination of speed and intelligence

      - `"claude-haiku-4-5"`

      - `"claude-haiku-4-5-20251001"`

      - `"claude-opus-4-5"`

        **Deprecated**: Will reach end-of-life on January 22, 2027. Please migrate to claude-opus-5-5. Visit https://docs.anthropic.com/en/docs/resources/model-deprecations for more information.

        Powerful intelligence for long-running agents and coding

      - `"claude-opus-4-5-20251101"`

        **Deprecated**: Will reach end-of-life on January 22, 2027. Please migrate to claude-opus-5-5. Visit https://docs.anthropic.com/en/docs/resources/model-deprecations for more information.

        Powerful intelligence for long-running agents and coding

      - `string`

    - `effort: optional BetaManagedAgentsEffortLow or BetaManagedAgentsEffortMedium or BetaManagedAgentsEffortHigh or 2 more`

      How hard Claude works on each inference call. One of `low`, `medium`, `high`, `xhigh`, `max`. Always present; resolved to the per-model default at save time when not supplied.

      - `BetaManagedAgentsEffortLow object`

        Low effort. Favors latency over reasoning depth.

        - `type: "low"`

      - `BetaManagedAgentsEffortMedium object`

        Medium effort. Balances latency and reasoning depth.

        - `type: "medium"`

      - `BetaManagedAgentsEffortHigh object`

        High effort. Favors reasoning depth.

        - `type: "high"`

      - `BetaManagedAgentsEffortXHigh object`

        Extra-high effort. Not all models accept this level.

        - `type: "xhigh"`

      - `BetaManagedAgentsEffortMax object`

        Maximum effort. Favors reasoning depth over latency.

        - `type: "max"`

    - `inference_geo: optional string`

      Geographic region for model inference. When unset, requests fall through to the workspace's default_inference_geo.

    - `speed: optional "standard" or "fast"`

      Inference speed mode. `fast` provides significantly faster output token generation at premium pricing. Defaults to `standard`. Not all models support `fast`; invalid combinations are rejected at create time.

      - `"standard"`

      - `"fast"`

  - `multiagent: BetaManagedAgentsBedrockMultiagent or null`

    Multiagent orchestration configuration. Null when the agent is single-threaded.

    - `BetaManagedAgentsBedrockMultiagentCoordinator object`

      Resolved coordinator topology with a concrete agent roster.

      - `type: "coordinator"`

      - `agents: array of BetaManagedAgentsBedrockMultiagentRosterEntry`

        Agents the coordinator may spawn as session threads, each resolved to a specific version.

        - `BetaManagedAgentsAgentReference object`

          A resolved agent reference with a concrete version.

          - `type: "agent"`

          - `id: string`

          - `version: number`

            format: int32

  - `name: string`

    Human-readable name of the agent.

  - `resource_arn: string or null`

    ARN of the agent itself, not of an IAM role. It never changes. Null for an agent that was created without one.

    maxLength: 512

  - `skills: array of BetaManagedAgentsSandboxSkill`

    Folders of skills available to the agent.

    - `BetaManagedAgentsSandboxPathSkill object`

      A folder in the session's sandbox that contains skills, as returned in API responses.

      - `type: "sandbox_path"`

      - `path: string`

        Absolute path of the folder.

    - `BetaManagedAgentsS3MountSkill object`

      An S3 folder that contains skills, as returned in API responses.

      - `type: "s3_mount"`

      - `mount_path: string`

        Where the folder is mounted in the sandbox.

      - `region: string`

        AWS Region of the bucket.

      - `s3_uri: string`

        The S3 folder, with exactly one trailing `/`. `{session_id}` is returned as written.

  - `system: string or null`

    System prompt. Null until set.

  - `tools: array of BetaManagedAgentsBedrockAgentTool`

    Tool configurations available to the agent, with every default filled in.

    - `BetaManagedAgentsAgentToolset20260401 object`

      - `type: "agent_toolset_20260401"`

      - `configs: array of BetaManagedAgentsAgentToolConfig`

        - `BetaManagedAgentsBashToolConfig object`

          Configuration for the bash tool.

          - `type: "bash"`

          - `enabled: boolean`

          - `name: "bash"`

          - `permission_policy: BetaManagedAgentsAlwaysAllowPolicy or BetaManagedAgentsAlwaysAskPolicy or BetaManagedAgentsAutoPolicy`

            Permission policy for tool execution.

            - `BetaManagedAgentsAlwaysAllowPolicy object`

              Tool calls are automatically approved without user confirmation.

              - `type: "always_allow"`

            - `BetaManagedAgentsAlwaysAskPolicy object`

              Tool calls require user confirmation before execution.

              - `type: "always_ask"`

            - `BetaManagedAgentsAutoPolicy object`

              The server decides each tool call individually: it judges, from the tool, its input, and the session content so far, whether the call is safe to execute or high-risk, and evaluates it to allow when judged safe and to deny when judged high-risk. A call the server cannot reach a judgement on evaluates to ask, or for some causes to deny, for example when the organization is out of credits or has reached a spend limit.

              - `type: "auto"`

        - `BetaManagedAgentsEditToolConfig object`

          Configuration for the edit tool.

          - `type: "edit"`

          - `enabled: boolean`

          - `name: "edit"`

          - `permission_policy: BetaManagedAgentsAlwaysAllowPolicy or BetaManagedAgentsAlwaysAskPolicy or BetaManagedAgentsAutoPolicy`

            Permission policy for tool execution.

            - `BetaManagedAgentsAlwaysAllowPolicy object`

              Tool calls are automatically approved without user confirmation.

            - `BetaManagedAgentsAlwaysAskPolicy object`

              Tool calls require user confirmation before execution.

            - `BetaManagedAgentsAutoPolicy object`

              The server decides each tool call individually: it judges, from the tool, its input, and the session content so far, whether the call is safe to execute or high-risk, and evaluates it to allow when judged safe and to deny when judged high-risk. A call the server cannot reach a judgement on evaluates to ask, or for some causes to deny, for example when the organization is out of credits or has reached a spend limit.

        - `BetaManagedAgentsReadToolConfig object`

          Configuration for the read tool.

          - `type: "read"`

          - `enabled: boolean`

          - `name: "read"`

          - `permission_policy: BetaManagedAgentsAlwaysAllowPolicy or BetaManagedAgentsAlwaysAskPolicy or BetaManagedAgentsAutoPolicy`

            Permission policy for tool execution.

            - `BetaManagedAgentsAlwaysAllowPolicy object`

              Tool calls are automatically approved without user confirmation.

            - `BetaManagedAgentsAlwaysAskPolicy object`

              Tool calls require user confirmation before execution.

            - `BetaManagedAgentsAutoPolicy object`

              The server decides each tool call individually: it judges, from the tool, its input, and the session content so far, whether the call is safe to execute or high-risk, and evaluates it to allow when judged safe and to deny when judged high-risk. A call the server cannot reach a judgement on evaluates to ask, or for some causes to deny, for example when the organization is out of credits or has reached a spend limit.

        - `BetaManagedAgentsWriteToolConfig object`

          Configuration for the write tool.

          - `type: "write"`

          - `enabled: boolean`

          - `name: "write"`

          - `permission_policy: BetaManagedAgentsAlwaysAllowPolicy or BetaManagedAgentsAlwaysAskPolicy or BetaManagedAgentsAutoPolicy`

            Permission policy for tool execution.

            - `BetaManagedAgentsAlwaysAllowPolicy object`

              Tool calls are automatically approved without user confirmation.

            - `BetaManagedAgentsAlwaysAskPolicy object`

              Tool calls require user confirmation before execution.

            - `BetaManagedAgentsAutoPolicy object`

              The server decides each tool call individually: it judges, from the tool, its input, and the session content so far, whether the call is safe to execute or high-risk, and evaluates it to allow when judged safe and to deny when judged high-risk. A call the server cannot reach a judgement on evaluates to ask, or for some causes to deny, for example when the organization is out of credits or has reached a spend limit.

        - `BetaManagedAgentsGlobToolConfig object`

          Configuration for the glob tool.

          - `type: "glob"`

          - `enabled: boolean`

          - `name: "glob"`

          - `permission_policy: BetaManagedAgentsAlwaysAllowPolicy or BetaManagedAgentsAlwaysAskPolicy or BetaManagedAgentsAutoPolicy`

            Permission policy for tool execution.

            - `BetaManagedAgentsAlwaysAllowPolicy object`

              Tool calls are automatically approved without user confirmation.

            - `BetaManagedAgentsAlwaysAskPolicy object`

              Tool calls require user confirmation before execution.

            - `BetaManagedAgentsAutoPolicy object`

              The server decides each tool call individually: it judges, from the tool, its input, and the session content so far, whether the call is safe to execute or high-risk, and evaluates it to allow when judged safe and to deny when judged high-risk. A call the server cannot reach a judgement on evaluates to ask, or for some causes to deny, for example when the organization is out of credits or has reached a spend limit.

        - `BetaManagedAgentsGrepToolConfig object`

          Configuration for the grep tool.

          - `type: "grep"`

          - `enabled: boolean`

          - `name: "grep"`

          - `permission_policy: BetaManagedAgentsAlwaysAllowPolicy or BetaManagedAgentsAlwaysAskPolicy or BetaManagedAgentsAutoPolicy`

            Permission policy for tool execution.

            - `BetaManagedAgentsAlwaysAllowPolicy object`

              Tool calls are automatically approved without user confirmation.

            - `BetaManagedAgentsAlwaysAskPolicy object`

              Tool calls require user confirmation before execution.

            - `BetaManagedAgentsAutoPolicy object`

              The server decides each tool call individually: it judges, from the tool, its input, and the session content so far, whether the call is safe to execute or high-risk, and evaluates it to allow when judged safe and to deny when judged high-risk. A call the server cannot reach a judgement on evaluates to ask, or for some causes to deny, for example when the organization is out of credits or has reached a spend limit.

        - `BetaManagedAgentsWebFetchToolConfig object`

          Configuration for the web_fetch tool.

          - `type: "web_fetch"`

          - `enabled: boolean`

          - `name: "web_fetch"`

          - `permission_policy: BetaManagedAgentsAlwaysAllowPolicy or BetaManagedAgentsAlwaysAskPolicy or BetaManagedAgentsAutoPolicy`

            Permission policy for tool execution.

            - `BetaManagedAgentsAlwaysAllowPolicy object`

              Tool calls are automatically approved without user confirmation.

            - `BetaManagedAgentsAlwaysAskPolicy object`

              Tool calls require user confirmation before execution.

            - `BetaManagedAgentsAutoPolicy object`

              The server decides each tool call individually: it judges, from the tool, its input, and the session content so far, whether the call is safe to execute or high-risk, and evaluates it to allow when judged safe and to deny when judged high-risk. A call the server cannot reach a judgement on evaluates to ask, or for some causes to deny, for example when the organization is out of credits or has reached a spend limit.

          - `url_sources: BetaManagedAgentsWebFetchURLSources or null`

            Which sources contribute URLs the tool may fetch, always in the object form. Null when not set, which allows every source.

            - `client_tool_results: BetaManagedAgentsWebFetchURLSourceToolFilter or null`

              Which custom tools' results contribute URLs that may be fetched. Null when not set, which allows every custom tool's results.

              - `BetaManagedAgentsWebFetchURLSourceAll object`

                Every URL from this source may be fetched. This is the default.

                - `type: "all"`

              - `BetaManagedAgentsWebFetchURLSourceNone object`

                This source contributes no URLs that may be fetched.

                - `type: "none"`

              - `BetaManagedAgentsWebFetchURLSourceOnly object`

                Only the named tools' results contribute URLs that may be fetched.

                - `type: "only"`

                - `tools: array of BetaManagedAgentsWebFetchURLSourceToolReference`

                  The tools whose results contribute. Between 1 and 128 entries, each with a different name. An empty list is rejected; use "none" to allow no tool's results.

                  - `type: "tool_reference"`

                    Must be "tool_reference".

                  - `name: string`

                    Name of the tool. Compared exactly, so upper and lower case letters are different.

                    minLength: 1, maxLength: 128

              - `BetaManagedAgentsWebFetchURLSourceExcept object`

                Every tool's results contribute URLs that may be fetched, except the named tools' results.

                - `type: "except"`

                - `tools: array of BetaManagedAgentsWebFetchURLSourceToolReference`

                  The tools whose results do not contribute. Between 1 and 128 entries, each with a different name. An empty list is rejected; use "all" to leave out no tool's results.

                  - `type: "tool_reference"`

                    Must be "tool_reference".

                  - `name: string`

                    Name of the tool. Compared exactly, so upper and lower case letters are different.

                    minLength: 1, maxLength: 128

            - `server_tool_results: BetaManagedAgentsWebFetchURLSourceToolFilter or null`

              Which of the web_search and web_fetch tools' results contribute URLs that may be fetched. Null when not set, which allows both.

            - `user_input: BetaManagedAgentsWebFetchURLSourceUserInput or null`

              Whether URLs in the text of user messages may be fetched. Null when not set, which allows them.

              - `BetaManagedAgentsWebFetchURLSourceAll object`

                Every URL from this source may be fetched. This is the default.

              - `BetaManagedAgentsWebFetchURLSourceNone object`

                This source contributes no URLs that may be fetched.

          - `allowed_domains: optional array of string`

          - `blocked_domains: optional array of string`

          - `max_content_tokens: optional number or null`

            format: int32

        - `BetaManagedAgentsWebSearchToolConfig object`

          Configuration for the web_search tool.

          - `type: "web_search"`

          - `enabled: boolean`

          - `name: "web_search"`

          - `permission_policy: BetaManagedAgentsAlwaysAllowPolicy or BetaManagedAgentsAlwaysAskPolicy or BetaManagedAgentsAutoPolicy`

            Permission policy for tool execution.

            - `BetaManagedAgentsAlwaysAllowPolicy object`

              Tool calls are automatically approved without user confirmation.

            - `BetaManagedAgentsAlwaysAskPolicy object`

              Tool calls require user confirmation before execution.

            - `BetaManagedAgentsAutoPolicy object`

              The server decides each tool call individually: it judges, from the tool, its input, and the session content so far, whether the call is safe to execute or high-risk, and evaluates it to allow when judged safe and to deny when judged high-risk. A call the server cannot reach a judgement on evaluates to ask, or for some causes to deny, for example when the organization is out of credits or has reached a spend limit.

          - `allowed_domains: optional array of string`

          - `blocked_domains: optional array of string`

          - `user_location: optional BetaManagedAgentsUserLocation or null`

            Approximate user location for search result localization.

            - `type: "approximate"`

              Location precision. Only "approximate" is supported.

            - `city: optional string or null`

              City name.

              minLength: 1, maxLength: 255

            - `country: optional string or null`

              Two-letter ISO 3166-1 country code, uppercase.

              pattern: ^[A-Z]{2}$

            - `region: optional string or null`

              Region or state name.

              minLength: 1, maxLength: 255

            - `timezone: optional string or null`

              IANA timezone identifier, e.g. "America/Los_Angeles".

              minLength: 1, maxLength: 255

      - `default_config: BetaManagedAgentsAgentToolsetDefaultConfig`

        Resolved default configuration for agent tools.

        - `enabled: boolean`

        - `permission_policy: BetaManagedAgentsAlwaysAllowPolicy or BetaManagedAgentsAlwaysAskPolicy or BetaManagedAgentsAutoPolicy`

          Permission policy for tool execution.

          - `BetaManagedAgentsAlwaysAllowPolicy object`

            Tool calls are automatically approved without user confirmation.

          - `BetaManagedAgentsAlwaysAskPolicy object`

            Tool calls require user confirmation before execution.

          - `BetaManagedAgentsAutoPolicy object`

            The server decides each tool call individually: it judges, from the tool, its input, and the session content so far, whether the call is safe to execute or high-risk, and evaluates it to allow when judged safe and to deny when judged high-risk. A call the server cannot reach a judgement on evaluates to ask, or for some causes to deny, for example when the organization is out of credits or has reached a spend limit.

    - `BetaManagedAgentsMCPToolset object`

      - `type: "mcp_toolset"`

      - `configs: array of BetaManagedAgentsMCPToolConfig`

        - `enabled: boolean`

        - `name: string`

        - `permission_policy: BetaManagedAgentsAlwaysAllowPolicy or BetaManagedAgentsAlwaysAskPolicy or BetaManagedAgentsAutoPolicy`

          Permission policy for tool execution.

          - `BetaManagedAgentsAlwaysAllowPolicy object`

            Tool calls are automatically approved without user confirmation.

          - `BetaManagedAgentsAlwaysAskPolicy object`

            Tool calls require user confirmation before execution.

          - `BetaManagedAgentsAutoPolicy object`

            The server decides each tool call individually: it judges, from the tool, its input, and the session content so far, whether the call is safe to execute or high-risk, and evaluates it to allow when judged safe and to deny when judged high-risk. A call the server cannot reach a judgement on evaluates to ask, or for some causes to deny, for example when the organization is out of credits or has reached a spend limit.

      - `default_config: BetaManagedAgentsMCPToolsetDefaultConfig`

        Resolved default configuration for all tools from an MCP server.

        - `enabled: boolean`

        - `permission_policy: BetaManagedAgentsAlwaysAllowPolicy or BetaManagedAgentsAlwaysAskPolicy or BetaManagedAgentsAutoPolicy`

          Permission policy for tool execution.

          - `BetaManagedAgentsAlwaysAllowPolicy object`

            Tool calls are automatically approved without user confirmation.

          - `BetaManagedAgentsAlwaysAskPolicy object`

            Tool calls require user confirmation before execution.

          - `BetaManagedAgentsAutoPolicy object`

            The server decides each tool call individually: it judges, from the tool, its input, and the session content so far, whether the call is safe to execute or high-risk, and evaluates it to allow when judged safe and to deny when judged high-risk. A call the server cannot reach a judgement on evaluates to ask, or for some causes to deny, for example when the organization is out of credits or has reached a spend limit.

      - `mcp_server_name: string`

    - `BetaManagedAgentsCustomTool object`

      A custom tool as returned in API responses.

      - `type: "custom"`

      - `description: string`

      - `input_schema: BetaManagedAgentsCustomToolInputSchema`

        JSON Schema for custom tool input parameters.

        - `type: "object"`

        - `properties: optional map[unknown] or null`

        - `required: optional array of string or null`

      - `name: string`

      - `permission_policy: optional BetaManagedAgentsAlwaysAllowPolicy or BetaManagedAgentsAlwaysAskPolicy or BetaManagedAgentsAutoPolicy`

        Permission policy for this tool. Can be absent when none was set, which means always_allow.

        - `BetaManagedAgentsAlwaysAllowPolicy object`

          Tool calls are automatically approved without user confirmation.

        - `BetaManagedAgentsAlwaysAskPolicy object`

          Tool calls require user confirmation before execution.

        - `BetaManagedAgentsAutoPolicy object`

          The server decides each tool call individually: it judges, from the tool, its input, and the session content so far, whether the call is safe to execute or high-risk, and evaluates it to allow when judged safe and to deny when judged high-risk. A call the server cannot reach a judgement on evaluates to ask, or for some causes to deny, for example when the organization is out of credits or has reached a spend limit.

    - `BetaManagedAgentsMemoryToolset20261030 object`

      The memory toolset of an agent, with every default filled in.

      - `type: "memory_toolset_20261030"`

      - `configs: array of BetaManagedAgentsMemoryToolConfig`

        The entries the request sent, in its order. Empty if it sent none.

        - `type: BetaManagedAgentsMemoryToolName`

          The same value as `name`.

          - `"memory_list"`

          - `"memory_read"`

          - `"memory_search"`

          - `"memory_write"`

          - `"memory_str_replace"`

          - `"memory_append"`

          - `"memory_delete"`

        - `enabled: boolean`

        - `name: BetaManagedAgentsMemoryToolName`

          Memory tool identifier. `memory_list`, `memory_read` and `memory_search` read. `memory_write`, `memory_str_replace`, `memory_append` and `memory_delete` write.

        - `permission_policy: BetaManagedAgentsAlwaysAllowPolicy or BetaManagedAgentsAlwaysAskPolicy or BetaManagedAgentsAutoPolicy`

          Permission policy for tool execution.

          - `BetaManagedAgentsAlwaysAllowPolicy object`

            Tool calls are automatically approved without user confirmation.

          - `BetaManagedAgentsAlwaysAskPolicy object`

            Tool calls require user confirmation before execution.

          - `BetaManagedAgentsAutoPolicy object`

            The server decides each tool call individually: it judges, from the tool, its input, and the session content so far, whether the call is safe to execute or high-risk, and evaluates it to allow when judged safe and to deny when judged high-risk. A call the server cannot reach a judgement on evaluates to ask, or for some causes to deny, for example when the organization is out of credits or has reached a spend limit.

      - `default_config: BetaManagedAgentsAgentToolsetDefaultConfig`

        Resolved default configuration for agent tools.

  - `updated_at: string`

    When this version was written.

    format: date-time

  - `version: number`

    The agent's current version. Starts at 1 and increments when an update changes the agent.

    format: int32

  - `execution_identity: optional BetaManagedAgentsBedrockExecutionIdentity or null`

    The IAM role that a session of this agent can take when its create-session request names no role (see the text of `execution_identity` on create session), as an object: `{"type": "aws_role", "role_arn": "<role ARN>"}`. This field does not limit the roles of the agent's sessions: a create-session request can name another role. It is not the execution role of the session's sandbox. This field is null only for an agent that was stored with no role, which no request can create.

    - `BetaManagedAgentsAWSRoleExecutionIdentity object`

      An AWS IAM role principal as returned in API responses.

      - `type: "aws_role"`

      - `role_arn: string`

        The IAM role's ARN.

#### Example

```bash
curl https://bedrock.$AWS_REGION.amazonaws.com/anthropic/v1/agents/$AGENT_ID/archive \
    -X POST \
    -H 'anthropic-version: 2026-10-21' \
    -H 'anthropic-beta: managed-agents-2026-04-01' \
    --aws-sigv4 "aws:amz:$AWS_REGION:bedrock" \
    --user "$AWS_ACCESS_KEY_ID:$AWS_SECRET_ACCESS_KEY" \
    -H "x-amz-security-token: $AWS_SESSION_TOKEN"
```

##### Response (200)

```json
{
  "id": "agent_011CZkYpogX7uDKUyvBTophP",
  "archived_at": null,
  "created_at": "2026-03-15T10:00:00Z",
  "created_by": {
    "arn": "arn:aws:iam::111122223333:role/ExampleRole",
    "role_id": "AROAEXAMPLEID",
    "type": "role_actor"
  },
  "description": "A general-purpose starter agent.",
  "mcp_servers": [
    {
      "gateway_arn": "arn:aws:bedrock-agentcore:us-east-1:111122223333:gateway/example-gateway-a1b2c3d4e5",
      "name": "example-mcp",
      "type": "aws_agentcore_gateway"
    }
  ],
  "metadata": {
    "foo": "bar"
  },
  "model": {
    "id": "us.anthropic.claude-sonnet-5-5",
    "effort": {
      "type": "low"
    },
    "inference_geo": "inference_geo",
    "speed": "standard"
  },
  "multiagent": null,
  "name": "My First Agent",
  "resource_arn": null,
  "skills": [
    {
      "path": "/workspace/skills",
      "type": "sandbox_path"
    }
  ],
  "system": "You are a general-purpose agent that can research, write code, run commands, and use connected tools to complete the user's task end to end.",
  "tools": [
    {
      "configs": [],
      "default_config": {
        "enabled": true,
        "permission_policy": {
          "type": "always_ask"
        }
      },
      "type": "agent_toolset_20260401"
    },
    {
      "configs": [],
      "default_config": {
        "enabled": true,
        "permission_policy": {
          "type": "always_ask"
        }
      },
      "mcp_server_name": "example-mcp",
      "type": "mcp_toolset"
    }
  ],
  "type": "agent",
  "updated_at": "2026-03-15T10:00:00Z",
  "version": 1,
  "execution_identity": {
    "role_arn": "arn:aws:iam::111122223333:role/ExampleAgentRole",
    "type": "aws_role"
  }
}
```

## Beta › Bedrock › Agents › Versions

### List Agent Versions

**GET** `/anthropic/v1/agents/{agent_id}/versions`

List Agent Versions

#### Path parameters

- `agent_id: string`

  Agent ID to list versions for.

#### Query parameters

- `limit: optional number`

  Maximum results per page. Default 20, maximum 100.

  format: int32, maximum: 100

- `page: optional string`

  Opaque pagination cursor.

#### Headers

- `"anthropic-version": optional string`

  The version of the Claude API you want to use.

  Read more about versioning and our version history [here](https://platform.claude.com/docs/en/api/versioning?sdk=http).

- `"anthropic-beta": optional array of AnthropicBeta`

  This endpoint is in beta: requests must send `managed-agents-2026-04-01` in this header.

  - `string`

  - `"computer-use-2024-10-22"`

  - `"computer-use-2025-01-24"`

  - `"output-128k-2025-02-19"`

  - `"mcp-client-2025-04-04"`

  - `"mcp-client-2025-11-20"`

  - `"dev-full-thinking-2025-05-14"`

  - `"interleaved-thinking-2025-05-14"`

  - `"code-execution-2025-05-22"`

  - `"context-1m-2025-08-07"`

  - `"context-management-2025-06-27"`

  - `"model-context-window-exceeded-2025-08-26"`

  - `"fast-mode-2026-02-01"`

  - `"output-300k-2026-03-24"`

  - `"user-profiles-2026-03-24"`

  - `"user-profiles-2026-08-18"`

  - `"user-profiles-2026-09-04"`

  - `"advisor-tool-2026-03-01"`

  - `"managed-agents-2026-04-01"`

  - `"dreaming-2026-04-21"`

  - `"thinking-token-count-2026-05-13"`

  - `"server-side-fallback-2026-06-01"`

  - `"server-side-fallback-2026-07-01"`

  - `"fallback-credit-2026-06-01"`

  - `"fallback-credit-2026-07-01"`

  - `"agent-memory-2026-07-22"`

  - `"mid-conversation-tool-changes-2026-07-01"`

  - `"compact-2026-01-12"`

  - `"computer-use-2025-11-24"`

  - `"mcp-tunnels-2026-06-22"`

  - `"structured-outputs-2025-11-13"`

  - `"task-budgets-2026-03-13"`

  - `"thinking-display-updates-2026-08-18"`

  - `"mid-conversation-output-config-2026-07-01"`

  - `"thinking-binding-controls-2026-08-01"`

  - `"mid-conversation-system-clear-at-2026-08-21"`

  - `"compact-2026-09-04"`

  - `"inline-tools-2026-09-15"`

  - `"mcp-client-2026-09-15"`

  - `"ce-plugins-2026-09-01"`

  - `"spend-limit-reads-2026-09-26"`

  - `"telemetry-destinations-2026-08-11"`

  - `"webhooks-2026-10-07"`

  - `"admin-user-sign-out-2026-10-08"`

  - `"message-threads-2026-08-12"`

  - `"analytics-usage-cost-2026-08-24"`

  - `"experimental-claude-tag-2026-10-21"`

  - `"admin-ip-allowlist-2026-10-22"`

  - `"ce-claude-code-managed-settings-2026-10-06"`

  - `"ce-connectors-2026-09-16"`

  - `"ce-project-tags-2026-10-09"`

  - `"efs-2026-10-01"`

  - `"google-managed-data-controls-2026-09-01"`

  - `"mcp-client-2026-11-21"`

  - `"platform-efs-attestation-2026-11-05"`

  - `"resumption-2026-10-08"`

  - `"thinking-display-titles-2026-12-01"`

  - `"user-profiles-billing-2026-10-01"`

#### Returns

- `data: array of BetaManagedAgentsBedrockAgentListItem`

  Agent versions.

  - `type: "agent"`

  - `id: string`

    Unique identifier of the agent.

    pattern: ^agent_(local_)?01[1-9A-HJ-NP-Za-km-z]{22}$

  - `archived_at: string or null`

    When the agent was archived. Null if not archived.

    format: date-time

  - `created_at: string`

    When version 1 was created. The same on every version.

    format: date-time

  - `model: BetaManagedAgentsBedrockAgentListItemModel`

    Model the agent uses. A list returns only the model's `id`.

    - `id: BetaManagedAgentsModel`

      The model that will power your agent.

      See [models](https://docs.anthropic.com/en/docs/models-overview) for additional details and options.

      - `"claude-opus-5-6"`

        Powerful intelligence for coding, knowledge work, and long-running agents

      - `"claude-sonnet-5-6"`

        Efficient model for coding and agents

      - `"claude-fable-5-2"`

        Built for the most ambitious work in coding, enterprise workflows, and the sciences

      - `"claude-haiku-5-5"`

        Fastest model for high-volume, real-time tasks

      - `"claude-sonnet-5-5"`

        Efficient model for coding and agents

      - `"claude-opus-5-5"`

        Powerful intelligence for coding, knowledge work, and long-running agents

      - `"claude-fable-5-1"`

        Frontier intelligence for ambitious tasks across coding, scientific discovery, and enterprise workflows

      - `"claude-sonnet-5"`

        Efficient model for coding and agents

      - `"claude-fable-5"`

        Next generation of intelligence for the hardest knowledge work and coding problems

      - `"claude-opus-5"`

        Powerful intelligence for long-running agents and coding

      - `"claude-opus-4-8"`

        Powerful intelligence for long-running agents and coding

      - `"claude-opus-4-7"`

        Powerful intelligence for long-running agents and coding

      - `"claude-opus-4-6"`

        Powerful intelligence for long-running agents and coding

      - `"claude-sonnet-4-6"`

        Best combination of speed and intelligence

      - `"claude-haiku-4-5"`

      - `"claude-haiku-4-5-20251001"`

      - `"claude-opus-4-5"`

        **Deprecated**: Will reach end-of-life on January 22, 2027. Please migrate to claude-opus-5-5. Visit https://docs.anthropic.com/en/docs/resources/model-deprecations for more information.

        Powerful intelligence for long-running agents and coding

      - `"claude-opus-4-5-20251101"`

        **Deprecated**: Will reach end-of-life on January 22, 2027. Please migrate to claude-opus-5-5. Visit https://docs.anthropic.com/en/docs/resources/model-deprecations for more information.

        Powerful intelligence for long-running agents and coding

      - `string`

  - `name: string`

    Human-readable name of the agent.

  - `resource_arn: string or null`

    ARN of the agent itself, not of an IAM role. It never changes. Null for an agent that was created without one.

    maxLength: 512

  - `updated_at: string`

    When this version was written.

    format: date-time

  - `version: number`

    The version of the agent that this item shows. In the list of agents, it is the agent's current version. In the list of an agent's versions, each item shows a different version. Starts at 1 and increments when an update changes the agent.

    format: int32

- `next_page: optional string or null`

  Opaque cursor for the next page. Null or omitted when there are no more results.

  pattern: ^page_[A-Za-z0-9_-]+$

#### Example

```bash
curl https://bedrock.$AWS_REGION.amazonaws.com/anthropic/v1/agents/$AGENT_ID/versions \
    -H 'anthropic-version: 2026-10-21' \
    -H 'anthropic-beta: managed-agents-2026-04-01' \
    --aws-sigv4 "aws:amz:$AWS_REGION:bedrock" \
    --user "$AWS_ACCESS_KEY_ID:$AWS_SECRET_ACCESS_KEY" \
    -H "x-amz-security-token: $AWS_SESSION_TOKEN"
```

##### Response (200)

```json
{
  "data": [
    {
      "id": "agent_011CZkYpogX7uDKUyvBTophP",
      "archived_at": null,
      "created_at": "2026-03-15T10:00:00Z",
      "model": {
        "id": "us.anthropic.claude-sonnet-5-5"
      },
      "name": "My First Agent",
      "resource_arn": null,
      "type": "agent",
      "updated_at": "2026-03-15T10:00:00Z",
      "version": 1
    }
  ],
  "next_page": "page_N"
}
```

## Beta › Bedrock › Sessions

To set up the client, see [Claude Managed Agents for Amazon Bedrock](https://platform.claude.com/docs/en/managed-agents/amazon-bedrock?sdk=http).

### Create Session

**POST** `/anthropic/v1/sessions`

Creates a session. In a session that has an `s3_mount` or `s3_object` resource, a request with `initial_events` tries to start the sandbox and does not wait for it: if the sandbox does not start, the session is still created. In such a session, `session.error` events report a failed mount or copy, or a `working_directory` that cannot be created, and can report other causes. Messages the session accepted in `initial_events` are kept if the sandbox does not start, so do not send them again. In a session with no S3 resource and no S3 skills folder, a request with `initial_events` can wait for the sandbox and fail if it does not start.

#### Headers

- `"anthropic-version": optional string`

  The version of the Claude API you want to use.

  Read more about versioning and our version history [here](https://platform.claude.com/docs/en/api/versioning?sdk=http).

- `"anthropic-beta": optional array of AnthropicBeta`

  This endpoint is in beta: requests must send `managed-agents-2026-04-01` in this header.

  - `string`

  - `"computer-use-2024-10-22"`

  - `"computer-use-2025-01-24"`

  - `"output-128k-2025-02-19"`

  - `"mcp-client-2025-04-04"`

  - `"mcp-client-2025-11-20"`

  - `"dev-full-thinking-2025-05-14"`

  - `"interleaved-thinking-2025-05-14"`

  - `"code-execution-2025-05-22"`

  - `"context-1m-2025-08-07"`

  - `"context-management-2025-06-27"`

  - `"model-context-window-exceeded-2025-08-26"`

  - `"fast-mode-2026-02-01"`

  - `"output-300k-2026-03-24"`

  - `"user-profiles-2026-03-24"`

  - `"user-profiles-2026-08-18"`

  - `"user-profiles-2026-09-04"`

  - `"advisor-tool-2026-03-01"`

  - `"managed-agents-2026-04-01"`

  - `"dreaming-2026-04-21"`

  - `"thinking-token-count-2026-05-13"`

  - `"server-side-fallback-2026-06-01"`

  - `"server-side-fallback-2026-07-01"`

  - `"fallback-credit-2026-06-01"`

  - `"fallback-credit-2026-07-01"`

  - `"agent-memory-2026-07-22"`

  - `"mid-conversation-tool-changes-2026-07-01"`

  - `"compact-2026-01-12"`

  - `"computer-use-2025-11-24"`

  - `"mcp-tunnels-2026-06-22"`

  - `"structured-outputs-2025-11-13"`

  - `"task-budgets-2026-03-13"`

  - `"thinking-display-updates-2026-08-18"`

  - `"mid-conversation-output-config-2026-07-01"`

  - `"thinking-binding-controls-2026-08-01"`

  - `"mid-conversation-system-clear-at-2026-08-21"`

  - `"compact-2026-09-04"`

  - `"inline-tools-2026-09-15"`

  - `"mcp-client-2026-09-15"`

  - `"ce-plugins-2026-09-01"`

  - `"spend-limit-reads-2026-09-26"`

  - `"telemetry-destinations-2026-08-11"`

  - `"webhooks-2026-10-07"`

  - `"admin-user-sign-out-2026-10-08"`

  - `"message-threads-2026-08-12"`

  - `"analytics-usage-cost-2026-08-24"`

  - `"experimental-claude-tag-2026-10-21"`

  - `"admin-ip-allowlist-2026-10-22"`

  - `"ce-claude-code-managed-settings-2026-10-06"`

  - `"ce-connectors-2026-09-16"`

  - `"ce-project-tags-2026-10-09"`

  - `"efs-2026-10-01"`

  - `"google-managed-data-controls-2026-09-01"`

  - `"mcp-client-2026-11-21"`

  - `"platform-efs-attestation-2026-11-05"`

  - `"resumption-2026-10-08"`

  - `"thinking-display-titles-2026-12-01"`

  - `"user-profiles-billing-2026-10-01"`

#### Body parameters

- `agent: string or BetaManagedAgentsAgentParams or BetaManagedAgentsBedrockAgentWithOverridesParams`

  Agent identifier. Accepts the `agent` ID string, which pins the latest version for the session, or an `agent` object with both id and version specified.

  - `string`

  - `BetaManagedAgentsAgentParams object`

    Specification for an Agent. Provide a specific `version` or use the short-form `agent="agent_id"` for the most recent version

    - `type: "agent"`

    - `id: string`

      The `agent` ID.

      minLength: 1, maxLength: 128

    - `version: optional number`

      The specific `agent` version to use. Omit to use the latest version. Must be at least 1 if specified.

      format: int32

  - `BetaManagedAgentsBedrockAgentWithOverridesParams object`

    Reference to an `agent` plus optional configuration overrides. Each provided field replaces the agent's value for this session; the agent resource is unchanged.

    - `type: "agent_with_overrides"`

    - `id: string`

      The `agent` ID.

    - `mcp_servers: optional array of BetaManagedAgentsGatewayMCPServerParams or null`

      Replacement MCP server list. Full replacement: the provided array becomes the MCP servers. Send an empty array or null to clear; omit to preserve the agent's servers. Maximum 20.

      - `BetaManagedAgentsAWSAgentCoreGatewayMCPServerParams object`

        MCP server connection through an Amazon Bedrock AgentCore gateway.

        - `type: "aws_agentcore_gateway"`

        - `gateway_arn: string`

          ARN of the gateway. Each server of an agent names a different gateway.

          minLength: 1, maxLength: 2048, pattern: ^arn:aws:bedrock-agentcore:[a-z]{2}(-[a-z]+)+-[0-9]:[0-9]{12}:gateway/([0-9a-z]-?){1,48}-[0-9a-z]{10}$

        - `name: string`

          Unique name for this server, referenced by mcp_toolset configurations. 1-255 characters.

          minLength: 1, maxLength: 255

    - `model: optional string or BetaManagedAgentsBedrockModelConfigParams`

      Replacement model. Amazon Bedrock takes an inference profile ID, such as `us.anthropic.claude-sonnet-5-5`. The prefix of the ID, such as `us.`, `eu.` or `global.`, decides where the model runs. Amazon Bedrock refuses these with a 400 error: a Claude model name (`claude-sonnet-5-5`), an ID with no geography prefix (`anthropic.claude-sonnet-5-5`) and an inference profile ARN. Send the inference profile ID as a string, or as `id` in an object. Omit to use the agent's model.

      - `string`

      - `BetaManagedAgentsBedrockModelConfigParams object`

        An object that defines additional configuration control over model use

        - `id: string`

          The inference profile ID of the model, such as `us.anthropic.claude-sonnet-5-5`.

          minLength: 1, maxLength: 256

        - `effort: optional "low" or "medium" or "high" or 2 more or BetaManagedAgentsEffortLow or BetaManagedAgentsEffortMedium or 3 more or null`

          How hard Claude works on each inference call. Accepts a bare level string (`"high"`) or `{"type": "high"}`. When omitted, the model's default level applies, if the model has one. An agent update that omits it and sends the stored model ID keeps the stored level, if the model still accepts that level.

          - `"low"`

            Low effort. Favors latency over reasoning depth.

          - `"medium"`

            Medium effort. Balances latency and reasoning depth.

          - `"high"`

            High effort. Favors reasoning depth.

          - `"xhigh"`

            Extra-high effort. Not all models accept this level.

          - `"max"`

            Maximum effort. Favors reasoning depth over latency.

          - `BetaManagedAgentsEffortLow object`

            Low effort. Favors latency over reasoning depth.

            - `type: "low"`

          - `BetaManagedAgentsEffortMedium object`

            Medium effort. Balances latency and reasoning depth.

            - `type: "medium"`

          - `BetaManagedAgentsEffortHigh object`

            High effort. Favors reasoning depth.

            - `type: "high"`

          - `BetaManagedAgentsEffortXHigh object`

            Extra-high effort. Not all models accept this level.

            - `type: "xhigh"`

          - `BetaManagedAgentsEffortMax object`

            Maximum effort. Favors reasoning depth over latency.

            - `type: "max"`

    - `skills: optional array of BetaManagedAgentsSandboxSkillParams or null`

      Replacement list of skills folders. Full replacement: the provided array becomes the skills. Send an empty array or null to clear; omit to preserve the agent's skills. Maximum 20.

      - `BetaManagedAgentsSandboxPathSkillParams object`

        A folder in the session's sandbox that contains skills. The session's agent must have the `read` tool enabled.

        - `type: "sandbox_path"`

        - `path: string`

          Absolute path of the folder. Up to 1024 printable ASCII characters, with no ".." segment and no template variable. Not `/mnt/memory` or anything under it, because sessions write there.

          minLength: 1, maxLength: 1024, pattern: ^/[\x20-\x7E]*$

      - `BetaManagedAgentsS3MountSkillParams object`

        An S3 folder that contains skills. It is mounted read-only at `mount_path` each time the session's sandbox starts. If S3 folders and files are not turned on for your account, any request that names this entry fails with a 400 error: ask your AWS contact. The session's `environment_id` must name an AgentCore Runtime on platform version V2, or an endpoint of one, and that runtime's image must be able to mount S3 folders (the Claude Managed Agents for Amazon Bedrock guide shows how to build one). Otherwise the create-session request fails with a 400 error, or every start of the sandbox fails with `s3_mount_error`. The session's agent must have the `read` tool enabled. The sandbox's execution role must be able to list and read the folder. That role is not the one in `execution_identity`.

        - `type: "s3_mount"`

        - `mount_path: string`

          Where the folder is mounted in the sandbox: a path under `/mnt/` of letters, digits, `.`, `_`, `-` and `/`, with no empty, "." or ".." segment and no trailing `/`. Up to 1024 characters, and up to 255 characters in each segment. A segment is the text between two `/`, or the text after the last `/`. Not `/mnt/workspace`, `/mnt/memory`, or anything under either.

          maxLength: 1024, pattern: ^/mnt(/[A-Za-z0-9._-]+)+$

        - `region: string`

          AWS Region of the bucket, such as `us-east-1`.

          minLength: 1, maxLength: 32, pattern: ^[a-z]{2}(-[a-z]+)+-[0-9]+$

        - `s3_uri: string`

          The S3 folder, as `s3://bucket/folder/` with one or more folder names. Up to 1024 characters, with any `{session_id}` filled in. The bucket must be a general purpose bucket. Use the bucket's name, not an access point alias. A folder name can be the template variable `{session_id}`. Send those characters as written: the service replaces them with each session's own ID when that session is created.

          maxLength: 1024, pattern: ^s3://[a-z0-9][a-z0-9.-]{1,61}[a-z0-9](/(\{session_id\}|[A-Za-z0-9][A-Za-z0-9._-]{0,254}))+/?$

    - `system: optional string or null`

      Replacement system prompt. Up to 100,000 characters. Set to null to clear the agent's system prompt; omit to preserve it.

      maxLength: 100000

    - `tools: optional array of BetaManagedAgentsBedrockAgentToolParams or null`

      Replacement tool list. Full replacement: the provided array becomes the tool configuration. Send an empty array or null to clear; omit to preserve the agent's tools. Maximum 256. `web_fetch` and `web_search` are not supported on Amazon Bedrock: a `configs` entry that names either fails with a 400 error.

      - `BetaManagedAgentsAgentToolset20260401Params object`

        Configuration for built-in agent tools. Use this to enable or disable groups of tools available to the agent.

        - `type: "agent_toolset_20260401"`

        - `configs: optional array of BetaManagedAgentsAgentToolConfigParams`

          Per-tool configuration overrides.

          - `BetaManagedAgentsBashToolConfigParams object`

            Configuration override for the bash tool.

            - `type: optional "bash"`

            - `name: "bash"`

              Must be "bash".

            - `enabled: optional boolean or null`

              Whether this tool is enabled and available to Claude. Overrides the default_config setting.

            - `permission_policy: optional BetaManagedAgentsAlwaysAllowPolicy or BetaManagedAgentsAlwaysAskPolicy or BetaManagedAgentsAutoPolicy or null`

              Permission policy for this tool. Controls whether tool calls are auto-approved or require confirmation.

              - `BetaManagedAgentsAlwaysAllowPolicy object`

                Tool calls are automatically approved without user confirmation.

                - `type: "always_allow"`

              - `BetaManagedAgentsAlwaysAskPolicy object`

                Tool calls require user confirmation before execution.

                - `type: "always_ask"`

              - `BetaManagedAgentsAutoPolicy object`

                The server decides each tool call individually: it judges, from the tool, its input, and the session content so far, whether the call is safe to execute or high-risk, and evaluates it to allow when judged safe and to deny when judged high-risk. A call the server cannot reach a judgement on evaluates to ask, or for some causes to deny, for example when the organization is out of credits or has reached a spend limit.

                - `type: "auto"`

          - `BetaManagedAgentsEditToolConfigParams object`

            Configuration override for the edit tool.

            - `type: optional "edit"`

            - `name: "edit"`

              Must be "edit".

            - `enabled: optional boolean or null`

              Whether this tool is enabled and available to Claude. Overrides the default_config setting.

            - `permission_policy: optional BetaManagedAgentsAlwaysAllowPolicy or BetaManagedAgentsAlwaysAskPolicy or BetaManagedAgentsAutoPolicy or null`

              Permission policy for this tool. Controls whether tool calls are auto-approved or require confirmation.

              - `BetaManagedAgentsAlwaysAllowPolicy object`

                Tool calls are automatically approved without user confirmation.

              - `BetaManagedAgentsAlwaysAskPolicy object`

                Tool calls require user confirmation before execution.

              - `BetaManagedAgentsAutoPolicy object`

                The server decides each tool call individually: it judges, from the tool, its input, and the session content so far, whether the call is safe to execute or high-risk, and evaluates it to allow when judged safe and to deny when judged high-risk. A call the server cannot reach a judgement on evaluates to ask, or for some causes to deny, for example when the organization is out of credits or has reached a spend limit.

          - `BetaManagedAgentsReadToolConfigParams object`

            Configuration override for the read tool.

            - `type: optional "read"`

            - `name: "read"`

              Must be "read".

            - `enabled: optional boolean or null`

              Whether this tool is enabled and available to Claude. Overrides the default_config setting.

            - `permission_policy: optional BetaManagedAgentsAlwaysAllowPolicy or BetaManagedAgentsAlwaysAskPolicy or BetaManagedAgentsAutoPolicy or null`

              Permission policy for this tool. Controls whether tool calls are auto-approved or require confirmation.

              - `BetaManagedAgentsAlwaysAllowPolicy object`

                Tool calls are automatically approved without user confirmation.

              - `BetaManagedAgentsAlwaysAskPolicy object`

                Tool calls require user confirmation before execution.

              - `BetaManagedAgentsAutoPolicy object`

                The server decides each tool call individually: it judges, from the tool, its input, and the session content so far, whether the call is safe to execute or high-risk, and evaluates it to allow when judged safe and to deny when judged high-risk. A call the server cannot reach a judgement on evaluates to ask, or for some causes to deny, for example when the organization is out of credits or has reached a spend limit.

          - `BetaManagedAgentsWriteToolConfigParams object`

            Configuration override for the write tool.

            - `type: optional "write"`

            - `name: "write"`

              Must be "write".

            - `enabled: optional boolean or null`

              Whether this tool is enabled and available to Claude. Overrides the default_config setting.

            - `permission_policy: optional BetaManagedAgentsAlwaysAllowPolicy or BetaManagedAgentsAlwaysAskPolicy or BetaManagedAgentsAutoPolicy or null`

              Permission policy for this tool. Controls whether tool calls are auto-approved or require confirmation.

              - `BetaManagedAgentsAlwaysAllowPolicy object`

                Tool calls are automatically approved without user confirmation.

              - `BetaManagedAgentsAlwaysAskPolicy object`

                Tool calls require user confirmation before execution.

              - `BetaManagedAgentsAutoPolicy object`

                The server decides each tool call individually: it judges, from the tool, its input, and the session content so far, whether the call is safe to execute or high-risk, and evaluates it to allow when judged safe and to deny when judged high-risk. A call the server cannot reach a judgement on evaluates to ask, or for some causes to deny, for example when the organization is out of credits or has reached a spend limit.

          - `BetaManagedAgentsGlobToolConfigParams object`

            Configuration override for the glob tool.

            - `type: optional "glob"`

            - `name: "glob"`

              Must be "glob".

            - `enabled: optional boolean or null`

              Whether this tool is enabled and available to Claude. Overrides the default_config setting.

            - `permission_policy: optional BetaManagedAgentsAlwaysAllowPolicy or BetaManagedAgentsAlwaysAskPolicy or BetaManagedAgentsAutoPolicy or null`

              Permission policy for this tool. Controls whether tool calls are auto-approved or require confirmation.

              - `BetaManagedAgentsAlwaysAllowPolicy object`

                Tool calls are automatically approved without user confirmation.

              - `BetaManagedAgentsAlwaysAskPolicy object`

                Tool calls require user confirmation before execution.

              - `BetaManagedAgentsAutoPolicy object`

                The server decides each tool call individually: it judges, from the tool, its input, and the session content so far, whether the call is safe to execute or high-risk, and evaluates it to allow when judged safe and to deny when judged high-risk. A call the server cannot reach a judgement on evaluates to ask, or for some causes to deny, for example when the organization is out of credits or has reached a spend limit.

          - `BetaManagedAgentsGrepToolConfigParams object`

            Configuration override for the grep tool.

            - `type: optional "grep"`

            - `name: "grep"`

              Must be "grep".

            - `enabled: optional boolean or null`

              Whether this tool is enabled and available to Claude. Overrides the default_config setting.

            - `permission_policy: optional BetaManagedAgentsAlwaysAllowPolicy or BetaManagedAgentsAlwaysAskPolicy or BetaManagedAgentsAutoPolicy or null`

              Permission policy for this tool. Controls whether tool calls are auto-approved or require confirmation.

              - `BetaManagedAgentsAlwaysAllowPolicy object`

                Tool calls are automatically approved without user confirmation.

              - `BetaManagedAgentsAlwaysAskPolicy object`

                Tool calls require user confirmation before execution.

              - `BetaManagedAgentsAutoPolicy object`

                The server decides each tool call individually: it judges, from the tool, its input, and the session content so far, whether the call is safe to execute or high-risk, and evaluates it to allow when judged safe and to deny when judged high-risk. A call the server cannot reach a judgement on evaluates to ask, or for some causes to deny, for example when the organization is out of credits or has reached a spend limit.

          - `BetaManagedAgentsWebFetchToolConfigParams object`

            Configuration override for the web_fetch tool.

            - `type: optional "web_fetch"`

            - `name: "web_fetch"`

              Must be "web_fetch".

            - `allowed_domains: optional array of string`

              Only fetch URLs whose host is one of these domains or a subdomain of one. Each entry is a plain hostname like "docs.example.com" (no scheme, port, or path). At most 64 entries; an empty list is rejected (omit the field instead). Cannot be combined with blocked_domains.

            - `blocked_domains: optional array of string`

              Never fetch URLs whose host is one of these domains or a subdomain of one. Each entry is a plain hostname like "ads.example.com" (no scheme, port, or path). At most 64 entries; an empty list is rejected (omit the field instead). Cannot be combined with allowed_domains.

            - `enabled: optional boolean or null`

              Whether this tool is enabled and available to Claude. Overrides the default_config setting.

            - `max_content_tokens: optional number or null`

              Maximum number of tokens of fetched text content to include in context per call. Does not apply to binary content such as PDFs.

              format: int32

            - `permission_policy: optional BetaManagedAgentsAlwaysAllowPolicy or BetaManagedAgentsAlwaysAskPolicy or BetaManagedAgentsAutoPolicy or null`

              Permission policy for this tool. Controls whether tool calls are auto-approved or require confirmation.

              - `BetaManagedAgentsAlwaysAllowPolicy object`

                Tool calls are automatically approved without user confirmation.

              - `BetaManagedAgentsAlwaysAskPolicy object`

                Tool calls require user confirmation before execution.

              - `BetaManagedAgentsAutoPolicy object`

                The server decides each tool call individually: it judges, from the tool, its input, and the session content so far, whether the call is safe to execute or high-risk, and evaluates it to allow when judged safe and to deny when judged high-risk. A call the server cannot reach a judgement on evaluates to ask, or for some causes to deny, for example when the organization is out of credits or has reached a spend limit.

            - `url_sources: optional BetaManagedAgentsWebFetchURLSourcesParams or null`

              Which sources contribute URLs the tool may fetch. Omit to allow every source.

              - `client_tool_results: optional BetaManagedAgentsWebFetchURLSourceToolFilterParams or null`

                Which custom tools' results contribute URLs that may be fetched: "all" (the default), "none", or an only or except list. Each name in a list must be a custom tool in the same tools array.

                - `BetaManagedAgentsWebFetchURLSourceShorthand = "all" or "none"`

                  String form of a url_sources value that has no field other than its type: "all" means {"type": "all"} and "none" means {"type": "none"}.

                  - `"all"`

                  - `"none"`

                - `BetaManagedAgentsWebFetchURLSourceToolFilter = BetaManagedAgentsWebFetchURLSourceAll or BetaManagedAgentsWebFetchURLSourceNone or BetaManagedAgentsWebFetchURLSourceOnly or BetaManagedAgentsWebFetchURLSourceExcept`

                  Which tools' results contribute URLs that may be fetched.

                  - `BetaManagedAgentsWebFetchURLSourceAll object`

                    Every URL from this source may be fetched. This is the default.

                    - `type: "all"`

                  - `BetaManagedAgentsWebFetchURLSourceNone object`

                    This source contributes no URLs that may be fetched.

                    - `type: "none"`

                  - `BetaManagedAgentsWebFetchURLSourceOnly object`

                    Only the named tools' results contribute URLs that may be fetched.

                    - `type: "only"`

                    - `tools: array of BetaManagedAgentsWebFetchURLSourceToolReference`

                      The tools whose results contribute. Between 1 and 128 entries, each with a different name. An empty list is rejected; use "none" to allow no tool's results.

                      - `type: "tool_reference"`

                        Must be "tool_reference".

                      - `name: string`

                        Name of the tool. Compared exactly, so upper and lower case letters are different.

                        minLength: 1, maxLength: 128

                  - `BetaManagedAgentsWebFetchURLSourceExcept object`

                    Every tool's results contribute URLs that may be fetched, except the named tools' results.

                    - `type: "except"`

                    - `tools: array of BetaManagedAgentsWebFetchURLSourceToolReference`

                      The tools whose results do not contribute. Between 1 and 128 entries, each with a different name. An empty list is rejected; use "all" to leave out no tool's results.

                      - `type: "tool_reference"`

                        Must be "tool_reference".

                      - `name: string`

                        Name of the tool. Compared exactly, so upper and lower case letters are different.

                        minLength: 1, maxLength: 128

              - `server_tool_results: optional BetaManagedAgentsWebFetchURLSourceToolFilterParams or null`

                Which of the web_search and web_fetch tools' results contribute URLs that may be fetched: "all" (the default), "none", or an only or except list. Each name in a list must be "web_search" or "web_fetch".

              - `user_input: optional BetaManagedAgentsWebFetchURLSourceUserInputParams or null`

                Whether URLs in the text of user messages may be fetched: "all" (the default) or "none".

                - `BetaManagedAgentsWebFetchURLSourceShorthand = "all" or "none"`

                  String form of a url_sources value that has no field other than its type: "all" means {"type": "all"} and "none" means {"type": "none"}.

                - `BetaManagedAgentsWebFetchURLSourceUserInput = BetaManagedAgentsWebFetchURLSourceAll or BetaManagedAgentsWebFetchURLSourceNone`

                  Whether URLs in the text of user messages may be fetched.

                  - `BetaManagedAgentsWebFetchURLSourceAll object`

                    Every URL from this source may be fetched. This is the default.

                  - `BetaManagedAgentsWebFetchURLSourceNone object`

                    This source contributes no URLs that may be fetched.

          - `BetaManagedAgentsWebSearchToolConfigParams object`

            Configuration override for the web_search tool.

            - `type: optional "web_search"`

            - `name: "web_search"`

              Must be "web_search".

            - `allowed_domains: optional array of string`

              Only return search results whose host is one of these domains or a subdomain of one. Each entry is a plain hostname like "docs.example.com" (no scheme or port; an optional path suffix is accepted). At most 64 entries; an empty list is rejected (omit the field instead). Cannot be combined with blocked_domains.

            - `blocked_domains: optional array of string`

              Never return search results whose host is one of these domains or a subdomain of one. Each entry is a plain hostname like "ads.example.com" (no scheme or port; an optional path suffix is accepted). At most 64 entries; an empty list is rejected (omit the field instead). Cannot be combined with allowed_domains.

            - `enabled: optional boolean or null`

              Whether this tool is enabled and available to Claude. Overrides the default_config setting.

            - `permission_policy: optional BetaManagedAgentsAlwaysAllowPolicy or BetaManagedAgentsAlwaysAskPolicy or BetaManagedAgentsAutoPolicy or null`

              Permission policy for this tool. Controls whether tool calls are auto-approved or require confirmation.

              - `BetaManagedAgentsAlwaysAllowPolicy object`

                Tool calls are automatically approved without user confirmation.

              - `BetaManagedAgentsAlwaysAskPolicy object`

                Tool calls require user confirmation before execution.

              - `BetaManagedAgentsAutoPolicy object`

                The server decides each tool call individually: it judges, from the tool, its input, and the session content so far, whether the call is safe to execute or high-risk, and evaluates it to allow when judged safe and to deny when judged high-risk. A call the server cannot reach a judgement on evaluates to ask, or for some causes to deny, for example when the organization is out of credits or has reached a spend limit.

            - `user_location: optional BetaManagedAgentsUserLocation or null`

              Approximate user location for search result localization.

              - `type: "approximate"`

                Location precision. Only "approximate" is supported.

              - `city: optional string or null`

                City name.

                minLength: 1, maxLength: 255

              - `country: optional string or null`

                Two-letter ISO 3166-1 country code, uppercase.

                pattern: ^[A-Z]{2}$

              - `region: optional string or null`

                Region or state name.

                minLength: 1, maxLength: 255

              - `timezone: optional string or null`

                IANA timezone identifier, e.g. "America/Los_Angeles".

                minLength: 1, maxLength: 255

        - `default_config: optional BetaManagedAgentsAgentToolsetDefaultConfigParams or null`

          Default configuration applied to all tools in this set.

          - `enabled: optional boolean or null`

            Whether tools are enabled and available to Claude by default. Defaults to true if not specified.

          - `permission_policy: optional BetaManagedAgentsAlwaysAllowPolicy or BetaManagedAgentsAlwaysAskPolicy or BetaManagedAgentsAutoPolicy or null`

            Default permission policy for tools. Controls whether tool calls are auto-approved or require confirmation.

            - `BetaManagedAgentsAlwaysAllowPolicy object`

              Tool calls are automatically approved without user confirmation.

            - `BetaManagedAgentsAlwaysAskPolicy object`

              Tool calls require user confirmation before execution.

            - `BetaManagedAgentsAutoPolicy object`

              The server decides each tool call individually: it judges, from the tool, its input, and the session content so far, whether the call is safe to execute or high-risk, and evaluates it to allow when judged safe and to deny when judged high-risk. A call the server cannot reach a judgement on evaluates to ask, or for some causes to deny, for example when the organization is out of credits or has reached a spend limit.

      - `BetaManagedAgentsMCPToolsetParams object`

        Configuration for tools from an MCP server defined in `mcp_servers`.

        - `type: "mcp_toolset"`

        - `mcp_server_name: string`

          Name of the MCP server. Must match a server name from the mcp_servers array. 1-255 characters.

          minLength: 1, maxLength: 255

        - `configs: optional array of BetaManagedAgentsMCPToolConfigParams`

          Per-tool configuration overrides.

          - `name: string`

            Name of the MCP tool to configure. 1-128 characters.

            minLength: 1, maxLength: 128

          - `enabled: optional boolean or null`

            Whether this tool is enabled. Overrides the `default_config` setting.

          - `permission_policy: optional BetaManagedAgentsAlwaysAllowPolicy or BetaManagedAgentsAlwaysAskPolicy or BetaManagedAgentsAutoPolicy or null`

            Permission policy for this tool. Overrides the `default_config` setting.

            - `BetaManagedAgentsAlwaysAllowPolicy object`

              Tool calls are automatically approved without user confirmation.

            - `BetaManagedAgentsAlwaysAskPolicy object`

              Tool calls require user confirmation before execution.

            - `BetaManagedAgentsAutoPolicy object`

              The server decides each tool call individually: it judges, from the tool, its input, and the session content so far, whether the call is safe to execute or high-risk, and evaluates it to allow when judged safe and to deny when judged high-risk. A call the server cannot reach a judgement on evaluates to ask, or for some causes to deny, for example when the organization is out of credits or has reached a spend limit.

        - `default_config: optional BetaManagedAgentsMCPToolsetDefaultConfigParams or null`

          Default configuration for all tools from this server.

          - `enabled: optional boolean or null`

            Whether tools are enabled by default. Defaults to true if not specified.

          - `permission_policy: optional BetaManagedAgentsAlwaysAllowPolicy or BetaManagedAgentsAlwaysAskPolicy or BetaManagedAgentsAutoPolicy or null`

            Default permission policy for tools from this server.

            - `BetaManagedAgentsAlwaysAllowPolicy object`

              Tool calls are automatically approved without user confirmation.

            - `BetaManagedAgentsAlwaysAskPolicy object`

              Tool calls require user confirmation before execution.

            - `BetaManagedAgentsAutoPolicy object`

              The server decides each tool call individually: it judges, from the tool, its input, and the session content so far, whether the call is safe to execute or high-risk, and evaluates it to allow when judged safe and to deny when judged high-risk. A call the server cannot reach a judgement on evaluates to ask, or for some causes to deny, for example when the organization is out of credits or has reached a spend limit.

      - `BetaManagedAgentsCustomToolParams object`

        A custom tool that the API client runs rather than the agent. Calls reach the client as `agent.custom_tool_use` events, and each event says what the client does next. The tool's `permission_policy` sets how the server decides each call: it allows the call (`always_allow`), asks for a `user.tool_confirmation` first (`always_ask`), or judges each call and can allow it, ask or refuse it (`auto`).

        - `type: "custom"`

        - `description: string`

          Description of what the tool does, shown to the agent to help it decide when to use the tool.

          minLength: 1

        - `input_schema: BetaManagedAgentsCustomToolInputSchema`

          JSON Schema defining the expected input parameters for the tool.

          - `type: "object"`

          - `properties: optional map[unknown] or null`

          - `required: optional array of string or null`

        - `name: string`

          Unique name for the tool. 1-128 characters; letters, digits, underscores, and hyphens.

          minLength: 1, maxLength: 128, pattern: ^[a-zA-Z0-9_-]{1,128}$

        - `permission_policy: optional BetaManagedAgentsAlwaysAllowPolicy or BetaManagedAgentsAlwaysAskPolicy or BetaManagedAgentsAutoPolicy or null`

          Permission policy for this tool, evaluated by the server for each call. The decision is in `evaluated_permission` on the call's `agent.custom_tool_use` event. On allow the client runs the tool and sends `user.custom_tool_result`. On ask the client first answers with `user.tool_confirmation` naming the event id and, if it allowed the call, runs the tool and sends `user.custom_tool_result` for the same id. On deny the client does not run the tool: the server closes the call with an error result itself, any result the client sends for that id has no effect, and the agent continues. Defaults to always_allow.

          - `BetaManagedAgentsAlwaysAllowPolicy object`

            Tool calls are automatically approved without user confirmation.

          - `BetaManagedAgentsAlwaysAskPolicy object`

            Tool calls require user confirmation before execution.

          - `BetaManagedAgentsAutoPolicy object`

            The server decides each tool call individually: it judges, from the tool, its input, and the session content so far, whether the call is safe to execute or high-risk, and evaluates it to allow when judged safe and to deny when judged high-risk. A call the server cannot reach a judgement on evaluates to ask, or for some causes to deny, for example when the organization is out of credits or has reached a spend limit.

      - `BetaManagedAgentsMemoryToolset20261030Params object`

        Gives an agent the memory tools, through which it reads and writes the memory stores attached to its session. An entry with `type` alone enables every memory tool with `always_allow`.

        A thread is offered a memory tool only if its own agent's entry enables it and the session has a `memory_store` resource. A writing tool also needs a store attached `read_write`.

        - `type: "memory_toolset_20261030"`

        - `configs: optional array of BetaManagedAgentsMemoryToolConfigParams or null`

          Per-tool configuration overrides. Null is treated as an empty array.

          - `type: optional BetaManagedAgentsMemoryToolName`

            Optional. Must equal `name`.

            - `"memory_list"`

            - `"memory_read"`

            - `"memory_search"`

            - `"memory_write"`

            - `"memory_str_replace"`

            - `"memory_append"`

            - `"memory_delete"`

          - `name: BetaManagedAgentsMemoryToolName`

            The memory tool this entry configures. At most one entry per tool.

          - `enabled: optional boolean or null`

            Whether this tool is enabled and available to Claude. Overrides the default_config setting.

          - `permission_policy: optional BetaManagedAgentsAlwaysAllowPolicy or BetaManagedAgentsAlwaysAskPolicy or BetaManagedAgentsAutoPolicy or null`

            Permission policy for this tool. Overrides the default_config setting.

            - `BetaManagedAgentsAlwaysAllowPolicy object`

              Tool calls are automatically approved without user confirmation.

            - `BetaManagedAgentsAlwaysAskPolicy object`

              Tool calls require user confirmation before execution.

            - `BetaManagedAgentsAutoPolicy object`

              The server decides each tool call individually: it judges, from the tool, its input, and the session content so far, whether the call is safe to execute or high-risk, and evaluates it to allow when judged safe and to deny when judged high-risk. A call the server cannot reach a judgement on evaluates to ask, or for some causes to deny, for example when the organization is out of credits or has reached a spend limit.

        - `default_config: optional BetaManagedAgentsAgentToolsetDefaultConfigParams or null`

          Default configuration applied to all tools in this set. Defaults: `enabled` true, `permission_policy` `always_allow`.

    - `version: optional number or null`

      The specific `agent` version to use. Omit, or send null, to use the latest version.

      format: int32

- `environment_id: string`

  ARN of the sandbox where the session's built-in tools run. Up to 2048 printable ASCII characters, with no space and no `#`.

  maxLength: 2048, pattern: ^arn:[!-"$-~]*$

- `budget: optional BetaManagedAgentsBudgetLimit`

  Enforced spend ceiling for the session. Omit to create an uncapped session. Every model the session can run (the agent's model and the model of each agent in its `multiagent` roster) must have a list price, or the request fails with a 400 error. If the service does not support this field, the request fails with a 400 error that names `budget`, and the session is not created. A retry does not help. A session created without this field has no spend ceiling, so send the request again without it only if you accept that.

  - `type: "limit"`

  - `max_list_cost: BetaMonetaryAmount`

    Maximum list cost the session may accrue. List price is used regardless of any negotiated discount, so the cap fires at or before the actual charge.

    - `amount: string`

      Amount in minor units of the currency, as an integer decimal string with no leading zeros: "2500" is $25.00 and "50" is fifty cents. A string rather than a number so no float rounding is ever applied.

      maxLength: 19, pattern: ^(0|[1-9]\d*)$

    - `currency: BetaCurrency`

      Uppercase ISO-4217 currency code. `USD` is the only currency currently supported; the accepted set is closed and grows only when a new currency is priced.

- `execution_identity: optional BetaManagedAgentsBedrockExecutionIdentityParams`

  The IAM role that the session runs as, in your account, as an object: `{"type": "aws_role", "role_arn": "<role ARN>"}`. It is not the execution role of the sandbox that `environment_id` names. `role_arn` is the older name for this field. New code uses this field. A request with both fails with a 400 error. If the agent has a list of allowed roles, which no response shows, the role must be in that list, also when the session takes the agent's role, or the request fails with a 400 error. If that happens, use a new agent, which has no list.

  If you sign in as an IAM role, name the role here. If you leave out this field and `role_arn`, Amazon Bedrock can add a role, the session can take the agent's `execution_identity`, or the request can fail with a 400 error. To be sure of the role, name it.

  If you signed in through an identity provider (`person_actor`), you cannot name a role: a request that holds this field or `role_arn` fails. Amazon Bedrock can also refuse every agent operation, such as create agent and list agents. Leave out this field and `role_arn`, and send in `agent` only the ID of an agent that has an `execution_identity`. Only a caller that signs in as an IAM role can create that agent and give you its ID. The session runs as the agent's role. A create-session request on an agent with no role fails with a 400 error.

  - `BetaManagedAgentsAWSRoleExecutionIdentityParams object`

    An AWS IAM role principal.

    - `type: "aws_role"`

    - `role_arn: string`

      The IAM role's ARN, e.g. "arn:aws:iam::123456789012:role/my-agent-runner". Maximum 2048 characters.

      maxLength: 2048, pattern: ^arn:aws(-[a-z]+)*:iam::[0-9]{12}:role/[\w+=,.@/-]+$

- `initial_events: optional array of BetaManagedAgentsBedrockSessionInitialEventParams or null`

  Initial events to send to the `session` at creation, processed in order. Supports only `user.message` events. Maximum 50 events. Null is treated as absent.

  - `BetaManagedAgentsBedrockUserMessageEventParams object`

    Parameters for sending a user message to the session.

    - `type: "user.message"`

    - `content: array of BetaManagedAgentsBedrockUserContentBlock`

      Array of content blocks for the user message.

      - `BetaManagedAgentsTextBlock object`

        Regular text content.

        - `type: "text"`

        - `text: string`

          The text content.

          minLength: 1

      - `BetaManagedAgentsBedrockImageBlock object`

        Image content, specified directly as base64 data. Amazon Bedrock does not take an image by URL or by file ID.

        - `type: "image"`

        - `source: BetaManagedAgentsBedrockImageSource`

          The source of the image data.

          - `BetaManagedAgentsBase64ImageSource object`

            Base64-encoded image data.

            - `type: "base64"`

            - `data: string`

              Base64-encoded image data.

              minLength: 1

            - `media_type: string`

              MIME type of the image (e.g., "image/png", "image/jpeg", "image/gif", "image/webp").

              minLength: 1

      - `BetaManagedAgentsBedrockDocumentBlock object`

        Document content, specified directly as base64 data or as text. Amazon Bedrock does not take a document by URL or by file ID. A base64 document must be a PDF, with `media_type` set to `application/pdf`.

        - `type: "document"`

        - `source: BetaManagedAgentsBedrockDocumentSource`

          The source of the document data.

          - `BetaManagedAgentsBase64DocumentSource object`

            Base64-encoded document data.

            - `type: "base64"`

            - `data: string`

              Base64-encoded document data.

              minLength: 1

            - `media_type: string`

              MIME type of the document (e.g., "application/pdf").

              minLength: 1

          - `BetaManagedAgentsPlainTextDocumentSource object`

            Plain text document content.

            - `type: "text"`

            - `data: string`

              The plain text content.

              minLength: 1

            - `media_type: "text/plain"`

              MIME type of the text content. Must be "text/plain".

        - `context: optional string or null`

          Additional context about the document for the model.

        - `title: optional string or null`

          The title of the document.

- `metadata: optional map[string]`

  Arbitrary key-value metadata attached to the session. Maximum 16 pairs, keys up to 64 chars, values up to 512 chars.

- `resources: optional array of BetaManagedAgentsBedrockSessionResourceParams or null`

  Resources for the session's sandbox. Maximum 8 `memory_store` entries, and 20 of the other types together. Null is treated as absent.

  - `BetaManagedAgentsMemoryStoreResourceParam object`

    Parameters for attaching a memory store to an agent session.

    - `type: "memory_store"`

    - `memory_store_id: string`

      The memory store ID (memstore_...). Must belong to the caller's organization and workspace.

      pattern: ^memstore_[a-zA-Z0-9_]+$

    - `access: optional "read_write" or "read_only" or null`

      Access mode for the mounted store. Defaults to read_write. read_only mounts the store as a read-only filesystem.

      - `"read_write"`

      - `"read_only"`

    - `instructions: optional string or null`

      Per-attachment guidance for the agent on how to use this store. Rendered into the memory section of the system prompt. Max 4096 chars.

      maxLength: 4096

  - `BetaManagedAgentsS3MountResourceParams object`

    An S3 folder to mount into the session's sandbox. It is mounted each time the sandbox starts. If S3 folders and files are not turned on for your account, the create-session request fails with a 400 error: ask your AWS contact. The session's `environment_id` must name an AgentCore Runtime on platform version V2, or an endpoint of one, and that runtime's image must be able to mount S3 folders (the Claude Managed Agents for Amazon Bedrock guide shows how to build one). Otherwise the create-session request fails with a 400 error, or every start of the sandbox fails with `s3_mount_error`. The session's agent must have the `read` tool enabled.

    - `type: "s3_mount"`

    - `mount_as: "read_write" or "read_only"`

      The mode the folder is mounted in each time the sandbox starts. Required, so no folder starts writable unless you ask for it. In a `read_write` folder a tool can create, replace and delete files, but cannot append to or rename them. A save that appends, renames or changes a file in place fails and can leave the file empty, so a tool should build the file elsewhere and copy it in.

      This is only the starting mode. Code in the sandbox may be able to mount the folder again in the other mode, and can call S3 directly as the execution role of the sandbox that `environment_id` names. That role is not the one in `execution_identity`. To keep a folder read-only, give the sandbox's execution role no write access to it.

      In either mode, the sandbox's execution role must be able to list and read the folder. A folder that it can write but not read can mount while it is empty, and then fail at every start with `s3_access_denied_error` once it holds a file.

      - `"read_write"`

      - `"read_only"`

    - `mount_path: string`

      Where the folder is mounted in the sandbox: a path under `/mnt/` of letters, digits, `.`, `_`, `-` and `/`, with no empty, "." or ".." segment and no trailing `/`. Up to 1024 characters, and up to 255 characters in each segment. A segment is the text between two `/`, or the text after the last `/`. Not `/mnt/workspace` or anything under it.

      maxLength: 1024, pattern: ^/mnt(/[A-Za-z0-9._-]+)+$

    - `region: string`

      AWS Region of the bucket, such as `us-east-1`.

      minLength: 1, maxLength: 32, pattern: ^[a-z]{2}(-[a-z]+)+-[0-9]+$

    - `s3_uri: string`

      The S3 folder, as `s3://bucket/folder/` with one or more folder names. Up to 1024 characters, with any `{session_id}` filled in. The bucket must be a general purpose bucket. Use the bucket's name, not an access point alias. A folder name can be the template variable `{session_id}`. Send those characters as written: the service replaces them with the session's ID when the session is created.

      maxLength: 1024, pattern: ^s3://[a-z0-9][a-z0-9.-]{1,61}[a-z0-9](/(\{session_id\}|[A-Za-z0-9][A-Za-z0-9._-]{0,254}))+/?$

    - `description: optional string or null`

      What the folder holds. Given to the model as context. Up to 1024 characters.

      maxLength: 1024

    - `instructions: optional string or null`

      How the agent should use the folder. Given to the model as context. Up to 4096 characters.

      maxLength: 4096

    - `is_output: optional boolean or null`

      Whether the agent writes finished work here. If true, the model is told to put finished work there. Defaults to false, which null also selects. Needs `mount_as` to be `read_write`.

  - `BetaManagedAgentsS3ObjectResourceParams object`

    One S3 object to copy into the session's sandbox. It is copied when the sandbox first starts, and again at a later start only if the copy is gone. To keep a changed file, have the agent save it in an `s3_mount` folder mounted `read_write`. An object can be up to 100 MB, and the objects of one session up to 250 MB in all, where 1 MB is 1,000,000 bytes. If S3 folders and files are not turned on for your account, the create-session request fails with a 400 error: ask your AWS contact. The session's `environment_id` must name an AgentCore Runtime on platform version V2, or an endpoint of one, and that runtime's image must support S3 folders and files (the Claude Managed Agents for Amazon Bedrock guide shows how to build one). Otherwise the create-session request fails with a 400 error, or every start of the sandbox fails with `s3_copy_error`. The session's agent must have the `read` tool enabled. The sandbox's execution role must be able to read the object. That role is not the one in `execution_identity`.

    - `type: "s3_object"`

    - `mount_path: string`

      Full path of the copied file, its name included: a path under `/mnt/` of letters, digits, `.`, `_`, `-` and `/`, with no empty, "." or ".." segment and no trailing `/`. Up to 1024 characters, and up to 255 characters in each segment. A segment is the text between two `/`, or the text after the last `/`. Not `/mnt/workspace` itself; a path under it is accepted. The copy fails with `s3_copy_error` if the session's tools cannot write there, so use a path they can write to, such as one under `/mnt/workspace`. It fails with `mount_path_conflict_error` if the path is on storage shared between sessions.

      maxLength: 1024, pattern: ^/mnt(/[A-Za-z0-9._-]+)+$

    - `region: string`

      AWS Region of the bucket, such as `us-east-1`.

      minLength: 1, maxLength: 32, pattern: ^[a-z]{2}(-[a-z]+)+-[0-9]+$

    - `s3_uri: string`

      The S3 object, as `s3://bucket/name` or `s3://bucket/folder/name`, with no trailing `/`. Up to 1024 bytes in total, with any `{session_id}` filled in, and up to 255 bytes in each name after the bucket. The bucket must be a general purpose bucket. Use the bucket's name, not an access point alias.

      Each folder name must begin with an ASCII letter or digit and hold only ASCII letters, digits, `.`, `_` and `-`.

      The object's own name is accepted if it follows the same rule. Other names can fail with a 400 error, as `Q3 report.xlsx` does, and a retry does not help. Copy the object to a name that follows the rule, and send that name. For more on object names, see the Claude Managed Agents for Amazon Bedrock guide.

      Any name after the bucket can instead be exactly the template variable `{session_id}`, with no other text in that name. Send those characters as written: the service replaces them with the session's ID when the session is created.

      maxLength: 1024, pattern: ^s3://[a-z0-9][a-z0-9.-]{1,61}[a-z0-9]/((\{session_id\}|[A-Za-z0-9][A-Za-z0-9._-]{0,254})/)*(\{session_id\}|[^\x00-\x20\x22-\x25\x2A\x2D\x2F\x3C\x3E\x3F\x5B-\x5E\x60\x7B-\x9F][^\x00-\x1F\x22-\x25\x2A\x2F\x3C\x3E\x3F\x5B-\x5E\x60\x7B-\x9F]{0,254})$

    - `description: optional string or null`

      What the file holds. Given to the model as context. Up to 1024 characters.

      maxLength: 1024

    - `instructions: optional string or null`

      How the agent should use the file. Given to the model as context. Up to 4096 characters.

      maxLength: 4096

  - `BetaManagedAgentsSandboxPathResourceParams object`

    A folder or file that the session's sandbox already holds. Nothing is mounted, and the path is not checked to exist. The session's agent must have the `read` tool enabled.

    - `type: "sandbox_path"`

    - `path: string`

      Absolute path of the folder or file. Up to 1024 printable ASCII characters, with no ".." segment and no template variable.

      minLength: 1, maxLength: 1024, pattern: ^/[\x20-\x7E]*$

    - `description: optional string or null`

      What the path holds. Given to the model as context. Up to 1024 characters.

      maxLength: 1024

    - `instructions: optional string or null`

      How the agent should use the path. Given to the model as context. Up to 4096 characters.

      maxLength: 4096

    - `is_output: optional boolean or null`

      Whether the agent writes finished work here. If true, the model is told to put finished work there. Defaults to false, which null also selects.

- `role_arn: optional string`

  IAM role the session runs as, in your account. Up to 2048 characters. This is the older name for `execution_identity`, and every rule in that field's text applies to it. A request with both fields fails with a 400 error. An empty string does not leave this field out: the request fails with a 400 error.

  maxLength: 2048, pattern: ^arn:[!-9;-~]+:iam::[!-9;-~]+:role/[!-~]+$

- `title: optional string or null`

  Human-readable session title.

  maxLength: 500

- `working_directory: optional string or null`

  Absolute path in the sandbox where the session's built-in tools start. Up to 1024 printable ASCII characters, with no ".." segment. Defaults to `/mnt/workspace`, which null and an empty string also select.

  maxLength: 1024, pattern: ^(/[ -~]*)?$

#### Returns

- `BetaManagedAgentsBedrockSession object`

  A Managed Agents `session` on Amazon Bedrock.

  - `type: "session"`

  - `id: string`

    Unique identifier of the session.

    maxLength: 64, pattern: ^sesn_(local_)?01[1-9A-HJ-NP-Za-km-z]{22,}$

  - `agent: BetaManagedAgentsBedrockSessionAgent`

    The session's copy of its agent.

    - `type: "agent"`

    - `id: string`

      Unique identifier of the agent.

    - `description: string or null`

      Description of what the agent does. Null if unset.

    - `mcp_servers: array of BetaManagedAgentsGatewayMCPServer`

      MCP servers the agent connects to.

      - `BetaManagedAgentsAWSAgentCoreGatewayMCPServer object`

        MCP server connection through an Amazon Bedrock AgentCore gateway as returned in API responses.

        - `type: "aws_agentcore_gateway"`

        - `gateway_arn: string`

          ARN of the gateway.

        - `name: string`

          Unique name of this server, referenced by mcp_toolset configurations.

    - `model: BetaManagedAgentsModelConfig`

      Model the agent uses.

      - `id: BetaManagedAgentsModel`

        The model that will power your agent.

        See [models](https://docs.anthropic.com/en/docs/models-overview) for additional details and options.

        - `"claude-opus-5-6"`

          Powerful intelligence for coding, knowledge work, and long-running agents

        - `"claude-sonnet-5-6"`

          Efficient model for coding and agents

        - `"claude-fable-5-2"`

          Built for the most ambitious work in coding, enterprise workflows, and the sciences

        - `"claude-haiku-5-5"`

          Fastest model for high-volume, real-time tasks

        - `"claude-sonnet-5-5"`

          Efficient model for coding and agents

        - `"claude-opus-5-5"`

          Powerful intelligence for coding, knowledge work, and long-running agents

        - `"claude-fable-5-1"`

          Frontier intelligence for ambitious tasks across coding, scientific discovery, and enterprise workflows

        - `"claude-sonnet-5"`

          Efficient model for coding and agents

        - `"claude-fable-5"`

          Next generation of intelligence for the hardest knowledge work and coding problems

        - `"claude-opus-5"`

          Powerful intelligence for long-running agents and coding

        - `"claude-opus-4-8"`

          Powerful intelligence for long-running agents and coding

        - `"claude-opus-4-7"`

          Powerful intelligence for long-running agents and coding

        - `"claude-opus-4-6"`

          Powerful intelligence for long-running agents and coding

        - `"claude-sonnet-4-6"`

          Best combination of speed and intelligence

        - `"claude-haiku-4-5"`

        - `"claude-haiku-4-5-20251001"`

        - `"claude-opus-4-5"`

          **Deprecated**: Will reach end-of-life on January 22, 2027. Please migrate to claude-opus-5-5. Visit https://docs.anthropic.com/en/docs/resources/model-deprecations for more information.

          Powerful intelligence for long-running agents and coding

        - `"claude-opus-4-5-20251101"`

          **Deprecated**: Will reach end-of-life on January 22, 2027. Please migrate to claude-opus-5-5. Visit https://docs.anthropic.com/en/docs/resources/model-deprecations for more information.

          Powerful intelligence for long-running agents and coding

        - `string`

      - `effort: optional BetaManagedAgentsEffortLow or BetaManagedAgentsEffortMedium or BetaManagedAgentsEffortHigh or 2 more`

        How hard Claude works on each inference call. One of `low`, `medium`, `high`, `xhigh`, `max`. Always present; resolved to the per-model default at save time when not supplied.

        - `BetaManagedAgentsEffortLow object`

          Low effort. Favors latency over reasoning depth.

          - `type: "low"`

        - `BetaManagedAgentsEffortMedium object`

          Medium effort. Balances latency and reasoning depth.

          - `type: "medium"`

        - `BetaManagedAgentsEffortHigh object`

          High effort. Favors reasoning depth.

          - `type: "high"`

        - `BetaManagedAgentsEffortXHigh object`

          Extra-high effort. Not all models accept this level.

          - `type: "xhigh"`

        - `BetaManagedAgentsEffortMax object`

          Maximum effort. Favors reasoning depth over latency.

          - `type: "max"`

      - `inference_geo: optional string`

        Geographic region for model inference. When unset, requests fall through to the workspace's default_inference_geo.

      - `speed: optional "standard" or "fast"`

        Inference speed mode. `fast` provides significantly faster output token generation at premium pricing. Defaults to `standard`. Not all models support `fast`; invalid combinations are rejected at create time.

        - `"standard"`

        - `"fast"`

    - `multiagent: BetaManagedAgentsBedrockSessionMultiagent or null`

      Resolved multiagent orchestration configuration. Null when the agent is single-threaded.

      - `BetaManagedAgentsBedrockSessionMultiagentCoordinator object`

        Resolved coordinator topology with full agent definitions for each roster member.

        - `type: "coordinator"`

        - `agents: array of BetaManagedAgentsBedrockSessionRosterEntry`

          Full `agent` definitions the coordinator may spawn as session threads.

          - `BetaManagedAgentsBedrockSessionThreadAgent object`

            Resolved `agent` definition for a single `session_thread` on Amazon Bedrock. Snapshot of the agent at thread creation time. The multiagent roster is not repeated here; read it from the session's `agent`.

            - `type: "agent"`

            - `id: string`

              Unique identifier of the agent.

            - `description: string or null`

              Description of what the agent does. Null if unset.

            - `mcp_servers: array of BetaManagedAgentsGatewayMCPServer`

              MCP servers the agent connects to.

              - `BetaManagedAgentsAWSAgentCoreGatewayMCPServer object`

                MCP server connection through an Amazon Bedrock AgentCore gateway as returned in API responses.

            - `model: BetaManagedAgentsModelConfig`

              Model the agent uses.

            - `name: string`

              Human-readable name of the agent.

            - `skills: array of BetaManagedAgentsSandboxSkill`

              Folders of skills available to the agent, with `{session_id}` filled in.

              - `BetaManagedAgentsSandboxPathSkill object`

                A folder in the session's sandbox that contains skills, as returned in API responses.

                - `type: "sandbox_path"`

                - `path: string`

                  Absolute path of the folder.

              - `BetaManagedAgentsS3MountSkill object`

                An S3 folder that contains skills, as returned in API responses.

                - `type: "s3_mount"`

                - `mount_path: string`

                  Where the folder is mounted in the sandbox.

                - `region: string`

                  AWS Region of the bucket.

                - `s3_uri: string`

                  The S3 folder, with exactly one trailing `/`. `{session_id}` is returned as written.

            - `system: string or null`

              System prompt. Null if unset.

            - `tools: array of BetaManagedAgentsBedrockAgentTool`

              Tool configurations available to the agent.

              - `BetaManagedAgentsAgentToolset20260401 object`

                - `type: "agent_toolset_20260401"`

                - `configs: array of BetaManagedAgentsAgentToolConfig`

                  - `BetaManagedAgentsBashToolConfig object`

                    Configuration for the bash tool.

                    - `type: "bash"`

                    - `enabled: boolean`

                    - `name: "bash"`

                    - `permission_policy: BetaManagedAgentsAlwaysAllowPolicy or BetaManagedAgentsAlwaysAskPolicy or BetaManagedAgentsAutoPolicy`

                      Permission policy for tool execution.

                      - `BetaManagedAgentsAlwaysAllowPolicy object`

                        Tool calls are automatically approved without user confirmation.

                        - `type: "always_allow"`

                      - `BetaManagedAgentsAlwaysAskPolicy object`

                        Tool calls require user confirmation before execution.

                        - `type: "always_ask"`

                      - `BetaManagedAgentsAutoPolicy object`

                        The server decides each tool call individually: it judges, from the tool, its input, and the session content so far, whether the call is safe to execute or high-risk, and evaluates it to allow when judged safe and to deny when judged high-risk. A call the server cannot reach a judgement on evaluates to ask, or for some causes to deny, for example when the organization is out of credits or has reached a spend limit.

                        - `type: "auto"`

                  - `BetaManagedAgentsEditToolConfig object`

                    Configuration for the edit tool.

                    - `type: "edit"`

                    - `enabled: boolean`

                    - `name: "edit"`

                    - `permission_policy: BetaManagedAgentsAlwaysAllowPolicy or BetaManagedAgentsAlwaysAskPolicy or BetaManagedAgentsAutoPolicy`

                      Permission policy for tool execution.

                      - `BetaManagedAgentsAlwaysAllowPolicy object`

                        Tool calls are automatically approved without user confirmation.

                      - `BetaManagedAgentsAlwaysAskPolicy object`

                        Tool calls require user confirmation before execution.

                      - `BetaManagedAgentsAutoPolicy object`

                        The server decides each tool call individually: it judges, from the tool, its input, and the session content so far, whether the call is safe to execute or high-risk, and evaluates it to allow when judged safe and to deny when judged high-risk. A call the server cannot reach a judgement on evaluates to ask, or for some causes to deny, for example when the organization is out of credits or has reached a spend limit.

                  - `BetaManagedAgentsReadToolConfig object`

                    Configuration for the read tool.

                    - `type: "read"`

                    - `enabled: boolean`

                    - `name: "read"`

                    - `permission_policy: BetaManagedAgentsAlwaysAllowPolicy or BetaManagedAgentsAlwaysAskPolicy or BetaManagedAgentsAutoPolicy`

                      Permission policy for tool execution.

                      - `BetaManagedAgentsAlwaysAllowPolicy object`

                        Tool calls are automatically approved without user confirmation.

                      - `BetaManagedAgentsAlwaysAskPolicy object`

                        Tool calls require user confirmation before execution.

                      - `BetaManagedAgentsAutoPolicy object`

                        The server decides each tool call individually: it judges, from the tool, its input, and the session content so far, whether the call is safe to execute or high-risk, and evaluates it to allow when judged safe and to deny when judged high-risk. A call the server cannot reach a judgement on evaluates to ask, or for some causes to deny, for example when the organization is out of credits or has reached a spend limit.

                  - `BetaManagedAgentsWriteToolConfig object`

                    Configuration for the write tool.

                    - `type: "write"`

                    - `enabled: boolean`

                    - `name: "write"`

                    - `permission_policy: BetaManagedAgentsAlwaysAllowPolicy or BetaManagedAgentsAlwaysAskPolicy or BetaManagedAgentsAutoPolicy`

                      Permission policy for tool execution.

                      - `BetaManagedAgentsAlwaysAllowPolicy object`

                        Tool calls are automatically approved without user confirmation.

                      - `BetaManagedAgentsAlwaysAskPolicy object`

                        Tool calls require user confirmation before execution.

                      - `BetaManagedAgentsAutoPolicy object`

                        The server decides each tool call individually: it judges, from the tool, its input, and the session content so far, whether the call is safe to execute or high-risk, and evaluates it to allow when judged safe and to deny when judged high-risk. A call the server cannot reach a judgement on evaluates to ask, or for some causes to deny, for example when the organization is out of credits or has reached a spend limit.

                  - `BetaManagedAgentsGlobToolConfig object`

                    Configuration for the glob tool.

                    - `type: "glob"`

                    - `enabled: boolean`

                    - `name: "glob"`

                    - `permission_policy: BetaManagedAgentsAlwaysAllowPolicy or BetaManagedAgentsAlwaysAskPolicy or BetaManagedAgentsAutoPolicy`

                      Permission policy for tool execution.

                      - `BetaManagedAgentsAlwaysAllowPolicy object`

                        Tool calls are automatically approved without user confirmation.

                      - `BetaManagedAgentsAlwaysAskPolicy object`

                        Tool calls require user confirmation before execution.

                      - `BetaManagedAgentsAutoPolicy object`

                        The server decides each tool call individually: it judges, from the tool, its input, and the session content so far, whether the call is safe to execute or high-risk, and evaluates it to allow when judged safe and to deny when judged high-risk. A call the server cannot reach a judgement on evaluates to ask, or for some causes to deny, for example when the organization is out of credits or has reached a spend limit.

                  - `BetaManagedAgentsGrepToolConfig object`

                    Configuration for the grep tool.

                    - `type: "grep"`

                    - `enabled: boolean`

                    - `name: "grep"`

                    - `permission_policy: BetaManagedAgentsAlwaysAllowPolicy or BetaManagedAgentsAlwaysAskPolicy or BetaManagedAgentsAutoPolicy`

                      Permission policy for tool execution.

                      - `BetaManagedAgentsAlwaysAllowPolicy object`

                        Tool calls are automatically approved without user confirmation.

                      - `BetaManagedAgentsAlwaysAskPolicy object`

                        Tool calls require user confirmation before execution.

                      - `BetaManagedAgentsAutoPolicy object`

                        The server decides each tool call individually: it judges, from the tool, its input, and the session content so far, whether the call is safe to execute or high-risk, and evaluates it to allow when judged safe and to deny when judged high-risk. A call the server cannot reach a judgement on evaluates to ask, or for some causes to deny, for example when the organization is out of credits or has reached a spend limit.

                  - `BetaManagedAgentsWebFetchToolConfig object`

                    Configuration for the web_fetch tool.

                    - `type: "web_fetch"`

                    - `enabled: boolean`

                    - `name: "web_fetch"`

                    - `permission_policy: BetaManagedAgentsAlwaysAllowPolicy or BetaManagedAgentsAlwaysAskPolicy or BetaManagedAgentsAutoPolicy`

                      Permission policy for tool execution.

                      - `BetaManagedAgentsAlwaysAllowPolicy object`

                        Tool calls are automatically approved without user confirmation.

                      - `BetaManagedAgentsAlwaysAskPolicy object`

                        Tool calls require user confirmation before execution.

                      - `BetaManagedAgentsAutoPolicy object`

                        The server decides each tool call individually: it judges, from the tool, its input, and the session content so far, whether the call is safe to execute or high-risk, and evaluates it to allow when judged safe and to deny when judged high-risk. A call the server cannot reach a judgement on evaluates to ask, or for some causes to deny, for example when the organization is out of credits or has reached a spend limit.

                    - `url_sources: BetaManagedAgentsWebFetchURLSources or null`

                      Which sources contribute URLs the tool may fetch, always in the object form. Null when not set, which allows every source.

                      - `client_tool_results: BetaManagedAgentsWebFetchURLSourceToolFilter or null`

                        Which custom tools' results contribute URLs that may be fetched. Null when not set, which allows every custom tool's results.

                        - `BetaManagedAgentsWebFetchURLSourceAll object`

                          Every URL from this source may be fetched. This is the default.

                          - `type: "all"`

                        - `BetaManagedAgentsWebFetchURLSourceNone object`

                          This source contributes no URLs that may be fetched.

                          - `type: "none"`

                        - `BetaManagedAgentsWebFetchURLSourceOnly object`

                          Only the named tools' results contribute URLs that may be fetched.

                          - `type: "only"`

                          - `tools: array of BetaManagedAgentsWebFetchURLSourceToolReference`

                            The tools whose results contribute. Between 1 and 128 entries, each with a different name. An empty list is rejected; use "none" to allow no tool's results.

                            - `type: "tool_reference"`

                              Must be "tool_reference".

                            - `name: string`

                              Name of the tool. Compared exactly, so upper and lower case letters are different.

                              minLength: 1, maxLength: 128

                        - `BetaManagedAgentsWebFetchURLSourceExcept object`

                          Every tool's results contribute URLs that may be fetched, except the named tools' results.

                          - `type: "except"`

                          - `tools: array of BetaManagedAgentsWebFetchURLSourceToolReference`

                            The tools whose results do not contribute. Between 1 and 128 entries, each with a different name. An empty list is rejected; use "all" to leave out no tool's results.

                            - `type: "tool_reference"`

                              Must be "tool_reference".

                            - `name: string`

                              Name of the tool. Compared exactly, so upper and lower case letters are different.

                              minLength: 1, maxLength: 128

                      - `server_tool_results: BetaManagedAgentsWebFetchURLSourceToolFilter or null`

                        Which of the web_search and web_fetch tools' results contribute URLs that may be fetched. Null when not set, which allows both.

                      - `user_input: BetaManagedAgentsWebFetchURLSourceUserInput or null`

                        Whether URLs in the text of user messages may be fetched. Null when not set, which allows them.

                        - `BetaManagedAgentsWebFetchURLSourceAll object`

                          Every URL from this source may be fetched. This is the default.

                        - `BetaManagedAgentsWebFetchURLSourceNone object`

                          This source contributes no URLs that may be fetched.

                    - `allowed_domains: optional array of string`

                    - `blocked_domains: optional array of string`

                    - `max_content_tokens: optional number or null`

                      format: int32

                  - `BetaManagedAgentsWebSearchToolConfig object`

                    Configuration for the web_search tool.

                    - `type: "web_search"`

                    - `enabled: boolean`

                    - `name: "web_search"`

                    - `permission_policy: BetaManagedAgentsAlwaysAllowPolicy or BetaManagedAgentsAlwaysAskPolicy or BetaManagedAgentsAutoPolicy`

                      Permission policy for tool execution.

                      - `BetaManagedAgentsAlwaysAllowPolicy object`

                        Tool calls are automatically approved without user confirmation.

                      - `BetaManagedAgentsAlwaysAskPolicy object`

                        Tool calls require user confirmation before execution.

                      - `BetaManagedAgentsAutoPolicy object`

                        The server decides each tool call individually: it judges, from the tool, its input, and the session content so far, whether the call is safe to execute or high-risk, and evaluates it to allow when judged safe and to deny when judged high-risk. A call the server cannot reach a judgement on evaluates to ask, or for some causes to deny, for example when the organization is out of credits or has reached a spend limit.

                    - `allowed_domains: optional array of string`

                    - `blocked_domains: optional array of string`

                    - `user_location: optional BetaManagedAgentsUserLocation or null`

                      Approximate user location for search result localization.

                      - `type: "approximate"`

                        Location precision. Only "approximate" is supported.

                      - `city: optional string or null`

                        City name.

                        minLength: 1, maxLength: 255

                      - `country: optional string or null`

                        Two-letter ISO 3166-1 country code, uppercase.

                        pattern: ^[A-Z]{2}$

                      - `region: optional string or null`

                        Region or state name.

                        minLength: 1, maxLength: 255

                      - `timezone: optional string or null`

                        IANA timezone identifier, e.g. "America/Los_Angeles".

                        minLength: 1, maxLength: 255

                - `default_config: BetaManagedAgentsAgentToolsetDefaultConfig`

                  Resolved default configuration for agent tools.

                  - `enabled: boolean`

                  - `permission_policy: BetaManagedAgentsAlwaysAllowPolicy or BetaManagedAgentsAlwaysAskPolicy or BetaManagedAgentsAutoPolicy`

                    Permission policy for tool execution.

                    - `BetaManagedAgentsAlwaysAllowPolicy object`

                      Tool calls are automatically approved without user confirmation.

                    - `BetaManagedAgentsAlwaysAskPolicy object`

                      Tool calls require user confirmation before execution.

                    - `BetaManagedAgentsAutoPolicy object`

                      The server decides each tool call individually: it judges, from the tool, its input, and the session content so far, whether the call is safe to execute or high-risk, and evaluates it to allow when judged safe and to deny when judged high-risk. A call the server cannot reach a judgement on evaluates to ask, or for some causes to deny, for example when the organization is out of credits or has reached a spend limit.

              - `BetaManagedAgentsMCPToolset object`

                - `type: "mcp_toolset"`

                - `configs: array of BetaManagedAgentsMCPToolConfig`

                  - `enabled: boolean`

                  - `name: string`

                  - `permission_policy: BetaManagedAgentsAlwaysAllowPolicy or BetaManagedAgentsAlwaysAskPolicy or BetaManagedAgentsAutoPolicy`

                    Permission policy for tool execution.

                    - `BetaManagedAgentsAlwaysAllowPolicy object`

                      Tool calls are automatically approved without user confirmation.

                    - `BetaManagedAgentsAlwaysAskPolicy object`

                      Tool calls require user confirmation before execution.

                    - `BetaManagedAgentsAutoPolicy object`

                      The server decides each tool call individually: it judges, from the tool, its input, and the session content so far, whether the call is safe to execute or high-risk, and evaluates it to allow when judged safe and to deny when judged high-risk. A call the server cannot reach a judgement on evaluates to ask, or for some causes to deny, for example when the organization is out of credits or has reached a spend limit.

                - `default_config: BetaManagedAgentsMCPToolsetDefaultConfig`

                  Resolved default configuration for all tools from an MCP server.

                  - `enabled: boolean`

                  - `permission_policy: BetaManagedAgentsAlwaysAllowPolicy or BetaManagedAgentsAlwaysAskPolicy or BetaManagedAgentsAutoPolicy`

                    Permission policy for tool execution.

                    - `BetaManagedAgentsAlwaysAllowPolicy object`

                      Tool calls are automatically approved without user confirmation.

                    - `BetaManagedAgentsAlwaysAskPolicy object`

                      Tool calls require user confirmation before execution.

                    - `BetaManagedAgentsAutoPolicy object`

                      The server decides each tool call individually: it judges, from the tool, its input, and the session content so far, whether the call is safe to execute or high-risk, and evaluates it to allow when judged safe and to deny when judged high-risk. A call the server cannot reach a judgement on evaluates to ask, or for some causes to deny, for example when the organization is out of credits or has reached a spend limit.

                - `mcp_server_name: string`

              - `BetaManagedAgentsCustomTool object`

                A custom tool as returned in API responses.

                - `type: "custom"`

                - `description: string`

                - `input_schema: BetaManagedAgentsCustomToolInputSchema`

                  JSON Schema for custom tool input parameters.

                  - `type: "object"`

                  - `properties: optional map[unknown] or null`

                  - `required: optional array of string or null`

                - `name: string`

                - `permission_policy: optional BetaManagedAgentsAlwaysAllowPolicy or BetaManagedAgentsAlwaysAskPolicy or BetaManagedAgentsAutoPolicy`

                  Permission policy for this tool. Can be absent when none was set, which means always_allow.

                  - `BetaManagedAgentsAlwaysAllowPolicy object`

                    Tool calls are automatically approved without user confirmation.

                  - `BetaManagedAgentsAlwaysAskPolicy object`

                    Tool calls require user confirmation before execution.

                  - `BetaManagedAgentsAutoPolicy object`

                    The server decides each tool call individually: it judges, from the tool, its input, and the session content so far, whether the call is safe to execute or high-risk, and evaluates it to allow when judged safe and to deny when judged high-risk. A call the server cannot reach a judgement on evaluates to ask, or for some causes to deny, for example when the organization is out of credits or has reached a spend limit.

              - `BetaManagedAgentsMemoryToolset20261030 object`

                The memory toolset of an agent, with every default filled in.

                - `type: "memory_toolset_20261030"`

                - `configs: array of BetaManagedAgentsMemoryToolConfig`

                  The entries the request sent, in its order. Empty if it sent none.

                  - `type: BetaManagedAgentsMemoryToolName`

                    The same value as `name`.

                    - `"memory_list"`

                    - `"memory_read"`

                    - `"memory_search"`

                    - `"memory_write"`

                    - `"memory_str_replace"`

                    - `"memory_append"`

                    - `"memory_delete"`

                  - `enabled: boolean`

                  - `name: BetaManagedAgentsMemoryToolName`

                    Memory tool identifier. `memory_list`, `memory_read` and `memory_search` read. `memory_write`, `memory_str_replace`, `memory_append` and `memory_delete` write.

                  - `permission_policy: BetaManagedAgentsAlwaysAllowPolicy or BetaManagedAgentsAlwaysAskPolicy or BetaManagedAgentsAutoPolicy`

                    Permission policy for tool execution.

                    - `BetaManagedAgentsAlwaysAllowPolicy object`

                      Tool calls are automatically approved without user confirmation.

                    - `BetaManagedAgentsAlwaysAskPolicy object`

                      Tool calls require user confirmation before execution.

                    - `BetaManagedAgentsAutoPolicy object`

                      The server decides each tool call individually: it judges, from the tool, its input, and the session content so far, whether the call is safe to execute or high-risk, and evaluates it to allow when judged safe and to deny when judged high-risk. A call the server cannot reach a judgement on evaluates to ask, or for some causes to deny, for example when the organization is out of credits or has reached a spend limit.

                - `default_config: BetaManagedAgentsAgentToolsetDefaultConfig`

                  Resolved default configuration for agent tools.

            - `version: number`

              Version of the agent the snapshot was taken from.

              format: int32

    - `name: string`

      Human-readable name of the agent.

    - `skills: array of BetaManagedAgentsSandboxSkill`

      Folders of skills available to the agent, with `{session_id}` filled in.

      - `BetaManagedAgentsSandboxPathSkill object`

        A folder in the session's sandbox that contains skills, as returned in API responses.

      - `BetaManagedAgentsS3MountSkill object`

        An S3 folder that contains skills, as returned in API responses.

    - `system: string or null`

      System prompt. Null if unset.

    - `tools: array of BetaManagedAgentsBedrockAgentTool`

      Tool configurations available to the agent.

      - `BetaManagedAgentsAgentToolset20260401 object`

      - `BetaManagedAgentsMCPToolset object`

      - `BetaManagedAgentsCustomTool object`

        A custom tool as returned in API responses.

      - `BetaManagedAgentsMemoryToolset20261030 object`

        The memory toolset of an agent, with every default filled in.

    - `version: number`

      Version of the agent the session was created from.

      format: int32

  - `archived_at: string or null`

    When the session was archived. Null if not archived.

    format: date-time

  - `budget: BetaManagedAgentsBudgetLimit or null`

    The session's enforced spend ceiling, or null when no budget is set. The field can also be absent: read that as no budget.

    - `type: "limit"`

    - `max_list_cost: BetaMonetaryAmount`

      Maximum list cost the session may accrue. List price is used regardless of any negotiated discount, so the cap fires at or before the actual charge.

      - `amount: string`

        Amount in minor units of the currency, as an integer decimal string with no leading zeros: "2500" is $25.00 and "50" is fifty cents. A string rather than a number so no float rounding is ever applied.

        maxLength: 19, pattern: ^(0|[1-9]\d*)$

      - `currency: BetaCurrency`

        Uppercase ISO-4217 currency code. `USD` is the only currency currently supported; the accepted set is closed and grows only when a new currency is priced.

  - `created_at: string`

    When the session was created.

    format: date-time

  - `created_by: BetaManagedAgentsCallerIdentity or null`

    The caller that created the session. Null when no creator was recorded.

    - `BetaManagedAgentsPersonActor object`

      A person who signed in through an identity provider.

      - `type: "person_actor"`

      - `issuer: string`

        The person's identity provider.

        maxLength: 512

      - `subject: string`

        The person's subject at that identity provider.

        maxLength: 1024

    - `BetaManagedAgentsRoleActor object`

      An IAM role.

      - `type: "role_actor"`

      - `arn: string`

        The IAM role's ARN.

        maxLength: 768

      - `role_id: string`

        The IAM role's unique ID.

        maxLength: 128

    - `BetaManagedAgentsIAMUserActor object`

      An IAM user.

      - `type: "iam_user_actor"`

      - `arn: string`

        The IAM user's ARN at the time of the request. Renaming the user changes its ARN and not its ID.

        maxLength: 768

      - `iam_user_id: string`

        The IAM user's unique ID.

        maxLength: 128

    - `BetaManagedAgentsRootUserActor object`

      The root user of an AWS account.

      - `type: "root_user_actor"`

      - `arn: string`

        The root user's ARN.

        maxLength: 768

  - `environment_id: string`

    ARN of the sandbox where the session's built-in tools run.

  - `metadata: map[string]`

    Arbitrary key-value metadata.

  - `outcome_evaluations: array of BetaManagedAgentsOutcomeEvaluationResource`

    Per-outcome evaluation state. Amazon Bedrock does not support outcomes, so the list is empty unless the session already holds one.

    - `type: "outcome_evaluation"`

    - `completed_at: string or null`

      When the outcome reached a terminal result. Null while `pending`/`running`/`evaluating`.

      format: date-time

    - `description: string`

      What the agent should produce.

    - `explanation: string or null`

      Grader's verdict text from the most recent evaluation. For `satisfied`, explains why criteria are met; for `needs_revision` (intermediate), what's missing; for `failed`, why unrecoverable.

    - `iteration: number`

      0-indexed revision cycle the outcome is currently on.

      format: int32

    - `outcome_id: string`

      Server-generated outc_ ID for this outcome.

    - `result: string`

      Current evaluation state. `pending` before the agent begins work; `running` while producing or revising; `evaluating` while the grader scores; `satisfied`/`max_iterations_reached`/`failed`/`interrupted` are terminal.

  - `resource_arn: string or null`

    ARN of the session itself, not of an IAM role. It never changes. Null for a session that was created without one.

    maxLength: 512

  - `resources: array of BetaManagedAgentsBedrockSessionResource`

    Resources of the session's sandbox. They cannot be changed after the session is created.

    - `BetaManagedAgentsBedrockMemoryStoreResource object`

      A memory store attached to an agent session on Amazon Bedrock. `name` and `description` are copied from the memory store when the session is created.

      - `type: "memory_store"`

      - `id: string`

        Unique identifier of the resource.

        pattern: ^sesrsc_(local_)?01[1-9A-HJ-NP-Za-km-z]{22}$

      - `access: "read_write" or "read_only"`

        Access mode for the store. `read_write` if the request didn't set it.

        - `"read_write"`

        - `"read_only"`

      - `created_at: string`

        When the resource was created.

        format: date-time

      - `description: string`

        Description of the memory store when the session was created. Empty string when the store has none.

      - `instructions: string or null`

        Per-attachment guidance for the agent on how to use this store. Null if unset.

      - `memory_store_id: string`

        ID of the attached memory store (`memstore_...`).

      - `name: string`

        Display name of the memory store when the session was created.

      - `updated_at: string`

        When the resource was last updated.

        format: date-time

    - `BetaManagedAgentsS3MountResource object`

      An S3 folder mounted into the session's sandbox.

      - `type: "s3_mount"`

      - `id: string`

        Unique identifier of the resource.

        pattern: ^sesrsc_(local_)?01[1-9A-HJ-NP-Za-km-z]{22}$

      - `created_at: string`

        When the resource was created.

        format: date-time

      - `description: string or null`

        What the folder holds. Null if unset.

      - `instructions: string or null`

        How the agent should use the folder. Null if unset.

      - `is_output: boolean`

        Whether the agent writes finished work here.

      - `mount_as: "read_write" or "read_only"`

        The mode the folder is mounted in each time the sandbox starts, as set when the session was created. It does not report the folder's current mode.

        - `"read_write"`

        - `"read_only"`

      - `mount_path: string`

        Where the folder is mounted in the sandbox.

      - `region: string`

        AWS Region of the bucket.

      - `s3_uri: string`

        The S3 folder, with `{session_id}` filled in and exactly one trailing `/`.

      - `updated_at: string`

        When the resource was last updated.

        format: date-time

    - `BetaManagedAgentsS3ObjectResource object`

      One S3 object copied into the session's sandbox.

      - `type: "s3_object"`

      - `id: string`

        Unique identifier of the resource.

        pattern: ^sesrsc_(local_)?01[1-9A-HJ-NP-Za-km-z]{22}$

      - `created_at: string`

        When the resource was created.

        format: date-time

      - `description: string or null`

        What the file holds. Null if unset.

      - `instructions: string or null`

        How the agent should use the file. Null if unset.

      - `mount_path: string`

        Full path of the copied file in the sandbox.

      - `region: string`

        AWS Region of the bucket.

      - `s3_uri: string`

        The S3 object, with `{session_id}` filled in.

      - `updated_at: string`

        When the resource was last updated.

        format: date-time

    - `BetaManagedAgentsSandboxPathResource object`

      A folder or file that the session's sandbox already holds.

      - `type: "sandbox_path"`

      - `id: string`

        Unique identifier of the resource.

        pattern: ^sesrsc_(local_)?01[1-9A-HJ-NP-Za-km-z]{22}$

      - `created_at: string`

        When the resource was created.

        format: date-time

      - `description: string or null`

        What the path holds. Null if unset.

      - `instructions: string or null`

        How the agent should use the path. Null if unset.

      - `is_output: boolean`

        Whether the agent writes finished work here.

      - `path: string`

        Absolute path of the folder or file.

      - `updated_at: string`

        When the resource was last updated.

        format: date-time

  - `stats: BetaManagedAgentsSessionStats`

    Timing statistics for the session.

    - `active_seconds: optional number`

      Cumulative time in seconds the session spent in `running` status. Excludes idle time.

      format: double

    - `duration_seconds: optional number`

      Elapsed time since session creation in seconds. For terminated sessions, frozen at the final update.

      format: double

  - `status: "rescheduling" or "running" or "idle" or "terminated"`

    Current status of the session.

    - `"rescheduling"`

      Transient error occurred, retrying automatically.

    - `"running"`

      Agent is actively executing.

    - `"idle"`

      Agent is waiting for input, including user messages or tool confirmations. Sessions start in idle.

    - `"terminated"`

      Session has ended, either due to an error or completion.

  - `title: string or null`

    Human-readable session title. Null until set.

  - `updated_at: string`

    When the session was last updated.

    format: date-time

  - `usage: BetaManagedAgentsSessionUsage`

    Cumulative token usage for the session.

    - `active_seconds: optional number`

      Cumulative time in seconds during which the session had at least one thread in running status. Overlapping activity from concurrent threads is counted once, unlike `stats.active_seconds`, which sums each thread's own active time. This is the duration the session's runtime cost is priced on.

      format: double

    - `cache_creation: optional BetaManagedAgentsCacheCreationUsage`

      Tokens used to create prompt cache entries, broken down by cache TTL.

      - `ephemeral_1h_input_tokens: optional number`

        Tokens used to create 1-hour ephemeral cache entries.

        format: int64

      - `ephemeral_5m_input_tokens: optional number`

        Tokens used to create 5-minute ephemeral cache entries.

        format: int64

    - `cache_read_input_tokens: optional number`

      Total tokens read from prompt cache.

      format: int64

    - `input_tokens: optional number`

      Total input tokens consumed across all turns.

      format: int64

    - `list_cost: optional BetaMonetaryAmount or null`

      Cumulative list cost of the session across all turns, priced at public list rates. Absent until cost tracking is available for the session.

    - `output_tokens: optional number`

      Total output tokens generated across all turns.

      format: int64

    - `server_tool_use: optional BetaManagedAgentsServerToolUsage or null`

      Cumulative server-executed tool usage across all turns. Absent until server-tool tracking is available for the session.

      - `web_fetch_requests: optional number`

        Number of server-executed web fetch requests.

        format: int32

      - `web_search_requests: optional number`

        Number of server-executed web search requests.

        format: int32

  - `working_directory: string`

    Absolute path in the sandbox where the session's built-in tools start.

  - `execution_identity: optional BetaManagedAgentsBedrockExecutionIdentity or null`

    The IAM role that the session runs as, as an object: `{"type": "aws_role", "role_arn": "<role ARN>"}`. The role is set when the session is created and does not change. It is not the execution role of the sandbox that `environment_id` names. This field is null only for a session that was stored with no role, which no request can create.

    - `BetaManagedAgentsAWSRoleExecutionIdentity object`

      An AWS IAM role principal as returned in API responses.

      - `type: "aws_role"`

      - `role_arn: string`

        The IAM role's ARN.

#### Example

```bash
curl https://bedrock.$AWS_REGION.amazonaws.com/anthropic/v1/sessions \
    -H 'Content-Type: application/json' \
    -H 'anthropic-version: 2026-10-21' \
    -H 'anthropic-beta: managed-agents-2026-04-01' \
    --aws-sigv4 "aws:amz:$AWS_REGION:bedrock" \
    --user "$AWS_ACCESS_KEY_ID:$AWS_SECRET_ACCESS_KEY" \
    -H "x-amz-security-token: $AWS_SESSION_TOKEN" \
    -d '{
          "agent": "agent_011CZkYpogX7uDKUyvBTophP",
          "environment_id": "arn:aws:bedrock-agentcore:us-east-1:111122223333:runtime/example-sandbox-a1b2c3d4e5",
          "execution_identity": {
            "role_arn": "arn:aws:iam::111122223333:role/ExampleRole",
            "type": "aws_role"
          },
          "initial_events": [
            {
              "content": [
                {
                  "text": "Summarize claim 2291.",
                  "type": "text"
                }
              ],
              "type": "user.message"
            }
          ],
          "resources": [
            {
              "mount_as": "read_write",
              "mount_path": "/mnt/outputs",
              "region": "us-east-1",
              "s3_uri": "s3://acme-agents/outputs/{session_id}/",
              "type": "s3_mount",
              "description": "The finished claim report",
              "is_output": true
            }
          ],
          "title": "Claim 2291"
        }'
```

##### Response (200)

```json
{
  "id": "sesn_011CZkZAtmR3yMPDzynEDxu7",
  "agent": {
    "id": "agent_011CZkYpogX7uDKUyvBTophP",
    "description": "A general-purpose starter agent.",
    "mcp_servers": [],
    "model": {
      "id": "us.anthropic.claude-sonnet-5-5",
      "effort": {
        "type": "low"
      },
      "inference_geo": "inference_geo",
      "speed": "standard"
    },
    "multiagent": null,
    "name": "My First Agent",
    "skills": [
      {
        "path": "/opt/company-skills",
        "type": "sandbox_path"
      }
    ],
    "system": "You are a general-purpose agent that can research, write code, run commands, and use connected tools to complete the user's task end to end.",
    "tools": [
      {
        "configs": [],
        "default_config": {
          "enabled": true,
          "permission_policy": {
            "type": "always_ask"
          }
        },
        "type": "agent_toolset_20260401"
      }
    ],
    "type": "agent",
    "version": 1
  },
  "archived_at": null,
  "budget": null,
  "created_at": "2026-03-15T10:00:00Z",
  "created_by": {
    "arn": "arn:aws:iam::111122223333:role/ExampleRole",
    "role_id": "AROAEXAMPLEID",
    "type": "role_actor"
  },
  "environment_id": "arn:aws:bedrock-agentcore:us-east-1:111122223333:runtime/example-sandbox-a1b2c3d4e5",
  "metadata": {
    "foo": "bar"
  },
  "outcome_evaluations": [],
  "resource_arn": null,
  "resources": [
    {
      "id": "sesrsc_011CZkZB2nPq8yVxKdE4wQ1b",
      "created_at": "2026-03-15T10:00:00Z",
      "description": "The finished claim report",
      "instructions": null,
      "is_output": true,
      "mount_as": "read_write",
      "mount_path": "/mnt/outputs",
      "region": "us-east-1",
      "s3_uri": "s3://acme-agents/outputs/sesn_011CZkZAtmR3yMPDzynEDxu7/",
      "type": "s3_mount",
      "updated_at": "2026-03-15T10:00:00Z"
    }
  ],
  "stats": {
    "active_seconds": 0,
    "duration_seconds": 0
  },
  "status": "idle",
  "title": "Claim 2291",
  "type": "session",
  "updated_at": "2026-03-15T10:00:00Z",
  "usage": {
    "active_seconds": 0,
    "cache_creation": {
      "ephemeral_1h_input_tokens": 0,
      "ephemeral_5m_input_tokens": 0
    },
    "cache_read_input_tokens": 0,
    "input_tokens": 0,
    "list_cost": {
      "amount": "2500",
      "currency": "USD"
    },
    "output_tokens": 0,
    "server_tool_use": {
      "web_fetch_requests": 0,
      "web_search_requests": 3
    }
  },
  "working_directory": "/mnt/workspace",
  "execution_identity": {
    "role_arn": "arn:aws:iam::111122223333:role/ExampleRole",
    "type": "aws_role"
  }
}
```

### List Sessions

**GET** `/anthropic/v1/sessions`

List Sessions

#### Query parameters

- `agent_id: optional string`

  Filter sessions created with this agent ID.

- `agent_version: optional number`

  Filter by agent version. Only applies when `agent_id` is also set.

  format: int32

- `"created_at[gt]": optional string`

  Return sessions created after this time (exclusive).

  format: date-time

- `"created_at[gte]": optional string`

  Return sessions created at or after this time (inclusive).

  format: date-time

- `"created_at[lt]": optional string`

  Return sessions created before this time (exclusive).

  format: date-time

- `"created_at[lte]": optional string`

  Return sessions created at or before this time (inclusive).

  format: date-time

- `created_by_me: optional boolean`

  When true, returns only sessions that the caller created. Default: false.

- `include_archived: optional boolean`

  When true, includes archived sessions. Default: false (exclude archived).

- `limit: optional number`

  Maximum results per page. Default 100, maximum 100.

  format: int32, maximum: 100

- `memory_store_id: optional string`

  Filter sessions whose resources contain a `memory_store` with this memory store ID.

- `order: optional "asc" or "desc"`

  Sort direction for results, ordered by `created_at`. Defaults to `desc` (newest first).

  - `"asc"`

  - `"desc"`

- `page: optional string`

  Opaque pagination cursor from a previous response.

- `"statuses[]": optional array of "rescheduling" or "running" or "idle" or "terminated"`

  Filter by session status. Repeat the parameter to match any of multiple statuses.

  - `"rescheduling"`

    Transient error occurred, retrying automatically.

  - `"running"`

    Agent is actively executing.

  - `"idle"`

    Agent is waiting for input, including user messages or tool confirmations. Sessions start in idle.

  - `"terminated"`

    Session has ended, either due to an error or completion.

#### Headers

- `"anthropic-version": optional string`

  The version of the Claude API you want to use.

  Read more about versioning and our version history [here](https://platform.claude.com/docs/en/api/versioning?sdk=http).

- `"anthropic-beta": optional array of AnthropicBeta`

  This endpoint is in beta: requests must send `managed-agents-2026-04-01` in this header.

  - `string`

  - `"computer-use-2024-10-22"`

  - `"computer-use-2025-01-24"`

  - `"output-128k-2025-02-19"`

  - `"mcp-client-2025-04-04"`

  - `"mcp-client-2025-11-20"`

  - `"dev-full-thinking-2025-05-14"`

  - `"interleaved-thinking-2025-05-14"`

  - `"code-execution-2025-05-22"`

  - `"context-1m-2025-08-07"`

  - `"context-management-2025-06-27"`

  - `"model-context-window-exceeded-2025-08-26"`

  - `"fast-mode-2026-02-01"`

  - `"output-300k-2026-03-24"`

  - `"user-profiles-2026-03-24"`

  - `"user-profiles-2026-08-18"`

  - `"user-profiles-2026-09-04"`

  - `"advisor-tool-2026-03-01"`

  - `"managed-agents-2026-04-01"`

  - `"dreaming-2026-04-21"`

  - `"thinking-token-count-2026-05-13"`

  - `"server-side-fallback-2026-06-01"`

  - `"server-side-fallback-2026-07-01"`

  - `"fallback-credit-2026-06-01"`

  - `"fallback-credit-2026-07-01"`

  - `"agent-memory-2026-07-22"`

  - `"mid-conversation-tool-changes-2026-07-01"`

  - `"compact-2026-01-12"`

  - `"computer-use-2025-11-24"`

  - `"mcp-tunnels-2026-06-22"`

  - `"structured-outputs-2025-11-13"`

  - `"task-budgets-2026-03-13"`

  - `"thinking-display-updates-2026-08-18"`

  - `"mid-conversation-output-config-2026-07-01"`

  - `"thinking-binding-controls-2026-08-01"`

  - `"mid-conversation-system-clear-at-2026-08-21"`

  - `"compact-2026-09-04"`

  - `"inline-tools-2026-09-15"`

  - `"mcp-client-2026-09-15"`

  - `"ce-plugins-2026-09-01"`

  - `"spend-limit-reads-2026-09-26"`

  - `"telemetry-destinations-2026-08-11"`

  - `"webhooks-2026-10-07"`

  - `"admin-user-sign-out-2026-10-08"`

  - `"message-threads-2026-08-12"`

  - `"analytics-usage-cost-2026-08-24"`

  - `"experimental-claude-tag-2026-10-21"`

  - `"admin-ip-allowlist-2026-10-22"`

  - `"ce-claude-code-managed-settings-2026-10-06"`

  - `"ce-connectors-2026-09-16"`

  - `"ce-project-tags-2026-10-09"`

  - `"efs-2026-10-01"`

  - `"google-managed-data-controls-2026-09-01"`

  - `"mcp-client-2026-11-21"`

  - `"platform-efs-attestation-2026-11-05"`

  - `"resumption-2026-10-08"`

  - `"thinking-display-titles-2026-12-01"`

  - `"user-profiles-billing-2026-10-01"`

#### Returns

- `data: array of BetaManagedAgentsBedrockSessionListItem`

  List of sessions.

  - `type: "session"`

  - `id: string`

    Unique identifier of the session.

    maxLength: 64, pattern: ^sesn_(local_)?01[1-9A-HJ-NP-Za-km-z]{22,}$

  - `agent: BetaManagedAgentsBedrockSessionListItemAgent`

    The ID and the version of the agent that the session was created from. Retrieve the session to read its copy of the agent.

    - `id: string`

      Unique identifier of the agent.

    - `version: number`

      Version of the agent the session was created from.

      format: int32

  - `archived_at: string or null`

    When the session was archived. Null if not archived.

    format: date-time

  - `created_at: string`

    When the session was created.

    format: date-time

  - `created_by_me: boolean`

    True when the caller that made this list request created the session. Otherwise false.

  - `resource_arn: string or null`

    ARN of the session itself, not of an IAM role. It never changes. Null for a session that was created without one.

    maxLength: 512

  - `resources: array of BetaManagedAgentsBedrockSessionListItemResource`

    The session's memory store resources, each as its type tag and two IDs. A list shows no other kind of resource: a session whose resources are all of other kinds has an empty list here. Retrieve the session to read every resource in full.

    - `BetaManagedAgentsBedrockSessionListItemMemoryStoreResource object`

      A memory store attached to a `session`, as the list of sessions on Amazon Bedrock returns it: the type tag and the two IDs only. Retrieve the session to read the resource's other fields.

      - `type: "memory_store"`

      - `id: string`

        Unique identifier of the resource.

        pattern: ^sesrsc_(local_)?01[1-9A-HJ-NP-Za-km-z]{22}$

      - `memory_store_id: string`

        ID of the attached memory store (`memstore_...`).

  - `status: "rescheduling" or "running" or "idle" or "terminated"`

    Current status of the session.

    - `"rescheduling"`

      Transient error occurred, retrying automatically.

    - `"running"`

      Agent is actively executing.

    - `"idle"`

      Agent is waiting for input, including user messages or tool confirmations. Sessions start in idle.

    - `"terminated"`

      Session has ended, either due to an error or completion.

  - `title: string or null`

    Human-readable session title. Null until set.

  - `updated_at: string`

    When the session was last updated.

    format: date-time

  - `usage: BetaManagedAgentsBedrockSessionListItemUsage or null`

    Cumulative token usage for the session. A list returns only `input_tokens` and `output_tokens`.

    - `input_tokens: optional number`

      Total input tokens consumed across all turns.

      format: int64

    - `output_tokens: optional number`

      Total output tokens generated across all turns.

      format: int64

- `next_page: optional string or null`

  Opaque cursor for the next page. Null or omitted when there are no more results.

  pattern: ^page_[A-Za-z0-9_-]+$

- `prev_page: optional string or null`

  Opaque cursor for the previous page. Null or omitted on the first page. Pass as the `page` parameter to navigate backward.

  pattern: ^page_[A-Za-z0-9_-]+$

#### Example

```bash
curl https://bedrock.$AWS_REGION.amazonaws.com/anthropic/v1/sessions \
    -H 'anthropic-version: 2026-10-21' \
    -H 'anthropic-beta: managed-agents-2026-04-01' \
    --aws-sigv4 "aws:amz:$AWS_REGION:bedrock" \
    --user "$AWS_ACCESS_KEY_ID:$AWS_SECRET_ACCESS_KEY" \
    -H "x-amz-security-token: $AWS_SESSION_TOKEN"
```

##### Response (200)

```json
{
  "data": [
    {
      "id": "sesn_011CZkZAtmR3yMPDzynEDxu7",
      "agent": {
        "id": "agent_011CZkYpogX7uDKUyvBTophP",
        "version": 1
      },
      "archived_at": null,
      "created_at": "2026-03-15T10:00:00Z",
      "created_by_me": true,
      "resource_arn": null,
      "resources": [
        {
          "id": "sesrsc_011CZkZB2nPq8yVxKdE4wQ1a",
          "memory_store_id": "memstore_01Wf3kQ8tZxB2mVr7HcJ4aNd",
          "type": "memory_store"
        }
      ],
      "status": "idle",
      "title": "Claim 2291",
      "type": "session",
      "updated_at": "2026-03-15T10:00:00Z",
      "usage": {
        "input_tokens": 0,
        "output_tokens": 0
      }
    }
  ],
  "next_page": "page_N",
  "prev_page": "page_N"
}
```

### Get Session

**GET** `/anthropic/v1/sessions/{session_id}`

Get Session

#### Path parameters

- `session_id: string`

  Unique identifier of the session to retrieve.

#### Headers

- `"anthropic-version": optional string`

  The version of the Claude API you want to use.

  Read more about versioning and our version history [here](https://platform.claude.com/docs/en/api/versioning?sdk=http).

- `"anthropic-beta": optional array of AnthropicBeta`

  This endpoint is in beta: requests must send `managed-agents-2026-04-01` in this header.

  - `string`

  - `"computer-use-2024-10-22"`

  - `"computer-use-2025-01-24"`

  - `"output-128k-2025-02-19"`

  - `"mcp-client-2025-04-04"`

  - `"mcp-client-2025-11-20"`

  - `"dev-full-thinking-2025-05-14"`

  - `"interleaved-thinking-2025-05-14"`

  - `"code-execution-2025-05-22"`

  - `"context-1m-2025-08-07"`

  - `"context-management-2025-06-27"`

  - `"model-context-window-exceeded-2025-08-26"`

  - `"fast-mode-2026-02-01"`

  - `"output-300k-2026-03-24"`

  - `"user-profiles-2026-03-24"`

  - `"user-profiles-2026-08-18"`

  - `"user-profiles-2026-09-04"`

  - `"advisor-tool-2026-03-01"`

  - `"managed-agents-2026-04-01"`

  - `"dreaming-2026-04-21"`

  - `"thinking-token-count-2026-05-13"`

  - `"server-side-fallback-2026-06-01"`

  - `"server-side-fallback-2026-07-01"`

  - `"fallback-credit-2026-06-01"`

  - `"fallback-credit-2026-07-01"`

  - `"agent-memory-2026-07-22"`

  - `"mid-conversation-tool-changes-2026-07-01"`

  - `"compact-2026-01-12"`

  - `"computer-use-2025-11-24"`

  - `"mcp-tunnels-2026-06-22"`

  - `"structured-outputs-2025-11-13"`

  - `"task-budgets-2026-03-13"`

  - `"thinking-display-updates-2026-08-18"`

  - `"mid-conversation-output-config-2026-07-01"`

  - `"thinking-binding-controls-2026-08-01"`

  - `"mid-conversation-system-clear-at-2026-08-21"`

  - `"compact-2026-09-04"`

  - `"inline-tools-2026-09-15"`

  - `"mcp-client-2026-09-15"`

  - `"ce-plugins-2026-09-01"`

  - `"spend-limit-reads-2026-09-26"`

  - `"telemetry-destinations-2026-08-11"`

  - `"webhooks-2026-10-07"`

  - `"admin-user-sign-out-2026-10-08"`

  - `"message-threads-2026-08-12"`

  - `"analytics-usage-cost-2026-08-24"`

  - `"experimental-claude-tag-2026-10-21"`

  - `"admin-ip-allowlist-2026-10-22"`

  - `"ce-claude-code-managed-settings-2026-10-06"`

  - `"ce-connectors-2026-09-16"`

  - `"ce-project-tags-2026-10-09"`

  - `"efs-2026-10-01"`

  - `"google-managed-data-controls-2026-09-01"`

  - `"mcp-client-2026-11-21"`

  - `"platform-efs-attestation-2026-11-05"`

  - `"resumption-2026-10-08"`

  - `"thinking-display-titles-2026-12-01"`

  - `"user-profiles-billing-2026-10-01"`

#### Returns

- `BetaManagedAgentsBedrockSession object`

  A Managed Agents `session` on Amazon Bedrock.

  - `type: "session"`

  - `id: string`

    Unique identifier of the session.

    maxLength: 64, pattern: ^sesn_(local_)?01[1-9A-HJ-NP-Za-km-z]{22,}$

  - `agent: BetaManagedAgentsBedrockSessionAgent`

    The session's copy of its agent.

    - `type: "agent"`

    - `id: string`

      Unique identifier of the agent.

    - `description: string or null`

      Description of what the agent does. Null if unset.

    - `mcp_servers: array of BetaManagedAgentsGatewayMCPServer`

      MCP servers the agent connects to.

      - `BetaManagedAgentsAWSAgentCoreGatewayMCPServer object`

        MCP server connection through an Amazon Bedrock AgentCore gateway as returned in API responses.

        - `type: "aws_agentcore_gateway"`

        - `gateway_arn: string`

          ARN of the gateway.

        - `name: string`

          Unique name of this server, referenced by mcp_toolset configurations.

    - `model: BetaManagedAgentsModelConfig`

      Model the agent uses.

      - `id: BetaManagedAgentsModel`

        The model that will power your agent.

        See [models](https://docs.anthropic.com/en/docs/models-overview) for additional details and options.

        - `"claude-opus-5-6"`

          Powerful intelligence for coding, knowledge work, and long-running agents

        - `"claude-sonnet-5-6"`

          Efficient model for coding and agents

        - `"claude-fable-5-2"`

          Built for the most ambitious work in coding, enterprise workflows, and the sciences

        - `"claude-haiku-5-5"`

          Fastest model for high-volume, real-time tasks

        - `"claude-sonnet-5-5"`

          Efficient model for coding and agents

        - `"claude-opus-5-5"`

          Powerful intelligence for coding, knowledge work, and long-running agents

        - `"claude-fable-5-1"`

          Frontier intelligence for ambitious tasks across coding, scientific discovery, and enterprise workflows

        - `"claude-sonnet-5"`

          Efficient model for coding and agents

        - `"claude-fable-5"`

          Next generation of intelligence for the hardest knowledge work and coding problems

        - `"claude-opus-5"`

          Powerful intelligence for long-running agents and coding

        - `"claude-opus-4-8"`

          Powerful intelligence for long-running agents and coding

        - `"claude-opus-4-7"`

          Powerful intelligence for long-running agents and coding

        - `"claude-opus-4-6"`

          Powerful intelligence for long-running agents and coding

        - `"claude-sonnet-4-6"`

          Best combination of speed and intelligence

        - `"claude-haiku-4-5"`

        - `"claude-haiku-4-5-20251001"`

        - `"claude-opus-4-5"`

          **Deprecated**: Will reach end-of-life on January 22, 2027. Please migrate to claude-opus-5-5. Visit https://docs.anthropic.com/en/docs/resources/model-deprecations for more information.

          Powerful intelligence for long-running agents and coding

        - `"claude-opus-4-5-20251101"`

          **Deprecated**: Will reach end-of-life on January 22, 2027. Please migrate to claude-opus-5-5. Visit https://docs.anthropic.com/en/docs/resources/model-deprecations for more information.

          Powerful intelligence for long-running agents and coding

        - `string`

      - `effort: optional BetaManagedAgentsEffortLow or BetaManagedAgentsEffortMedium or BetaManagedAgentsEffortHigh or 2 more`

        How hard Claude works on each inference call. One of `low`, `medium`, `high`, `xhigh`, `max`. Always present; resolved to the per-model default at save time when not supplied.

        - `BetaManagedAgentsEffortLow object`

          Low effort. Favors latency over reasoning depth.

          - `type: "low"`

        - `BetaManagedAgentsEffortMedium object`

          Medium effort. Balances latency and reasoning depth.

          - `type: "medium"`

        - `BetaManagedAgentsEffortHigh object`

          High effort. Favors reasoning depth.

          - `type: "high"`

        - `BetaManagedAgentsEffortXHigh object`

          Extra-high effort. Not all models accept this level.

          - `type: "xhigh"`

        - `BetaManagedAgentsEffortMax object`

          Maximum effort. Favors reasoning depth over latency.

          - `type: "max"`

      - `inference_geo: optional string`

        Geographic region for model inference. When unset, requests fall through to the workspace's default_inference_geo.

      - `speed: optional "standard" or "fast"`

        Inference speed mode. `fast` provides significantly faster output token generation at premium pricing. Defaults to `standard`. Not all models support `fast`; invalid combinations are rejected at create time.

        - `"standard"`

        - `"fast"`

    - `multiagent: BetaManagedAgentsBedrockSessionMultiagent or null`

      Resolved multiagent orchestration configuration. Null when the agent is single-threaded.

      - `BetaManagedAgentsBedrockSessionMultiagentCoordinator object`

        Resolved coordinator topology with full agent definitions for each roster member.

        - `type: "coordinator"`

        - `agents: array of BetaManagedAgentsBedrockSessionRosterEntry`

          Full `agent` definitions the coordinator may spawn as session threads.

          - `BetaManagedAgentsBedrockSessionThreadAgent object`

            Resolved `agent` definition for a single `session_thread` on Amazon Bedrock. Snapshot of the agent at thread creation time. The multiagent roster is not repeated here; read it from the session's `agent`.

            - `type: "agent"`

            - `id: string`

              Unique identifier of the agent.

            - `description: string or null`

              Description of what the agent does. Null if unset.

            - `mcp_servers: array of BetaManagedAgentsGatewayMCPServer`

              MCP servers the agent connects to.

              - `BetaManagedAgentsAWSAgentCoreGatewayMCPServer object`

                MCP server connection through an Amazon Bedrock AgentCore gateway as returned in API responses.

            - `model: BetaManagedAgentsModelConfig`

              Model the agent uses.

            - `name: string`

              Human-readable name of the agent.

            - `skills: array of BetaManagedAgentsSandboxSkill`

              Folders of skills available to the agent, with `{session_id}` filled in.

              - `BetaManagedAgentsSandboxPathSkill object`

                A folder in the session's sandbox that contains skills, as returned in API responses.

                - `type: "sandbox_path"`

                - `path: string`

                  Absolute path of the folder.

              - `BetaManagedAgentsS3MountSkill object`

                An S3 folder that contains skills, as returned in API responses.

                - `type: "s3_mount"`

                - `mount_path: string`

                  Where the folder is mounted in the sandbox.

                - `region: string`

                  AWS Region of the bucket.

                - `s3_uri: string`

                  The S3 folder, with exactly one trailing `/`. `{session_id}` is returned as written.

            - `system: string or null`

              System prompt. Null if unset.

            - `tools: array of BetaManagedAgentsBedrockAgentTool`

              Tool configurations available to the agent.

              - `BetaManagedAgentsAgentToolset20260401 object`

                - `type: "agent_toolset_20260401"`

                - `configs: array of BetaManagedAgentsAgentToolConfig`

                  - `BetaManagedAgentsBashToolConfig object`

                    Configuration for the bash tool.

                    - `type: "bash"`

                    - `enabled: boolean`

                    - `name: "bash"`

                    - `permission_policy: BetaManagedAgentsAlwaysAllowPolicy or BetaManagedAgentsAlwaysAskPolicy or BetaManagedAgentsAutoPolicy`

                      Permission policy for tool execution.

                      - `BetaManagedAgentsAlwaysAllowPolicy object`

                        Tool calls are automatically approved without user confirmation.

                        - `type: "always_allow"`

                      - `BetaManagedAgentsAlwaysAskPolicy object`

                        Tool calls require user confirmation before execution.

                        - `type: "always_ask"`

                      - `BetaManagedAgentsAutoPolicy object`

                        The server decides each tool call individually: it judges, from the tool, its input, and the session content so far, whether the call is safe to execute or high-risk, and evaluates it to allow when judged safe and to deny when judged high-risk. A call the server cannot reach a judgement on evaluates to ask, or for some causes to deny, for example when the organization is out of credits or has reached a spend limit.

                        - `type: "auto"`

                  - `BetaManagedAgentsEditToolConfig object`

                    Configuration for the edit tool.

                    - `type: "edit"`

                    - `enabled: boolean`

                    - `name: "edit"`

                    - `permission_policy: BetaManagedAgentsAlwaysAllowPolicy or BetaManagedAgentsAlwaysAskPolicy or BetaManagedAgentsAutoPolicy`

                      Permission policy for tool execution.

                      - `BetaManagedAgentsAlwaysAllowPolicy object`

                        Tool calls are automatically approved without user confirmation.

                      - `BetaManagedAgentsAlwaysAskPolicy object`

                        Tool calls require user confirmation before execution.

                      - `BetaManagedAgentsAutoPolicy object`

                        The server decides each tool call individually: it judges, from the tool, its input, and the session content so far, whether the call is safe to execute or high-risk, and evaluates it to allow when judged safe and to deny when judged high-risk. A call the server cannot reach a judgement on evaluates to ask, or for some causes to deny, for example when the organization is out of credits or has reached a spend limit.

                  - `BetaManagedAgentsReadToolConfig object`

                    Configuration for the read tool.

                    - `type: "read"`

                    - `enabled: boolean`

                    - `name: "read"`

                    - `permission_policy: BetaManagedAgentsAlwaysAllowPolicy or BetaManagedAgentsAlwaysAskPolicy or BetaManagedAgentsAutoPolicy`

                      Permission policy for tool execution.

                      - `BetaManagedAgentsAlwaysAllowPolicy object`

                        Tool calls are automatically approved without user confirmation.

                      - `BetaManagedAgentsAlwaysAskPolicy object`

                        Tool calls require user confirmation before execution.

                      - `BetaManagedAgentsAutoPolicy object`

                        The server decides each tool call individually: it judges, from the tool, its input, and the session content so far, whether the call is safe to execute or high-risk, and evaluates it to allow when judged safe and to deny when judged high-risk. A call the server cannot reach a judgement on evaluates to ask, or for some causes to deny, for example when the organization is out of credits or has reached a spend limit.

                  - `BetaManagedAgentsWriteToolConfig object`

                    Configuration for the write tool.

                    - `type: "write"`

                    - `enabled: boolean`

                    - `name: "write"`

                    - `permission_policy: BetaManagedAgentsAlwaysAllowPolicy or BetaManagedAgentsAlwaysAskPolicy or BetaManagedAgentsAutoPolicy`

                      Permission policy for tool execution.

                      - `BetaManagedAgentsAlwaysAllowPolicy object`

                        Tool calls are automatically approved without user confirmation.

                      - `BetaManagedAgentsAlwaysAskPolicy object`

                        Tool calls require user confirmation before execution.

                      - `BetaManagedAgentsAutoPolicy object`

                        The server decides each tool call individually: it judges, from the tool, its input, and the session content so far, whether the call is safe to execute or high-risk, and evaluates it to allow when judged safe and to deny when judged high-risk. A call the server cannot reach a judgement on evaluates to ask, or for some causes to deny, for example when the organization is out of credits or has reached a spend limit.

                  - `BetaManagedAgentsGlobToolConfig object`

                    Configuration for the glob tool.

                    - `type: "glob"`

                    - `enabled: boolean`

                    - `name: "glob"`

                    - `permission_policy: BetaManagedAgentsAlwaysAllowPolicy or BetaManagedAgentsAlwaysAskPolicy or BetaManagedAgentsAutoPolicy`

                      Permission policy for tool execution.

                      - `BetaManagedAgentsAlwaysAllowPolicy object`

                        Tool calls are automatically approved without user confirmation.

                      - `BetaManagedAgentsAlwaysAskPolicy object`

                        Tool calls require user confirmation before execution.

                      - `BetaManagedAgentsAutoPolicy object`

                        The server decides each tool call individually: it judges, from the tool, its input, and the session content so far, whether the call is safe to execute or high-risk, and evaluates it to allow when judged safe and to deny when judged high-risk. A call the server cannot reach a judgement on evaluates to ask, or for some causes to deny, for example when the organization is out of credits or has reached a spend limit.

                  - `BetaManagedAgentsGrepToolConfig object`

                    Configuration for the grep tool.

                    - `type: "grep"`

                    - `enabled: boolean`

                    - `name: "grep"`

                    - `permission_policy: BetaManagedAgentsAlwaysAllowPolicy or BetaManagedAgentsAlwaysAskPolicy or BetaManagedAgentsAutoPolicy`

                      Permission policy for tool execution.

                      - `BetaManagedAgentsAlwaysAllowPolicy object`

                        Tool calls are automatically approved without user confirmation.

                      - `BetaManagedAgentsAlwaysAskPolicy object`

                        Tool calls require user confirmation before execution.

                      - `BetaManagedAgentsAutoPolicy object`

                        The server decides each tool call individually: it judges, from the tool, its input, and the session content so far, whether the call is safe to execute or high-risk, and evaluates it to allow when judged safe and to deny when judged high-risk. A call the server cannot reach a judgement on evaluates to ask, or for some causes to deny, for example when the organization is out of credits or has reached a spend limit.

                  - `BetaManagedAgentsWebFetchToolConfig object`

                    Configuration for the web_fetch tool.

                    - `type: "web_fetch"`

                    - `enabled: boolean`

                    - `name: "web_fetch"`

                    - `permission_policy: BetaManagedAgentsAlwaysAllowPolicy or BetaManagedAgentsAlwaysAskPolicy or BetaManagedAgentsAutoPolicy`

                      Permission policy for tool execution.

                      - `BetaManagedAgentsAlwaysAllowPolicy object`

                        Tool calls are automatically approved without user confirmation.

                      - `BetaManagedAgentsAlwaysAskPolicy object`

                        Tool calls require user confirmation before execution.

                      - `BetaManagedAgentsAutoPolicy object`

                        The server decides each tool call individually: it judges, from the tool, its input, and the session content so far, whether the call is safe to execute or high-risk, and evaluates it to allow when judged safe and to deny when judged high-risk. A call the server cannot reach a judgement on evaluates to ask, or for some causes to deny, for example when the organization is out of credits or has reached a spend limit.

                    - `url_sources: BetaManagedAgentsWebFetchURLSources or null`

                      Which sources contribute URLs the tool may fetch, always in the object form. Null when not set, which allows every source.

                      - `client_tool_results: BetaManagedAgentsWebFetchURLSourceToolFilter or null`

                        Which custom tools' results contribute URLs that may be fetched. Null when not set, which allows every custom tool's results.

                        - `BetaManagedAgentsWebFetchURLSourceAll object`

                          Every URL from this source may be fetched. This is the default.

                          - `type: "all"`

                        - `BetaManagedAgentsWebFetchURLSourceNone object`

                          This source contributes no URLs that may be fetched.

                          - `type: "none"`

                        - `BetaManagedAgentsWebFetchURLSourceOnly object`

                          Only the named tools' results contribute URLs that may be fetched.

                          - `type: "only"`

                          - `tools: array of BetaManagedAgentsWebFetchURLSourceToolReference`

                            The tools whose results contribute. Between 1 and 128 entries, each with a different name. An empty list is rejected; use "none" to allow no tool's results.

                            - `type: "tool_reference"`

                              Must be "tool_reference".

                            - `name: string`

                              Name of the tool. Compared exactly, so upper and lower case letters are different.

                              minLength: 1, maxLength: 128

                        - `BetaManagedAgentsWebFetchURLSourceExcept object`

                          Every tool's results contribute URLs that may be fetched, except the named tools' results.

                          - `type: "except"`

                          - `tools: array of BetaManagedAgentsWebFetchURLSourceToolReference`

                            The tools whose results do not contribute. Between 1 and 128 entries, each with a different name. An empty list is rejected; use "all" to leave out no tool's results.

                            - `type: "tool_reference"`

                              Must be "tool_reference".

                            - `name: string`

                              Name of the tool. Compared exactly, so upper and lower case letters are different.

                              minLength: 1, maxLength: 128

                      - `server_tool_results: BetaManagedAgentsWebFetchURLSourceToolFilter or null`

                        Which of the web_search and web_fetch tools' results contribute URLs that may be fetched. Null when not set, which allows both.

                      - `user_input: BetaManagedAgentsWebFetchURLSourceUserInput or null`

                        Whether URLs in the text of user messages may be fetched. Null when not set, which allows them.

                        - `BetaManagedAgentsWebFetchURLSourceAll object`

                          Every URL from this source may be fetched. This is the default.

                        - `BetaManagedAgentsWebFetchURLSourceNone object`

                          This source contributes no URLs that may be fetched.

                    - `allowed_domains: optional array of string`

                    - `blocked_domains: optional array of string`

                    - `max_content_tokens: optional number or null`

                      format: int32

                  - `BetaManagedAgentsWebSearchToolConfig object`

                    Configuration for the web_search tool.

                    - `type: "web_search"`

                    - `enabled: boolean`

                    - `name: "web_search"`

                    - `permission_policy: BetaManagedAgentsAlwaysAllowPolicy or BetaManagedAgentsAlwaysAskPolicy or BetaManagedAgentsAutoPolicy`

                      Permission policy for tool execution.

                      - `BetaManagedAgentsAlwaysAllowPolicy object`

                        Tool calls are automatically approved without user confirmation.

                      - `BetaManagedAgentsAlwaysAskPolicy object`

                        Tool calls require user confirmation before execution.

                      - `BetaManagedAgentsAutoPolicy object`

                        The server decides each tool call individually: it judges, from the tool, its input, and the session content so far, whether the call is safe to execute or high-risk, and evaluates it to allow when judged safe and to deny when judged high-risk. A call the server cannot reach a judgement on evaluates to ask, or for some causes to deny, for example when the organization is out of credits or has reached a spend limit.

                    - `allowed_domains: optional array of string`

                    - `blocked_domains: optional array of string`

                    - `user_location: optional BetaManagedAgentsUserLocation or null`

                      Approximate user location for search result localization.

                      - `type: "approximate"`

                        Location precision. Only "approximate" is supported.

                      - `city: optional string or null`

                        City name.

                        minLength: 1, maxLength: 255

                      - `country: optional string or null`

                        Two-letter ISO 3166-1 country code, uppercase.

                        pattern: ^[A-Z]{2}$

                      - `region: optional string or null`

                        Region or state name.

                        minLength: 1, maxLength: 255

                      - `timezone: optional string or null`

                        IANA timezone identifier, e.g. "America/Los_Angeles".

                        minLength: 1, maxLength: 255

                - `default_config: BetaManagedAgentsAgentToolsetDefaultConfig`

                  Resolved default configuration for agent tools.

                  - `enabled: boolean`

                  - `permission_policy: BetaManagedAgentsAlwaysAllowPolicy or BetaManagedAgentsAlwaysAskPolicy or BetaManagedAgentsAutoPolicy`

                    Permission policy for tool execution.

                    - `BetaManagedAgentsAlwaysAllowPolicy object`

                      Tool calls are automatically approved without user confirmation.

                    - `BetaManagedAgentsAlwaysAskPolicy object`

                      Tool calls require user confirmation before execution.

                    - `BetaManagedAgentsAutoPolicy object`

                      The server decides each tool call individually: it judges, from the tool, its input, and the session content so far, whether the call is safe to execute or high-risk, and evaluates it to allow when judged safe and to deny when judged high-risk. A call the server cannot reach a judgement on evaluates to ask, or for some causes to deny, for example when the organization is out of credits or has reached a spend limit.

              - `BetaManagedAgentsMCPToolset object`

                - `type: "mcp_toolset"`

                - `configs: array of BetaManagedAgentsMCPToolConfig`

                  - `enabled: boolean`

                  - `name: string`

                  - `permission_policy: BetaManagedAgentsAlwaysAllowPolicy or BetaManagedAgentsAlwaysAskPolicy or BetaManagedAgentsAutoPolicy`

                    Permission policy for tool execution.

                    - `BetaManagedAgentsAlwaysAllowPolicy object`

                      Tool calls are automatically approved without user confirmation.

                    - `BetaManagedAgentsAlwaysAskPolicy object`

                      Tool calls require user confirmation before execution.

                    - `BetaManagedAgentsAutoPolicy object`

                      The server decides each tool call individually: it judges, from the tool, its input, and the session content so far, whether the call is safe to execute or high-risk, and evaluates it to allow when judged safe and to deny when judged high-risk. A call the server cannot reach a judgement on evaluates to ask, or for some causes to deny, for example when the organization is out of credits or has reached a spend limit.

                - `default_config: BetaManagedAgentsMCPToolsetDefaultConfig`

                  Resolved default configuration for all tools from an MCP server.

                  - `enabled: boolean`

                  - `permission_policy: BetaManagedAgentsAlwaysAllowPolicy or BetaManagedAgentsAlwaysAskPolicy or BetaManagedAgentsAutoPolicy`

                    Permission policy for tool execution.

                    - `BetaManagedAgentsAlwaysAllowPolicy object`

                      Tool calls are automatically approved without user confirmation.

                    - `BetaManagedAgentsAlwaysAskPolicy object`

                      Tool calls require user confirmation before execution.

                    - `BetaManagedAgentsAutoPolicy object`

                      The server decides each tool call individually: it judges, from the tool, its input, and the session content so far, whether the call is safe to execute or high-risk, and evaluates it to allow when judged safe and to deny when judged high-risk. A call the server cannot reach a judgement on evaluates to ask, or for some causes to deny, for example when the organization is out of credits or has reached a spend limit.

                - `mcp_server_name: string`

              - `BetaManagedAgentsCustomTool object`

                A custom tool as returned in API responses.

                - `type: "custom"`

                - `description: string`

                - `input_schema: BetaManagedAgentsCustomToolInputSchema`

                  JSON Schema for custom tool input parameters.

                  - `type: "object"`

                  - `properties: optional map[unknown] or null`

                  - `required: optional array of string or null`

                - `name: string`

                - `permission_policy: optional BetaManagedAgentsAlwaysAllowPolicy or BetaManagedAgentsAlwaysAskPolicy or BetaManagedAgentsAutoPolicy`

                  Permission policy for this tool. Can be absent when none was set, which means always_allow.

                  - `BetaManagedAgentsAlwaysAllowPolicy object`

                    Tool calls are automatically approved without user confirmation.

                  - `BetaManagedAgentsAlwaysAskPolicy object`

                    Tool calls require user confirmation before execution.

                  - `BetaManagedAgentsAutoPolicy object`

                    The server decides each tool call individually: it judges, from the tool, its input, and the session content so far, whether the call is safe to execute or high-risk, and evaluates it to allow when judged safe and to deny when judged high-risk. A call the server cannot reach a judgement on evaluates to ask, or for some causes to deny, for example when the organization is out of credits or has reached a spend limit.

              - `BetaManagedAgentsMemoryToolset20261030 object`

                The memory toolset of an agent, with every default filled in.

                - `type: "memory_toolset_20261030"`

                - `configs: array of BetaManagedAgentsMemoryToolConfig`

                  The entries the request sent, in its order. Empty if it sent none.

                  - `type: BetaManagedAgentsMemoryToolName`

                    The same value as `name`.

                    - `"memory_list"`

                    - `"memory_read"`

                    - `"memory_search"`

                    - `"memory_write"`

                    - `"memory_str_replace"`

                    - `"memory_append"`

                    - `"memory_delete"`

                  - `enabled: boolean`

                  - `name: BetaManagedAgentsMemoryToolName`

                    Memory tool identifier. `memory_list`, `memory_read` and `memory_search` read. `memory_write`, `memory_str_replace`, `memory_append` and `memory_delete` write.

                  - `permission_policy: BetaManagedAgentsAlwaysAllowPolicy or BetaManagedAgentsAlwaysAskPolicy or BetaManagedAgentsAutoPolicy`

                    Permission policy for tool execution.

                    - `BetaManagedAgentsAlwaysAllowPolicy object`

                      Tool calls are automatically approved without user confirmation.

                    - `BetaManagedAgentsAlwaysAskPolicy object`

                      Tool calls require user confirmation before execution.

                    - `BetaManagedAgentsAutoPolicy object`

                      The server decides each tool call individually: it judges, from the tool, its input, and the session content so far, whether the call is safe to execute or high-risk, and evaluates it to allow when judged safe and to deny when judged high-risk. A call the server cannot reach a judgement on evaluates to ask, or for some causes to deny, for example when the organization is out of credits or has reached a spend limit.

                - `default_config: BetaManagedAgentsAgentToolsetDefaultConfig`

                  Resolved default configuration for agent tools.

            - `version: number`

              Version of the agent the snapshot was taken from.

              format: int32

    - `name: string`

      Human-readable name of the agent.

    - `skills: array of BetaManagedAgentsSandboxSkill`

      Folders of skills available to the agent, with `{session_id}` filled in.

      - `BetaManagedAgentsSandboxPathSkill object`

        A folder in the session's sandbox that contains skills, as returned in API responses.

      - `BetaManagedAgentsS3MountSkill object`

        An S3 folder that contains skills, as returned in API responses.

    - `system: string or null`

      System prompt. Null if unset.

    - `tools: array of BetaManagedAgentsBedrockAgentTool`

      Tool configurations available to the agent.

      - `BetaManagedAgentsAgentToolset20260401 object`

      - `BetaManagedAgentsMCPToolset object`

      - `BetaManagedAgentsCustomTool object`

        A custom tool as returned in API responses.

      - `BetaManagedAgentsMemoryToolset20261030 object`

        The memory toolset of an agent, with every default filled in.

    - `version: number`

      Version of the agent the session was created from.

      format: int32

  - `archived_at: string or null`

    When the session was archived. Null if not archived.

    format: date-time

  - `budget: BetaManagedAgentsBudgetLimit or null`

    The session's enforced spend ceiling, or null when no budget is set. The field can also be absent: read that as no budget.

    - `type: "limit"`

    - `max_list_cost: BetaMonetaryAmount`

      Maximum list cost the session may accrue. List price is used regardless of any negotiated discount, so the cap fires at or before the actual charge.

      - `amount: string`

        Amount in minor units of the currency, as an integer decimal string with no leading zeros: "2500" is $25.00 and "50" is fifty cents. A string rather than a number so no float rounding is ever applied.

        maxLength: 19, pattern: ^(0|[1-9]\d*)$

      - `currency: BetaCurrency`

        Uppercase ISO-4217 currency code. `USD` is the only currency currently supported; the accepted set is closed and grows only when a new currency is priced.

  - `created_at: string`

    When the session was created.

    format: date-time

  - `created_by: BetaManagedAgentsCallerIdentity or null`

    The caller that created the session. Null when no creator was recorded.

    - `BetaManagedAgentsPersonActor object`

      A person who signed in through an identity provider.

      - `type: "person_actor"`

      - `issuer: string`

        The person's identity provider.

        maxLength: 512

      - `subject: string`

        The person's subject at that identity provider.

        maxLength: 1024

    - `BetaManagedAgentsRoleActor object`

      An IAM role.

      - `type: "role_actor"`

      - `arn: string`

        The IAM role's ARN.

        maxLength: 768

      - `role_id: string`

        The IAM role's unique ID.

        maxLength: 128

    - `BetaManagedAgentsIAMUserActor object`

      An IAM user.

      - `type: "iam_user_actor"`

      - `arn: string`

        The IAM user's ARN at the time of the request. Renaming the user changes its ARN and not its ID.

        maxLength: 768

      - `iam_user_id: string`

        The IAM user's unique ID.

        maxLength: 128

    - `BetaManagedAgentsRootUserActor object`

      The root user of an AWS account.

      - `type: "root_user_actor"`

      - `arn: string`

        The root user's ARN.

        maxLength: 768

  - `environment_id: string`

    ARN of the sandbox where the session's built-in tools run.

  - `metadata: map[string]`

    Arbitrary key-value metadata.

  - `outcome_evaluations: array of BetaManagedAgentsOutcomeEvaluationResource`

    Per-outcome evaluation state. Amazon Bedrock does not support outcomes, so the list is empty unless the session already holds one.

    - `type: "outcome_evaluation"`

    - `completed_at: string or null`

      When the outcome reached a terminal result. Null while `pending`/`running`/`evaluating`.

      format: date-time

    - `description: string`

      What the agent should produce.

    - `explanation: string or null`

      Grader's verdict text from the most recent evaluation. For `satisfied`, explains why criteria are met; for `needs_revision` (intermediate), what's missing; for `failed`, why unrecoverable.

    - `iteration: number`

      0-indexed revision cycle the outcome is currently on.

      format: int32

    - `outcome_id: string`

      Server-generated outc_ ID for this outcome.

    - `result: string`

      Current evaluation state. `pending` before the agent begins work; `running` while producing or revising; `evaluating` while the grader scores; `satisfied`/`max_iterations_reached`/`failed`/`interrupted` are terminal.

  - `resource_arn: string or null`

    ARN of the session itself, not of an IAM role. It never changes. Null for a session that was created without one.

    maxLength: 512

  - `resources: array of BetaManagedAgentsBedrockSessionResource`

    Resources of the session's sandbox. They cannot be changed after the session is created.

    - `BetaManagedAgentsBedrockMemoryStoreResource object`

      A memory store attached to an agent session on Amazon Bedrock. `name` and `description` are copied from the memory store when the session is created.

      - `type: "memory_store"`

      - `id: string`

        Unique identifier of the resource.

        pattern: ^sesrsc_(local_)?01[1-9A-HJ-NP-Za-km-z]{22}$

      - `access: "read_write" or "read_only"`

        Access mode for the store. `read_write` if the request didn't set it.

        - `"read_write"`

        - `"read_only"`

      - `created_at: string`

        When the resource was created.

        format: date-time

      - `description: string`

        Description of the memory store when the session was created. Empty string when the store has none.

      - `instructions: string or null`

        Per-attachment guidance for the agent on how to use this store. Null if unset.

      - `memory_store_id: string`

        ID of the attached memory store (`memstore_...`).

      - `name: string`

        Display name of the memory store when the session was created.

      - `updated_at: string`

        When the resource was last updated.

        format: date-time

    - `BetaManagedAgentsS3MountResource object`

      An S3 folder mounted into the session's sandbox.

      - `type: "s3_mount"`

      - `id: string`

        Unique identifier of the resource.

        pattern: ^sesrsc_(local_)?01[1-9A-HJ-NP-Za-km-z]{22}$

      - `created_at: string`

        When the resource was created.

        format: date-time

      - `description: string or null`

        What the folder holds. Null if unset.

      - `instructions: string or null`

        How the agent should use the folder. Null if unset.

      - `is_output: boolean`

        Whether the agent writes finished work here.

      - `mount_as: "read_write" or "read_only"`

        The mode the folder is mounted in each time the sandbox starts, as set when the session was created. It does not report the folder's current mode.

        - `"read_write"`

        - `"read_only"`

      - `mount_path: string`

        Where the folder is mounted in the sandbox.

      - `region: string`

        AWS Region of the bucket.

      - `s3_uri: string`

        The S3 folder, with `{session_id}` filled in and exactly one trailing `/`.

      - `updated_at: string`

        When the resource was last updated.

        format: date-time

    - `BetaManagedAgentsS3ObjectResource object`

      One S3 object copied into the session's sandbox.

      - `type: "s3_object"`

      - `id: string`

        Unique identifier of the resource.

        pattern: ^sesrsc_(local_)?01[1-9A-HJ-NP-Za-km-z]{22}$

      - `created_at: string`

        When the resource was created.

        format: date-time

      - `description: string or null`

        What the file holds. Null if unset.

      - `instructions: string or null`

        How the agent should use the file. Null if unset.

      - `mount_path: string`

        Full path of the copied file in the sandbox.

      - `region: string`

        AWS Region of the bucket.

      - `s3_uri: string`

        The S3 object, with `{session_id}` filled in.

      - `updated_at: string`

        When the resource was last updated.

        format: date-time

    - `BetaManagedAgentsSandboxPathResource object`

      A folder or file that the session's sandbox already holds.

      - `type: "sandbox_path"`

      - `id: string`

        Unique identifier of the resource.

        pattern: ^sesrsc_(local_)?01[1-9A-HJ-NP-Za-km-z]{22}$

      - `created_at: string`

        When the resource was created.

        format: date-time

      - `description: string or null`

        What the path holds. Null if unset.

      - `instructions: string or null`

        How the agent should use the path. Null if unset.

      - `is_output: boolean`

        Whether the agent writes finished work here.

      - `path: string`

        Absolute path of the folder or file.

      - `updated_at: string`

        When the resource was last updated.

        format: date-time

  - `stats: BetaManagedAgentsSessionStats`

    Timing statistics for the session.

    - `active_seconds: optional number`

      Cumulative time in seconds the session spent in `running` status. Excludes idle time.

      format: double

    - `duration_seconds: optional number`

      Elapsed time since session creation in seconds. For terminated sessions, frozen at the final update.

      format: double

  - `status: "rescheduling" or "running" or "idle" or "terminated"`

    Current status of the session.

    - `"rescheduling"`

      Transient error occurred, retrying automatically.

    - `"running"`

      Agent is actively executing.

    - `"idle"`

      Agent is waiting for input, including user messages or tool confirmations. Sessions start in idle.

    - `"terminated"`

      Session has ended, either due to an error or completion.

  - `title: string or null`

    Human-readable session title. Null until set.

  - `updated_at: string`

    When the session was last updated.

    format: date-time

  - `usage: BetaManagedAgentsSessionUsage`

    Cumulative token usage for the session.

    - `active_seconds: optional number`

      Cumulative time in seconds during which the session had at least one thread in running status. Overlapping activity from concurrent threads is counted once, unlike `stats.active_seconds`, which sums each thread's own active time. This is the duration the session's runtime cost is priced on.

      format: double

    - `cache_creation: optional BetaManagedAgentsCacheCreationUsage`

      Tokens used to create prompt cache entries, broken down by cache TTL.

      - `ephemeral_1h_input_tokens: optional number`

        Tokens used to create 1-hour ephemeral cache entries.

        format: int64

      - `ephemeral_5m_input_tokens: optional number`

        Tokens used to create 5-minute ephemeral cache entries.

        format: int64

    - `cache_read_input_tokens: optional number`

      Total tokens read from prompt cache.

      format: int64

    - `input_tokens: optional number`

      Total input tokens consumed across all turns.

      format: int64

    - `list_cost: optional BetaMonetaryAmount or null`

      Cumulative list cost of the session across all turns, priced at public list rates. Absent until cost tracking is available for the session.

    - `output_tokens: optional number`

      Total output tokens generated across all turns.

      format: int64

    - `server_tool_use: optional BetaManagedAgentsServerToolUsage or null`

      Cumulative server-executed tool usage across all turns. Absent until server-tool tracking is available for the session.

      - `web_fetch_requests: optional number`

        Number of server-executed web fetch requests.

        format: int32

      - `web_search_requests: optional number`

        Number of server-executed web search requests.

        format: int32

  - `working_directory: string`

    Absolute path in the sandbox where the session's built-in tools start.

  - `execution_identity: optional BetaManagedAgentsBedrockExecutionIdentity or null`

    The IAM role that the session runs as, as an object: `{"type": "aws_role", "role_arn": "<role ARN>"}`. The role is set when the session is created and does not change. It is not the execution role of the sandbox that `environment_id` names. This field is null only for a session that was stored with no role, which no request can create.

    - `BetaManagedAgentsAWSRoleExecutionIdentity object`

      An AWS IAM role principal as returned in API responses.

      - `type: "aws_role"`

      - `role_arn: string`

        The IAM role's ARN.

#### Example

```bash
curl https://bedrock.$AWS_REGION.amazonaws.com/anthropic/v1/sessions/$SESSION_ID \
    -H 'anthropic-version: 2026-10-21' \
    -H 'anthropic-beta: managed-agents-2026-04-01' \
    --aws-sigv4 "aws:amz:$AWS_REGION:bedrock" \
    --user "$AWS_ACCESS_KEY_ID:$AWS_SECRET_ACCESS_KEY" \
    -H "x-amz-security-token: $AWS_SESSION_TOKEN"
```

##### Response (200)

```json
{
  "id": "sesn_011CZkZAtmR3yMPDzynEDxu7",
  "agent": {
    "id": "agent_011CZkYpogX7uDKUyvBTophP",
    "description": "A general-purpose starter agent.",
    "mcp_servers": [],
    "model": {
      "id": "us.anthropic.claude-sonnet-5-5",
      "effort": {
        "type": "low"
      },
      "inference_geo": "inference_geo",
      "speed": "standard"
    },
    "multiagent": null,
    "name": "My First Agent",
    "skills": [
      {
        "path": "/opt/company-skills",
        "type": "sandbox_path"
      }
    ],
    "system": "You are a general-purpose agent that can research, write code, run commands, and use connected tools to complete the user's task end to end.",
    "tools": [
      {
        "configs": [],
        "default_config": {
          "enabled": true,
          "permission_policy": {
            "type": "always_ask"
          }
        },
        "type": "agent_toolset_20260401"
      }
    ],
    "type": "agent",
    "version": 1
  },
  "archived_at": null,
  "budget": null,
  "created_at": "2026-03-15T10:00:00Z",
  "created_by": {
    "arn": "arn:aws:iam::111122223333:role/ExampleRole",
    "role_id": "AROAEXAMPLEID",
    "type": "role_actor"
  },
  "environment_id": "arn:aws:bedrock-agentcore:us-east-1:111122223333:runtime/example-sandbox-a1b2c3d4e5",
  "metadata": {
    "foo": "bar"
  },
  "outcome_evaluations": [],
  "resource_arn": null,
  "resources": [
    {
      "id": "sesrsc_011CZkZB2nPq8yVxKdE4wQ1b",
      "created_at": "2026-03-15T10:00:00Z",
      "description": "The finished claim report",
      "instructions": null,
      "is_output": true,
      "mount_as": "read_write",
      "mount_path": "/mnt/outputs",
      "region": "us-east-1",
      "s3_uri": "s3://acme-agents/outputs/sesn_011CZkZAtmR3yMPDzynEDxu7/",
      "type": "s3_mount",
      "updated_at": "2026-03-15T10:00:00Z"
    }
  ],
  "stats": {
    "active_seconds": 0,
    "duration_seconds": 0
  },
  "status": "idle",
  "title": "Claim 2291",
  "type": "session",
  "updated_at": "2026-03-15T10:00:00Z",
  "usage": {
    "active_seconds": 0,
    "cache_creation": {
      "ephemeral_1h_input_tokens": 0,
      "ephemeral_5m_input_tokens": 0
    },
    "cache_read_input_tokens": 0,
    "input_tokens": 0,
    "list_cost": {
      "amount": "2500",
      "currency": "USD"
    },
    "output_tokens": 0,
    "server_tool_use": {
      "web_fetch_requests": 0,
      "web_search_requests": 3
    }
  },
  "working_directory": "/mnt/workspace",
  "execution_identity": {
    "role_arn": "arn:aws:iam::111122223333:role/ExampleRole",
    "type": "aws_role"
  }
}
```

### Update Session

**POST** `/anthropic/v1/sessions/{session_id}`

Update Session

#### Path parameters

- `session_id: string`

  Unique identifier of the session to update.

#### Headers

- `"anthropic-version": optional string`

  The version of the Claude API you want to use.

  Read more about versioning and our version history [here](https://platform.claude.com/docs/en/api/versioning?sdk=http).

- `"anthropic-beta": optional array of AnthropicBeta`

  This endpoint is in beta: requests must send `managed-agents-2026-04-01` in this header.

  - `string`

  - `"computer-use-2024-10-22"`

  - `"computer-use-2025-01-24"`

  - `"output-128k-2025-02-19"`

  - `"mcp-client-2025-04-04"`

  - `"mcp-client-2025-11-20"`

  - `"dev-full-thinking-2025-05-14"`

  - `"interleaved-thinking-2025-05-14"`

  - `"code-execution-2025-05-22"`

  - `"context-1m-2025-08-07"`

  - `"context-management-2025-06-27"`

  - `"model-context-window-exceeded-2025-08-26"`

  - `"fast-mode-2026-02-01"`

  - `"output-300k-2026-03-24"`

  - `"user-profiles-2026-03-24"`

  - `"user-profiles-2026-08-18"`

  - `"user-profiles-2026-09-04"`

  - `"advisor-tool-2026-03-01"`

  - `"managed-agents-2026-04-01"`

  - `"dreaming-2026-04-21"`

  - `"thinking-token-count-2026-05-13"`

  - `"server-side-fallback-2026-06-01"`

  - `"server-side-fallback-2026-07-01"`

  - `"fallback-credit-2026-06-01"`

  - `"fallback-credit-2026-07-01"`

  - `"agent-memory-2026-07-22"`

  - `"mid-conversation-tool-changes-2026-07-01"`

  - `"compact-2026-01-12"`

  - `"computer-use-2025-11-24"`

  - `"mcp-tunnels-2026-06-22"`

  - `"structured-outputs-2025-11-13"`

  - `"task-budgets-2026-03-13"`

  - `"thinking-display-updates-2026-08-18"`

  - `"mid-conversation-output-config-2026-07-01"`

  - `"thinking-binding-controls-2026-08-01"`

  - `"mid-conversation-system-clear-at-2026-08-21"`

  - `"compact-2026-09-04"`

  - `"inline-tools-2026-09-15"`

  - `"mcp-client-2026-09-15"`

  - `"ce-plugins-2026-09-01"`

  - `"spend-limit-reads-2026-09-26"`

  - `"telemetry-destinations-2026-08-11"`

  - `"webhooks-2026-10-07"`

  - `"admin-user-sign-out-2026-10-08"`

  - `"message-threads-2026-08-12"`

  - `"analytics-usage-cost-2026-08-24"`

  - `"experimental-claude-tag-2026-10-21"`

  - `"admin-ip-allowlist-2026-10-22"`

  - `"ce-claude-code-managed-settings-2026-10-06"`

  - `"ce-connectors-2026-09-16"`

  - `"ce-project-tags-2026-10-09"`

  - `"efs-2026-10-01"`

  - `"google-managed-data-controls-2026-09-01"`

  - `"mcp-client-2026-11-21"`

  - `"platform-efs-attestation-2026-11-05"`

  - `"resumption-2026-10-08"`

  - `"thinking-display-titles-2026-12-01"`

  - `"user-profiles-billing-2026-10-01"`

#### Body parameters

- `agent: optional BetaManagedAgentsBedrockSessionAgentUpdate or null`

  Agent configuration update. Only `tools` and `mcp_servers` are updatable mid-session. The session must not be running. Null is treated as absent.

  - `mcp_servers: optional array of BetaManagedAgentsGatewayMCPServerParams or null`

    Replacement MCP server list. Full replacement: the provided array becomes the new value. Send an empty array or null to clear; omit to preserve.

    - `BetaManagedAgentsAWSAgentCoreGatewayMCPServerParams object`

      MCP server connection through an Amazon Bedrock AgentCore gateway.

      - `type: "aws_agentcore_gateway"`

      - `gateway_arn: string`

        ARN of the gateway. Each server of an agent names a different gateway.

        minLength: 1, maxLength: 2048, pattern: ^arn:aws:bedrock-agentcore:[a-z]{2}(-[a-z]+)+-[0-9]:[0-9]{12}:gateway/([0-9a-z]-?){1,48}-[0-9a-z]{10}$

      - `name: string`

        Unique name for this server, referenced by mcp_toolset configurations. 1-255 characters.

        minLength: 1, maxLength: 255

  - `tools: optional array of BetaManagedAgentsBedrockAgentToolParams or null`

    Replacement tool list. Full replacement: the provided array becomes the new value. Send an empty array or null to clear; omit to preserve. `web_fetch` and `web_search` are not supported on Amazon Bedrock: a `configs` entry that names either fails with a 400 error.

    - `BetaManagedAgentsAgentToolset20260401Params object`

      Configuration for built-in agent tools. Use this to enable or disable groups of tools available to the agent.

      - `type: "agent_toolset_20260401"`

      - `configs: optional array of BetaManagedAgentsAgentToolConfigParams`

        Per-tool configuration overrides.

        - `BetaManagedAgentsBashToolConfigParams object`

          Configuration override for the bash tool.

          - `type: optional "bash"`

          - `name: "bash"`

            Must be "bash".

          - `enabled: optional boolean or null`

            Whether this tool is enabled and available to Claude. Overrides the default_config setting.

          - `permission_policy: optional BetaManagedAgentsAlwaysAllowPolicy or BetaManagedAgentsAlwaysAskPolicy or BetaManagedAgentsAutoPolicy or null`

            Permission policy for this tool. Controls whether tool calls are auto-approved or require confirmation.

            - `BetaManagedAgentsAlwaysAllowPolicy object`

              Tool calls are automatically approved without user confirmation.

              - `type: "always_allow"`

            - `BetaManagedAgentsAlwaysAskPolicy object`

              Tool calls require user confirmation before execution.

              - `type: "always_ask"`

            - `BetaManagedAgentsAutoPolicy object`

              The server decides each tool call individually: it judges, from the tool, its input, and the session content so far, whether the call is safe to execute or high-risk, and evaluates it to allow when judged safe and to deny when judged high-risk. A call the server cannot reach a judgement on evaluates to ask, or for some causes to deny, for example when the organization is out of credits or has reached a spend limit.

              - `type: "auto"`

        - `BetaManagedAgentsEditToolConfigParams object`

          Configuration override for the edit tool.

          - `type: optional "edit"`

          - `name: "edit"`

            Must be "edit".

          - `enabled: optional boolean or null`

            Whether this tool is enabled and available to Claude. Overrides the default_config setting.

          - `permission_policy: optional BetaManagedAgentsAlwaysAllowPolicy or BetaManagedAgentsAlwaysAskPolicy or BetaManagedAgentsAutoPolicy or null`

            Permission policy for this tool. Controls whether tool calls are auto-approved or require confirmation.

            - `BetaManagedAgentsAlwaysAllowPolicy object`

              Tool calls are automatically approved without user confirmation.

            - `BetaManagedAgentsAlwaysAskPolicy object`

              Tool calls require user confirmation before execution.

            - `BetaManagedAgentsAutoPolicy object`

              The server decides each tool call individually: it judges, from the tool, its input, and the session content so far, whether the call is safe to execute or high-risk, and evaluates it to allow when judged safe and to deny when judged high-risk. A call the server cannot reach a judgement on evaluates to ask, or for some causes to deny, for example when the organization is out of credits or has reached a spend limit.

        - `BetaManagedAgentsReadToolConfigParams object`

          Configuration override for the read tool.

          - `type: optional "read"`

          - `name: "read"`

            Must be "read".

          - `enabled: optional boolean or null`

            Whether this tool is enabled and available to Claude. Overrides the default_config setting.

          - `permission_policy: optional BetaManagedAgentsAlwaysAllowPolicy or BetaManagedAgentsAlwaysAskPolicy or BetaManagedAgentsAutoPolicy or null`

            Permission policy for this tool. Controls whether tool calls are auto-approved or require confirmation.

            - `BetaManagedAgentsAlwaysAllowPolicy object`

              Tool calls are automatically approved without user confirmation.

            - `BetaManagedAgentsAlwaysAskPolicy object`

              Tool calls require user confirmation before execution.

            - `BetaManagedAgentsAutoPolicy object`

              The server decides each tool call individually: it judges, from the tool, its input, and the session content so far, whether the call is safe to execute or high-risk, and evaluates it to allow when judged safe and to deny when judged high-risk. A call the server cannot reach a judgement on evaluates to ask, or for some causes to deny, for example when the organization is out of credits or has reached a spend limit.

        - `BetaManagedAgentsWriteToolConfigParams object`

          Configuration override for the write tool.

          - `type: optional "write"`

          - `name: "write"`

            Must be "write".

          - `enabled: optional boolean or null`

            Whether this tool is enabled and available to Claude. Overrides the default_config setting.

          - `permission_policy: optional BetaManagedAgentsAlwaysAllowPolicy or BetaManagedAgentsAlwaysAskPolicy or BetaManagedAgentsAutoPolicy or null`

            Permission policy for this tool. Controls whether tool calls are auto-approved or require confirmation.

            - `BetaManagedAgentsAlwaysAllowPolicy object`

              Tool calls are automatically approved without user confirmation.

            - `BetaManagedAgentsAlwaysAskPolicy object`

              Tool calls require user confirmation before execution.

            - `BetaManagedAgentsAutoPolicy object`

              The server decides each tool call individually: it judges, from the tool, its input, and the session content so far, whether the call is safe to execute or high-risk, and evaluates it to allow when judged safe and to deny when judged high-risk. A call the server cannot reach a judgement on evaluates to ask, or for some causes to deny, for example when the organization is out of credits or has reached a spend limit.

        - `BetaManagedAgentsGlobToolConfigParams object`

          Configuration override for the glob tool.

          - `type: optional "glob"`

          - `name: "glob"`

            Must be "glob".

          - `enabled: optional boolean or null`

            Whether this tool is enabled and available to Claude. Overrides the default_config setting.

          - `permission_policy: optional BetaManagedAgentsAlwaysAllowPolicy or BetaManagedAgentsAlwaysAskPolicy or BetaManagedAgentsAutoPolicy or null`

            Permission policy for this tool. Controls whether tool calls are auto-approved or require confirmation.

            - `BetaManagedAgentsAlwaysAllowPolicy object`

              Tool calls are automatically approved without user confirmation.

            - `BetaManagedAgentsAlwaysAskPolicy object`

              Tool calls require user confirmation before execution.

            - `BetaManagedAgentsAutoPolicy object`

              The server decides each tool call individually: it judges, from the tool, its input, and the session content so far, whether the call is safe to execute or high-risk, and evaluates it to allow when judged safe and to deny when judged high-risk. A call the server cannot reach a judgement on evaluates to ask, or for some causes to deny, for example when the organization is out of credits or has reached a spend limit.

        - `BetaManagedAgentsGrepToolConfigParams object`

          Configuration override for the grep tool.

          - `type: optional "grep"`

          - `name: "grep"`

            Must be "grep".

          - `enabled: optional boolean or null`

            Whether this tool is enabled and available to Claude. Overrides the default_config setting.

          - `permission_policy: optional BetaManagedAgentsAlwaysAllowPolicy or BetaManagedAgentsAlwaysAskPolicy or BetaManagedAgentsAutoPolicy or null`

            Permission policy for this tool. Controls whether tool calls are auto-approved or require confirmation.

            - `BetaManagedAgentsAlwaysAllowPolicy object`

              Tool calls are automatically approved without user confirmation.

            - `BetaManagedAgentsAlwaysAskPolicy object`

              Tool calls require user confirmation before execution.

            - `BetaManagedAgentsAutoPolicy object`

              The server decides each tool call individually: it judges, from the tool, its input, and the session content so far, whether the call is safe to execute or high-risk, and evaluates it to allow when judged safe and to deny when judged high-risk. A call the server cannot reach a judgement on evaluates to ask, or for some causes to deny, for example when the organization is out of credits or has reached a spend limit.

        - `BetaManagedAgentsWebFetchToolConfigParams object`

          Configuration override for the web_fetch tool.

          - `type: optional "web_fetch"`

          - `name: "web_fetch"`

            Must be "web_fetch".

          - `allowed_domains: optional array of string`

            Only fetch URLs whose host is one of these domains or a subdomain of one. Each entry is a plain hostname like "docs.example.com" (no scheme, port, or path). At most 64 entries; an empty list is rejected (omit the field instead). Cannot be combined with blocked_domains.

          - `blocked_domains: optional array of string`

            Never fetch URLs whose host is one of these domains or a subdomain of one. Each entry is a plain hostname like "ads.example.com" (no scheme, port, or path). At most 64 entries; an empty list is rejected (omit the field instead). Cannot be combined with allowed_domains.

          - `enabled: optional boolean or null`

            Whether this tool is enabled and available to Claude. Overrides the default_config setting.

          - `max_content_tokens: optional number or null`

            Maximum number of tokens of fetched text content to include in context per call. Does not apply to binary content such as PDFs.

            format: int32

          - `permission_policy: optional BetaManagedAgentsAlwaysAllowPolicy or BetaManagedAgentsAlwaysAskPolicy or BetaManagedAgentsAutoPolicy or null`

            Permission policy for this tool. Controls whether tool calls are auto-approved or require confirmation.

            - `BetaManagedAgentsAlwaysAllowPolicy object`

              Tool calls are automatically approved without user confirmation.

            - `BetaManagedAgentsAlwaysAskPolicy object`

              Tool calls require user confirmation before execution.

            - `BetaManagedAgentsAutoPolicy object`

              The server decides each tool call individually: it judges, from the tool, its input, and the session content so far, whether the call is safe to execute or high-risk, and evaluates it to allow when judged safe and to deny when judged high-risk. A call the server cannot reach a judgement on evaluates to ask, or for some causes to deny, for example when the organization is out of credits or has reached a spend limit.

          - `url_sources: optional BetaManagedAgentsWebFetchURLSourcesParams or null`

            Which sources contribute URLs the tool may fetch. Omit to allow every source.

            - `client_tool_results: optional BetaManagedAgentsWebFetchURLSourceToolFilterParams or null`

              Which custom tools' results contribute URLs that may be fetched: "all" (the default), "none", or an only or except list. Each name in a list must be a custom tool in the same tools array.

              - `BetaManagedAgentsWebFetchURLSourceShorthand = "all" or "none"`

                String form of a url_sources value that has no field other than its type: "all" means {"type": "all"} and "none" means {"type": "none"}.

                - `"all"`

                - `"none"`

              - `BetaManagedAgentsWebFetchURLSourceToolFilter = BetaManagedAgentsWebFetchURLSourceAll or BetaManagedAgentsWebFetchURLSourceNone or BetaManagedAgentsWebFetchURLSourceOnly or BetaManagedAgentsWebFetchURLSourceExcept`

                Which tools' results contribute URLs that may be fetched.

                - `BetaManagedAgentsWebFetchURLSourceAll object`

                  Every URL from this source may be fetched. This is the default.

                  - `type: "all"`

                - `BetaManagedAgentsWebFetchURLSourceNone object`

                  This source contributes no URLs that may be fetched.

                  - `type: "none"`

                - `BetaManagedAgentsWebFetchURLSourceOnly object`

                  Only the named tools' results contribute URLs that may be fetched.

                  - `type: "only"`

                  - `tools: array of BetaManagedAgentsWebFetchURLSourceToolReference`

                    The tools whose results contribute. Between 1 and 128 entries, each with a different name. An empty list is rejected; use "none" to allow no tool's results.

                    - `type: "tool_reference"`

                      Must be "tool_reference".

                    - `name: string`

                      Name of the tool. Compared exactly, so upper and lower case letters are different.

                      minLength: 1, maxLength: 128

                - `BetaManagedAgentsWebFetchURLSourceExcept object`

                  Every tool's results contribute URLs that may be fetched, except the named tools' results.

                  - `type: "except"`

                  - `tools: array of BetaManagedAgentsWebFetchURLSourceToolReference`

                    The tools whose results do not contribute. Between 1 and 128 entries, each with a different name. An empty list is rejected; use "all" to leave out no tool's results.

                    - `type: "tool_reference"`

                      Must be "tool_reference".

                    - `name: string`

                      Name of the tool. Compared exactly, so upper and lower case letters are different.

                      minLength: 1, maxLength: 128

            - `server_tool_results: optional BetaManagedAgentsWebFetchURLSourceToolFilterParams or null`

              Which of the web_search and web_fetch tools' results contribute URLs that may be fetched: "all" (the default), "none", or an only or except list. Each name in a list must be "web_search" or "web_fetch".

            - `user_input: optional BetaManagedAgentsWebFetchURLSourceUserInputParams or null`

              Whether URLs in the text of user messages may be fetched: "all" (the default) or "none".

              - `BetaManagedAgentsWebFetchURLSourceShorthand = "all" or "none"`

                String form of a url_sources value that has no field other than its type: "all" means {"type": "all"} and "none" means {"type": "none"}.

              - `BetaManagedAgentsWebFetchURLSourceUserInput = BetaManagedAgentsWebFetchURLSourceAll or BetaManagedAgentsWebFetchURLSourceNone`

                Whether URLs in the text of user messages may be fetched.

                - `BetaManagedAgentsWebFetchURLSourceAll object`

                  Every URL from this source may be fetched. This is the default.

                - `BetaManagedAgentsWebFetchURLSourceNone object`

                  This source contributes no URLs that may be fetched.

        - `BetaManagedAgentsWebSearchToolConfigParams object`

          Configuration override for the web_search tool.

          - `type: optional "web_search"`

          - `name: "web_search"`

            Must be "web_search".

          - `allowed_domains: optional array of string`

            Only return search results whose host is one of these domains or a subdomain of one. Each entry is a plain hostname like "docs.example.com" (no scheme or port; an optional path suffix is accepted). At most 64 entries; an empty list is rejected (omit the field instead). Cannot be combined with blocked_domains.

          - `blocked_domains: optional array of string`

            Never return search results whose host is one of these domains or a subdomain of one. Each entry is a plain hostname like "ads.example.com" (no scheme or port; an optional path suffix is accepted). At most 64 entries; an empty list is rejected (omit the field instead). Cannot be combined with allowed_domains.

          - `enabled: optional boolean or null`

            Whether this tool is enabled and available to Claude. Overrides the default_config setting.

          - `permission_policy: optional BetaManagedAgentsAlwaysAllowPolicy or BetaManagedAgentsAlwaysAskPolicy or BetaManagedAgentsAutoPolicy or null`

            Permission policy for this tool. Controls whether tool calls are auto-approved or require confirmation.

            - `BetaManagedAgentsAlwaysAllowPolicy object`

              Tool calls are automatically approved without user confirmation.

            - `BetaManagedAgentsAlwaysAskPolicy object`

              Tool calls require user confirmation before execution.

            - `BetaManagedAgentsAutoPolicy object`

              The server decides each tool call individually: it judges, from the tool, its input, and the session content so far, whether the call is safe to execute or high-risk, and evaluates it to allow when judged safe and to deny when judged high-risk. A call the server cannot reach a judgement on evaluates to ask, or for some causes to deny, for example when the organization is out of credits or has reached a spend limit.

          - `user_location: optional BetaManagedAgentsUserLocation or null`

            Approximate user location for search result localization.

            - `type: "approximate"`

              Location precision. Only "approximate" is supported.

            - `city: optional string or null`

              City name.

              minLength: 1, maxLength: 255

            - `country: optional string or null`

              Two-letter ISO 3166-1 country code, uppercase.

              pattern: ^[A-Z]{2}$

            - `region: optional string or null`

              Region or state name.

              minLength: 1, maxLength: 255

            - `timezone: optional string or null`

              IANA timezone identifier, e.g. "America/Los_Angeles".

              minLength: 1, maxLength: 255

      - `default_config: optional BetaManagedAgentsAgentToolsetDefaultConfigParams or null`

        Default configuration applied to all tools in this set.

        - `enabled: optional boolean or null`

          Whether tools are enabled and available to Claude by default. Defaults to true if not specified.

        - `permission_policy: optional BetaManagedAgentsAlwaysAllowPolicy or BetaManagedAgentsAlwaysAskPolicy or BetaManagedAgentsAutoPolicy or null`

          Default permission policy for tools. Controls whether tool calls are auto-approved or require confirmation.

          - `BetaManagedAgentsAlwaysAllowPolicy object`

            Tool calls are automatically approved without user confirmation.

          - `BetaManagedAgentsAlwaysAskPolicy object`

            Tool calls require user confirmation before execution.

          - `BetaManagedAgentsAutoPolicy object`

            The server decides each tool call individually: it judges, from the tool, its input, and the session content so far, whether the call is safe to execute or high-risk, and evaluates it to allow when judged safe and to deny when judged high-risk. A call the server cannot reach a judgement on evaluates to ask, or for some causes to deny, for example when the organization is out of credits or has reached a spend limit.

    - `BetaManagedAgentsMCPToolsetParams object`

      Configuration for tools from an MCP server defined in `mcp_servers`.

      - `type: "mcp_toolset"`

      - `mcp_server_name: string`

        Name of the MCP server. Must match a server name from the mcp_servers array. 1-255 characters.

        minLength: 1, maxLength: 255

      - `configs: optional array of BetaManagedAgentsMCPToolConfigParams`

        Per-tool configuration overrides.

        - `name: string`

          Name of the MCP tool to configure. 1-128 characters.

          minLength: 1, maxLength: 128

        - `enabled: optional boolean or null`

          Whether this tool is enabled. Overrides the `default_config` setting.

        - `permission_policy: optional BetaManagedAgentsAlwaysAllowPolicy or BetaManagedAgentsAlwaysAskPolicy or BetaManagedAgentsAutoPolicy or null`

          Permission policy for this tool. Overrides the `default_config` setting.

          - `BetaManagedAgentsAlwaysAllowPolicy object`

            Tool calls are automatically approved without user confirmation.

          - `BetaManagedAgentsAlwaysAskPolicy object`

            Tool calls require user confirmation before execution.

          - `BetaManagedAgentsAutoPolicy object`

            The server decides each tool call individually: it judges, from the tool, its input, and the session content so far, whether the call is safe to execute or high-risk, and evaluates it to allow when judged safe and to deny when judged high-risk. A call the server cannot reach a judgement on evaluates to ask, or for some causes to deny, for example when the organization is out of credits or has reached a spend limit.

      - `default_config: optional BetaManagedAgentsMCPToolsetDefaultConfigParams or null`

        Default configuration for all tools from this server.

        - `enabled: optional boolean or null`

          Whether tools are enabled by default. Defaults to true if not specified.

        - `permission_policy: optional BetaManagedAgentsAlwaysAllowPolicy or BetaManagedAgentsAlwaysAskPolicy or BetaManagedAgentsAutoPolicy or null`

          Default permission policy for tools from this server.

          - `BetaManagedAgentsAlwaysAllowPolicy object`

            Tool calls are automatically approved without user confirmation.

          - `BetaManagedAgentsAlwaysAskPolicy object`

            Tool calls require user confirmation before execution.

          - `BetaManagedAgentsAutoPolicy object`

            The server decides each tool call individually: it judges, from the tool, its input, and the session content so far, whether the call is safe to execute or high-risk, and evaluates it to allow when judged safe and to deny when judged high-risk. A call the server cannot reach a judgement on evaluates to ask, or for some causes to deny, for example when the organization is out of credits or has reached a spend limit.

    - `BetaManagedAgentsCustomToolParams object`

      A custom tool that the API client runs rather than the agent. Calls reach the client as `agent.custom_tool_use` events, and each event says what the client does next. The tool's `permission_policy` sets how the server decides each call: it allows the call (`always_allow`), asks for a `user.tool_confirmation` first (`always_ask`), or judges each call and can allow it, ask or refuse it (`auto`).

      - `type: "custom"`

      - `description: string`

        Description of what the tool does, shown to the agent to help it decide when to use the tool.

        minLength: 1

      - `input_schema: BetaManagedAgentsCustomToolInputSchema`

        JSON Schema defining the expected input parameters for the tool.

        - `type: "object"`

        - `properties: optional map[unknown] or null`

        - `required: optional array of string or null`

      - `name: string`

        Unique name for the tool. 1-128 characters; letters, digits, underscores, and hyphens.

        minLength: 1, maxLength: 128, pattern: ^[a-zA-Z0-9_-]{1,128}$

      - `permission_policy: optional BetaManagedAgentsAlwaysAllowPolicy or BetaManagedAgentsAlwaysAskPolicy or BetaManagedAgentsAutoPolicy or null`

        Permission policy for this tool, evaluated by the server for each call. The decision is in `evaluated_permission` on the call's `agent.custom_tool_use` event. On allow the client runs the tool and sends `user.custom_tool_result`. On ask the client first answers with `user.tool_confirmation` naming the event id and, if it allowed the call, runs the tool and sends `user.custom_tool_result` for the same id. On deny the client does not run the tool: the server closes the call with an error result itself, any result the client sends for that id has no effect, and the agent continues. Defaults to always_allow.

        - `BetaManagedAgentsAlwaysAllowPolicy object`

          Tool calls are automatically approved without user confirmation.

        - `BetaManagedAgentsAlwaysAskPolicy object`

          Tool calls require user confirmation before execution.

        - `BetaManagedAgentsAutoPolicy object`

          The server decides each tool call individually: it judges, from the tool, its input, and the session content so far, whether the call is safe to execute or high-risk, and evaluates it to allow when judged safe and to deny when judged high-risk. A call the server cannot reach a judgement on evaluates to ask, or for some causes to deny, for example when the organization is out of credits or has reached a spend limit.

    - `BetaManagedAgentsMemoryToolset20261030Params object`

      Gives an agent the memory tools, through which it reads and writes the memory stores attached to its session. An entry with `type` alone enables every memory tool with `always_allow`.

      A thread is offered a memory tool only if its own agent's entry enables it and the session has a `memory_store` resource. A writing tool also needs a store attached `read_write`.

      - `type: "memory_toolset_20261030"`

      - `configs: optional array of BetaManagedAgentsMemoryToolConfigParams or null`

        Per-tool configuration overrides. Null is treated as an empty array.

        - `type: optional BetaManagedAgentsMemoryToolName`

          Optional. Must equal `name`.

          - `"memory_list"`

          - `"memory_read"`

          - `"memory_search"`

          - `"memory_write"`

          - `"memory_str_replace"`

          - `"memory_append"`

          - `"memory_delete"`

        - `name: BetaManagedAgentsMemoryToolName`

          The memory tool this entry configures. At most one entry per tool.

        - `enabled: optional boolean or null`

          Whether this tool is enabled and available to Claude. Overrides the default_config setting.

        - `permission_policy: optional BetaManagedAgentsAlwaysAllowPolicy or BetaManagedAgentsAlwaysAskPolicy or BetaManagedAgentsAutoPolicy or null`

          Permission policy for this tool. Overrides the default_config setting.

          - `BetaManagedAgentsAlwaysAllowPolicy object`

            Tool calls are automatically approved without user confirmation.

          - `BetaManagedAgentsAlwaysAskPolicy object`

            Tool calls require user confirmation before execution.

          - `BetaManagedAgentsAutoPolicy object`

            The server decides each tool call individually: it judges, from the tool, its input, and the session content so far, whether the call is safe to execute or high-risk, and evaluates it to allow when judged safe and to deny when judged high-risk. A call the server cannot reach a judgement on evaluates to ask, or for some causes to deny, for example when the organization is out of credits or has reached a spend limit.

      - `default_config: optional BetaManagedAgentsAgentToolsetDefaultConfigParams or null`

        Default configuration applied to all tools in this set. Defaults: `enabled` true, `permission_policy` `always_allow`.

- `budget: optional BetaManagedAgentsBudgetLimit or null`

  Enforced spend ceiling for the session. Set an object to replace the budget of a session that was created with one, or `null` to remove it; omit this field to keep the budget. A budget cannot be added to a session created without one, and a removed budget cannot be re-added. You can change the budget until the session is terminated. An object fails with a 400 error if its `max_list_cost` is at or below the session's consumed list cost, or if the session has used a model that has no list price. `null` skips those two checks, and changes nothing on a session that has no budget. A change restarts the work that the budget stopped, with no new event from the client. In a session that has an `s3_mount` or `s3_object` resource, restarting the work also starts the sandbox if none is running. If the sandbox does not start, the update still succeeds. In such a session, `session.error` events report a failed mount or copy, or a `working_directory` that cannot be created, and can report other causes. If the service does not support this field, the request fails with a 400 error that names `budget`, even with `null`, and nothing is saved. A retry does not help. To make the other changes, send the request again without this field. The session's budget then stays as it was.

  - `type: "limit"`

  - `max_list_cost: BetaMonetaryAmount`

    Maximum list cost the session may accrue. List price is used regardless of any negotiated discount, so the cap fires at or before the actual charge.

    - `amount: string`

      Amount in minor units of the currency, as an integer decimal string with no leading zeros: "2500" is $25.00 and "50" is fifty cents. A string rather than a number so no float rounding is ever applied.

      maxLength: 19, pattern: ^(0|[1-9]\d*)$

    - `currency: BetaCurrency`

      Uppercase ISO-4217 currency code. `USD` is the only currency currently supported; the accepted set is closed and grows only when a new currency is priced.

- `metadata: optional map[string] or null`

  Changes to the metadata. Set a key to a string to add or replace it, or to null to delete it. Omit this field to keep the metadata as it is. Do not set the whole field to null. It does not clear the metadata: the service either ignores the null or fails the request with a 400 error and saves nothing. To clear the metadata, set each key to null.

- `title: optional string or null`

  Human-readable session title. Null leaves the title unchanged.

  minLength: 1, maxLength: 500

#### Returns

- `BetaManagedAgentsBedrockSession object`

  A Managed Agents `session` on Amazon Bedrock.

  - `type: "session"`

  - `id: string`

    Unique identifier of the session.

    maxLength: 64, pattern: ^sesn_(local_)?01[1-9A-HJ-NP-Za-km-z]{22,}$

  - `agent: BetaManagedAgentsBedrockSessionAgent`

    The session's copy of its agent.

    - `type: "agent"`

    - `id: string`

      Unique identifier of the agent.

    - `description: string or null`

      Description of what the agent does. Null if unset.

    - `mcp_servers: array of BetaManagedAgentsGatewayMCPServer`

      MCP servers the agent connects to.

      - `BetaManagedAgentsAWSAgentCoreGatewayMCPServer object`

        MCP server connection through an Amazon Bedrock AgentCore gateway as returned in API responses.

        - `type: "aws_agentcore_gateway"`

        - `gateway_arn: string`

          ARN of the gateway.

        - `name: string`

          Unique name of this server, referenced by mcp_toolset configurations.

    - `model: BetaManagedAgentsModelConfig`

      Model the agent uses.

      - `id: BetaManagedAgentsModel`

        The model that will power your agent.

        See [models](https://docs.anthropic.com/en/docs/models-overview) for additional details and options.

        - `"claude-opus-5-6"`

          Powerful intelligence for coding, knowledge work, and long-running agents

        - `"claude-sonnet-5-6"`

          Efficient model for coding and agents

        - `"claude-fable-5-2"`

          Built for the most ambitious work in coding, enterprise workflows, and the sciences

        - `"claude-haiku-5-5"`

          Fastest model for high-volume, real-time tasks

        - `"claude-sonnet-5-5"`

          Efficient model for coding and agents

        - `"claude-opus-5-5"`

          Powerful intelligence for coding, knowledge work, and long-running agents

        - `"claude-fable-5-1"`

          Frontier intelligence for ambitious tasks across coding, scientific discovery, and enterprise workflows

        - `"claude-sonnet-5"`

          Efficient model for coding and agents

        - `"claude-fable-5"`

          Next generation of intelligence for the hardest knowledge work and coding problems

        - `"claude-opus-5"`

          Powerful intelligence for long-running agents and coding

        - `"claude-opus-4-8"`

          Powerful intelligence for long-running agents and coding

        - `"claude-opus-4-7"`

          Powerful intelligence for long-running agents and coding

        - `"claude-opus-4-6"`

          Powerful intelligence for long-running agents and coding

        - `"claude-sonnet-4-6"`

          Best combination of speed and intelligence

        - `"claude-haiku-4-5"`

        - `"claude-haiku-4-5-20251001"`

        - `"claude-opus-4-5"`

          **Deprecated**: Will reach end-of-life on January 22, 2027. Please migrate to claude-opus-5-5. Visit https://docs.anthropic.com/en/docs/resources/model-deprecations for more information.

          Powerful intelligence for long-running agents and coding

        - `"claude-opus-4-5-20251101"`

          **Deprecated**: Will reach end-of-life on January 22, 2027. Please migrate to claude-opus-5-5. Visit https://docs.anthropic.com/en/docs/resources/model-deprecations for more information.

          Powerful intelligence for long-running agents and coding

        - `string`

      - `effort: optional BetaManagedAgentsEffortLow or BetaManagedAgentsEffortMedium or BetaManagedAgentsEffortHigh or 2 more`

        How hard Claude works on each inference call. One of `low`, `medium`, `high`, `xhigh`, `max`. Always present; resolved to the per-model default at save time when not supplied.

        - `BetaManagedAgentsEffortLow object`

          Low effort. Favors latency over reasoning depth.

          - `type: "low"`

        - `BetaManagedAgentsEffortMedium object`

          Medium effort. Balances latency and reasoning depth.

          - `type: "medium"`

        - `BetaManagedAgentsEffortHigh object`

          High effort. Favors reasoning depth.

          - `type: "high"`

        - `BetaManagedAgentsEffortXHigh object`

          Extra-high effort. Not all models accept this level.

          - `type: "xhigh"`

        - `BetaManagedAgentsEffortMax object`

          Maximum effort. Favors reasoning depth over latency.

          - `type: "max"`

      - `inference_geo: optional string`

        Geographic region for model inference. When unset, requests fall through to the workspace's default_inference_geo.

      - `speed: optional "standard" or "fast"`

        Inference speed mode. `fast` provides significantly faster output token generation at premium pricing. Defaults to `standard`. Not all models support `fast`; invalid combinations are rejected at create time.

        - `"standard"`

        - `"fast"`

    - `multiagent: BetaManagedAgentsBedrockSessionMultiagent or null`

      Resolved multiagent orchestration configuration. Null when the agent is single-threaded.

      - `BetaManagedAgentsBedrockSessionMultiagentCoordinator object`

        Resolved coordinator topology with full agent definitions for each roster member.

        - `type: "coordinator"`

        - `agents: array of BetaManagedAgentsBedrockSessionRosterEntry`

          Full `agent` definitions the coordinator may spawn as session threads.

          - `BetaManagedAgentsBedrockSessionThreadAgent object`

            Resolved `agent` definition for a single `session_thread` on Amazon Bedrock. Snapshot of the agent at thread creation time. The multiagent roster is not repeated here; read it from the session's `agent`.

            - `type: "agent"`

            - `id: string`

              Unique identifier of the agent.

            - `description: string or null`

              Description of what the agent does. Null if unset.

            - `mcp_servers: array of BetaManagedAgentsGatewayMCPServer`

              MCP servers the agent connects to.

              - `BetaManagedAgentsAWSAgentCoreGatewayMCPServer object`

                MCP server connection through an Amazon Bedrock AgentCore gateway as returned in API responses.

            - `model: BetaManagedAgentsModelConfig`

              Model the agent uses.

            - `name: string`

              Human-readable name of the agent.

            - `skills: array of BetaManagedAgentsSandboxSkill`

              Folders of skills available to the agent, with `{session_id}` filled in.

              - `BetaManagedAgentsSandboxPathSkill object`

                A folder in the session's sandbox that contains skills, as returned in API responses.

                - `type: "sandbox_path"`

                - `path: string`

                  Absolute path of the folder.

              - `BetaManagedAgentsS3MountSkill object`

                An S3 folder that contains skills, as returned in API responses.

                - `type: "s3_mount"`

                - `mount_path: string`

                  Where the folder is mounted in the sandbox.

                - `region: string`

                  AWS Region of the bucket.

                - `s3_uri: string`

                  The S3 folder, with exactly one trailing `/`. `{session_id}` is returned as written.

            - `system: string or null`

              System prompt. Null if unset.

            - `tools: array of BetaManagedAgentsBedrockAgentTool`

              Tool configurations available to the agent.

              - `BetaManagedAgentsAgentToolset20260401 object`

                - `type: "agent_toolset_20260401"`

                - `configs: array of BetaManagedAgentsAgentToolConfig`

                  - `BetaManagedAgentsBashToolConfig object`

                    Configuration for the bash tool.

                    - `type: "bash"`

                    - `enabled: boolean`

                    - `name: "bash"`

                    - `permission_policy: BetaManagedAgentsAlwaysAllowPolicy or BetaManagedAgentsAlwaysAskPolicy or BetaManagedAgentsAutoPolicy`

                      Permission policy for tool execution.

                      - `BetaManagedAgentsAlwaysAllowPolicy object`

                        Tool calls are automatically approved without user confirmation.

                        - `type: "always_allow"`

                      - `BetaManagedAgentsAlwaysAskPolicy object`

                        Tool calls require user confirmation before execution.

                        - `type: "always_ask"`

                      - `BetaManagedAgentsAutoPolicy object`

                        The server decides each tool call individually: it judges, from the tool, its input, and the session content so far, whether the call is safe to execute or high-risk, and evaluates it to allow when judged safe and to deny when judged high-risk. A call the server cannot reach a judgement on evaluates to ask, or for some causes to deny, for example when the organization is out of credits or has reached a spend limit.

                        - `type: "auto"`

                  - `BetaManagedAgentsEditToolConfig object`

                    Configuration for the edit tool.

                    - `type: "edit"`

                    - `enabled: boolean`

                    - `name: "edit"`

                    - `permission_policy: BetaManagedAgentsAlwaysAllowPolicy or BetaManagedAgentsAlwaysAskPolicy or BetaManagedAgentsAutoPolicy`

                      Permission policy for tool execution.

                      - `BetaManagedAgentsAlwaysAllowPolicy object`

                        Tool calls are automatically approved without user confirmation.

                      - `BetaManagedAgentsAlwaysAskPolicy object`

                        Tool calls require user confirmation before execution.

                      - `BetaManagedAgentsAutoPolicy object`

                        The server decides each tool call individually: it judges, from the tool, its input, and the session content so far, whether the call is safe to execute or high-risk, and evaluates it to allow when judged safe and to deny when judged high-risk. A call the server cannot reach a judgement on evaluates to ask, or for some causes to deny, for example when the organization is out of credits or has reached a spend limit.

                  - `BetaManagedAgentsReadToolConfig object`

                    Configuration for the read tool.

                    - `type: "read"`

                    - `enabled: boolean`

                    - `name: "read"`

                    - `permission_policy: BetaManagedAgentsAlwaysAllowPolicy or BetaManagedAgentsAlwaysAskPolicy or BetaManagedAgentsAutoPolicy`

                      Permission policy for tool execution.

                      - `BetaManagedAgentsAlwaysAllowPolicy object`

                        Tool calls are automatically approved without user confirmation.

                      - `BetaManagedAgentsAlwaysAskPolicy object`

                        Tool calls require user confirmation before execution.

                      - `BetaManagedAgentsAutoPolicy object`

                        The server decides each tool call individually: it judges, from the tool, its input, and the session content so far, whether the call is safe to execute or high-risk, and evaluates it to allow when judged safe and to deny when judged high-risk. A call the server cannot reach a judgement on evaluates to ask, or for some causes to deny, for example when the organization is out of credits or has reached a spend limit.

                  - `BetaManagedAgentsWriteToolConfig object`

                    Configuration for the write tool.

                    - `type: "write"`

                    - `enabled: boolean`

                    - `name: "write"`

                    - `permission_policy: BetaManagedAgentsAlwaysAllowPolicy or BetaManagedAgentsAlwaysAskPolicy or BetaManagedAgentsAutoPolicy`

                      Permission policy for tool execution.

                      - `BetaManagedAgentsAlwaysAllowPolicy object`

                        Tool calls are automatically approved without user confirmation.

                      - `BetaManagedAgentsAlwaysAskPolicy object`

                        Tool calls require user confirmation before execution.

                      - `BetaManagedAgentsAutoPolicy object`

                        The server decides each tool call individually: it judges, from the tool, its input, and the session content so far, whether the call is safe to execute or high-risk, and evaluates it to allow when judged safe and to deny when judged high-risk. A call the server cannot reach a judgement on evaluates to ask, or for some causes to deny, for example when the organization is out of credits or has reached a spend limit.

                  - `BetaManagedAgentsGlobToolConfig object`

                    Configuration for the glob tool.

                    - `type: "glob"`

                    - `enabled: boolean`

                    - `name: "glob"`

                    - `permission_policy: BetaManagedAgentsAlwaysAllowPolicy or BetaManagedAgentsAlwaysAskPolicy or BetaManagedAgentsAutoPolicy`

                      Permission policy for tool execution.

                      - `BetaManagedAgentsAlwaysAllowPolicy object`

                        Tool calls are automatically approved without user confirmation.

                      - `BetaManagedAgentsAlwaysAskPolicy object`

                        Tool calls require user confirmation before execution.

                      - `BetaManagedAgentsAutoPolicy object`

                        The server decides each tool call individually: it judges, from the tool, its input, and the session content so far, whether the call is safe to execute or high-risk, and evaluates it to allow when judged safe and to deny when judged high-risk. A call the server cannot reach a judgement on evaluates to ask, or for some causes to deny, for example when the organization is out of credits or has reached a spend limit.

                  - `BetaManagedAgentsGrepToolConfig object`

                    Configuration for the grep tool.

                    - `type: "grep"`

                    - `enabled: boolean`

                    - `name: "grep"`

                    - `permission_policy: BetaManagedAgentsAlwaysAllowPolicy or BetaManagedAgentsAlwaysAskPolicy or BetaManagedAgentsAutoPolicy`

                      Permission policy for tool execution.

                      - `BetaManagedAgentsAlwaysAllowPolicy object`

                        Tool calls are automatically approved without user confirmation.

                      - `BetaManagedAgentsAlwaysAskPolicy object`

                        Tool calls require user confirmation before execution.

                      - `BetaManagedAgentsAutoPolicy object`

                        The server decides each tool call individually: it judges, from the tool, its input, and the session content so far, whether the call is safe to execute or high-risk, and evaluates it to allow when judged safe and to deny when judged high-risk. A call the server cannot reach a judgement on evaluates to ask, or for some causes to deny, for example when the organization is out of credits or has reached a spend limit.

                  - `BetaManagedAgentsWebFetchToolConfig object`

                    Configuration for the web_fetch tool.

                    - `type: "web_fetch"`

                    - `enabled: boolean`

                    - `name: "web_fetch"`

                    - `permission_policy: BetaManagedAgentsAlwaysAllowPolicy or BetaManagedAgentsAlwaysAskPolicy or BetaManagedAgentsAutoPolicy`

                      Permission policy for tool execution.

                      - `BetaManagedAgentsAlwaysAllowPolicy object`

                        Tool calls are automatically approved without user confirmation.

                      - `BetaManagedAgentsAlwaysAskPolicy object`

                        Tool calls require user confirmation before execution.

                      - `BetaManagedAgentsAutoPolicy object`

                        The server decides each tool call individually: it judges, from the tool, its input, and the session content so far, whether the call is safe to execute or high-risk, and evaluates it to allow when judged safe and to deny when judged high-risk. A call the server cannot reach a judgement on evaluates to ask, or for some causes to deny, for example when the organization is out of credits or has reached a spend limit.

                    - `url_sources: BetaManagedAgentsWebFetchURLSources or null`

                      Which sources contribute URLs the tool may fetch, always in the object form. Null when not set, which allows every source.

                      - `client_tool_results: BetaManagedAgentsWebFetchURLSourceToolFilter or null`

                        Which custom tools' results contribute URLs that may be fetched. Null when not set, which allows every custom tool's results.

                        - `BetaManagedAgentsWebFetchURLSourceAll object`

                          Every URL from this source may be fetched. This is the default.

                          - `type: "all"`

                        - `BetaManagedAgentsWebFetchURLSourceNone object`

                          This source contributes no URLs that may be fetched.

                          - `type: "none"`

                        - `BetaManagedAgentsWebFetchURLSourceOnly object`

                          Only the named tools' results contribute URLs that may be fetched.

                          - `type: "only"`

                          - `tools: array of BetaManagedAgentsWebFetchURLSourceToolReference`

                            The tools whose results contribute. Between 1 and 128 entries, each with a different name. An empty list is rejected; use "none" to allow no tool's results.

                            - `type: "tool_reference"`

                              Must be "tool_reference".

                            - `name: string`

                              Name of the tool. Compared exactly, so upper and lower case letters are different.

                              minLength: 1, maxLength: 128

                        - `BetaManagedAgentsWebFetchURLSourceExcept object`

                          Every tool's results contribute URLs that may be fetched, except the named tools' results.

                          - `type: "except"`

                          - `tools: array of BetaManagedAgentsWebFetchURLSourceToolReference`

                            The tools whose results do not contribute. Between 1 and 128 entries, each with a different name. An empty list is rejected; use "all" to leave out no tool's results.

                            - `type: "tool_reference"`

                              Must be "tool_reference".

                            - `name: string`

                              Name of the tool. Compared exactly, so upper and lower case letters are different.

                              minLength: 1, maxLength: 128

                      - `server_tool_results: BetaManagedAgentsWebFetchURLSourceToolFilter or null`

                        Which of the web_search and web_fetch tools' results contribute URLs that may be fetched. Null when not set, which allows both.

                      - `user_input: BetaManagedAgentsWebFetchURLSourceUserInput or null`

                        Whether URLs in the text of user messages may be fetched. Null when not set, which allows them.

                        - `BetaManagedAgentsWebFetchURLSourceAll object`

                          Every URL from this source may be fetched. This is the default.

                        - `BetaManagedAgentsWebFetchURLSourceNone object`

                          This source contributes no URLs that may be fetched.

                    - `allowed_domains: optional array of string`

                    - `blocked_domains: optional array of string`

                    - `max_content_tokens: optional number or null`

                      format: int32

                  - `BetaManagedAgentsWebSearchToolConfig object`

                    Configuration for the web_search tool.

                    - `type: "web_search"`

                    - `enabled: boolean`

                    - `name: "web_search"`

                    - `permission_policy: BetaManagedAgentsAlwaysAllowPolicy or BetaManagedAgentsAlwaysAskPolicy or BetaManagedAgentsAutoPolicy`

                      Permission policy for tool execution.

                      - `BetaManagedAgentsAlwaysAllowPolicy object`

                        Tool calls are automatically approved without user confirmation.

                      - `BetaManagedAgentsAlwaysAskPolicy object`

                        Tool calls require user confirmation before execution.

                      - `BetaManagedAgentsAutoPolicy object`

                        The server decides each tool call individually: it judges, from the tool, its input, and the session content so far, whether the call is safe to execute or high-risk, and evaluates it to allow when judged safe and to deny when judged high-risk. A call the server cannot reach a judgement on evaluates to ask, or for some causes to deny, for example when the organization is out of credits or has reached a spend limit.

                    - `allowed_domains: optional array of string`

                    - `blocked_domains: optional array of string`

                    - `user_location: optional BetaManagedAgentsUserLocation or null`

                      Approximate user location for search result localization.

                      - `type: "approximate"`

                        Location precision. Only "approximate" is supported.

                      - `city: optional string or null`

                        City name.

                        minLength: 1, maxLength: 255

                      - `country: optional string or null`

                        Two-letter ISO 3166-1 country code, uppercase.

                        pattern: ^[A-Z]{2}$

                      - `region: optional string or null`

                        Region or state name.

                        minLength: 1, maxLength: 255

                      - `timezone: optional string or null`

                        IANA timezone identifier, e.g. "America/Los_Angeles".

                        minLength: 1, maxLength: 255

                - `default_config: BetaManagedAgentsAgentToolsetDefaultConfig`

                  Resolved default configuration for agent tools.

                  - `enabled: boolean`

                  - `permission_policy: BetaManagedAgentsAlwaysAllowPolicy or BetaManagedAgentsAlwaysAskPolicy or BetaManagedAgentsAutoPolicy`

                    Permission policy for tool execution.

                    - `BetaManagedAgentsAlwaysAllowPolicy object`

                      Tool calls are automatically approved without user confirmation.

                    - `BetaManagedAgentsAlwaysAskPolicy object`

                      Tool calls require user confirmation before execution.

                    - `BetaManagedAgentsAutoPolicy object`

                      The server decides each tool call individually: it judges, from the tool, its input, and the session content so far, whether the call is safe to execute or high-risk, and evaluates it to allow when judged safe and to deny when judged high-risk. A call the server cannot reach a judgement on evaluates to ask, or for some causes to deny, for example when the organization is out of credits or has reached a spend limit.

              - `BetaManagedAgentsMCPToolset object`

                - `type: "mcp_toolset"`

                - `configs: array of BetaManagedAgentsMCPToolConfig`

                  - `enabled: boolean`

                  - `name: string`

                  - `permission_policy: BetaManagedAgentsAlwaysAllowPolicy or BetaManagedAgentsAlwaysAskPolicy or BetaManagedAgentsAutoPolicy`

                    Permission policy for tool execution.

                    - `BetaManagedAgentsAlwaysAllowPolicy object`

                      Tool calls are automatically approved without user confirmation.

                    - `BetaManagedAgentsAlwaysAskPolicy object`

                      Tool calls require user confirmation before execution.

                    - `BetaManagedAgentsAutoPolicy object`

                      The server decides each tool call individually: it judges, from the tool, its input, and the session content so far, whether the call is safe to execute or high-risk, and evaluates it to allow when judged safe and to deny when judged high-risk. A call the server cannot reach a judgement on evaluates to ask, or for some causes to deny, for example when the organization is out of credits or has reached a spend limit.

                - `default_config: BetaManagedAgentsMCPToolsetDefaultConfig`

                  Resolved default configuration for all tools from an MCP server.

                  - `enabled: boolean`

                  - `permission_policy: BetaManagedAgentsAlwaysAllowPolicy or BetaManagedAgentsAlwaysAskPolicy or BetaManagedAgentsAutoPolicy`

                    Permission policy for tool execution.

                    - `BetaManagedAgentsAlwaysAllowPolicy object`

                      Tool calls are automatically approved without user confirmation.

                    - `BetaManagedAgentsAlwaysAskPolicy object`

                      Tool calls require user confirmation before execution.

                    - `BetaManagedAgentsAutoPolicy object`

                      The server decides each tool call individually: it judges, from the tool, its input, and the session content so far, whether the call is safe to execute or high-risk, and evaluates it to allow when judged safe and to deny when judged high-risk. A call the server cannot reach a judgement on evaluates to ask, or for some causes to deny, for example when the organization is out of credits or has reached a spend limit.

                - `mcp_server_name: string`

              - `BetaManagedAgentsCustomTool object`

                A custom tool as returned in API responses.

                - `type: "custom"`

                - `description: string`

                - `input_schema: BetaManagedAgentsCustomToolInputSchema`

                  JSON Schema for custom tool input parameters.

                  - `type: "object"`

                  - `properties: optional map[unknown] or null`

                  - `required: optional array of string or null`

                - `name: string`

                - `permission_policy: optional BetaManagedAgentsAlwaysAllowPolicy or BetaManagedAgentsAlwaysAskPolicy or BetaManagedAgentsAutoPolicy`

                  Permission policy for this tool. Can be absent when none was set, which means always_allow.

                  - `BetaManagedAgentsAlwaysAllowPolicy object`

                    Tool calls are automatically approved without user confirmation.

                  - `BetaManagedAgentsAlwaysAskPolicy object`

                    Tool calls require user confirmation before execution.

                  - `BetaManagedAgentsAutoPolicy object`

                    The server decides each tool call individually: it judges, from the tool, its input, and the session content so far, whether the call is safe to execute or high-risk, and evaluates it to allow when judged safe and to deny when judged high-risk. A call the server cannot reach a judgement on evaluates to ask, or for some causes to deny, for example when the organization is out of credits or has reached a spend limit.

              - `BetaManagedAgentsMemoryToolset20261030 object`

                The memory toolset of an agent, with every default filled in.

                - `type: "memory_toolset_20261030"`

                - `configs: array of BetaManagedAgentsMemoryToolConfig`

                  The entries the request sent, in its order. Empty if it sent none.

                  - `type: BetaManagedAgentsMemoryToolName`

                    The same value as `name`.

                    - `"memory_list"`

                    - `"memory_read"`

                    - `"memory_search"`

                    - `"memory_write"`

                    - `"memory_str_replace"`

                    - `"memory_append"`

                    - `"memory_delete"`

                  - `enabled: boolean`

                  - `name: BetaManagedAgentsMemoryToolName`

                    Memory tool identifier. `memory_list`, `memory_read` and `memory_search` read. `memory_write`, `memory_str_replace`, `memory_append` and `memory_delete` write.

                  - `permission_policy: BetaManagedAgentsAlwaysAllowPolicy or BetaManagedAgentsAlwaysAskPolicy or BetaManagedAgentsAutoPolicy`

                    Permission policy for tool execution.

                    - `BetaManagedAgentsAlwaysAllowPolicy object`

                      Tool calls are automatically approved without user confirmation.

                    - `BetaManagedAgentsAlwaysAskPolicy object`

                      Tool calls require user confirmation before execution.

                    - `BetaManagedAgentsAutoPolicy object`

                      The server decides each tool call individually: it judges, from the tool, its input, and the session content so far, whether the call is safe to execute or high-risk, and evaluates it to allow when judged safe and to deny when judged high-risk. A call the server cannot reach a judgement on evaluates to ask, or for some causes to deny, for example when the organization is out of credits or has reached a spend limit.

                - `default_config: BetaManagedAgentsAgentToolsetDefaultConfig`

                  Resolved default configuration for agent tools.

            - `version: number`

              Version of the agent the snapshot was taken from.

              format: int32

    - `name: string`

      Human-readable name of the agent.

    - `skills: array of BetaManagedAgentsSandboxSkill`

      Folders of skills available to the agent, with `{session_id}` filled in.

      - `BetaManagedAgentsSandboxPathSkill object`

        A folder in the session's sandbox that contains skills, as returned in API responses.

      - `BetaManagedAgentsS3MountSkill object`

        An S3 folder that contains skills, as returned in API responses.

    - `system: string or null`

      System prompt. Null if unset.

    - `tools: array of BetaManagedAgentsBedrockAgentTool`

      Tool configurations available to the agent.

      - `BetaManagedAgentsAgentToolset20260401 object`

      - `BetaManagedAgentsMCPToolset object`

      - `BetaManagedAgentsCustomTool object`

        A custom tool as returned in API responses.

      - `BetaManagedAgentsMemoryToolset20261030 object`

        The memory toolset of an agent, with every default filled in.

    - `version: number`

      Version of the agent the session was created from.

      format: int32

  - `archived_at: string or null`

    When the session was archived. Null if not archived.

    format: date-time

  - `budget: BetaManagedAgentsBudgetLimit or null`

    The session's enforced spend ceiling, or null when no budget is set. The field can also be absent: read that as no budget.

    - `type: "limit"`

    - `max_list_cost: BetaMonetaryAmount`

      Maximum list cost the session may accrue. List price is used regardless of any negotiated discount, so the cap fires at or before the actual charge.

      - `amount: string`

        Amount in minor units of the currency, as an integer decimal string with no leading zeros: "2500" is $25.00 and "50" is fifty cents. A string rather than a number so no float rounding is ever applied.

        maxLength: 19, pattern: ^(0|[1-9]\d*)$

      - `currency: BetaCurrency`

        Uppercase ISO-4217 currency code. `USD` is the only currency currently supported; the accepted set is closed and grows only when a new currency is priced.

  - `created_at: string`

    When the session was created.

    format: date-time

  - `created_by: BetaManagedAgentsCallerIdentity or null`

    The caller that created the session. Null when no creator was recorded.

    - `BetaManagedAgentsPersonActor object`

      A person who signed in through an identity provider.

      - `type: "person_actor"`

      - `issuer: string`

        The person's identity provider.

        maxLength: 512

      - `subject: string`

        The person's subject at that identity provider.

        maxLength: 1024

    - `BetaManagedAgentsRoleActor object`

      An IAM role.

      - `type: "role_actor"`

      - `arn: string`

        The IAM role's ARN.

        maxLength: 768

      - `role_id: string`

        The IAM role's unique ID.

        maxLength: 128

    - `BetaManagedAgentsIAMUserActor object`

      An IAM user.

      - `type: "iam_user_actor"`

      - `arn: string`

        The IAM user's ARN at the time of the request. Renaming the user changes its ARN and not its ID.

        maxLength: 768

      - `iam_user_id: string`

        The IAM user's unique ID.

        maxLength: 128

    - `BetaManagedAgentsRootUserActor object`

      The root user of an AWS account.

      - `type: "root_user_actor"`

      - `arn: string`

        The root user's ARN.

        maxLength: 768

  - `environment_id: string`

    ARN of the sandbox where the session's built-in tools run.

  - `metadata: map[string]`

    Arbitrary key-value metadata.

  - `outcome_evaluations: array of BetaManagedAgentsOutcomeEvaluationResource`

    Per-outcome evaluation state. Amazon Bedrock does not support outcomes, so the list is empty unless the session already holds one.

    - `type: "outcome_evaluation"`

    - `completed_at: string or null`

      When the outcome reached a terminal result. Null while `pending`/`running`/`evaluating`.

      format: date-time

    - `description: string`

      What the agent should produce.

    - `explanation: string or null`

      Grader's verdict text from the most recent evaluation. For `satisfied`, explains why criteria are met; for `needs_revision` (intermediate), what's missing; for `failed`, why unrecoverable.

    - `iteration: number`

      0-indexed revision cycle the outcome is currently on.

      format: int32

    - `outcome_id: string`

      Server-generated outc_ ID for this outcome.

    - `result: string`

      Current evaluation state. `pending` before the agent begins work; `running` while producing or revising; `evaluating` while the grader scores; `satisfied`/`max_iterations_reached`/`failed`/`interrupted` are terminal.

  - `resource_arn: string or null`

    ARN of the session itself, not of an IAM role. It never changes. Null for a session that was created without one.

    maxLength: 512

  - `resources: array of BetaManagedAgentsBedrockSessionResource`

    Resources of the session's sandbox. They cannot be changed after the session is created.

    - `BetaManagedAgentsBedrockMemoryStoreResource object`

      A memory store attached to an agent session on Amazon Bedrock. `name` and `description` are copied from the memory store when the session is created.

      - `type: "memory_store"`

      - `id: string`

        Unique identifier of the resource.

        pattern: ^sesrsc_(local_)?01[1-9A-HJ-NP-Za-km-z]{22}$

      - `access: "read_write" or "read_only"`

        Access mode for the store. `read_write` if the request didn't set it.

        - `"read_write"`

        - `"read_only"`

      - `created_at: string`

        When the resource was created.

        format: date-time

      - `description: string`

        Description of the memory store when the session was created. Empty string when the store has none.

      - `instructions: string or null`

        Per-attachment guidance for the agent on how to use this store. Null if unset.

      - `memory_store_id: string`

        ID of the attached memory store (`memstore_...`).

      - `name: string`

        Display name of the memory store when the session was created.

      - `updated_at: string`

        When the resource was last updated.

        format: date-time

    - `BetaManagedAgentsS3MountResource object`

      An S3 folder mounted into the session's sandbox.

      - `type: "s3_mount"`

      - `id: string`

        Unique identifier of the resource.

        pattern: ^sesrsc_(local_)?01[1-9A-HJ-NP-Za-km-z]{22}$

      - `created_at: string`

        When the resource was created.

        format: date-time

      - `description: string or null`

        What the folder holds. Null if unset.

      - `instructions: string or null`

        How the agent should use the folder. Null if unset.

      - `is_output: boolean`

        Whether the agent writes finished work here.

      - `mount_as: "read_write" or "read_only"`

        The mode the folder is mounted in each time the sandbox starts, as set when the session was created. It does not report the folder's current mode.

        - `"read_write"`

        - `"read_only"`

      - `mount_path: string`

        Where the folder is mounted in the sandbox.

      - `region: string`

        AWS Region of the bucket.

      - `s3_uri: string`

        The S3 folder, with `{session_id}` filled in and exactly one trailing `/`.

      - `updated_at: string`

        When the resource was last updated.

        format: date-time

    - `BetaManagedAgentsS3ObjectResource object`

      One S3 object copied into the session's sandbox.

      - `type: "s3_object"`

      - `id: string`

        Unique identifier of the resource.

        pattern: ^sesrsc_(local_)?01[1-9A-HJ-NP-Za-km-z]{22}$

      - `created_at: string`

        When the resource was created.

        format: date-time

      - `description: string or null`

        What the file holds. Null if unset.

      - `instructions: string or null`

        How the agent should use the file. Null if unset.

      - `mount_path: string`

        Full path of the copied file in the sandbox.

      - `region: string`

        AWS Region of the bucket.

      - `s3_uri: string`

        The S3 object, with `{session_id}` filled in.

      - `updated_at: string`

        When the resource was last updated.

        format: date-time

    - `BetaManagedAgentsSandboxPathResource object`

      A folder or file that the session's sandbox already holds.

      - `type: "sandbox_path"`

      - `id: string`

        Unique identifier of the resource.

        pattern: ^sesrsc_(local_)?01[1-9A-HJ-NP-Za-km-z]{22}$

      - `created_at: string`

        When the resource was created.

        format: date-time

      - `description: string or null`

        What the path holds. Null if unset.

      - `instructions: string or null`

        How the agent should use the path. Null if unset.

      - `is_output: boolean`

        Whether the agent writes finished work here.

      - `path: string`

        Absolute path of the folder or file.

      - `updated_at: string`

        When the resource was last updated.

        format: date-time

  - `stats: BetaManagedAgentsSessionStats`

    Timing statistics for the session.

    - `active_seconds: optional number`

      Cumulative time in seconds the session spent in `running` status. Excludes idle time.

      format: double

    - `duration_seconds: optional number`

      Elapsed time since session creation in seconds. For terminated sessions, frozen at the final update.

      format: double

  - `status: "rescheduling" or "running" or "idle" or "terminated"`

    Current status of the session.

    - `"rescheduling"`

      Transient error occurred, retrying automatically.

    - `"running"`

      Agent is actively executing.

    - `"idle"`

      Agent is waiting for input, including user messages or tool confirmations. Sessions start in idle.

    - `"terminated"`

      Session has ended, either due to an error or completion.

  - `title: string or null`

    Human-readable session title. Null until set.

  - `updated_at: string`

    When the session was last updated.

    format: date-time

  - `usage: BetaManagedAgentsSessionUsage`

    Cumulative token usage for the session.

    - `active_seconds: optional number`

      Cumulative time in seconds during which the session had at least one thread in running status. Overlapping activity from concurrent threads is counted once, unlike `stats.active_seconds`, which sums each thread's own active time. This is the duration the session's runtime cost is priced on.

      format: double

    - `cache_creation: optional BetaManagedAgentsCacheCreationUsage`

      Tokens used to create prompt cache entries, broken down by cache TTL.

      - `ephemeral_1h_input_tokens: optional number`

        Tokens used to create 1-hour ephemeral cache entries.

        format: int64

      - `ephemeral_5m_input_tokens: optional number`

        Tokens used to create 5-minute ephemeral cache entries.

        format: int64

    - `cache_read_input_tokens: optional number`

      Total tokens read from prompt cache.

      format: int64

    - `input_tokens: optional number`

      Total input tokens consumed across all turns.

      format: int64

    - `list_cost: optional BetaMonetaryAmount or null`

      Cumulative list cost of the session across all turns, priced at public list rates. Absent until cost tracking is available for the session.

    - `output_tokens: optional number`

      Total output tokens generated across all turns.

      format: int64

    - `server_tool_use: optional BetaManagedAgentsServerToolUsage or null`

      Cumulative server-executed tool usage across all turns. Absent until server-tool tracking is available for the session.

      - `web_fetch_requests: optional number`

        Number of server-executed web fetch requests.

        format: int32

      - `web_search_requests: optional number`

        Number of server-executed web search requests.

        format: int32

  - `working_directory: string`

    Absolute path in the sandbox where the session's built-in tools start.

  - `execution_identity: optional BetaManagedAgentsBedrockExecutionIdentity or null`

    The IAM role that the session runs as, as an object: `{"type": "aws_role", "role_arn": "<role ARN>"}`. The role is set when the session is created and does not change. It is not the execution role of the sandbox that `environment_id` names. This field is null only for a session that was stored with no role, which no request can create.

    - `BetaManagedAgentsAWSRoleExecutionIdentity object`

      An AWS IAM role principal as returned in API responses.

      - `type: "aws_role"`

      - `role_arn: string`

        The IAM role's ARN.

#### Example

```bash
curl https://bedrock.$AWS_REGION.amazonaws.com/anthropic/v1/sessions/$SESSION_ID \
    -H 'Content-Type: application/json' \
    -H 'anthropic-version: 2026-10-21' \
    -H 'anthropic-beta: managed-agents-2026-04-01' \
    --aws-sigv4 "aws:amz:$AWS_REGION:bedrock" \
    --user "$AWS_ACCESS_KEY_ID:$AWS_SECRET_ACCESS_KEY" \
    -H "x-amz-security-token: $AWS_SESSION_TOKEN" \
    -d '{
          "title": "Claim 2291"
        }'
```

##### Response (200)

```json
{
  "id": "sesn_011CZkZAtmR3yMPDzynEDxu7",
  "agent": {
    "id": "agent_011CZkYpogX7uDKUyvBTophP",
    "description": "A general-purpose starter agent.",
    "mcp_servers": [],
    "model": {
      "id": "us.anthropic.claude-sonnet-5-5",
      "effort": {
        "type": "low"
      },
      "inference_geo": "inference_geo",
      "speed": "standard"
    },
    "multiagent": null,
    "name": "My First Agent",
    "skills": [
      {
        "path": "/opt/company-skills",
        "type": "sandbox_path"
      }
    ],
    "system": "You are a general-purpose agent that can research, write code, run commands, and use connected tools to complete the user's task end to end.",
    "tools": [
      {
        "configs": [],
        "default_config": {
          "enabled": true,
          "permission_policy": {
            "type": "always_ask"
          }
        },
        "type": "agent_toolset_20260401"
      }
    ],
    "type": "agent",
    "version": 1
  },
  "archived_at": null,
  "budget": null,
  "created_at": "2026-03-15T10:00:00Z",
  "created_by": {
    "arn": "arn:aws:iam::111122223333:role/ExampleRole",
    "role_id": "AROAEXAMPLEID",
    "type": "role_actor"
  },
  "environment_id": "arn:aws:bedrock-agentcore:us-east-1:111122223333:runtime/example-sandbox-a1b2c3d4e5",
  "metadata": {
    "foo": "bar"
  },
  "outcome_evaluations": [],
  "resource_arn": null,
  "resources": [
    {
      "id": "sesrsc_011CZkZB2nPq8yVxKdE4wQ1b",
      "created_at": "2026-03-15T10:00:00Z",
      "description": "The finished claim report",
      "instructions": null,
      "is_output": true,
      "mount_as": "read_write",
      "mount_path": "/mnt/outputs",
      "region": "us-east-1",
      "s3_uri": "s3://acme-agents/outputs/sesn_011CZkZAtmR3yMPDzynEDxu7/",
      "type": "s3_mount",
      "updated_at": "2026-03-15T10:00:00Z"
    }
  ],
  "stats": {
    "active_seconds": 0,
    "duration_seconds": 0
  },
  "status": "idle",
  "title": "Claim 2291",
  "type": "session",
  "updated_at": "2026-03-15T10:00:00Z",
  "usage": {
    "active_seconds": 0,
    "cache_creation": {
      "ephemeral_1h_input_tokens": 0,
      "ephemeral_5m_input_tokens": 0
    },
    "cache_read_input_tokens": 0,
    "input_tokens": 0,
    "list_cost": {
      "amount": "2500",
      "currency": "USD"
    },
    "output_tokens": 0,
    "server_tool_use": {
      "web_fetch_requests": 0,
      "web_search_requests": 3
    }
  },
  "working_directory": "/mnt/workspace",
  "execution_identity": {
    "role_arn": "arn:aws:iam::111122223333:role/ExampleRole",
    "type": "aws_role"
  }
}
```

### Delete Session

**DELETE** `/anthropic/v1/sessions/{session_id}`

Delete Session

#### Path parameters

- `session_id: string`

  Unique identifier of the session to delete.

#### Headers

- `"anthropic-version": optional string`

  The version of the Claude API you want to use.

  Read more about versioning and our version history [here](https://platform.claude.com/docs/en/api/versioning?sdk=http).

- `"anthropic-beta": optional array of AnthropicBeta`

  This endpoint is in beta: requests must send `managed-agents-2026-04-01` in this header.

  - `string`

  - `"computer-use-2024-10-22"`

  - `"computer-use-2025-01-24"`

  - `"output-128k-2025-02-19"`

  - `"mcp-client-2025-04-04"`

  - `"mcp-client-2025-11-20"`

  - `"dev-full-thinking-2025-05-14"`

  - `"interleaved-thinking-2025-05-14"`

  - `"code-execution-2025-05-22"`

  - `"context-1m-2025-08-07"`

  - `"context-management-2025-06-27"`

  - `"model-context-window-exceeded-2025-08-26"`

  - `"fast-mode-2026-02-01"`

  - `"output-300k-2026-03-24"`

  - `"user-profiles-2026-03-24"`

  - `"user-profiles-2026-08-18"`

  - `"user-profiles-2026-09-04"`

  - `"advisor-tool-2026-03-01"`

  - `"managed-agents-2026-04-01"`

  - `"dreaming-2026-04-21"`

  - `"thinking-token-count-2026-05-13"`

  - `"server-side-fallback-2026-06-01"`

  - `"server-side-fallback-2026-07-01"`

  - `"fallback-credit-2026-06-01"`

  - `"fallback-credit-2026-07-01"`

  - `"agent-memory-2026-07-22"`

  - `"mid-conversation-tool-changes-2026-07-01"`

  - `"compact-2026-01-12"`

  - `"computer-use-2025-11-24"`

  - `"mcp-tunnels-2026-06-22"`

  - `"structured-outputs-2025-11-13"`

  - `"task-budgets-2026-03-13"`

  - `"thinking-display-updates-2026-08-18"`

  - `"mid-conversation-output-config-2026-07-01"`

  - `"thinking-binding-controls-2026-08-01"`

  - `"mid-conversation-system-clear-at-2026-08-21"`

  - `"compact-2026-09-04"`

  - `"inline-tools-2026-09-15"`

  - `"mcp-client-2026-09-15"`

  - `"ce-plugins-2026-09-01"`

  - `"spend-limit-reads-2026-09-26"`

  - `"telemetry-destinations-2026-08-11"`

  - `"webhooks-2026-10-07"`

  - `"admin-user-sign-out-2026-10-08"`

  - `"message-threads-2026-08-12"`

  - `"analytics-usage-cost-2026-08-24"`

  - `"experimental-claude-tag-2026-10-21"`

  - `"admin-ip-allowlist-2026-10-22"`

  - `"ce-claude-code-managed-settings-2026-10-06"`

  - `"ce-connectors-2026-09-16"`

  - `"ce-project-tags-2026-10-09"`

  - `"efs-2026-10-01"`

  - `"google-managed-data-controls-2026-09-01"`

  - `"mcp-client-2026-11-21"`

  - `"platform-efs-attestation-2026-11-05"`

  - `"resumption-2026-10-08"`

  - `"thinking-display-titles-2026-12-01"`

  - `"user-profiles-billing-2026-10-01"`

#### Returns

- `BetaManagedAgentsDeletedSession object`

  Confirmation that a `session` has been permanently deleted.

  - `type: "session_deleted"`

  - `session_id: string`

    ID of the deleted session.

  - `id: string`

    **Deprecated**: Use `session_id` instead.

#### Example

```bash
curl https://bedrock.$AWS_REGION.amazonaws.com/anthropic/v1/sessions/$SESSION_ID \
    -X DELETE \
    -H 'anthropic-version: 2026-10-21' \
    -H 'anthropic-beta: managed-agents-2026-04-01' \
    --aws-sigv4 "aws:amz:$AWS_REGION:bedrock" \
    --user "$AWS_ACCESS_KEY_ID:$AWS_SECRET_ACCESS_KEY" \
    -H "x-amz-security-token: $AWS_SESSION_TOKEN"
```

##### Response (200)

```json
{
  "id": "sesn_011CZkZAtmR3yMPDzynEDxu7",
  "session_id": "sesn_011CZkZAtmR3yMPDzynEDxu7",
  "type": "session_deleted"
}
```

### Archive Session

**POST** `/anthropic/v1/sessions/{session_id}/archive`

Archive Session

#### Path parameters

- `session_id: string`

  Unique identifier of the session to archive.

#### Headers

- `"anthropic-version": optional string`

  The version of the Claude API you want to use.

  Read more about versioning and our version history [here](https://platform.claude.com/docs/en/api/versioning?sdk=http).

- `"anthropic-beta": optional array of AnthropicBeta`

  This endpoint is in beta: requests must send `managed-agents-2026-04-01` in this header.

  - `string`

  - `"computer-use-2024-10-22"`

  - `"computer-use-2025-01-24"`

  - `"output-128k-2025-02-19"`

  - `"mcp-client-2025-04-04"`

  - `"mcp-client-2025-11-20"`

  - `"dev-full-thinking-2025-05-14"`

  - `"interleaved-thinking-2025-05-14"`

  - `"code-execution-2025-05-22"`

  - `"context-1m-2025-08-07"`

  - `"context-management-2025-06-27"`

  - `"model-context-window-exceeded-2025-08-26"`

  - `"fast-mode-2026-02-01"`

  - `"output-300k-2026-03-24"`

  - `"user-profiles-2026-03-24"`

  - `"user-profiles-2026-08-18"`

  - `"user-profiles-2026-09-04"`

  - `"advisor-tool-2026-03-01"`

  - `"managed-agents-2026-04-01"`

  - `"dreaming-2026-04-21"`

  - `"thinking-token-count-2026-05-13"`

  - `"server-side-fallback-2026-06-01"`

  - `"server-side-fallback-2026-07-01"`

  - `"fallback-credit-2026-06-01"`

  - `"fallback-credit-2026-07-01"`

  - `"agent-memory-2026-07-22"`

  - `"mid-conversation-tool-changes-2026-07-01"`

  - `"compact-2026-01-12"`

  - `"computer-use-2025-11-24"`

  - `"mcp-tunnels-2026-06-22"`

  - `"structured-outputs-2025-11-13"`

  - `"task-budgets-2026-03-13"`

  - `"thinking-display-updates-2026-08-18"`

  - `"mid-conversation-output-config-2026-07-01"`

  - `"thinking-binding-controls-2026-08-01"`

  - `"mid-conversation-system-clear-at-2026-08-21"`

  - `"compact-2026-09-04"`

  - `"inline-tools-2026-09-15"`

  - `"mcp-client-2026-09-15"`

  - `"ce-plugins-2026-09-01"`

  - `"spend-limit-reads-2026-09-26"`

  - `"telemetry-destinations-2026-08-11"`

  - `"webhooks-2026-10-07"`

  - `"admin-user-sign-out-2026-10-08"`

  - `"message-threads-2026-08-12"`

  - `"analytics-usage-cost-2026-08-24"`

  - `"experimental-claude-tag-2026-10-21"`

  - `"admin-ip-allowlist-2026-10-22"`

  - `"ce-claude-code-managed-settings-2026-10-06"`

  - `"ce-connectors-2026-09-16"`

  - `"ce-project-tags-2026-10-09"`

  - `"efs-2026-10-01"`

  - `"google-managed-data-controls-2026-09-01"`

  - `"mcp-client-2026-11-21"`

  - `"platform-efs-attestation-2026-11-05"`

  - `"resumption-2026-10-08"`

  - `"thinking-display-titles-2026-12-01"`

  - `"user-profiles-billing-2026-10-01"`

#### Returns

- `BetaManagedAgentsBedrockSession object`

  A Managed Agents `session` on Amazon Bedrock.

  - `type: "session"`

  - `id: string`

    Unique identifier of the session.

    maxLength: 64, pattern: ^sesn_(local_)?01[1-9A-HJ-NP-Za-km-z]{22,}$

  - `agent: BetaManagedAgentsBedrockSessionAgent`

    The session's copy of its agent.

    - `type: "agent"`

    - `id: string`

      Unique identifier of the agent.

    - `description: string or null`

      Description of what the agent does. Null if unset.

    - `mcp_servers: array of BetaManagedAgentsGatewayMCPServer`

      MCP servers the agent connects to.

      - `BetaManagedAgentsAWSAgentCoreGatewayMCPServer object`

        MCP server connection through an Amazon Bedrock AgentCore gateway as returned in API responses.

        - `type: "aws_agentcore_gateway"`

        - `gateway_arn: string`

          ARN of the gateway.

        - `name: string`

          Unique name of this server, referenced by mcp_toolset configurations.

    - `model: BetaManagedAgentsModelConfig`

      Model the agent uses.

      - `id: BetaManagedAgentsModel`

        The model that will power your agent.

        See [models](https://docs.anthropic.com/en/docs/models-overview) for additional details and options.

        - `"claude-opus-5-6"`

          Powerful intelligence for coding, knowledge work, and long-running agents

        - `"claude-sonnet-5-6"`

          Efficient model for coding and agents

        - `"claude-fable-5-2"`

          Built for the most ambitious work in coding, enterprise workflows, and the sciences

        - `"claude-haiku-5-5"`

          Fastest model for high-volume, real-time tasks

        - `"claude-sonnet-5-5"`

          Efficient model for coding and agents

        - `"claude-opus-5-5"`

          Powerful intelligence for coding, knowledge work, and long-running agents

        - `"claude-fable-5-1"`

          Frontier intelligence for ambitious tasks across coding, scientific discovery, and enterprise workflows

        - `"claude-sonnet-5"`

          Efficient model for coding and agents

        - `"claude-fable-5"`

          Next generation of intelligence for the hardest knowledge work and coding problems

        - `"claude-opus-5"`

          Powerful intelligence for long-running agents and coding

        - `"claude-opus-4-8"`

          Powerful intelligence for long-running agents and coding

        - `"claude-opus-4-7"`

          Powerful intelligence for long-running agents and coding

        - `"claude-opus-4-6"`

          Powerful intelligence for long-running agents and coding

        - `"claude-sonnet-4-6"`

          Best combination of speed and intelligence

        - `"claude-haiku-4-5"`

        - `"claude-haiku-4-5-20251001"`

        - `"claude-opus-4-5"`

          **Deprecated**: Will reach end-of-life on January 22, 2027. Please migrate to claude-opus-5-5. Visit https://docs.anthropic.com/en/docs/resources/model-deprecations for more information.

          Powerful intelligence for long-running agents and coding

        - `"claude-opus-4-5-20251101"`

          **Deprecated**: Will reach end-of-life on January 22, 2027. Please migrate to claude-opus-5-5. Visit https://docs.anthropic.com/en/docs/resources/model-deprecations for more information.

          Powerful intelligence for long-running agents and coding

        - `string`

      - `effort: optional BetaManagedAgentsEffortLow or BetaManagedAgentsEffortMedium or BetaManagedAgentsEffortHigh or 2 more`

        How hard Claude works on each inference call. One of `low`, `medium`, `high`, `xhigh`, `max`. Always present; resolved to the per-model default at save time when not supplied.

        - `BetaManagedAgentsEffortLow object`

          Low effort. Favors latency over reasoning depth.

          - `type: "low"`

        - `BetaManagedAgentsEffortMedium object`

          Medium effort. Balances latency and reasoning depth.

          - `type: "medium"`

        - `BetaManagedAgentsEffortHigh object`

          High effort. Favors reasoning depth.

          - `type: "high"`

        - `BetaManagedAgentsEffortXHigh object`

          Extra-high effort. Not all models accept this level.

          - `type: "xhigh"`

        - `BetaManagedAgentsEffortMax object`

          Maximum effort. Favors reasoning depth over latency.

          - `type: "max"`

      - `inference_geo: optional string`

        Geographic region for model inference. When unset, requests fall through to the workspace's default_inference_geo.

      - `speed: optional "standard" or "fast"`

        Inference speed mode. `fast` provides significantly faster output token generation at premium pricing. Defaults to `standard`. Not all models support `fast`; invalid combinations are rejected at create time.

        - `"standard"`

        - `"fast"`

    - `multiagent: BetaManagedAgentsBedrockSessionMultiagent or null`

      Resolved multiagent orchestration configuration. Null when the agent is single-threaded.

      - `BetaManagedAgentsBedrockSessionMultiagentCoordinator object`

        Resolved coordinator topology with full agent definitions for each roster member.

        - `type: "coordinator"`

        - `agents: array of BetaManagedAgentsBedrockSessionRosterEntry`

          Full `agent` definitions the coordinator may spawn as session threads.

          - `BetaManagedAgentsBedrockSessionThreadAgent object`

            Resolved `agent` definition for a single `session_thread` on Amazon Bedrock. Snapshot of the agent at thread creation time. The multiagent roster is not repeated here; read it from the session's `agent`.

            - `type: "agent"`

            - `id: string`

              Unique identifier of the agent.

            - `description: string or null`

              Description of what the agent does. Null if unset.

            - `mcp_servers: array of BetaManagedAgentsGatewayMCPServer`

              MCP servers the agent connects to.

              - `BetaManagedAgentsAWSAgentCoreGatewayMCPServer object`

                MCP server connection through an Amazon Bedrock AgentCore gateway as returned in API responses.

            - `model: BetaManagedAgentsModelConfig`

              Model the agent uses.

            - `name: string`

              Human-readable name of the agent.

            - `skills: array of BetaManagedAgentsSandboxSkill`

              Folders of skills available to the agent, with `{session_id}` filled in.

              - `BetaManagedAgentsSandboxPathSkill object`

                A folder in the session's sandbox that contains skills, as returned in API responses.

                - `type: "sandbox_path"`

                - `path: string`

                  Absolute path of the folder.

              - `BetaManagedAgentsS3MountSkill object`

                An S3 folder that contains skills, as returned in API responses.

                - `type: "s3_mount"`

                - `mount_path: string`

                  Where the folder is mounted in the sandbox.

                - `region: string`

                  AWS Region of the bucket.

                - `s3_uri: string`

                  The S3 folder, with exactly one trailing `/`. `{session_id}` is returned as written.

            - `system: string or null`

              System prompt. Null if unset.

            - `tools: array of BetaManagedAgentsBedrockAgentTool`

              Tool configurations available to the agent.

              - `BetaManagedAgentsAgentToolset20260401 object`

                - `type: "agent_toolset_20260401"`

                - `configs: array of BetaManagedAgentsAgentToolConfig`

                  - `BetaManagedAgentsBashToolConfig object`

                    Configuration for the bash tool.

                    - `type: "bash"`

                    - `enabled: boolean`

                    - `name: "bash"`

                    - `permission_policy: BetaManagedAgentsAlwaysAllowPolicy or BetaManagedAgentsAlwaysAskPolicy or BetaManagedAgentsAutoPolicy`

                      Permission policy for tool execution.

                      - `BetaManagedAgentsAlwaysAllowPolicy object`

                        Tool calls are automatically approved without user confirmation.

                        - `type: "always_allow"`

                      - `BetaManagedAgentsAlwaysAskPolicy object`

                        Tool calls require user confirmation before execution.

                        - `type: "always_ask"`

                      - `BetaManagedAgentsAutoPolicy object`

                        The server decides each tool call individually: it judges, from the tool, its input, and the session content so far, whether the call is safe to execute or high-risk, and evaluates it to allow when judged safe and to deny when judged high-risk. A call the server cannot reach a judgement on evaluates to ask, or for some causes to deny, for example when the organization is out of credits or has reached a spend limit.

                        - `type: "auto"`

                  - `BetaManagedAgentsEditToolConfig object`

                    Configuration for the edit tool.

                    - `type: "edit"`

                    - `enabled: boolean`

                    - `name: "edit"`

                    - `permission_policy: BetaManagedAgentsAlwaysAllowPolicy or BetaManagedAgentsAlwaysAskPolicy or BetaManagedAgentsAutoPolicy`

                      Permission policy for tool execution.

                      - `BetaManagedAgentsAlwaysAllowPolicy object`

                        Tool calls are automatically approved without user confirmation.

                      - `BetaManagedAgentsAlwaysAskPolicy object`

                        Tool calls require user confirmation before execution.

                      - `BetaManagedAgentsAutoPolicy object`

                        The server decides each tool call individually: it judges, from the tool, its input, and the session content so far, whether the call is safe to execute or high-risk, and evaluates it to allow when judged safe and to deny when judged high-risk. A call the server cannot reach a judgement on evaluates to ask, or for some causes to deny, for example when the organization is out of credits or has reached a spend limit.

                  - `BetaManagedAgentsReadToolConfig object`

                    Configuration for the read tool.

                    - `type: "read"`

                    - `enabled: boolean`

                    - `name: "read"`

                    - `permission_policy: BetaManagedAgentsAlwaysAllowPolicy or BetaManagedAgentsAlwaysAskPolicy or BetaManagedAgentsAutoPolicy`

                      Permission policy for tool execution.

                      - `BetaManagedAgentsAlwaysAllowPolicy object`

                        Tool calls are automatically approved without user confirmation.

                      - `BetaManagedAgentsAlwaysAskPolicy object`

                        Tool calls require user confirmation before execution.

                      - `BetaManagedAgentsAutoPolicy object`

                        The server decides each tool call individually: it judges, from the tool, its input, and the session content so far, whether the call is safe to execute or high-risk, and evaluates it to allow when judged safe and to deny when judged high-risk. A call the server cannot reach a judgement on evaluates to ask, or for some causes to deny, for example when the organization is out of credits or has reached a spend limit.

                  - `BetaManagedAgentsWriteToolConfig object`

                    Configuration for the write tool.

                    - `type: "write"`

                    - `enabled: boolean`

                    - `name: "write"`

                    - `permission_policy: BetaManagedAgentsAlwaysAllowPolicy or BetaManagedAgentsAlwaysAskPolicy or BetaManagedAgentsAutoPolicy`

                      Permission policy for tool execution.

                      - `BetaManagedAgentsAlwaysAllowPolicy object`

                        Tool calls are automatically approved without user confirmation.

                      - `BetaManagedAgentsAlwaysAskPolicy object`

                        Tool calls require user confirmation before execution.

                      - `BetaManagedAgentsAutoPolicy object`

                        The server decides each tool call individually: it judges, from the tool, its input, and the session content so far, whether the call is safe to execute or high-risk, and evaluates it to allow when judged safe and to deny when judged high-risk. A call the server cannot reach a judgement on evaluates to ask, or for some causes to deny, for example when the organization is out of credits or has reached a spend limit.

                  - `BetaManagedAgentsGlobToolConfig object`

                    Configuration for the glob tool.

                    - `type: "glob"`

                    - `enabled: boolean`

                    - `name: "glob"`

                    - `permission_policy: BetaManagedAgentsAlwaysAllowPolicy or BetaManagedAgentsAlwaysAskPolicy or BetaManagedAgentsAutoPolicy`

                      Permission policy for tool execution.

                      - `BetaManagedAgentsAlwaysAllowPolicy object`

                        Tool calls are automatically approved without user confirmation.

                      - `BetaManagedAgentsAlwaysAskPolicy object`

                        Tool calls require user confirmation before execution.

                      - `BetaManagedAgentsAutoPolicy object`

                        The server decides each tool call individually: it judges, from the tool, its input, and the session content so far, whether the call is safe to execute or high-risk, and evaluates it to allow when judged safe and to deny when judged high-risk. A call the server cannot reach a judgement on evaluates to ask, or for some causes to deny, for example when the organization is out of credits or has reached a spend limit.

                  - `BetaManagedAgentsGrepToolConfig object`

                    Configuration for the grep tool.

                    - `type: "grep"`

                    - `enabled: boolean`

                    - `name: "grep"`

                    - `permission_policy: BetaManagedAgentsAlwaysAllowPolicy or BetaManagedAgentsAlwaysAskPolicy or BetaManagedAgentsAutoPolicy`

                      Permission policy for tool execution.

                      - `BetaManagedAgentsAlwaysAllowPolicy object`

                        Tool calls are automatically approved without user confirmation.

                      - `BetaManagedAgentsAlwaysAskPolicy object`

                        Tool calls require user confirmation before execution.

                      - `BetaManagedAgentsAutoPolicy object`

                        The server decides each tool call individually: it judges, from the tool, its input, and the session content so far, whether the call is safe to execute or high-risk, and evaluates it to allow when judged safe and to deny when judged high-risk. A call the server cannot reach a judgement on evaluates to ask, or for some causes to deny, for example when the organization is out of credits or has reached a spend limit.

                  - `BetaManagedAgentsWebFetchToolConfig object`

                    Configuration for the web_fetch tool.

                    - `type: "web_fetch"`

                    - `enabled: boolean`

                    - `name: "web_fetch"`

                    - `permission_policy: BetaManagedAgentsAlwaysAllowPolicy or BetaManagedAgentsAlwaysAskPolicy or BetaManagedAgentsAutoPolicy`

                      Permission policy for tool execution.

                      - `BetaManagedAgentsAlwaysAllowPolicy object`

                        Tool calls are automatically approved without user confirmation.

                      - `BetaManagedAgentsAlwaysAskPolicy object`

                        Tool calls require user confirmation before execution.

                      - `BetaManagedAgentsAutoPolicy object`

                        The server decides each tool call individually: it judges, from the tool, its input, and the session content so far, whether the call is safe to execute or high-risk, and evaluates it to allow when judged safe and to deny when judged high-risk. A call the server cannot reach a judgement on evaluates to ask, or for some causes to deny, for example when the organization is out of credits or has reached a spend limit.

                    - `url_sources: BetaManagedAgentsWebFetchURLSources or null`

                      Which sources contribute URLs the tool may fetch, always in the object form. Null when not set, which allows every source.

                      - `client_tool_results: BetaManagedAgentsWebFetchURLSourceToolFilter or null`

                        Which custom tools' results contribute URLs that may be fetched. Null when not set, which allows every custom tool's results.

                        - `BetaManagedAgentsWebFetchURLSourceAll object`

                          Every URL from this source may be fetched. This is the default.

                          - `type: "all"`

                        - `BetaManagedAgentsWebFetchURLSourceNone object`

                          This source contributes no URLs that may be fetched.

                          - `type: "none"`

                        - `BetaManagedAgentsWebFetchURLSourceOnly object`

                          Only the named tools' results contribute URLs that may be fetched.

                          - `type: "only"`

                          - `tools: array of BetaManagedAgentsWebFetchURLSourceToolReference`

                            The tools whose results contribute. Between 1 and 128 entries, each with a different name. An empty list is rejected; use "none" to allow no tool's results.

                            - `type: "tool_reference"`

                              Must be "tool_reference".

                            - `name: string`

                              Name of the tool. Compared exactly, so upper and lower case letters are different.

                              minLength: 1, maxLength: 128

                        - `BetaManagedAgentsWebFetchURLSourceExcept object`

                          Every tool's results contribute URLs that may be fetched, except the named tools' results.

                          - `type: "except"`

                          - `tools: array of BetaManagedAgentsWebFetchURLSourceToolReference`

                            The tools whose results do not contribute. Between 1 and 128 entries, each with a different name. An empty list is rejected; use "all" to leave out no tool's results.

                            - `type: "tool_reference"`

                              Must be "tool_reference".

                            - `name: string`

                              Name of the tool. Compared exactly, so upper and lower case letters are different.

                              minLength: 1, maxLength: 128

                      - `server_tool_results: BetaManagedAgentsWebFetchURLSourceToolFilter or null`

                        Which of the web_search and web_fetch tools' results contribute URLs that may be fetched. Null when not set, which allows both.

                      - `user_input: BetaManagedAgentsWebFetchURLSourceUserInput or null`

                        Whether URLs in the text of user messages may be fetched. Null when not set, which allows them.

                        - `BetaManagedAgentsWebFetchURLSourceAll object`

                          Every URL from this source may be fetched. This is the default.

                        - `BetaManagedAgentsWebFetchURLSourceNone object`

                          This source contributes no URLs that may be fetched.

                    - `allowed_domains: optional array of string`

                    - `blocked_domains: optional array of string`

                    - `max_content_tokens: optional number or null`

                      format: int32

                  - `BetaManagedAgentsWebSearchToolConfig object`

                    Configuration for the web_search tool.

                    - `type: "web_search"`

                    - `enabled: boolean`

                    - `name: "web_search"`

                    - `permission_policy: BetaManagedAgentsAlwaysAllowPolicy or BetaManagedAgentsAlwaysAskPolicy or BetaManagedAgentsAutoPolicy`

                      Permission policy for tool execution.

                      - `BetaManagedAgentsAlwaysAllowPolicy object`

                        Tool calls are automatically approved without user confirmation.

                      - `BetaManagedAgentsAlwaysAskPolicy object`

                        Tool calls require user confirmation before execution.

                      - `BetaManagedAgentsAutoPolicy object`

                        The server decides each tool call individually: it judges, from the tool, its input, and the session content so far, whether the call is safe to execute or high-risk, and evaluates it to allow when judged safe and to deny when judged high-risk. A call the server cannot reach a judgement on evaluates to ask, or for some causes to deny, for example when the organization is out of credits or has reached a spend limit.

                    - `allowed_domains: optional array of string`

                    - `blocked_domains: optional array of string`

                    - `user_location: optional BetaManagedAgentsUserLocation or null`

                      Approximate user location for search result localization.

                      - `type: "approximate"`

                        Location precision. Only "approximate" is supported.

                      - `city: optional string or null`

                        City name.

                        minLength: 1, maxLength: 255

                      - `country: optional string or null`

                        Two-letter ISO 3166-1 country code, uppercase.

                        pattern: ^[A-Z]{2}$

                      - `region: optional string or null`

                        Region or state name.

                        minLength: 1, maxLength: 255

                      - `timezone: optional string or null`

                        IANA timezone identifier, e.g. "America/Los_Angeles".

                        minLength: 1, maxLength: 255

                - `default_config: BetaManagedAgentsAgentToolsetDefaultConfig`

                  Resolved default configuration for agent tools.

                  - `enabled: boolean`

                  - `permission_policy: BetaManagedAgentsAlwaysAllowPolicy or BetaManagedAgentsAlwaysAskPolicy or BetaManagedAgentsAutoPolicy`

                    Permission policy for tool execution.

                    - `BetaManagedAgentsAlwaysAllowPolicy object`

                      Tool calls are automatically approved without user confirmation.

                    - `BetaManagedAgentsAlwaysAskPolicy object`

                      Tool calls require user confirmation before execution.

                    - `BetaManagedAgentsAutoPolicy object`

                      The server decides each tool call individually: it judges, from the tool, its input, and the session content so far, whether the call is safe to execute or high-risk, and evaluates it to allow when judged safe and to deny when judged high-risk. A call the server cannot reach a judgement on evaluates to ask, or for some causes to deny, for example when the organization is out of credits or has reached a spend limit.

              - `BetaManagedAgentsMCPToolset object`

                - `type: "mcp_toolset"`

                - `configs: array of BetaManagedAgentsMCPToolConfig`

                  - `enabled: boolean`

                  - `name: string`

                  - `permission_policy: BetaManagedAgentsAlwaysAllowPolicy or BetaManagedAgentsAlwaysAskPolicy or BetaManagedAgentsAutoPolicy`

                    Permission policy for tool execution.

                    - `BetaManagedAgentsAlwaysAllowPolicy object`

                      Tool calls are automatically approved without user confirmation.

                    - `BetaManagedAgentsAlwaysAskPolicy object`

                      Tool calls require user confirmation before execution.

                    - `BetaManagedAgentsAutoPolicy object`

                      The server decides each tool call individually: it judges, from the tool, its input, and the session content so far, whether the call is safe to execute or high-risk, and evaluates it to allow when judged safe and to deny when judged high-risk. A call the server cannot reach a judgement on evaluates to ask, or for some causes to deny, for example when the organization is out of credits or has reached a spend limit.

                - `default_config: BetaManagedAgentsMCPToolsetDefaultConfig`

                  Resolved default configuration for all tools from an MCP server.

                  - `enabled: boolean`

                  - `permission_policy: BetaManagedAgentsAlwaysAllowPolicy or BetaManagedAgentsAlwaysAskPolicy or BetaManagedAgentsAutoPolicy`

                    Permission policy for tool execution.

                    - `BetaManagedAgentsAlwaysAllowPolicy object`

                      Tool calls are automatically approved without user confirmation.

                    - `BetaManagedAgentsAlwaysAskPolicy object`

                      Tool calls require user confirmation before execution.

                    - `BetaManagedAgentsAutoPolicy object`

                      The server decides each tool call individually: it judges, from the tool, its input, and the session content so far, whether the call is safe to execute or high-risk, and evaluates it to allow when judged safe and to deny when judged high-risk. A call the server cannot reach a judgement on evaluates to ask, or for some causes to deny, for example when the organization is out of credits or has reached a spend limit.

                - `mcp_server_name: string`

              - `BetaManagedAgentsCustomTool object`

                A custom tool as returned in API responses.

                - `type: "custom"`

                - `description: string`

                - `input_schema: BetaManagedAgentsCustomToolInputSchema`

                  JSON Schema for custom tool input parameters.

                  - `type: "object"`

                  - `properties: optional map[unknown] or null`

                  - `required: optional array of string or null`

                - `name: string`

                - `permission_policy: optional BetaManagedAgentsAlwaysAllowPolicy or BetaManagedAgentsAlwaysAskPolicy or BetaManagedAgentsAutoPolicy`

                  Permission policy for this tool. Can be absent when none was set, which means always_allow.

                  - `BetaManagedAgentsAlwaysAllowPolicy object`

                    Tool calls are automatically approved without user confirmation.

                  - `BetaManagedAgentsAlwaysAskPolicy object`

                    Tool calls require user confirmation before execution.

                  - `BetaManagedAgentsAutoPolicy object`

                    The server decides each tool call individually: it judges, from the tool, its input, and the session content so far, whether the call is safe to execute or high-risk, and evaluates it to allow when judged safe and to deny when judged high-risk. A call the server cannot reach a judgement on evaluates to ask, or for some causes to deny, for example when the organization is out of credits or has reached a spend limit.

              - `BetaManagedAgentsMemoryToolset20261030 object`

                The memory toolset of an agent, with every default filled in.

                - `type: "memory_toolset_20261030"`

                - `configs: array of BetaManagedAgentsMemoryToolConfig`

                  The entries the request sent, in its order. Empty if it sent none.

                  - `type: BetaManagedAgentsMemoryToolName`

                    The same value as `name`.

                    - `"memory_list"`

                    - `"memory_read"`

                    - `"memory_search"`

                    - `"memory_write"`

                    - `"memory_str_replace"`

                    - `"memory_append"`

                    - `"memory_delete"`

                  - `enabled: boolean`

                  - `name: BetaManagedAgentsMemoryToolName`

                    Memory tool identifier. `memory_list`, `memory_read` and `memory_search` read. `memory_write`, `memory_str_replace`, `memory_append` and `memory_delete` write.

                  - `permission_policy: BetaManagedAgentsAlwaysAllowPolicy or BetaManagedAgentsAlwaysAskPolicy or BetaManagedAgentsAutoPolicy`

                    Permission policy for tool execution.

                    - `BetaManagedAgentsAlwaysAllowPolicy object`

                      Tool calls are automatically approved without user confirmation.

                    - `BetaManagedAgentsAlwaysAskPolicy object`

                      Tool calls require user confirmation before execution.

                    - `BetaManagedAgentsAutoPolicy object`

                      The server decides each tool call individually: it judges, from the tool, its input, and the session content so far, whether the call is safe to execute or high-risk, and evaluates it to allow when judged safe and to deny when judged high-risk. A call the server cannot reach a judgement on evaluates to ask, or for some causes to deny, for example when the organization is out of credits or has reached a spend limit.

                - `default_config: BetaManagedAgentsAgentToolsetDefaultConfig`

                  Resolved default configuration for agent tools.

            - `version: number`

              Version of the agent the snapshot was taken from.

              format: int32

    - `name: string`

      Human-readable name of the agent.

    - `skills: array of BetaManagedAgentsSandboxSkill`

      Folders of skills available to the agent, with `{session_id}` filled in.

      - `BetaManagedAgentsSandboxPathSkill object`

        A folder in the session's sandbox that contains skills, as returned in API responses.

      - `BetaManagedAgentsS3MountSkill object`

        An S3 folder that contains skills, as returned in API responses.

    - `system: string or null`

      System prompt. Null if unset.

    - `tools: array of BetaManagedAgentsBedrockAgentTool`

      Tool configurations available to the agent.

      - `BetaManagedAgentsAgentToolset20260401 object`

      - `BetaManagedAgentsMCPToolset object`

      - `BetaManagedAgentsCustomTool object`

        A custom tool as returned in API responses.

      - `BetaManagedAgentsMemoryToolset20261030 object`

        The memory toolset of an agent, with every default filled in.

    - `version: number`

      Version of the agent the session was created from.

      format: int32

  - `archived_at: string or null`

    When the session was archived. Null if not archived.

    format: date-time

  - `budget: BetaManagedAgentsBudgetLimit or null`

    The session's enforced spend ceiling, or null when no budget is set. The field can also be absent: read that as no budget.

    - `type: "limit"`

    - `max_list_cost: BetaMonetaryAmount`

      Maximum list cost the session may accrue. List price is used regardless of any negotiated discount, so the cap fires at or before the actual charge.

      - `amount: string`

        Amount in minor units of the currency, as an integer decimal string with no leading zeros: "2500" is $25.00 and "50" is fifty cents. A string rather than a number so no float rounding is ever applied.

        maxLength: 19, pattern: ^(0|[1-9]\d*)$

      - `currency: BetaCurrency`

        Uppercase ISO-4217 currency code. `USD` is the only currency currently supported; the accepted set is closed and grows only when a new currency is priced.

  - `created_at: string`

    When the session was created.

    format: date-time

  - `created_by: BetaManagedAgentsCallerIdentity or null`

    The caller that created the session. Null when no creator was recorded.

    - `BetaManagedAgentsPersonActor object`

      A person who signed in through an identity provider.

      - `type: "person_actor"`

      - `issuer: string`

        The person's identity provider.

        maxLength: 512

      - `subject: string`

        The person's subject at that identity provider.

        maxLength: 1024

    - `BetaManagedAgentsRoleActor object`

      An IAM role.

      - `type: "role_actor"`

      - `arn: string`

        The IAM role's ARN.

        maxLength: 768

      - `role_id: string`

        The IAM role's unique ID.

        maxLength: 128

    - `BetaManagedAgentsIAMUserActor object`

      An IAM user.

      - `type: "iam_user_actor"`

      - `arn: string`

        The IAM user's ARN at the time of the request. Renaming the user changes its ARN and not its ID.

        maxLength: 768

      - `iam_user_id: string`

        The IAM user's unique ID.

        maxLength: 128

    - `BetaManagedAgentsRootUserActor object`

      The root user of an AWS account.

      - `type: "root_user_actor"`

      - `arn: string`

        The root user's ARN.

        maxLength: 768

  - `environment_id: string`

    ARN of the sandbox where the session's built-in tools run.

  - `metadata: map[string]`

    Arbitrary key-value metadata.

  - `outcome_evaluations: array of BetaManagedAgentsOutcomeEvaluationResource`

    Per-outcome evaluation state. Amazon Bedrock does not support outcomes, so the list is empty unless the session already holds one.

    - `type: "outcome_evaluation"`

    - `completed_at: string or null`

      When the outcome reached a terminal result. Null while `pending`/`running`/`evaluating`.

      format: date-time

    - `description: string`

      What the agent should produce.

    - `explanation: string or null`

      Grader's verdict text from the most recent evaluation. For `satisfied`, explains why criteria are met; for `needs_revision` (intermediate), what's missing; for `failed`, why unrecoverable.

    - `iteration: number`

      0-indexed revision cycle the outcome is currently on.

      format: int32

    - `outcome_id: string`

      Server-generated outc_ ID for this outcome.

    - `result: string`

      Current evaluation state. `pending` before the agent begins work; `running` while producing or revising; `evaluating` while the grader scores; `satisfied`/`max_iterations_reached`/`failed`/`interrupted` are terminal.

  - `resource_arn: string or null`

    ARN of the session itself, not of an IAM role. It never changes. Null for a session that was created without one.

    maxLength: 512

  - `resources: array of BetaManagedAgentsBedrockSessionResource`

    Resources of the session's sandbox. They cannot be changed after the session is created.

    - `BetaManagedAgentsBedrockMemoryStoreResource object`

      A memory store attached to an agent session on Amazon Bedrock. `name` and `description` are copied from the memory store when the session is created.

      - `type: "memory_store"`

      - `id: string`

        Unique identifier of the resource.

        pattern: ^sesrsc_(local_)?01[1-9A-HJ-NP-Za-km-z]{22}$

      - `access: "read_write" or "read_only"`

        Access mode for the store. `read_write` if the request didn't set it.

        - `"read_write"`

        - `"read_only"`

      - `created_at: string`

        When the resource was created.

        format: date-time

      - `description: string`

        Description of the memory store when the session was created. Empty string when the store has none.

      - `instructions: string or null`

        Per-attachment guidance for the agent on how to use this store. Null if unset.

      - `memory_store_id: string`

        ID of the attached memory store (`memstore_...`).

      - `name: string`

        Display name of the memory store when the session was created.

      - `updated_at: string`

        When the resource was last updated.

        format: date-time

    - `BetaManagedAgentsS3MountResource object`

      An S3 folder mounted into the session's sandbox.

      - `type: "s3_mount"`

      - `id: string`

        Unique identifier of the resource.

        pattern: ^sesrsc_(local_)?01[1-9A-HJ-NP-Za-km-z]{22}$

      - `created_at: string`

        When the resource was created.

        format: date-time

      - `description: string or null`

        What the folder holds. Null if unset.

      - `instructions: string or null`

        How the agent should use the folder. Null if unset.

      - `is_output: boolean`

        Whether the agent writes finished work here.

      - `mount_as: "read_write" or "read_only"`

        The mode the folder is mounted in each time the sandbox starts, as set when the session was created. It does not report the folder's current mode.

        - `"read_write"`

        - `"read_only"`

      - `mount_path: string`

        Where the folder is mounted in the sandbox.

      - `region: string`

        AWS Region of the bucket.

      - `s3_uri: string`

        The S3 folder, with `{session_id}` filled in and exactly one trailing `/`.

      - `updated_at: string`

        When the resource was last updated.

        format: date-time

    - `BetaManagedAgentsS3ObjectResource object`

      One S3 object copied into the session's sandbox.

      - `type: "s3_object"`

      - `id: string`

        Unique identifier of the resource.

        pattern: ^sesrsc_(local_)?01[1-9A-HJ-NP-Za-km-z]{22}$

      - `created_at: string`

        When the resource was created.

        format: date-time

      - `description: string or null`

        What the file holds. Null if unset.

      - `instructions: string or null`

        How the agent should use the file. Null if unset.

      - `mount_path: string`

        Full path of the copied file in the sandbox.

      - `region: string`

        AWS Region of the bucket.

      - `s3_uri: string`

        The S3 object, with `{session_id}` filled in.

      - `updated_at: string`

        When the resource was last updated.

        format: date-time

    - `BetaManagedAgentsSandboxPathResource object`

      A folder or file that the session's sandbox already holds.

      - `type: "sandbox_path"`

      - `id: string`

        Unique identifier of the resource.

        pattern: ^sesrsc_(local_)?01[1-9A-HJ-NP-Za-km-z]{22}$

      - `created_at: string`

        When the resource was created.

        format: date-time

      - `description: string or null`

        What the path holds. Null if unset.

      - `instructions: string or null`

        How the agent should use the path. Null if unset.

      - `is_output: boolean`

        Whether the agent writes finished work here.

      - `path: string`

        Absolute path of the folder or file.

      - `updated_at: string`

        When the resource was last updated.

        format: date-time

  - `stats: BetaManagedAgentsSessionStats`

    Timing statistics for the session.

    - `active_seconds: optional number`

      Cumulative time in seconds the session spent in `running` status. Excludes idle time.

      format: double

    - `duration_seconds: optional number`

      Elapsed time since session creation in seconds. For terminated sessions, frozen at the final update.

      format: double

  - `status: "rescheduling" or "running" or "idle" or "terminated"`

    Current status of the session.

    - `"rescheduling"`

      Transient error occurred, retrying automatically.

    - `"running"`

      Agent is actively executing.

    - `"idle"`

      Agent is waiting for input, including user messages or tool confirmations. Sessions start in idle.

    - `"terminated"`

      Session has ended, either due to an error or completion.

  - `title: string or null`

    Human-readable session title. Null until set.

  - `updated_at: string`

    When the session was last updated.

    format: date-time

  - `usage: BetaManagedAgentsSessionUsage`

    Cumulative token usage for the session.

    - `active_seconds: optional number`

      Cumulative time in seconds during which the session had at least one thread in running status. Overlapping activity from concurrent threads is counted once, unlike `stats.active_seconds`, which sums each thread's own active time. This is the duration the session's runtime cost is priced on.

      format: double

    - `cache_creation: optional BetaManagedAgentsCacheCreationUsage`

      Tokens used to create prompt cache entries, broken down by cache TTL.

      - `ephemeral_1h_input_tokens: optional number`

        Tokens used to create 1-hour ephemeral cache entries.

        format: int64

      - `ephemeral_5m_input_tokens: optional number`

        Tokens used to create 5-minute ephemeral cache entries.

        format: int64

    - `cache_read_input_tokens: optional number`

      Total tokens read from prompt cache.

      format: int64

    - `input_tokens: optional number`

      Total input tokens consumed across all turns.

      format: int64

    - `list_cost: optional BetaMonetaryAmount or null`

      Cumulative list cost of the session across all turns, priced at public list rates. Absent until cost tracking is available for the session.

    - `output_tokens: optional number`

      Total output tokens generated across all turns.

      format: int64

    - `server_tool_use: optional BetaManagedAgentsServerToolUsage or null`

      Cumulative server-executed tool usage across all turns. Absent until server-tool tracking is available for the session.

      - `web_fetch_requests: optional number`

        Number of server-executed web fetch requests.

        format: int32

      - `web_search_requests: optional number`

        Number of server-executed web search requests.

        format: int32

  - `working_directory: string`

    Absolute path in the sandbox where the session's built-in tools start.

  - `execution_identity: optional BetaManagedAgentsBedrockExecutionIdentity or null`

    The IAM role that the session runs as, as an object: `{"type": "aws_role", "role_arn": "<role ARN>"}`. The role is set when the session is created and does not change. It is not the execution role of the sandbox that `environment_id` names. This field is null only for a session that was stored with no role, which no request can create.

    - `BetaManagedAgentsAWSRoleExecutionIdentity object`

      An AWS IAM role principal as returned in API responses.

      - `type: "aws_role"`

      - `role_arn: string`

        The IAM role's ARN.

#### Example

```bash
curl https://bedrock.$AWS_REGION.amazonaws.com/anthropic/v1/sessions/$SESSION_ID/archive \
    -X POST \
    -H 'anthropic-version: 2026-10-21' \
    -H 'anthropic-beta: managed-agents-2026-04-01' \
    --aws-sigv4 "aws:amz:$AWS_REGION:bedrock" \
    --user "$AWS_ACCESS_KEY_ID:$AWS_SECRET_ACCESS_KEY" \
    -H "x-amz-security-token: $AWS_SESSION_TOKEN"
```

##### Response (200)

```json
{
  "id": "sesn_011CZkZAtmR3yMPDzynEDxu7",
  "agent": {
    "id": "agent_011CZkYpogX7uDKUyvBTophP",
    "description": "A general-purpose starter agent.",
    "mcp_servers": [],
    "model": {
      "id": "us.anthropic.claude-sonnet-5-5",
      "effort": {
        "type": "low"
      },
      "inference_geo": "inference_geo",
      "speed": "standard"
    },
    "multiagent": null,
    "name": "My First Agent",
    "skills": [
      {
        "path": "/opt/company-skills",
        "type": "sandbox_path"
      }
    ],
    "system": "You are a general-purpose agent that can research, write code, run commands, and use connected tools to complete the user's task end to end.",
    "tools": [
      {
        "configs": [],
        "default_config": {
          "enabled": true,
          "permission_policy": {
            "type": "always_ask"
          }
        },
        "type": "agent_toolset_20260401"
      }
    ],
    "type": "agent",
    "version": 1
  },
  "archived_at": null,
  "budget": null,
  "created_at": "2026-03-15T10:00:00Z",
  "created_by": {
    "arn": "arn:aws:iam::111122223333:role/ExampleRole",
    "role_id": "AROAEXAMPLEID",
    "type": "role_actor"
  },
  "environment_id": "arn:aws:bedrock-agentcore:us-east-1:111122223333:runtime/example-sandbox-a1b2c3d4e5",
  "metadata": {
    "foo": "bar"
  },
  "outcome_evaluations": [],
  "resource_arn": null,
  "resources": [
    {
      "id": "sesrsc_011CZkZB2nPq8yVxKdE4wQ1b",
      "created_at": "2026-03-15T10:00:00Z",
      "description": "The finished claim report",
      "instructions": null,
      "is_output": true,
      "mount_as": "read_write",
      "mount_path": "/mnt/outputs",
      "region": "us-east-1",
      "s3_uri": "s3://acme-agents/outputs/sesn_011CZkZAtmR3yMPDzynEDxu7/",
      "type": "s3_mount",
      "updated_at": "2026-03-15T10:00:00Z"
    }
  ],
  "stats": {
    "active_seconds": 0,
    "duration_seconds": 0
  },
  "status": "idle",
  "title": "Claim 2291",
  "type": "session",
  "updated_at": "2026-03-15T10:00:00Z",
  "usage": {
    "active_seconds": 0,
    "cache_creation": {
      "ephemeral_1h_input_tokens": 0,
      "ephemeral_5m_input_tokens": 0
    },
    "cache_read_input_tokens": 0,
    "input_tokens": 0,
    "list_cost": {
      "amount": "2500",
      "currency": "USD"
    },
    "output_tokens": 0,
    "server_tool_use": {
      "web_fetch_requests": 0,
      "web_search_requests": 3
    }
  },
  "working_directory": "/mnt/workspace",
  "execution_identity": {
    "role_arn": "arn:aws:iam::111122223333:role/ExampleRole",
    "type": "aws_role"
  }
}
```

## Beta › Bedrock › Sessions › Events

### List Events

**GET** `/anthropic/v1/sessions/{session_id}/events`

Lists the session's events. The result of a built-in tool call can be a `user.tool_result` event or an `agent.tool_result` event, so handle both.

#### Path parameters

- `session_id: string`

  Session ID to list events for.

#### Query parameters

- `"created_at[gt]": optional string`

  Return events created after this time (exclusive). Compared against the event's `processed_at` value.

  format: date-time

- `"created_at[gte]": optional string`

  Return events created at or after this time (inclusive). Compared against the event's `processed_at` value.

  format: date-time

- `"created_at[lt]": optional string`

  Return events created before this time (exclusive). Compared against the event's `processed_at` value.

  format: date-time

- `"created_at[lte]": optional string`

  Return events created at or before this time (inclusive). Compared against the event's `processed_at` value.

  format: date-time

- `limit: optional number`

  Maximum results per page. Default 1000, maximum 1000.

  format: int32, maximum: 1000

- `order: optional "asc" or "desc"`

  Sort direction for results, ordered by the event's `processed_at`. Defaults to `asc` (chronological).

  - `"asc"`

  - `"desc"`

- `page: optional string`

  Opaque pagination cursor from a previous response's `next_page`.

- `"types[]": optional array of BetaManagedAgentsBedrockSessionEventType`

  Filter by event type. Values match the `type` field on returned events (for example, `user.message` or `agent.tool_use`). Omit to return all event types. If the service does not support MCP elicitation, a request that names `agent.mcp_elicitation` or `user.mcp_elicitation_response` fails with a 400 error. Send the request again without those types.

  - `"user.message"`

  - `"user.interrupt"`

  - `"user.tool_confirmation"`

  - `"user.custom_tool_result"`

  - `"user.define_outcome"`

  - `"user.tool_result"`

  - `"system.message"`

  - `"agent.custom_tool_use"`

  - `"agent.message"`

  - `"agent.thinking"`

  - `"agent.mcp_tool_use"`

  - `"agent.mcp_tool_result"`

  - `"agent.tool_use"`

  - `"agent.tool_result"`

  - `"agent.thread_message_received"`

  - `"agent.thread_message_sent"`

  - `"agent.thread_context_compacted"`

  - `"session.error"`

  - `"session.status_rescheduled"`

  - `"session.status_running"`

  - `"session.status_idle"`

  - `"session.status_terminated"`

  - `"session.thread_created"`

  - `"session.thread_status_running"`

  - `"session.thread_status_idle"`

  - `"session.thread_status_terminated"`

  - `"session.thread_status_rescheduled"`

  - `"session.updated"`

  - `"session.usage"`

  - `"agent.mcp_elicitation"`

  - `"user.mcp_elicitation_response"`

  - `"span.model_request_start"`

  - `"span.model_request_end"`

  - `"span.outcome_evaluation_start"`

  - `"span.outcome_evaluation_ongoing"`

  - `"span.outcome_evaluation_end"`

#### Headers

- `"anthropic-version": optional string`

  The version of the Claude API you want to use.

  Read more about versioning and our version history [here](https://platform.claude.com/docs/en/api/versioning?sdk=http).

- `"anthropic-beta": optional array of AnthropicBeta`

  This endpoint is in beta: requests must send `managed-agents-2026-04-01` in this header.

  - `string`

  - `"computer-use-2024-10-22"`

  - `"computer-use-2025-01-24"`

  - `"output-128k-2025-02-19"`

  - `"mcp-client-2025-04-04"`

  - `"mcp-client-2025-11-20"`

  - `"dev-full-thinking-2025-05-14"`

  - `"interleaved-thinking-2025-05-14"`

  - `"code-execution-2025-05-22"`

  - `"context-1m-2025-08-07"`

  - `"context-management-2025-06-27"`

  - `"model-context-window-exceeded-2025-08-26"`

  - `"fast-mode-2026-02-01"`

  - `"output-300k-2026-03-24"`

  - `"user-profiles-2026-03-24"`

  - `"user-profiles-2026-08-18"`

  - `"user-profiles-2026-09-04"`

  - `"advisor-tool-2026-03-01"`

  - `"managed-agents-2026-04-01"`

  - `"dreaming-2026-04-21"`

  - `"thinking-token-count-2026-05-13"`

  - `"server-side-fallback-2026-06-01"`

  - `"server-side-fallback-2026-07-01"`

  - `"fallback-credit-2026-06-01"`

  - `"fallback-credit-2026-07-01"`

  - `"agent-memory-2026-07-22"`

  - `"mid-conversation-tool-changes-2026-07-01"`

  - `"compact-2026-01-12"`

  - `"computer-use-2025-11-24"`

  - `"mcp-tunnels-2026-06-22"`

  - `"structured-outputs-2025-11-13"`

  - `"task-budgets-2026-03-13"`

  - `"thinking-display-updates-2026-08-18"`

  - `"mid-conversation-output-config-2026-07-01"`

  - `"thinking-binding-controls-2026-08-01"`

  - `"mid-conversation-system-clear-at-2026-08-21"`

  - `"compact-2026-09-04"`

  - `"inline-tools-2026-09-15"`

  - `"mcp-client-2026-09-15"`

  - `"ce-plugins-2026-09-01"`

  - `"spend-limit-reads-2026-09-26"`

  - `"telemetry-destinations-2026-08-11"`

  - `"webhooks-2026-10-07"`

  - `"admin-user-sign-out-2026-10-08"`

  - `"message-threads-2026-08-12"`

  - `"analytics-usage-cost-2026-08-24"`

  - `"experimental-claude-tag-2026-10-21"`

  - `"admin-ip-allowlist-2026-10-22"`

  - `"ce-claude-code-managed-settings-2026-10-06"`

  - `"ce-connectors-2026-09-16"`

  - `"ce-project-tags-2026-10-09"`

  - `"efs-2026-10-01"`

  - `"google-managed-data-controls-2026-09-01"`

  - `"mcp-client-2026-11-21"`

  - `"platform-efs-attestation-2026-11-05"`

  - `"resumption-2026-10-08"`

  - `"thinking-display-titles-2026-12-01"`

  - `"user-profiles-billing-2026-10-01"`

#### Returns

- `data: array of BetaManagedAgentsBedrockSessionEvent`

  Events for the session, ordered by `processed_at`.

  - `BetaManagedAgentsBedrockUserMessageEvent object`

    A user message event in the session conversation.

    - `type: "user.message"`

    - `id: string`

      Unique identifier for this event.

      pattern: ^sevt_(local_)?01[1-9A-HJ-NP-Za-km-z]{22}$

    - `content: array of BetaManagedAgentsTextBlock or BetaManagedAgentsImageBlock or BetaManagedAgentsDocumentBlock or BetaManagedAgentsRedactedBlock`

      Array of content blocks comprising the user message.

      - `BetaManagedAgentsTextBlock object`

        Regular text content.

        - `type: "text"`

        - `text: string`

          The text content.

          minLength: 1

      - `BetaManagedAgentsImageBlock object`

        Image content specified directly as base64 data or as a reference via a URL.

        - `type: "image"`

        - `source: BetaManagedAgentsBase64ImageSource or BetaManagedAgentsURLImageSource or BetaManagedAgentsFileImageSource`

          The source of the image data.

          - `BetaManagedAgentsBase64ImageSource object`

            Base64-encoded image data.

            - `type: "base64"`

            - `data: string`

              Base64-encoded image data.

              minLength: 1

            - `media_type: string`

              MIME type of the image (e.g., "image/png", "image/jpeg", "image/gif", "image/webp").

              minLength: 1

          - `BetaManagedAgentsURLImageSource object`

            Image referenced by URL.

            - `type: "url"`

            - `url: string`

              URL of the image to fetch.

              minLength: 1

          - `BetaManagedAgentsFileImageSource object`

            Image referenced by file ID.

            - `type: "file"`

            - `file_id: string`

              ID of a previously uploaded file.

              minLength: 1

      - `BetaManagedAgentsDocumentBlock object`

        Document content, either specified directly as base64 data, as text, or as a reference via a URL.

        - `type: "document"`

        - `source: BetaManagedAgentsBase64DocumentSource or BetaManagedAgentsPlainTextDocumentSource or BetaManagedAgentsURLDocumentSource or BetaManagedAgentsFileDocumentSource`

          The source of the document data.

          - `BetaManagedAgentsBase64DocumentSource object`

            Base64-encoded document data.

            - `type: "base64"`

            - `data: string`

              Base64-encoded document data.

              minLength: 1

            - `media_type: string`

              MIME type of the document (e.g., "application/pdf").

              minLength: 1

          - `BetaManagedAgentsPlainTextDocumentSource object`

            Plain text document content.

            - `type: "text"`

            - `data: string`

              The plain text content.

              minLength: 1

            - `media_type: "text/plain"`

              MIME type of the text content. Must be "text/plain".

          - `BetaManagedAgentsURLDocumentSource object`

            Document referenced by URL.

            - `type: "url"`

            - `url: string`

              URL of the document to fetch.

              minLength: 1

          - `BetaManagedAgentsFileDocumentSource object`

            Document referenced by file ID.

            - `type: "file"`

            - `file_id: string`

              ID of a previously uploaded file.

              minLength: 1

        - `context: optional string or null`

          Additional context about the document for the model.

        - `title: optional string or null`

          The title of the document.

      - `BetaManagedAgentsRedactedBlock object`

        Placeholder for content withheld by Anthropic model policy.

        - `type: "redacted"`

    - `sent_by: BetaManagedAgentsCallerIdentity or null`

      The caller that sent this event. Null when no sender was recorded.

      - `BetaManagedAgentsPersonActor object`

        A person who signed in through an identity provider.

        - `type: "person_actor"`

        - `issuer: string`

          The person's identity provider.

          maxLength: 512

        - `subject: string`

          The person's subject at that identity provider.

          maxLength: 1024

      - `BetaManagedAgentsRoleActor object`

        An IAM role.

        - `type: "role_actor"`

        - `arn: string`

          The IAM role's ARN.

          maxLength: 768

        - `role_id: string`

          The IAM role's unique ID.

          maxLength: 128

      - `BetaManagedAgentsIAMUserActor object`

        An IAM user.

        - `type: "iam_user_actor"`

        - `arn: string`

          The IAM user's ARN at the time of the request. Renaming the user changes its ARN and not its ID.

          maxLength: 768

        - `iam_user_id: string`

          The IAM user's unique ID.

          maxLength: 128

      - `BetaManagedAgentsRootUserActor object`

        The root user of an AWS account.

        - `type: "root_user_actor"`

        - `arn: string`

          The root user's ARN.

          maxLength: 768

    - `processed_at: optional string`

      Timestamp when the agent finished processing this message. Omitted while the event is queued.

      format: date-time

  - `BetaManagedAgentsBedrockUserInterruptEvent object`

    An interrupt event that pauses agent execution and returns control to the user.

    - `type: "user.interrupt"`

    - `id: string`

      Unique identifier for this event.

      pattern: ^sevt_(local_)?01[1-9A-HJ-NP-Za-km-z]{22}$

    - `sent_by: BetaManagedAgentsCallerIdentity or null`

      The caller that sent this event. Null when no sender was recorded.

    - `processed_at: optional string`

      Timestamp when the interrupt was processed. Omitted while the event is queued.

      format: date-time

    - `session_thread_id: optional string`

      If absent, interrupts every non-archived thread in a multiagent session (or the primary alone in a single-agent session). If present, interrupts only the named thread.

      pattern: ^sthr_(local_)?01[1-9A-HJ-NP-Za-km-z]{22}$

  - `BetaManagedAgentsBedrockUserToolConfirmationEvent object`

    A tool confirmation event that approves or denies a pending tool execution.

    - `type: "user.tool_confirmation"`

    - `id: string`

      Unique identifier for this event.

      pattern: ^sevt_(local_)?01[1-9A-HJ-NP-Za-km-z]{22}$

    - `result: "allow" or "deny"`

      The confirmation result: 'allow' or 'deny'.

      - `"allow"`

      - `"deny"`

    - `sent_by: BetaManagedAgentsCallerIdentity or null`

      The caller that sent this event. Null when no sender was recorded.

    - `tool_use_id: string`

      The id of the `agent.tool_use`, `agent.mcp_tool_use` or `agent.custom_tool_use` event this confirmation answers. That event has `evaluated_permission` `ask`. A `session.status_idle` event's `stop_reason.event_ids` field can also list the id, but that event can come much later, or never.

      pattern: ^(sevt_|toolu_)[A-Za-z0-9_-]+$

    - `deny_message: optional string`

      Message providing context for a 'deny' decision.

    - `processed_at: optional string`

      Timestamp when the confirmation was processed. Omitted while the event is queued.

      format: date-time

    - `session_thread_id: optional string`

      Set by the server to the subagent thread this confirmation was routed to. Omitted when it was routed to the primary thread.

      pattern: ^sthr_(local_)?01[1-9A-HJ-NP-Za-km-z]{22}$

  - `BetaManagedAgentsBedrockUserCustomToolResultEvent object`

    Event sent by the client providing the result of a custom tool execution.

    - `type: "user.custom_tool_result"`

    - `id: string`

      Unique identifier for this event.

      pattern: ^sevt_(local_)?01[1-9A-HJ-NP-Za-km-z]{22}$

    - `custom_tool_use_id: string`

      The id of the `agent.custom_tool_use` event this result corresponds to. A `session.status_idle` event's `stop_reason.event_ids` field can also list the id, but that event can come much later, or never.

    - `sent_by: BetaManagedAgentsCallerIdentity or null`

      The caller that sent this event. Null when no sender was recorded.

    - `content: optional array of BetaManagedAgentsTextBlock or BetaManagedAgentsImageBlock or BetaManagedAgentsDocumentBlock or BetaManagedAgentsSearchResultBlock`

      The result content returned by the tool.

      - `BetaManagedAgentsTextBlock object`

        Regular text content.

      - `BetaManagedAgentsImageBlock object`

        Image content specified directly as base64 data or as a reference via a URL.

      - `BetaManagedAgentsDocumentBlock object`

        Document content, either specified directly as base64 data, as text, or as a reference via a URL.

      - `BetaManagedAgentsSearchResultBlock object`

        A block containing a web search result.

        - `type: "search_result"`

        - `citations: BetaManagedAgentsSearchResultCitations`

          Citation settings for this search result.

          - `enabled: boolean`

            Whether citations are enabled for this search result.

        - `content: array of BetaManagedAgentsSearchResultContent`

          Array of text content blocks from the search result.

          - `type: "text"`

          - `text: string`

            The text content.

            minLength: 1

        - `source: string`

          The URL source of the search result.

          minLength: 1

        - `title: string`

          The title of the search result.

          minLength: 1

    - `is_error: optional boolean`

      Whether the tool execution resulted in an error.

    - `processed_at: optional string`

      Timestamp when this result was processed. Omitted while the event is queued.

      format: date-time

    - `session_thread_id: optional string`

      Set by the server to the subagent thread this result was routed to. Omitted when it was routed to the primary thread.

      pattern: ^sthr_(local_)?01[1-9A-HJ-NP-Za-km-z]{22}$

  - `BetaManagedAgentsBedrockUserDefineOutcomeEvent object`

    A stored `user.define_outcome` event. It holds the server-generated `outcome_id` that the `span.outcome_evaluation_*` events reference. Amazon Bedrock does not support outcomes: a request that sends this event fails with a 400 error. When the error has details, `error.details.error_code` is `feature_unsupported_on_platform`.

    - `type: "user.define_outcome"`

    - `id: string`

      Unique identifier for this event.

      pattern: ^sevt_(local_)?01[1-9A-HJ-NP-Za-km-z]{22}$

    - `description: string`

      What the agent should produce. Copied from the input event.

    - `max_iterations: number or null`

      Evaluate-then-revise cycles before giving up. Null when the input event set none.

      format: int32

    - `outcome_id: string`

      Server-generated `outc_` ID for this outcome. Referenced by `span.outcome_evaluation_*` events and the session's `outcome_evaluations` list.

      pattern: ^outc_(local_)?01[1-9A-HJ-NP-Za-km-z]{22}$

    - `processed_at: string`

      The arrival time while the outcome waits, then the time the server processed the event.

      format: date-time

    - `rubric: BetaManagedAgentsFileRubric or BetaManagedAgentsTextRubric`

      How to grade the outcome.

      - `BetaManagedAgentsFileRubric object`

        Rubric referenced by a file uploaded via the Files API.

        - `type: "file"`

        - `file_id: string`

          ID of the rubric file.

      - `BetaManagedAgentsTextRubric object`

        Rubric content provided inline as text.

        - `type: "text"`

        - `content: string`

          Rubric content. Plain text or markdown — the grader treats it as freeform text.

    - `sent_by: BetaManagedAgentsCallerIdentity or null`

      The caller that sent this event. Null when no sender was recorded.

  - `BetaManagedAgentsUserToolResultEvent object`

    Event sent by the client providing the result of an agent-toolset tool execution. Only valid on `self_hosted` environments, where sandbox-routed tools are executed by the client rather than the server.

    - `type: "user.tool_result"`

    - `id: string`

      Unique identifier for this event.

    - `tool_use_id: string`

      The id of the `agent.tool_use` event this result corresponds to, which can be found in the last `session.status_idle` [event's](https://platform.claude.com/docs/en/api/beta/sessions/events/list?sdk=http#beta_managed_agents_session_requires_action.event_ids) `stop_reason.event_ids` field. If the session has `async_tools` enabled, the session may never enter the idle state, so watch for `agent.tool_use` events and not session status. Run a call only if its `evaluated_permission` is `allow`, or after a `user.tool_confirmation` allows it.

    - `content: optional array of BetaManagedAgentsTextBlock or BetaManagedAgentsImageBlock or BetaManagedAgentsDocumentBlock or BetaManagedAgentsSearchResultBlock`

      The result content returned by the tool.

      - `BetaManagedAgentsTextBlock object`

        Regular text content.

      - `BetaManagedAgentsImageBlock object`

        Image content specified directly as base64 data or as a reference via a URL.

      - `BetaManagedAgentsDocumentBlock object`

        Document content, either specified directly as base64 data, as text, or as a reference via a URL.

      - `BetaManagedAgentsSearchResultBlock object`

        A block containing a web search result.

    - `is_error: optional boolean or null`

      Whether the tool execution resulted in an error.

    - `processed_at: optional string or null`

      Timestamp when this result was processed.

      format: date-time

    - `session_thread_id: optional string or null`

      Set by the server to the subagent thread this result was routed to. Omitted when it was routed to the primary thread.

  - `BetaManagedAgentsBedrockSystemMessageEvent object`

    A mid-conversation system message event. Carries system-role content that is appended to the session as a `role: "system"` turn.

    - `type: "system.message"`

    - `id: string`

      Unique identifier for this event.

      pattern: ^sevt_(local_)?01[1-9A-HJ-NP-Za-km-z]{22}$

    - `content: array of BetaManagedAgentsSystemContentBlock`

      System content blocks. Text-only.

      - `type: "text"`

      - `text: string`

        The text content.

        minLength: 1

    - `sent_by: BetaManagedAgentsCallerIdentity or null`

      The caller that sent this event. Null when no sender was recorded.

    - `processed_at: optional string`

      Timestamp when this system message was processed. Omitted while the event is queued.

      format: date-time

  - `BetaManagedAgentsAgentCustomToolUseEvent object`

    Event emitted when the agent calls a custom tool. When `evaluated_permission` is present, act on it as soon as this event arrives, without waiting for `session.status_idle`: on `allow`, run the tool and send `user.custom_tool_result`; on `ask`, send `user.tool_confirmation`; on `deny`, do not run the tool. The session stays `running` while it has other work to do, so an idle event for this call can come much later, or never. When `evaluated_permission` is absent, no decision is shown and the server may have refused the call: run it only once a `session.status_idle` lists its id in `stop_reason.event_ids`, even if that takes a long time or never happens. In either case, the server can close a call before the client answers it, for example at an interrupt: a result for this event's id that the client did not send then appears on the thread that made the call. The call is then over: do not start the tool, stop it if it is running, and send nothing more for this id.

    - `type: "agent.custom_tool_use"`

    - `id: string`

      Unique identifier for this event.

    - `input: map[unknown]`

      Input parameters for the tool call.

    - `name: string`

      Name of the custom tool being called.

    - `processed_at: string`

      Timestamp when this tool use was processed.

      format: date-time

    - `evaluated_permission: optional BetaManagedAgentsAgentEvaluatedPermission`

      The server's permission decision for this call. allow: the call waits for the client to run the tool and send `user.custom_tool_result`. ask: the call waits for a `user.tool_confirmation` naming this event's id; if the client allows the call, it then runs the tool and sends `user.custom_tool_result` for the same id, and no new `agent.custom_tool_use` event comes for it. deny: the call is not for the client to run; the server closes it with an error result itself, and any result the client sends for this id has no effect. Can be absent, for example on events recorded before custom tools carried a permission policy. An absent value is not a decision, and the server may have refused the call: run such a call only once a `session.status_idle` lists its id in `stop_reason.event_ids`. If `evaluated_permission` is present, do not wait for an idle event.

      - `"allow"`

      - `"ask"`

      - `"deny"`

    - `evaluation: optional BetaManagedAgentsAgentToolEvaluation`

      Which resolved permission_policy produced evaluated_permission: always_allow, always_ask, or auto (with the server's per-invocation judgement). Absent when evaluated_permission is absent, and when the server refused the call before any policy applied (for example, the tool was removed from the session); such a refusal has evaluated_permission deny.

      - `BetaManagedAgentsAgentToolEvaluationAlwaysAllow object`

        The resolved permission_policy was always_allow; accompanies evaluated_permission "allow".

        - `type: "always_allow"`

      - `BetaManagedAgentsAgentToolEvaluationAlwaysAsk object`

        The resolved permission_policy was always_ask; accompanies evaluated_permission "ask".

        - `type: "always_ask"`

      - `BetaManagedAgentsAgentToolEvaluationAuto object`

        The resolved permission_policy was auto: the server judged this invocation individually.

        - `type: "auto"`

        - `evaluated_permission: BetaManagedAgentsAgentAutoEvaluatedPermission`

          The server's judgement for this invocation.

          - `BetaManagedAgentsAgentAutoEvaluatedPermissionAllow object`

            The server judged the invocation safe to execute without client approval.

            - `type: "allow"`

          - `BetaManagedAgentsAgentAutoEvaluatedPermissionAsk object`

            The server reached no judgement; the invocation is held for client approval.

            - `type: "ask"`

            - `reason_code: string`

              The judgement's grounds in registry-bound terms, for client branching and audit rather than end-user display. Open registry; currently "indeterminate" (no judgement was reached). Clients must tolerate values outside this set.

              maxLength: 64

          - `BetaManagedAgentsAgentAutoEvaluatedPermissionDeny object`

            The server judged the invocation high-risk, or reached no judgement and did not hold it for client approval (for example, because the organization is out of credits or has reached a spend limit): it is not executed, and an error tool result is appended in its place.

            - `type: "deny"`

            - `reason_code: string`

              The judgement's grounds in registry-bound terms. Open registry; currently "high_risk" (judged high-risk; the call does not run) and "indeterminate" (no judgement was reached; the call does not run). Clients must tolerate values outside this set.

              maxLength: 64

    - `session_thread_id: optional string or null`

      When set, this event was cross-posted from a subagent's thread to surface its custom tool use on the primary thread's stream. Empty on the thread's own events. Informational only: the server routes the matching `user.custom_tool_result` by `custom_tool_use_id`, so clients do not send it back.

  - `BetaManagedAgentsAgentMessageEvent object`

    An agent response event in the session conversation.

    - `type: "agent.message"`

    - `id: string`

      Unique identifier for this event.

    - `content: array of BetaManagedAgentsTextBlock or BetaManagedAgentsRedactedBlock`

      Array of text blocks comprising the agent response.

      - `BetaManagedAgentsTextBlock object`

        Regular text content.

      - `BetaManagedAgentsRedactedBlock object`

        Placeholder for content withheld by Anthropic model policy.

    - `processed_at: string`

      Timestamp when this response was generated.

      format: date-time

  - `BetaManagedAgentsAgentThinkingEvent object`

    Indicates the agent is making forward progress via extended thinking. A progress signal, not a content carrier.

    - `type: "agent.thinking"`

    - `id: string`

      Unique identifier for this event.

    - `processed_at: string`

      Timestamp when this thinking was produced.

      format: date-time

  - `BetaManagedAgentsAgentMCPToolUseEvent object`

    Event emitted when the agent invokes a tool provided by an MCP server.

    - `type: "agent.mcp_tool_use"`

    - `id: string`

      Unique identifier for this event.

    - `input: map[unknown]`

      Input parameters for the tool call.

    - `mcp_server_name: string`

      Name of the MCP server providing the tool.

    - `name: string`

      Name of the MCP tool being used.

    - `processed_at: string`

      Timestamp when this event was processed.

      format: date-time

    - `evaluated_permission: optional BetaManagedAgentsAgentEvaluatedPermission`

      The evaluated permission policy for this tool invocation.

    - `evaluation: optional BetaManagedAgentsAgentToolEvaluation`

      Which resolved permission_policy produced evaluated_permission: always_allow, always_ask, or auto (with the server's per-invocation judgement). Absent only when the server refused the call before any policy applied (for example, the named tool is not enabled in the session); such a refusal has evaluated_permission deny. An event recorded before this field existed reads as the arm its evaluated_permission implies (always_allow for allow, always_ask for ask).

    - `session_thread_id: optional string or null`

      When set, this event was cross-posted from a subagent's thread to surface its permission request on the primary thread's stream. Empty on the thread's own events. Informational only: the server routes the matching `user.tool_confirmation` by `tool_use_id`, so clients do not send it back.

  - `BetaManagedAgentsBedrockAgentMCPToolResultEvent object`

    Event representing the result of an MCP tool execution.

    - `type: "agent.mcp_tool_result"`

    - `id: string`

      Unique identifier for this event.

      pattern: ^sevt_(local_)?01[1-9A-HJ-NP-Za-km-z]{22}$

    - `content: array of BetaManagedAgentsTextBlock or BetaManagedAgentsImageBlock or BetaManagedAgentsDocumentBlock or BetaManagedAgentsSearchResultBlock`

      The result content returned by the tool.

      - `BetaManagedAgentsTextBlock object`

        Regular text content.

      - `BetaManagedAgentsImageBlock object`

        Image content specified directly as base64 data or as a reference via a URL.

      - `BetaManagedAgentsDocumentBlock object`

        Document content, either specified directly as base64 data, as text, or as a reference via a URL.

      - `BetaManagedAgentsSearchResultBlock object`

        A block containing a web search result.

    - `is_error: boolean`

      Whether the tool execution resulted in an error.

    - `mcp_tool_use_id: string`

      The id of the `agent.mcp_tool_use` event this result corresponds to.

      pattern: ^sevt_(local_)?01[1-9A-HJ-NP-Za-km-z]{22}$

    - `processed_at: string or null`

      Timestamp when this event was processed. Null while the result is queued.

      format: date-time

  - `BetaManagedAgentsAgentToolUseEvent object`

    Event emitted when the agent invokes a built-in agent tool.

    - `type: "agent.tool_use"`

    - `id: string`

      Unique identifier for this event.

    - `input: map[unknown]`

      Input parameters for the tool call.

    - `name: string`

      Name of the agent tool being used.

    - `processed_at: string`

      Timestamp when this event was processed.

      format: date-time

    - `evaluated_permission: optional BetaManagedAgentsAgentEvaluatedPermission`

      The evaluated permission policy for this tool invocation.

    - `evaluation: optional BetaManagedAgentsAgentToolEvaluation`

      Which resolved permission_policy produced evaluated_permission: always_allow, always_ask, or auto (with the server's per-invocation judgement). Absent only when the server refused the call before any policy applied (for example, the named tool is not enabled in the session); such a refusal has evaluated_permission deny. An event recorded before this field existed reads as the arm its evaluated_permission implies (always_allow for allow, always_ask for ask).

    - `session_thread_id: optional string or null`

      When set, this event was cross-posted from a subagent's thread to surface its permission request on the primary thread's stream. Empty on the thread's own events. Informational only: the server routes the matching `user.tool_confirmation` or `user.tool_result` by `tool_use_id`, so clients do not send it back.

  - `BetaManagedAgentsBedrockAgentToolResultEvent object`

    The result of a tool call that the service ran or ended itself, such as a memory tool call, or a built-in tool call that was interrupted or denied. A call that goes to the sandbox normally gets a `user.tool_result` event instead, even when the sandbox does not start or stops answering. Clients cannot send either event.

    - `type: "agent.tool_result"`

    - `id: string`

      Unique identifier for this event.

      pattern: ^sevt_(local_)?01[1-9A-HJ-NP-Za-km-z]{22}$

    - `content: array of BetaManagedAgentsTextBlock or BetaManagedAgentsImageBlock or BetaManagedAgentsDocumentBlock or BetaManagedAgentsSearchResultBlock`

      The result content returned by the tool.

      - `BetaManagedAgentsTextBlock object`

        Regular text content.

      - `BetaManagedAgentsImageBlock object`

        Image content specified directly as base64 data or as a reference via a URL.

      - `BetaManagedAgentsDocumentBlock object`

        Document content, either specified directly as base64 data, as text, or as a reference via a URL.

      - `BetaManagedAgentsSearchResultBlock object`

        A block containing a web search result.

    - `is_error: boolean`

      Whether the tool execution resulted in an error.

    - `processed_at: string or null`

      Timestamp when this event was processed. Null while the result is queued.

      format: date-time

    - `tool_use_id: string`

      The id of the `agent.tool_use` event this result corresponds to.

      pattern: ^sevt_(local_)?01[1-9A-HJ-NP-Za-km-z]{22}$

  - `BetaManagedAgentsAgentThreadMessageReceivedEvent object`

    Delivery event written to the target thread's input stream when an agent-to-agent message arrives.

    - `type: "agent.thread_message_received"`

    - `id: string`

      Unique identifier for this event.

    - `content: array of BetaManagedAgentsTextBlock or BetaManagedAgentsImageBlock or BetaManagedAgentsDocumentBlock or BetaManagedAgentsRedactedBlock`

      Message content blocks.

      - `BetaManagedAgentsTextBlock object`

        Regular text content.

      - `BetaManagedAgentsImageBlock object`

        Image content specified directly as base64 data or as a reference via a URL.

      - `BetaManagedAgentsDocumentBlock object`

        Document content, either specified directly as base64 data, as text, or as a reference via a URL.

      - `BetaManagedAgentsRedactedBlock object`

        Placeholder for content withheld by Anthropic model policy.

    - `from_session_thread_id: string`

      Public `sthr_` ID of the thread that sent the message.

    - `processed_at: string`

      Timestamp when the message was received.

      format: date-time

    - `from_agent_name: optional string or null`

      Name of the callable agent this message came from. Absent when received from the primary agent.

  - `BetaManagedAgentsAgentThreadMessageSentEvent object`

    Observability event emitted to the sender's output stream when an agent-to-agent message is sent.

    - `type: "agent.thread_message_sent"`

    - `id: string`

      Unique identifier for this event.

    - `content: array of BetaManagedAgentsTextBlock or BetaManagedAgentsImageBlock or BetaManagedAgentsDocumentBlock or BetaManagedAgentsRedactedBlock`

      Message content blocks.

      - `BetaManagedAgentsTextBlock object`

        Regular text content.

      - `BetaManagedAgentsImageBlock object`

        Image content specified directly as base64 data or as a reference via a URL.

      - `BetaManagedAgentsDocumentBlock object`

        Document content, either specified directly as base64 data, as text, or as a reference via a URL.

      - `BetaManagedAgentsRedactedBlock object`

        Placeholder for content withheld by Anthropic model policy.

    - `processed_at: string`

      Timestamp when the message was sent.

      format: date-time

    - `to_session_thread_id: string`

      Public `sthr_` ID of the thread the message was sent to.

    - `to_agent_name: optional string or null`

      Name of the callable agent this message was sent to. Absent when sent to the primary agent.

  - `BetaManagedAgentsAgentThreadContextCompactedEvent object`

    Indicates that context compaction (summarization) occurred during the session.

    - `type: "agent.thread_context_compacted"`

    - `id: string`

      Unique identifier for this event.

    - `processed_at: string`

      Timestamp when compaction was processed.

      format: date-time

  - `BetaManagedAgentsBedrockSessionErrorEvent object`

    An error event indicating a problem occurred during session execution.

    - `type: "session.error"`

    - `id: string`

      Unique identifier for this event.

      pattern: ^sevt_(local_)?01[1-9A-HJ-NP-Za-km-z]{22}$

    - `error: BetaManagedAgentsUnknownErrorObject or BetaManagedAgentsModelOverloadedErrorObject or BetaManagedAgentsModelRateLimitedErrorObject or 11 more`

      - `BetaManagedAgentsUnknownErrorObject object`

        An unknown or unexpected error occurred during session execution. A fallback variant; clients that don't recognize a new error code can match on `retry_status` and `message` alone.

        - `type: "unknown_error"`

        - `message: string`

          Human-readable error description.

        - `retry_status: BetaManagedAgentsRetryStatusRetrying or BetaManagedAgentsRetryStatusExhausted or BetaManagedAgentsRetryStatusTerminal`

          What the client should do next.

          - `BetaManagedAgentsRetryStatusRetrying object`

            The server is retrying automatically. Client should wait; the same error type may fire again as retrying, then once as exhausted when the retry budget runs out.

            - `type: "retrying"`

          - `BetaManagedAgentsRetryStatusExhausted object`

            This turn is dead and the session returns to idle. Client may send a new prompt. User messages that the agent has not yet read stay queued for a later turn. If the session has `async_tools` enabled, it can stay `running` with no time limit. The client can send a new prompt before it goes idle, which can end open tool calls. It can also go idle with `requires_action` if a tool call still waits on the client.

            - `type: "exhausted"`

          - `BetaManagedAgentsRetryStatusTerminal object`

            The session encountered a terminal error and will transition to `terminated` state.

            - `type: "terminal"`

      - `BetaManagedAgentsModelOverloadedErrorObject object`

        The model is currently overloaded. Emitted after automatic retries are exhausted.

        - `type: "model_overloaded_error"`

        - `message: string`

          Human-readable error description.

        - `retry_status: BetaManagedAgentsRetryStatusRetrying or BetaManagedAgentsRetryStatusExhausted or BetaManagedAgentsRetryStatusTerminal`

          What the client should do next.

          - `BetaManagedAgentsRetryStatusRetrying object`

            The server is retrying automatically. Client should wait; the same error type may fire again as retrying, then once as exhausted when the retry budget runs out.

          - `BetaManagedAgentsRetryStatusExhausted object`

            This turn is dead and the session returns to idle. Client may send a new prompt. User messages that the agent has not yet read stay queued for a later turn. If the session has `async_tools` enabled, it can stay `running` with no time limit. The client can send a new prompt before it goes idle, which can end open tool calls. It can also go idle with `requires_action` if a tool call still waits on the client.

          - `BetaManagedAgentsRetryStatusTerminal object`

            The session encountered a terminal error and will transition to `terminated` state.

      - `BetaManagedAgentsModelRateLimitedErrorObject object`

        The model request was rate-limited.

        - `type: "model_rate_limited_error"`

        - `message: string`

          Human-readable error description.

        - `retry_status: BetaManagedAgentsRetryStatusRetrying or BetaManagedAgentsRetryStatusExhausted or BetaManagedAgentsRetryStatusTerminal`

          What the client should do next.

          - `BetaManagedAgentsRetryStatusRetrying object`

            The server is retrying automatically. Client should wait; the same error type may fire again as retrying, then once as exhausted when the retry budget runs out.

          - `BetaManagedAgentsRetryStatusExhausted object`

            This turn is dead and the session returns to idle. Client may send a new prompt. User messages that the agent has not yet read stay queued for a later turn. If the session has `async_tools` enabled, it can stay `running` with no time limit. The client can send a new prompt before it goes idle, which can end open tool calls. It can also go idle with `requires_action` if a tool call still waits on the client.

          - `BetaManagedAgentsRetryStatusTerminal object`

            The session encountered a terminal error and will transition to `terminated` state.

      - `BetaManagedAgentsModelRequestFailedErrorObject object`

        A model request failed for a reason other than overload or rate-limiting.

        - `type: "model_request_failed_error"`

        - `message: string`

          Human-readable error description.

        - `retry_status: BetaManagedAgentsRetryStatusRetrying or BetaManagedAgentsRetryStatusExhausted or BetaManagedAgentsRetryStatusTerminal`

          What the client should do next.

          - `BetaManagedAgentsRetryStatusRetrying object`

            The server is retrying automatically. Client should wait; the same error type may fire again as retrying, then once as exhausted when the retry budget runs out.

          - `BetaManagedAgentsRetryStatusExhausted object`

            This turn is dead and the session returns to idle. Client may send a new prompt. User messages that the agent has not yet read stay queued for a later turn. If the session has `async_tools` enabled, it can stay `running` with no time limit. The client can send a new prompt before it goes idle, which can end open tool calls. It can also go idle with `requires_action` if a tool call still waits on the client.

          - `BetaManagedAgentsRetryStatusTerminal object`

            The session encountered a terminal error and will transition to `terminated` state.

      - `BetaManagedAgentsMCPConnectionFailedErrorObject object`

        Failed to connect to an MCP server.

        - `type: "mcp_connection_failed_error"`

        - `mcp_server_name: string`

          Name of the MCP server that failed to connect.

        - `message: string`

          Human-readable error description.

        - `retry_status: BetaManagedAgentsRetryStatusRetrying or BetaManagedAgentsRetryStatusExhausted or BetaManagedAgentsRetryStatusTerminal`

          What the client should do next.

          - `BetaManagedAgentsRetryStatusRetrying object`

            The server is retrying automatically. Client should wait; the same error type may fire again as retrying, then once as exhausted when the retry budget runs out.

          - `BetaManagedAgentsRetryStatusExhausted object`

            This turn is dead and the session returns to idle. Client may send a new prompt. User messages that the agent has not yet read stay queued for a later turn. If the session has `async_tools` enabled, it can stay `running` with no time limit. The client can send a new prompt before it goes idle, which can end open tool calls. It can also go idle with `requires_action` if a tool call still waits on the client.

          - `BetaManagedAgentsRetryStatusTerminal object`

            The session encountered a terminal error and will transition to `terminated` state.

      - `BetaManagedAgentsMCPAuthenticationFailedErrorObject object`

        Authentication to an MCP server failed.

        - `type: "mcp_authentication_failed_error"`

        - `mcp_server_name: string`

          Name of the MCP server that failed authentication.

        - `message: string`

          Human-readable error description.

        - `retry_status: BetaManagedAgentsRetryStatusRetrying or BetaManagedAgentsRetryStatusExhausted or BetaManagedAgentsRetryStatusTerminal`

          What the client should do next.

          - `BetaManagedAgentsRetryStatusRetrying object`

            The server is retrying automatically. Client should wait; the same error type may fire again as retrying, then once as exhausted when the retry budget runs out.

          - `BetaManagedAgentsRetryStatusExhausted object`

            This turn is dead and the session returns to idle. Client may send a new prompt. User messages that the agent has not yet read stay queued for a later turn. If the session has `async_tools` enabled, it can stay `running` with no time limit. The client can send a new prompt before it goes idle, which can end open tool calls. It can also go idle with `requires_action` if a tool call still waits on the client.

          - `BetaManagedAgentsRetryStatusTerminal object`

            The session encountered a terminal error and will transition to `terminated` state.

      - `BetaManagedAgentsToolUseLimitReachedErrorObject object`

        The turn stopped at one of two limits on tool use, not because a request failed. One limit is on tool-use rounds (one model response that calls tools, plus running those tools, is one round). The other is on model responses in a row that each request a single tool call and are cut off by the model's output or context limit before the call is complete. None of those calls runs. `message` states the limit that applied. The thread goes idle with `stop_reason: retries_exhausted` (a child thread then terminates); the next `user.message` starts a new turn. If the session has `async_tools` enabled, the thread can stay `running` first. It can also go idle with `requires_action`, without terminating, if a tool call still waits on the client.

        - `type: "tool_use_limit_reached_error"`

        - `message: string`

          Human-readable error description.

        - `retry_status: BetaManagedAgentsRetryStatusRetrying or BetaManagedAgentsRetryStatusExhausted or BetaManagedAgentsRetryStatusTerminal`

          What the client should do next.

          - `BetaManagedAgentsRetryStatusRetrying object`

            The server is retrying automatically. Client should wait; the same error type may fire again as retrying, then once as exhausted when the retry budget runs out.

          - `BetaManagedAgentsRetryStatusExhausted object`

            This turn is dead and the session returns to idle. Client may send a new prompt. User messages that the agent has not yet read stay queued for a later turn. If the session has `async_tools` enabled, it can stay `running` with no time limit. The client can send a new prompt before it goes idle, which can end open tool calls. It can also go idle with `requires_action` if a tool call still waits on the client.

          - `BetaManagedAgentsRetryStatusTerminal object`

            The session encountered a terminal error and will transition to `terminated` state.

      - `BetaManagedAgentsCompactionLimitReachedErrorObject object`

        The turn stopped because the context was compacted the maximum number of times in a row without the model producing a message or a tool call, not because a request failed. The thread goes idle with `stop_reason: retries_exhausted` (a child thread then terminates); the next `user.message` starts a new turn. If the session has `async_tools` enabled, the thread can stay `running` first. It can also go idle with `requires_action`, without terminating, if a tool call still waits on the client.

        - `type: "compaction_limit_reached_error"`

        - `message: string`

          Human-readable error description.

        - `retry_status: BetaManagedAgentsRetryStatusRetrying or BetaManagedAgentsRetryStatusExhausted or BetaManagedAgentsRetryStatusTerminal`

          What the client should do next.

          - `BetaManagedAgentsRetryStatusRetrying object`

            The server is retrying automatically. Client should wait; the same error type may fire again as retrying, then once as exhausted when the retry budget runs out.

          - `BetaManagedAgentsRetryStatusExhausted object`

            This turn is dead and the session returns to idle. Client may send a new prompt. User messages that the agent has not yet read stay queued for a later turn. If the session has `async_tools` enabled, it can stay `running` with no time limit. The client can send a new prompt before it goes idle, which can end open tool calls. It can also go idle with `requires_action` if a tool call still waits on the client.

          - `BetaManagedAgentsRetryStatusTerminal object`

            The session encountered a terminal error and will transition to `terminated` state.

      - `BetaManagedAgentsS3AccessDeniedErrorObject object`

        S3 refused the sandbox's execution role, or the bucket does not belong to the account that created the session. No tool runs in the sandbox until it starts successfully.

        - `type: "s3_access_denied_error"`

        - `message: string`

          Human-readable error description.

        - `path: string or null`

          The `mount_path` of the entry that failed. Null when it could not be identified.

        - `retry_status: BetaManagedAgentsRetryStatusRetrying or BetaManagedAgentsRetryStatusExhausted or BetaManagedAgentsRetryStatusTerminal`

          What the client should do next. Always `exhausted`. Fix the cause before trying again. This error can end a running turn with the stop reason `retries_exhausted`. To retry, send a new message, which tries the mounts and copies again. Messages the session already accepted are kept, so do not send them again. If the session is already idle, it keeps its stop reason, and no `session.status_idle` event follows.

          - `BetaManagedAgentsRetryStatusRetrying object`

            The server is retrying automatically. Client should wait; the same error type may fire again as retrying, then once as exhausted when the retry budget runs out.

          - `BetaManagedAgentsRetryStatusExhausted object`

            This turn is dead and the session returns to idle. Client may send a new prompt. User messages that the agent has not yet read stay queued for a later turn. If the session has `async_tools` enabled, it can stay `running` with no time limit. The client can send a new prompt before it goes idle, which can end open tool calls. It can also go idle with `requires_action` if a tool call still waits on the client.

          - `BetaManagedAgentsRetryStatusTerminal object`

            The session encountered a terminal error and will transition to `terminated` state.

      - `BetaManagedAgentsS3NotFoundErrorObject object`

        The bucket of a mount, or the object of a copy, does not exist. No tool runs in the sandbox until it starts successfully.

        - `type: "s3_not_found_error"`

        - `message: string`

          Human-readable error description.

        - `path: string or null`

          The `mount_path` of the entry that failed. Null when it could not be identified.

        - `retry_status: BetaManagedAgentsRetryStatusRetrying or BetaManagedAgentsRetryStatusExhausted or BetaManagedAgentsRetryStatusTerminal`

          What the client should do next. Always `exhausted`. Fix the cause before trying again. This error can end a running turn with the stop reason `retries_exhausted`. To retry, send a new message, which tries the mounts and copies again. Messages the session already accepted are kept, so do not send them again. If the session is already idle, it keeps its stop reason, and no `session.status_idle` event follows.

          - `BetaManagedAgentsRetryStatusRetrying object`

            The server is retrying automatically. Client should wait; the same error type may fire again as retrying, then once as exhausted when the retry budget runs out.

          - `BetaManagedAgentsRetryStatusExhausted object`

            This turn is dead and the session returns to idle. Client may send a new prompt. User messages that the agent has not yet read stay queued for a later turn. If the session has `async_tools` enabled, it can stay `running` with no time limit. The client can send a new prompt before it goes idle, which can end open tool calls. It can also go idle with `requires_action` if a tool call still waits on the client.

          - `BetaManagedAgentsRetryStatusTerminal object`

            The session encountered a terminal error and will transition to `terminated` state.

      - `BetaManagedAgentsS3MountErrorObject object`

        A mount failed, and no more specific error type describes the cause. It can also be sent, with a null `path`, when the sandbox is not ready in time. No tool runs in the sandbox until it starts successfully.

        - `type: "s3_mount_error"`

        - `message: string`

          Human-readable error description.

        - `path: string or null`

          The `mount_path` of the entry that failed. Null when it could not be identified.

        - `retry_status: BetaManagedAgentsRetryStatusRetrying or BetaManagedAgentsRetryStatusExhausted or BetaManagedAgentsRetryStatusTerminal`

          What the client should do next. Always `exhausted`. Fix the cause, if there is one, before trying again. This error can end a running turn with the stop reason `retries_exhausted`. To retry, send a new message, which tries the mounts and copies again. Messages the session already accepted are kept, so do not send them again. If the session is already idle, it keeps its stop reason, and no `session.status_idle` event follows. If the sandbox stopped while a tool call was running and the retry fails too, create a new session.

          - `BetaManagedAgentsRetryStatusRetrying object`

            The server is retrying automatically. Client should wait; the same error type may fire again as retrying, then once as exhausted when the retry budget runs out.

          - `BetaManagedAgentsRetryStatusExhausted object`

            This turn is dead and the session returns to idle. Client may send a new prompt. User messages that the agent has not yet read stay queued for a later turn. If the session has `async_tools` enabled, it can stay `running` with no time limit. The client can send a new prompt before it goes idle, which can end open tool calls. It can also go idle with `requires_action` if a tool call still waits on the client.

          - `BetaManagedAgentsRetryStatusTerminal object`

            The session encountered a terminal error and will transition to `terminated` state.

      - `BetaManagedAgentsS3CopyErrorObject object`

        A copy failed, and no more specific error type describes the cause. An object over the `s3_object` size limits is one such cause. No tool runs in the sandbox until it starts successfully.

        - `type: "s3_copy_error"`

        - `message: string`

          Human-readable error description.

        - `path: string or null`

          The `mount_path` of the entry that failed. Null when it could not be identified.

        - `retry_status: BetaManagedAgentsRetryStatusRetrying or BetaManagedAgentsRetryStatusExhausted or BetaManagedAgentsRetryStatusTerminal`

          What the client should do next. Always `exhausted`. Fix the cause before trying again. This error can end a running turn with the stop reason `retries_exhausted`. To retry, send a new message, which tries the mounts and copies again. Messages the session already accepted are kept, so do not send them again. If the session is already idle, it keeps its stop reason, and no `session.status_idle` event follows.

          - `BetaManagedAgentsRetryStatusRetrying object`

            The server is retrying automatically. Client should wait; the same error type may fire again as retrying, then once as exhausted when the retry budget runs out.

          - `BetaManagedAgentsRetryStatusExhausted object`

            This turn is dead and the session returns to idle. Client may send a new prompt. User messages that the agent has not yet read stay queued for a later turn. If the session has `async_tools` enabled, it can stay `running` with no time limit. The client can send a new prompt before it goes idle, which can end open tool calls. It can also go idle with `requires_action` if a tool call still waits on the client.

          - `BetaManagedAgentsRetryStatusTerminal object`

            The session encountered a terminal error and will transition to `terminated` state.

      - `BetaManagedAgentsMountPathConflictErrorObject object`

        The `mount_path` of an `s3_mount` or `s3_object` is at, above, or under a mount the sandbox already holds. An `s3_object` under storage kept for this session alone, such as AgentCore session storage, is not a conflict. A retry cannot clear the conflict: create a new session with another path, or change the sandbox.

        - `type: "mount_path_conflict_error"`

        - `message: string`

          Human-readable error description.

        - `path: string or null`

          The `mount_path` of the entry that failed. Null when it could not be identified.

        - `retry_status: BetaManagedAgentsRetryStatusRetrying or BetaManagedAgentsRetryStatusExhausted or BetaManagedAgentsRetryStatusTerminal`

          What the client should do next. Always `exhausted`. Create a new session with another path, or change the sandbox. This error can end a running turn with the stop reason `retries_exhausted`. If the session is already idle, it keeps its stop reason, and no `session.status_idle` event follows.

          - `BetaManagedAgentsRetryStatusRetrying object`

            The server is retrying automatically. Client should wait; the same error type may fire again as retrying, then once as exhausted when the retry budget runs out.

          - `BetaManagedAgentsRetryStatusExhausted object`

            This turn is dead and the session returns to idle. Client may send a new prompt. User messages that the agent has not yet read stay queued for a later turn. If the session has `async_tools` enabled, it can stay `running` with no time limit. The client can send a new prompt before it goes idle, which can end open tool calls. It can also go idle with `requires_action` if a tool call still waits on the client.

          - `BetaManagedAgentsRetryStatusTerminal object`

            The session encountered a terminal error and will transition to `terminated` state.

      - `BetaManagedAgentsWorkingDirectoryErrorObject object`

        `working_directory` does not exist, and the user the session's tools run as may not create it. A retry cannot clear it: create a new session with another path, or change the sandbox.

        - `type: "working_directory_error"`

        - `message: string`

          Human-readable error description.

        - `path: string or null`

          The session's `working_directory`. Null when it could not be identified.

        - `retry_status: BetaManagedAgentsRetryStatusRetrying or BetaManagedAgentsRetryStatusExhausted or BetaManagedAgentsRetryStatusTerminal`

          What the client should do next. Always `exhausted`. Create a new session with another path, or change the sandbox. This error can end a running turn with the stop reason `retries_exhausted`. If the session is already idle, it keeps its stop reason, and no `session.status_idle` event follows.

          - `BetaManagedAgentsRetryStatusRetrying object`

            The server is retrying automatically. Client should wait; the same error type may fire again as retrying, then once as exhausted when the retry budget runs out.

          - `BetaManagedAgentsRetryStatusExhausted object`

            This turn is dead and the session returns to idle. Client may send a new prompt. User messages that the agent has not yet read stay queued for a later turn. If the session has `async_tools` enabled, it can stay `running` with no time limit. The client can send a new prompt before it goes idle, which can end open tool calls. It can also go idle with `requires_action` if a tool call still waits on the client.

          - `BetaManagedAgentsRetryStatusTerminal object`

            The session encountered a terminal error and will transition to `terminated` state.

    - `processed_at: string`

      Timestamp when the error occurred.

      format: date-time

  - `BetaManagedAgentsSessionStatusRescheduledEvent object`

    Indicates the session is recovering from an error state and is rescheduled for execution.

    - `type: "session.status_rescheduled"`

    - `id: string`

      Unique identifier for this event.

    - `processed_at: string`

      Timestamp of status change.

      format: date-time

  - `BetaManagedAgentsSessionStatusRunningEvent object`

    Indicates the session is actively running and the agent is working.

    - `type: "session.status_running"`

    - `id: string`

      Unique identifier for this event.

    - `processed_at: string`

      Timestamp of status change.

      format: date-time

  - `BetaManagedAgentsSessionStatusIdleEvent object`

    Indicates the agent has paused and is awaiting user input.

    - `type: "session.status_idle"`

    - `id: string`

      Unique identifier for this event.

    - `processed_at: string`

      Timestamp of status change.

      format: date-time

    - `stop_details: BetaManagedAgentsSessionRefusalStopDetails or null`

      Structured information about why the session stopped. `null` when there is nothing more to report.

      - `type: "refusal"`

      - `category: "cyber" or "bio" or "frontier_llm" or 3 more or null`

        The policy category that triggered the refusal, or `null` when there is no named category. New values can be added over time.

        - `"cyber"`

        - `"bio"`

        - `"frontier_llm"`

        - `"reasoning_extraction"`

        - `"general_harms"`

        - `"cryptanalysis"`

      - `explanation: string or null`

        Human-readable explanation of the refusal, or `null` when none is available. The wording can change, so do not parse it.

    - `stop_reason: BetaManagedAgentsSessionEndTurn or BetaManagedAgentsSessionRequiresAction or BetaManagedAgentsSessionRetriesExhausted or 2 more`

      - `BetaManagedAgentsSessionEndTurn object`

        The agent completed its turn naturally and is ready for the next user message.

        - `type: "end_turn"`

      - `BetaManagedAgentsSessionRequiresAction object`

        The agent is idle waiting on one or more blocking user-input events (tool confirmation, custom tool result, etc.). Resolving all of them transitions the session back to running. If the session has `async_tools` enabled, it can also go back to running after some of them are resolved, after an accepted `user.message`, or with no input from the client.

        - `type: "requires_action"`

        - `event_ids: array of string`

          The ids of events the agent is blocked on. Resolving fewer than all re-emits `session.status_idle` with the remainder. If the session has `async_tools` enabled, it can go to `running` first, and the next idle event can list other ids. Several idle events can list the same id, so execute each call only once.

      - `BetaManagedAgentsSessionRetriesExhausted object`

        The turn ended because repeated errors exhausted the retry budget or an error escalated to `retry_status: 'exhausted'`.

        - `type: "retries_exhausted"`

      - `BetaManagedAgentsSessionBudgetReached object`

        The agent stopped because the session's tracked list cost reached its budget, or because its usage includes a model with no list price (which the budget cannot measure). Raise the budget to continue — or, if raising is rejected because a model has no list price, remove the budget.

        - `type: "budget_reached"`

      - `BetaManagedAgentsSessionRefusal object`

        The turn ended because the model's response was refused, for example by a safety classifier.

        - `type: "refusal"`

  - `BetaManagedAgentsSessionStatusTerminatedEvent object`

    Indicates the session has terminated, either due to an error or completion.

    - `type: "session.status_terminated"`

    - `id: string`

      Unique identifier for this event.

    - `processed_at: string`

      Timestamp of status change.

      format: date-time

  - `BetaManagedAgentsSessionThreadCreatedEvent object`

    Emitted when a child thread is created. Written to the parent thread's output stream so clients observing the session see child creation.

    - `type: "session.thread_created"`

    - `id: string`

      Unique identifier for this event.

    - `agent_name: string`

      Name of the callable agent the thread runs.

    - `processed_at: string`

      Timestamp when the thread was created.

      format: date-time

    - `session_thread_id: string`

      Public `sthr_` ID of the newly created thread.

    - `workflow_run_id: string or null`

      Identifier of the workflow run that created the thread, or `null` for any other thread.

  - `BetaManagedAgentsSessionThreadStatusRunningEvent object`

    A session thread has begun executing. Emitted on the thread's own stream and cross-posted to the primary stream for child threads.

    - `type: "session.thread_status_running"`

    - `id: string`

      Unique identifier for this event.

    - `agent_name: string`

      Name of the agent the thread runs.

    - `processed_at: string`

      Timestamp of the status transition.

      format: date-time

    - `session_thread_id: string`

      Public sthr_ ID of the thread that started running.

  - `BetaManagedAgentsSessionThreadStatusIdleEvent object`

    A session thread has yielded and is awaiting input. Emitted on the thread's own stream and cross-posted to the primary stream for child threads.

    - `type: "session.thread_status_idle"`

    - `id: string`

      Unique identifier for this event.

    - `agent_name: string`

      Name of the agent the thread runs.

    - `processed_at: string`

      Timestamp of the status transition.

      format: date-time

    - `session_thread_id: string`

      Public sthr_ ID of the thread that went idle.

    - `stop_details: BetaManagedAgentsSessionRefusalStopDetails or null`

      Structured information about why the thread stopped. `null` when there is nothing more to report.

    - `stop_reason: BetaManagedAgentsSessionEndTurn or BetaManagedAgentsSessionRequiresAction or BetaManagedAgentsSessionRetriesExhausted or 2 more`

      - `BetaManagedAgentsSessionEndTurn object`

        The agent completed its turn naturally and is ready for the next user message.

      - `BetaManagedAgentsSessionRequiresAction object`

        The agent is idle waiting on one or more blocking user-input events (tool confirmation, custom tool result, etc.). Resolving all of them transitions the session back to running. If the session has `async_tools` enabled, it can also go back to running after some of them are resolved, after an accepted `user.message`, or with no input from the client.

      - `BetaManagedAgentsSessionRetriesExhausted object`

        The turn ended because repeated errors exhausted the retry budget or an error escalated to `retry_status: 'exhausted'`.

      - `BetaManagedAgentsSessionBudgetReached object`

        The agent stopped because the session's tracked list cost reached its budget, or because its usage includes a model with no list price (which the budget cannot measure). Raise the budget to continue — or, if raising is rejected because a model has no list price, remove the budget.

      - `BetaManagedAgentsSessionRefusal object`

        The turn ended because the model's response was refused, for example by a safety classifier.

  - `BetaManagedAgentsSessionThreadStatusTerminatedEvent object`

    A session thread has terminated and will accept no further input. Emitted on the thread's own stream and cross-posted to the primary stream for child threads.

    - `type: "session.thread_status_terminated"`

    - `id: string`

      Unique identifier for this event.

    - `agent_name: string`

      Name of the agent the thread runs.

    - `processed_at: string`

      Timestamp of the status transition.

      format: date-time

    - `session_thread_id: string`

      Public sthr_ ID of the thread that terminated.

  - `BetaManagedAgentsSessionThreadStatusRescheduledEvent object`

    A session thread hit a transient error and is retrying automatically. Emitted on the thread's own stream and cross-posted to the primary stream for child threads.

    - `type: "session.thread_status_rescheduled"`

    - `id: string`

      Unique identifier for this event.

    - `agent_name: string`

      Name of the agent the thread runs.

    - `processed_at: string`

      Timestamp of the status transition.

      format: date-time

    - `session_thread_id: string`

      Public sthr_ ID of the thread that is retrying.

  - `BetaManagedAgentsBedrockSessionUpdatedEvent object`

    Emitted when a session update changed at least one field. The new configuration applies from the next turn.

    - `type: "session.updated"`

    - `id: string`

      Unique identifier for this event.

      pattern: ^sevt_(local_)?01[1-9A-HJ-NP-Za-km-z]{22}$

    - `processed_at: string`

      Timestamp when the update was applied.

      format: date-time

    - `sent_by: BetaManagedAgentsCallerIdentity or null`

      The caller that made the update. Null when none was recorded.

    - `agent: optional BetaManagedAgentsBedrockSessionAgent`

      The session's effective agent configuration after the update. Present only when the update changed `agent` (tools or mcp_servers); when present it is the full materialised snapshot, not a diff.

      - `type: "agent"`

      - `id: string`

        Unique identifier of the agent.

      - `description: string or null`

        Description of what the agent does. Null if unset.

      - `mcp_servers: array of BetaManagedAgentsGatewayMCPServer`

        MCP servers the agent connects to.

        - `BetaManagedAgentsAWSAgentCoreGatewayMCPServer object`

          MCP server connection through an Amazon Bedrock AgentCore gateway as returned in API responses.

          - `type: "aws_agentcore_gateway"`

          - `gateway_arn: string`

            ARN of the gateway.

          - `name: string`

            Unique name of this server, referenced by mcp_toolset configurations.

      - `model: BetaManagedAgentsModelConfig`

        Model the agent uses.

        - `id: BetaManagedAgentsModel`

          The model that will power your agent.

          See [models](https://docs.anthropic.com/en/docs/models-overview) for additional details and options.

          - `"claude-opus-5-6"`

            Powerful intelligence for coding, knowledge work, and long-running agents

          - `"claude-sonnet-5-6"`

            Efficient model for coding and agents

          - `"claude-fable-5-2"`

            Built for the most ambitious work in coding, enterprise workflows, and the sciences

          - `"claude-haiku-5-5"`

            Fastest model for high-volume, real-time tasks

          - `"claude-sonnet-5-5"`

            Efficient model for coding and agents

          - `"claude-opus-5-5"`

            Powerful intelligence for coding, knowledge work, and long-running agents

          - `"claude-fable-5-1"`

            Frontier intelligence for ambitious tasks across coding, scientific discovery, and enterprise workflows

          - `"claude-sonnet-5"`

            Efficient model for coding and agents

          - `"claude-fable-5"`

            Next generation of intelligence for the hardest knowledge work and coding problems

          - `"claude-opus-5"`

            Powerful intelligence for long-running agents and coding

          - `"claude-opus-4-8"`

            Powerful intelligence for long-running agents and coding

          - `"claude-opus-4-7"`

            Powerful intelligence for long-running agents and coding

          - `"claude-opus-4-6"`

            Powerful intelligence for long-running agents and coding

          - `"claude-sonnet-4-6"`

            Best combination of speed and intelligence

          - `"claude-haiku-4-5"`

          - `"claude-haiku-4-5-20251001"`

          - `"claude-opus-4-5"`

            **Deprecated**: Will reach end-of-life on January 22, 2027. Please migrate to claude-opus-5-5. Visit https://docs.anthropic.com/en/docs/resources/model-deprecations for more information.

            Powerful intelligence for long-running agents and coding

          - `"claude-opus-4-5-20251101"`

            **Deprecated**: Will reach end-of-life on January 22, 2027. Please migrate to claude-opus-5-5. Visit https://docs.anthropic.com/en/docs/resources/model-deprecations for more information.

            Powerful intelligence for long-running agents and coding

          - `string`

        - `effort: optional BetaManagedAgentsEffortLow or BetaManagedAgentsEffortMedium or BetaManagedAgentsEffortHigh or 2 more`

          How hard Claude works on each inference call. One of `low`, `medium`, `high`, `xhigh`, `max`. Always present; resolved to the per-model default at save time when not supplied.

          - `BetaManagedAgentsEffortLow object`

            Low effort. Favors latency over reasoning depth.

            - `type: "low"`

          - `BetaManagedAgentsEffortMedium object`

            Medium effort. Balances latency and reasoning depth.

            - `type: "medium"`

          - `BetaManagedAgentsEffortHigh object`

            High effort. Favors reasoning depth.

            - `type: "high"`

          - `BetaManagedAgentsEffortXHigh object`

            Extra-high effort. Not all models accept this level.

            - `type: "xhigh"`

          - `BetaManagedAgentsEffortMax object`

            Maximum effort. Favors reasoning depth over latency.

            - `type: "max"`

        - `inference_geo: optional string`

          Geographic region for model inference. When unset, requests fall through to the workspace's default_inference_geo.

        - `speed: optional "standard" or "fast"`

          Inference speed mode. `fast` provides significantly faster output token generation at premium pricing. Defaults to `standard`. Not all models support `fast`; invalid combinations are rejected at create time.

          - `"standard"`

          - `"fast"`

      - `multiagent: BetaManagedAgentsBedrockSessionMultiagent or null`

        Resolved multiagent orchestration configuration. Null when the agent is single-threaded.

        - `BetaManagedAgentsBedrockSessionMultiagentCoordinator object`

          Resolved coordinator topology with full agent definitions for each roster member.

          - `type: "coordinator"`

          - `agents: array of BetaManagedAgentsBedrockSessionRosterEntry`

            Full `agent` definitions the coordinator may spawn as session threads.

            - `BetaManagedAgentsBedrockSessionThreadAgent object`

              Resolved `agent` definition for a single `session_thread` on Amazon Bedrock. Snapshot of the agent at thread creation time. The multiagent roster is not repeated here; read it from the session's `agent`.

              - `type: "agent"`

              - `id: string`

                Unique identifier of the agent.

              - `description: string or null`

                Description of what the agent does. Null if unset.

              - `mcp_servers: array of BetaManagedAgentsGatewayMCPServer`

                MCP servers the agent connects to.

                - `BetaManagedAgentsAWSAgentCoreGatewayMCPServer object`

                  MCP server connection through an Amazon Bedrock AgentCore gateway as returned in API responses.

              - `model: BetaManagedAgentsModelConfig`

                Model the agent uses.

              - `name: string`

                Human-readable name of the agent.

              - `skills: array of BetaManagedAgentsSandboxSkill`

                Folders of skills available to the agent, with `{session_id}` filled in.

                - `BetaManagedAgentsSandboxPathSkill object`

                  A folder in the session's sandbox that contains skills, as returned in API responses.

                  - `type: "sandbox_path"`

                  - `path: string`

                    Absolute path of the folder.

                - `BetaManagedAgentsS3MountSkill object`

                  An S3 folder that contains skills, as returned in API responses.

                  - `type: "s3_mount"`

                  - `mount_path: string`

                    Where the folder is mounted in the sandbox.

                  - `region: string`

                    AWS Region of the bucket.

                  - `s3_uri: string`

                    The S3 folder, with exactly one trailing `/`. `{session_id}` is returned as written.

              - `system: string or null`

                System prompt. Null if unset.

              - `tools: array of BetaManagedAgentsBedrockAgentTool`

                Tool configurations available to the agent.

                - `BetaManagedAgentsAgentToolset20260401 object`

                  - `type: "agent_toolset_20260401"`

                  - `configs: array of BetaManagedAgentsAgentToolConfig`

                    - `BetaManagedAgentsBashToolConfig object`

                      Configuration for the bash tool.

                      - `type: "bash"`

                      - `enabled: boolean`

                      - `name: "bash"`

                      - `permission_policy: BetaManagedAgentsAlwaysAllowPolicy or BetaManagedAgentsAlwaysAskPolicy or BetaManagedAgentsAutoPolicy`

                        Permission policy for tool execution.

                        - `BetaManagedAgentsAlwaysAllowPolicy object`

                          Tool calls are automatically approved without user confirmation.

                          - `type: "always_allow"`

                        - `BetaManagedAgentsAlwaysAskPolicy object`

                          Tool calls require user confirmation before execution.

                          - `type: "always_ask"`

                        - `BetaManagedAgentsAutoPolicy object`

                          The server decides each tool call individually: it judges, from the tool, its input, and the session content so far, whether the call is safe to execute or high-risk, and evaluates it to allow when judged safe and to deny when judged high-risk. A call the server cannot reach a judgement on evaluates to ask, or for some causes to deny, for example when the organization is out of credits or has reached a spend limit.

                          - `type: "auto"`

                    - `BetaManagedAgentsEditToolConfig object`

                      Configuration for the edit tool.

                      - `type: "edit"`

                      - `enabled: boolean`

                      - `name: "edit"`

                      - `permission_policy: BetaManagedAgentsAlwaysAllowPolicy or BetaManagedAgentsAlwaysAskPolicy or BetaManagedAgentsAutoPolicy`

                        Permission policy for tool execution.

                        - `BetaManagedAgentsAlwaysAllowPolicy object`

                          Tool calls are automatically approved without user confirmation.

                        - `BetaManagedAgentsAlwaysAskPolicy object`

                          Tool calls require user confirmation before execution.

                        - `BetaManagedAgentsAutoPolicy object`

                          The server decides each tool call individually: it judges, from the tool, its input, and the session content so far, whether the call is safe to execute or high-risk, and evaluates it to allow when judged safe and to deny when judged high-risk. A call the server cannot reach a judgement on evaluates to ask, or for some causes to deny, for example when the organization is out of credits or has reached a spend limit.

                    - `BetaManagedAgentsReadToolConfig object`

                      Configuration for the read tool.

                      - `type: "read"`

                      - `enabled: boolean`

                      - `name: "read"`

                      - `permission_policy: BetaManagedAgentsAlwaysAllowPolicy or BetaManagedAgentsAlwaysAskPolicy or BetaManagedAgentsAutoPolicy`

                        Permission policy for tool execution.

                        - `BetaManagedAgentsAlwaysAllowPolicy object`

                          Tool calls are automatically approved without user confirmation.

                        - `BetaManagedAgentsAlwaysAskPolicy object`

                          Tool calls require user confirmation before execution.

                        - `BetaManagedAgentsAutoPolicy object`

                          The server decides each tool call individually: it judges, from the tool, its input, and the session content so far, whether the call is safe to execute or high-risk, and evaluates it to allow when judged safe and to deny when judged high-risk. A call the server cannot reach a judgement on evaluates to ask, or for some causes to deny, for example when the organization is out of credits or has reached a spend limit.

                    - `BetaManagedAgentsWriteToolConfig object`

                      Configuration for the write tool.

                      - `type: "write"`

                      - `enabled: boolean`

                      - `name: "write"`

                      - `permission_policy: BetaManagedAgentsAlwaysAllowPolicy or BetaManagedAgentsAlwaysAskPolicy or BetaManagedAgentsAutoPolicy`

                        Permission policy for tool execution.

                        - `BetaManagedAgentsAlwaysAllowPolicy object`

                          Tool calls are automatically approved without user confirmation.

                        - `BetaManagedAgentsAlwaysAskPolicy object`

                          Tool calls require user confirmation before execution.

                        - `BetaManagedAgentsAutoPolicy object`

                          The server decides each tool call individually: it judges, from the tool, its input, and the session content so far, whether the call is safe to execute or high-risk, and evaluates it to allow when judged safe and to deny when judged high-risk. A call the server cannot reach a judgement on evaluates to ask, or for some causes to deny, for example when the organization is out of credits or has reached a spend limit.

                    - `BetaManagedAgentsGlobToolConfig object`

                      Configuration for the glob tool.

                      - `type: "glob"`

                      - `enabled: boolean`

                      - `name: "glob"`

                      - `permission_policy: BetaManagedAgentsAlwaysAllowPolicy or BetaManagedAgentsAlwaysAskPolicy or BetaManagedAgentsAutoPolicy`

                        Permission policy for tool execution.

                        - `BetaManagedAgentsAlwaysAllowPolicy object`

                          Tool calls are automatically approved without user confirmation.

                        - `BetaManagedAgentsAlwaysAskPolicy object`

                          Tool calls require user confirmation before execution.

                        - `BetaManagedAgentsAutoPolicy object`

                          The server decides each tool call individually: it judges, from the tool, its input, and the session content so far, whether the call is safe to execute or high-risk, and evaluates it to allow when judged safe and to deny when judged high-risk. A call the server cannot reach a judgement on evaluates to ask, or for some causes to deny, for example when the organization is out of credits or has reached a spend limit.

                    - `BetaManagedAgentsGrepToolConfig object`

                      Configuration for the grep tool.

                      - `type: "grep"`

                      - `enabled: boolean`

                      - `name: "grep"`

                      - `permission_policy: BetaManagedAgentsAlwaysAllowPolicy or BetaManagedAgentsAlwaysAskPolicy or BetaManagedAgentsAutoPolicy`

                        Permission policy for tool execution.

                        - `BetaManagedAgentsAlwaysAllowPolicy object`

                          Tool calls are automatically approved without user confirmation.

                        - `BetaManagedAgentsAlwaysAskPolicy object`

                          Tool calls require user confirmation before execution.

                        - `BetaManagedAgentsAutoPolicy object`

                          The server decides each tool call individually: it judges, from the tool, its input, and the session content so far, whether the call is safe to execute or high-risk, and evaluates it to allow when judged safe and to deny when judged high-risk. A call the server cannot reach a judgement on evaluates to ask, or for some causes to deny, for example when the organization is out of credits or has reached a spend limit.

                    - `BetaManagedAgentsWebFetchToolConfig object`

                      Configuration for the web_fetch tool.

                      - `type: "web_fetch"`

                      - `enabled: boolean`

                      - `name: "web_fetch"`

                      - `permission_policy: BetaManagedAgentsAlwaysAllowPolicy or BetaManagedAgentsAlwaysAskPolicy or BetaManagedAgentsAutoPolicy`

                        Permission policy for tool execution.

                        - `BetaManagedAgentsAlwaysAllowPolicy object`

                          Tool calls are automatically approved without user confirmation.

                        - `BetaManagedAgentsAlwaysAskPolicy object`

                          Tool calls require user confirmation before execution.

                        - `BetaManagedAgentsAutoPolicy object`

                          The server decides each tool call individually: it judges, from the tool, its input, and the session content so far, whether the call is safe to execute or high-risk, and evaluates it to allow when judged safe and to deny when judged high-risk. A call the server cannot reach a judgement on evaluates to ask, or for some causes to deny, for example when the organization is out of credits or has reached a spend limit.

                      - `url_sources: BetaManagedAgentsWebFetchURLSources or null`

                        Which sources contribute URLs the tool may fetch, always in the object form. Null when not set, which allows every source.

                        - `client_tool_results: BetaManagedAgentsWebFetchURLSourceToolFilter or null`

                          Which custom tools' results contribute URLs that may be fetched. Null when not set, which allows every custom tool's results.

                          - `BetaManagedAgentsWebFetchURLSourceAll object`

                            Every URL from this source may be fetched. This is the default.

                            - `type: "all"`

                          - `BetaManagedAgentsWebFetchURLSourceNone object`

                            This source contributes no URLs that may be fetched.

                            - `type: "none"`

                          - `BetaManagedAgentsWebFetchURLSourceOnly object`

                            Only the named tools' results contribute URLs that may be fetched.

                            - `type: "only"`

                            - `tools: array of BetaManagedAgentsWebFetchURLSourceToolReference`

                              The tools whose results contribute. Between 1 and 128 entries, each with a different name. An empty list is rejected; use "none" to allow no tool's results.

                              - `type: "tool_reference"`

                                Must be "tool_reference".

                              - `name: string`

                                Name of the tool. Compared exactly, so upper and lower case letters are different.

                                minLength: 1, maxLength: 128

                          - `BetaManagedAgentsWebFetchURLSourceExcept object`

                            Every tool's results contribute URLs that may be fetched, except the named tools' results.

                            - `type: "except"`

                            - `tools: array of BetaManagedAgentsWebFetchURLSourceToolReference`

                              The tools whose results do not contribute. Between 1 and 128 entries, each with a different name. An empty list is rejected; use "all" to leave out no tool's results.

                              - `type: "tool_reference"`

                                Must be "tool_reference".

                              - `name: string`

                                Name of the tool. Compared exactly, so upper and lower case letters are different.

                                minLength: 1, maxLength: 128

                        - `server_tool_results: BetaManagedAgentsWebFetchURLSourceToolFilter or null`

                          Which of the web_search and web_fetch tools' results contribute URLs that may be fetched. Null when not set, which allows both.

                        - `user_input: BetaManagedAgentsWebFetchURLSourceUserInput or null`

                          Whether URLs in the text of user messages may be fetched. Null when not set, which allows them.

                          - `BetaManagedAgentsWebFetchURLSourceAll object`

                            Every URL from this source may be fetched. This is the default.

                          - `BetaManagedAgentsWebFetchURLSourceNone object`

                            This source contributes no URLs that may be fetched.

                      - `allowed_domains: optional array of string`

                      - `blocked_domains: optional array of string`

                      - `max_content_tokens: optional number or null`

                        format: int32

                    - `BetaManagedAgentsWebSearchToolConfig object`

                      Configuration for the web_search tool.

                      - `type: "web_search"`

                      - `enabled: boolean`

                      - `name: "web_search"`

                      - `permission_policy: BetaManagedAgentsAlwaysAllowPolicy or BetaManagedAgentsAlwaysAskPolicy or BetaManagedAgentsAutoPolicy`

                        Permission policy for tool execution.

                        - `BetaManagedAgentsAlwaysAllowPolicy object`

                          Tool calls are automatically approved without user confirmation.

                        - `BetaManagedAgentsAlwaysAskPolicy object`

                          Tool calls require user confirmation before execution.

                        - `BetaManagedAgentsAutoPolicy object`

                          The server decides each tool call individually: it judges, from the tool, its input, and the session content so far, whether the call is safe to execute or high-risk, and evaluates it to allow when judged safe and to deny when judged high-risk. A call the server cannot reach a judgement on evaluates to ask, or for some causes to deny, for example when the organization is out of credits or has reached a spend limit.

                      - `allowed_domains: optional array of string`

                      - `blocked_domains: optional array of string`

                      - `user_location: optional BetaManagedAgentsUserLocation or null`

                        Approximate user location for search result localization.

                        - `type: "approximate"`

                          Location precision. Only "approximate" is supported.

                        - `city: optional string or null`

                          City name.

                          minLength: 1, maxLength: 255

                        - `country: optional string or null`

                          Two-letter ISO 3166-1 country code, uppercase.

                          pattern: ^[A-Z]{2}$

                        - `region: optional string or null`

                          Region or state name.

                          minLength: 1, maxLength: 255

                        - `timezone: optional string or null`

                          IANA timezone identifier, e.g. "America/Los_Angeles".

                          minLength: 1, maxLength: 255

                  - `default_config: BetaManagedAgentsAgentToolsetDefaultConfig`

                    Resolved default configuration for agent tools.

                    - `enabled: boolean`

                    - `permission_policy: BetaManagedAgentsAlwaysAllowPolicy or BetaManagedAgentsAlwaysAskPolicy or BetaManagedAgentsAutoPolicy`

                      Permission policy for tool execution.

                      - `BetaManagedAgentsAlwaysAllowPolicy object`

                        Tool calls are automatically approved without user confirmation.

                      - `BetaManagedAgentsAlwaysAskPolicy object`

                        Tool calls require user confirmation before execution.

                      - `BetaManagedAgentsAutoPolicy object`

                        The server decides each tool call individually: it judges, from the tool, its input, and the session content so far, whether the call is safe to execute or high-risk, and evaluates it to allow when judged safe and to deny when judged high-risk. A call the server cannot reach a judgement on evaluates to ask, or for some causes to deny, for example when the organization is out of credits or has reached a spend limit.

                - `BetaManagedAgentsMCPToolset object`

                  - `type: "mcp_toolset"`

                  - `configs: array of BetaManagedAgentsMCPToolConfig`

                    - `enabled: boolean`

                    - `name: string`

                    - `permission_policy: BetaManagedAgentsAlwaysAllowPolicy or BetaManagedAgentsAlwaysAskPolicy or BetaManagedAgentsAutoPolicy`

                      Permission policy for tool execution.

                      - `BetaManagedAgentsAlwaysAllowPolicy object`

                        Tool calls are automatically approved without user confirmation.

                      - `BetaManagedAgentsAlwaysAskPolicy object`

                        Tool calls require user confirmation before execution.

                      - `BetaManagedAgentsAutoPolicy object`

                        The server decides each tool call individually: it judges, from the tool, its input, and the session content so far, whether the call is safe to execute or high-risk, and evaluates it to allow when judged safe and to deny when judged high-risk. A call the server cannot reach a judgement on evaluates to ask, or for some causes to deny, for example when the organization is out of credits or has reached a spend limit.

                  - `default_config: BetaManagedAgentsMCPToolsetDefaultConfig`

                    Resolved default configuration for all tools from an MCP server.

                    - `enabled: boolean`

                    - `permission_policy: BetaManagedAgentsAlwaysAllowPolicy or BetaManagedAgentsAlwaysAskPolicy or BetaManagedAgentsAutoPolicy`

                      Permission policy for tool execution.

                      - `BetaManagedAgentsAlwaysAllowPolicy object`

                        Tool calls are automatically approved without user confirmation.

                      - `BetaManagedAgentsAlwaysAskPolicy object`

                        Tool calls require user confirmation before execution.

                      - `BetaManagedAgentsAutoPolicy object`

                        The server decides each tool call individually: it judges, from the tool, its input, and the session content so far, whether the call is safe to execute or high-risk, and evaluates it to allow when judged safe and to deny when judged high-risk. A call the server cannot reach a judgement on evaluates to ask, or for some causes to deny, for example when the organization is out of credits or has reached a spend limit.

                  - `mcp_server_name: string`

                - `BetaManagedAgentsCustomTool object`

                  A custom tool as returned in API responses.

                  - `type: "custom"`

                  - `description: string`

                  - `input_schema: BetaManagedAgentsCustomToolInputSchema`

                    JSON Schema for custom tool input parameters.

                    - `type: "object"`

                    - `properties: optional map[unknown] or null`

                    - `required: optional array of string or null`

                  - `name: string`

                  - `permission_policy: optional BetaManagedAgentsAlwaysAllowPolicy or BetaManagedAgentsAlwaysAskPolicy or BetaManagedAgentsAutoPolicy`

                    Permission policy for this tool. Can be absent when none was set, which means always_allow.

                    - `BetaManagedAgentsAlwaysAllowPolicy object`

                      Tool calls are automatically approved without user confirmation.

                    - `BetaManagedAgentsAlwaysAskPolicy object`

                      Tool calls require user confirmation before execution.

                    - `BetaManagedAgentsAutoPolicy object`

                      The server decides each tool call individually: it judges, from the tool, its input, and the session content so far, whether the call is safe to execute or high-risk, and evaluates it to allow when judged safe and to deny when judged high-risk. A call the server cannot reach a judgement on evaluates to ask, or for some causes to deny, for example when the organization is out of credits or has reached a spend limit.

                - `BetaManagedAgentsMemoryToolset20261030 object`

                  The memory toolset of an agent, with every default filled in.

                  - `type: "memory_toolset_20261030"`

                  - `configs: array of BetaManagedAgentsMemoryToolConfig`

                    The entries the request sent, in its order. Empty if it sent none.

                    - `type: BetaManagedAgentsMemoryToolName`

                      The same value as `name`.

                      - `"memory_list"`

                      - `"memory_read"`

                      - `"memory_search"`

                      - `"memory_write"`

                      - `"memory_str_replace"`

                      - `"memory_append"`

                      - `"memory_delete"`

                    - `enabled: boolean`

                    - `name: BetaManagedAgentsMemoryToolName`

                      Memory tool identifier. `memory_list`, `memory_read` and `memory_search` read. `memory_write`, `memory_str_replace`, `memory_append` and `memory_delete` write.

                    - `permission_policy: BetaManagedAgentsAlwaysAllowPolicy or BetaManagedAgentsAlwaysAskPolicy or BetaManagedAgentsAutoPolicy`

                      Permission policy for tool execution.

                      - `BetaManagedAgentsAlwaysAllowPolicy object`

                        Tool calls are automatically approved without user confirmation.

                      - `BetaManagedAgentsAlwaysAskPolicy object`

                        Tool calls require user confirmation before execution.

                      - `BetaManagedAgentsAutoPolicy object`

                        The server decides each tool call individually: it judges, from the tool, its input, and the session content so far, whether the call is safe to execute or high-risk, and evaluates it to allow when judged safe and to deny when judged high-risk. A call the server cannot reach a judgement on evaluates to ask, or for some causes to deny, for example when the organization is out of credits or has reached a spend limit.

                  - `default_config: BetaManagedAgentsAgentToolsetDefaultConfig`

                    Resolved default configuration for agent tools.

              - `version: number`

                Version of the agent the snapshot was taken from.

                format: int32

      - `name: string`

        Human-readable name of the agent.

      - `skills: array of BetaManagedAgentsSandboxSkill`

        Folders of skills available to the agent, with `{session_id}` filled in.

        - `BetaManagedAgentsSandboxPathSkill object`

          A folder in the session's sandbox that contains skills, as returned in API responses.

        - `BetaManagedAgentsS3MountSkill object`

          An S3 folder that contains skills, as returned in API responses.

      - `system: string or null`

        System prompt. Null if unset.

      - `tools: array of BetaManagedAgentsBedrockAgentTool`

        Tool configurations available to the agent.

        - `BetaManagedAgentsAgentToolset20260401 object`

        - `BetaManagedAgentsMCPToolset object`

        - `BetaManagedAgentsCustomTool object`

          A custom tool as returned in API responses.

        - `BetaManagedAgentsMemoryToolset20261030 object`

          The memory toolset of an agent, with every default filled in.

      - `version: number`

        Version of the agent the session was created from.

        format: int32

    - `budget: optional BetaManagedAgentsBudgetLimit or null`

      The session's budget after the update: the new budget when set or replaced, or null when the update removed it. Present only when the update changed the budget.

      - `type: "limit"`

      - `max_list_cost: BetaMonetaryAmount`

        Maximum list cost the session may accrue. List price is used regardless of any negotiated discount, so the cap fires at or before the actual charge.

        - `amount: string`

          Amount in minor units of the currency, as an integer decimal string with no leading zeros: "2500" is $25.00 and "50" is fifty cents. A string rather than a number so no float rounding is ever applied.

          maxLength: 19, pattern: ^(0|[1-9]\d*)$

        - `currency: BetaCurrency`

          Uppercase ISO-4217 currency code. `USD` is the only currency currently supported; the accepted set is closed and grows only when a new currency is priced.

    - `metadata: optional map[string]`

      The session's full metadata after the update, when this field has entries. If the field is absent or `{}`, the metadata did not change or was cleared. To get the metadata, read the session.

    - `title: optional string`

      The session's new title. Present only when the update changed it.

  - `BetaManagedAgentsSessionDeletedEvent object`

    Emitted when a session has been deleted. Terminates any active event stream — no further events will be emitted for this session.

    - `type: "session.deleted"`

    - `id: string`

      Unique identifier for this event.

    - `processed_at: string`

      Timestamp when the session was deleted.

      format: date-time

  - `BetaManagedAgentsSessionUsageEvent object`

    Periodic snapshot of the session's cumulative usage and tracked list cost.

    - `type: "session.usage"`

    - `id: string`

      Unique identifier for this event.

    - `processed_at: string`

      Timestamp when the snapshot was taken.

      format: date-time

    - `usage: BetaManagedAgentsSessionUsageSnapshot`

      The session's cumulative usage at the snapshot time.

      - `active_seconds: optional number`

        Cumulative time in seconds during which the session had at least one thread in running status. Overlapping activity from concurrent threads is counted once. This is the duration the session's runtime cost is priced on.

        format: double

      - `cache_creation: optional BetaManagedAgentsCacheCreationUsage`

        Tokens used to create prompt cache entries, broken down by cache TTL.

        - `ephemeral_1h_input_tokens: optional number`

          Tokens used to create 1-hour ephemeral cache entries.

          format: int64

        - `ephemeral_5m_input_tokens: optional number`

          Tokens used to create 5-minute ephemeral cache entries.

          format: int64

      - `cache_read_input_tokens: optional number`

        Total tokens read from prompt cache.

        format: int64

      - `input_tokens: optional number`

        Total input tokens consumed across all turns.

        format: int64

      - `list_cost: optional BetaMonetaryAmount`

        Cumulative list cost of the session across all turns, priced at public list rates.

      - `output_tokens: optional number`

        Total output tokens generated across all turns.

        format: int64

      - `server_tool_use: optional BetaManagedAgentsServerToolUsage`

        Cumulative server-executed tool usage across all turns.

        - `web_fetch_requests: optional number`

          Number of server-executed web fetch requests.

          format: int32

        - `web_search_requests: optional number`

          Number of server-executed web search requests.

          format: int32

    - `budget: optional BetaManagedAgentsBudgetLimit or null`

      The session's configured budget at the snapshot time, or null when the session has no budget.

  - `BetaManagedAgentsBedrockAgentMCPElicitationEvent object`

    An MCP server needs a person to act before it can finish a tool call, for example to sign in or give consent at a link. MCP calls this an elicitation. The person is the one who signed in through an identity provider and created the session: the `person_actor` in the session's `created_by`. The service sends this event only on a session that a person created and whose agent names a gateway that takes the person's token. On any other session, for example one whose `created_by` is a `role_actor`, a tool call whose MCP server asks ends with an error result.

    Show the request to the person, then send a `user.mcp_elicitation_response` event. Until then, or until a `user.interrupt` reaches the thread, the call waits. Such an interrupt ends the tool call with an error result, and the service applies no answer after it. The wait has no default answer and no time limit, but you can answer only while the session accepts events: a terminated or archived session accepts none. If the person needs a new link, send `accept`. A new link comes only if the MCP server asks again.

    Act on this event when it arrives. Do not wait for `session.status_idle`, which comes only when every thread is idle. The `session.thread_status_idle` event of the waiting thread has `stop_reason.type` `requires_action`, and its `stop_reason.event_ids` holds this event's id.

    - `type: "agent.mcp_elicitation"`

    - `id: string`

      Identifier for this event. A child thread's event has two copies, one in each stream, with the same id. A `user.mcp_elicitation_response` names it in `mcp_elicitation_id`.

      pattern: ^sevt_(local_)?01[1-9A-HJ-NP-Za-km-z]{22}$

    - `mcp_server_name: string`

      Name of the MCP server that asks. It is the same name as on the `agent.mcp_tool_use` event of the waiting call, and it names an entry of `mcp_servers` on the agent whose thread made the call.

    - `mcp_tool_use_id: string`

      The id of the `agent.mcp_tool_use` event of the waiting call. That event has the tool's name. If a child thread made the call, that event may be in the child thread's stream and not in the primary thread's stream. On the primary thread's copy of this event, `session_thread_id` names that thread.

      pattern: ^sevt_(local_)?01[1-9A-HJ-NP-Za-km-z]{22}$

    - `processed_at: string`

      Timestamp when this event was processed.

      format: date-time

    - `request: BetaManagedAgentsBedrockMCPElicitationRequest`

      What the MCP server asks the person to do.

      - `BetaManagedAgentsBedrockMCPElicitationURLRequest object`

        A link that the MCP server asks the person to open. The MCP server writes both the link and the message, and the service checks the form of the link and its host, not the page that it leads to. Every AWS account shares that host, so the host does not show who made the link or where it leads. Treat the link and the message as untrusted content from the MCP server. Show the person the whole link and which MCP server asks (`mcp_server_name` on the `agent.mcp_elicitation` event). Do not fetch or open the link until the person chooses to. Open it in a browser view that neither your application nor a model can read.

        - `type: "url"`

        - `message: string`

          Plain text from the MCP server, at most 10,000 characters. Empty when the MCP server gave none. The service takes the link out of this text: a word that holds the link's host reads `[link removed]`, and the whole text reads `[link removed]` when another word holds a part of the link that can be secret. Show it as plain text. Do not turn any address in it into a clickable link.

        - `url: string or null`

          The link, an `https` address of at most 8,192 bytes on the host `bedrock-agentcore.{region}.amazonaws.com`, where `{region}` is the AWS Region in the gateway's `gateway_arn`, with no port, user name or password. Only the person who created the session can read it. Every other caller gets null: to get the link, your application must read this event while signed in as that person.

    - `session_thread_id: string or null`

      The id of the child thread that made the call. It has a value only on the copy of this event in the primary thread's stream. Null on the child thread's own stream, and when the primary thread made the call. Both copies have the same `id`, so answer once.

      pattern: ^sthr_(local_)?01[1-9A-HJ-NP-Za-km-z]{22}$

  - `BetaManagedAgentsBedrockUserMCPElicitationResponseEvent object`

    An answer to an `agent.mcp_elicitation`, as the service returns it. The event list holds only the answer that the service applied. The response to your send-events request holds this event for every answer, even for an answer that the service did not apply.

    - `type: "user.mcp_elicitation_response"`

    - `id: string`

      Unique identifier for this event.

      pattern: ^sevt_(local_)?01[1-9A-HJ-NP-Za-km-z]{22}$

    - `mcp_elicitation_id: string`

      The id of the `agent.mcp_elicitation` event that this answers.

      pattern: ^sevt_(local_)?01[1-9A-HJ-NP-Za-km-z]{22}$

    - `processed_at: string or null`

      Timestamp when the service applied the answer. Null until then, so it is always null in the response to your send-events request.

      format: date-time

    - `response: BetaManagedAgentsBedrockMCPElicitationResponse`

      The answer. More types can be added: if you read a type that you do not recognize, treat the elicitation as answered.

      - `BetaManagedAgentsBedrockMCPElicitationAccept object`

        Send this in any of three cases: your application has completed the consent (see the parameters of `user.mcp_elicitation_response`), the person has already given the same consent at a different link, or the person needs a new link. The service then makes the tool call again with the same input, and writes no second `agent.mcp_tool_use` event. If the tool is by then removed or disabled, or the `mcp_servers` entry of that name has changed, the service does not make the call, and the tool call ends with an error result. If the first call already changed something, that change can happen twice. `accept` does not show that the consent succeeded: only the MCP server knows that, and it can ask again with a new `agent.mcp_elicitation`.

        - `type: "accept"`

      - `BetaManagedAgentsBedrockMCPElicitationDecline object`

        The person said no. The tool call ends with an error result.

        - `type: "decline"`

      - `BetaManagedAgentsBedrockMCPElicitationCancel object`

        The person left without choosing. The tool call ends with an error result.

        - `type: "cancel"`

    - `sent_by: BetaManagedAgentsCallerIdentity or null`

      The caller that sent this event. Null when no sender was recorded.

    - `session_thread_id: string or null`

      The id of the child thread that waited. Null if the primary thread made the call. It can also be null in the response to your send-events request, for an answer that the service did not apply. This event is in the primary thread's stream.

      pattern: ^sthr_(local_)?01[1-9A-HJ-NP-Za-km-z]{22}$

  - `BetaManagedAgentsSpanModelRequestStartEvent object`

    Emitted when a model request is initiated by the agent.

    - `type: "span.model_request_start"`

    - `id: string`

      Unique identifier for this event.

    - `processed_at: string`

      Timestamp when the model request started.

      format: date-time

  - `BetaManagedAgentsSpanModelRequestEndEvent object`

    Emitted when a model request completes.

    - `type: "span.model_request_end"`

    - `id: string`

      Unique identifier for this event.

    - `is_error: boolean or null`

      Whether the model request resulted in an error.

    - `model_request_start_id: string`

      The id of the corresponding `span.model_request_start` event.

    - `model_usage: BetaManagedAgentsSpanModelUsage`

      Token usage for this model request.

      - `cache_creation_input_tokens: number`

        Tokens used to create prompt cache in this request.

        format: int32

      - `cache_read_input_tokens: number`

        Tokens read from prompt cache in this request.

        format: int32

      - `input_tokens: number`

        Input tokens consumed by this request.

        format: int32

      - `output_tokens: number`

        Output tokens generated by this request.

        format: int32

      - `speed: optional "standard" or "fast" or null`

        Inference speed tier this request actually ran at. Mirrors `usage.speed` on /v1/messages. Only present when the fast-mode beta is active.

        - `"standard"`

        - `"fast"`

    - `processed_at: string`

      Timestamp when the model request completed.

      format: date-time

  - `BetaManagedAgentsSpanOutcomeEvaluationStartEvent object`

    Emitted when an outcome evaluation cycle begins.

    - `type: "span.outcome_evaluation_start"`

    - `id: string`

      Unique identifier for this event.

    - `iteration: number`

      0-indexed revision cycle. 0 is the first evaluation; 1 is the re-evaluation after the first revision; etc.

      format: int32

    - `outcome_id: string`

      The `outc_` ID of the outcome being evaluated.

    - `processed_at: string`

      Timestamp when outcome evaluation started.

      format: date-time

  - `BetaManagedAgentsSpanOutcomeEvaluationOngoingEvent object`

    Periodic heartbeat emitted while an outcome evaluation cycle is in progress. Distinguishes 'evaluation is actively running' from 'evaluation is stuck' between the corresponding `span.outcome_evaluation_start` and `span.outcome_evaluation_end` events.

    - `type: "span.outcome_evaluation_ongoing"`

    - `id: string`

      Unique identifier for this event.

    - `iteration: number`

      0-indexed revision cycle, matching the corresponding `span.outcome_evaluation_start`.

      format: int32

    - `outcome_id: string`

      The `outc_` ID of the outcome being evaluated.

    - `processed_at: string`

      Timestamp when this heartbeat was emitted.

      format: date-time

  - `BetaManagedAgentsSpanOutcomeEvaluationEndEvent object`

    Emitted when an outcome evaluation cycle completes. Carries the verdict and aggregate token usage. A verdict of `needs_revision` means another evaluation cycle follows; `satisfied`, `max_iterations_reached`, `failed`, or `interrupted` are terminal — no further evaluation cycles follow.

    - `type: "span.outcome_evaluation_end"`

    - `id: string`

      Unique identifier for this event.

    - `explanation: string`

      Human-readable explanation of the verdict. For `needs_revision`, describes which criteria failed and why.

    - `iteration: number`

      0-indexed revision cycle, matching the corresponding `span.outcome_evaluation_start`.

      format: int32

    - `outcome_evaluation_start_id: string`

      The id of the corresponding `span.outcome_evaluation_start` event.

    - `outcome_id: string`

      The `outc_` ID of the outcome being evaluated.

    - `processed_at: string`

      Timestamp when outcome evaluation ended.

      format: date-time

    - `result: string`

      Evaluation verdict. 'satisfied': criteria met, session goes idle. 'needs_revision': criteria not met, another revision cycle follows. 'max_iterations_reached': evaluation budget exhausted with criteria still unmet — one final acknowledgment turn follows before the session goes idle, but no further evaluation runs. 'failed': grader determined the rubric does not apply to the deliverables. 'interrupted': user sent an interrupt while evaluation was in progress.

    - `usage: BetaManagedAgentsSpanModelUsage`

      Aggregate token usage for this evaluation cycle. Sums across all grader model requests within the cycle.

- `next_page: optional string`

  Opaque cursor for the next page. Omitted when there are no more results.

  pattern: ^page_[A-Za-z0-9_-]+$

#### Example

```bash
curl https://bedrock.$AWS_REGION.amazonaws.com/anthropic/v1/sessions/$SESSION_ID/events \
    -H 'anthropic-version: 2026-10-21' \
    -H 'anthropic-beta: managed-agents-2026-04-01' \
    --aws-sigv4 "aws:amz:$AWS_REGION:bedrock" \
    --user "$AWS_ACCESS_KEY_ID:$AWS_SECRET_ACCESS_KEY" \
    -H "x-amz-security-token: $AWS_SESSION_TOKEN"
```

##### Response (200)

```json
{
  "data": [
    {
      "id": "sevt_011CZkZGPp1iBcp4kaQSihUm",
      "content": [
        {
          "text": "Summarize claim 2291.",
          "type": "text"
        }
      ],
      "sent_by": {
        "arn": "arn:aws:iam::111122223333:role/ExampleRole",
        "role_id": "AROAEXAMPLEID",
        "type": "role_actor"
      },
      "type": "user.message",
      "processed_at": "2026-03-15T10:00:00Z"
    }
  ],
  "next_page": "page_N"
}
```

### Send Events

**POST** `/anthropic/v1/sessions/{session_id}/events`

Sends events to the session. Unless it holds only `user.interrupt` events, the request tries to start the session's sandbox if none is running. In a session that has an `s3_mount` or `s3_object` resource, the request does not wait for the sandbox: if the sandbox does not start, the request still succeeds. In such a session, `session.error` events report a failed mount or copy, or a `working_directory` that cannot be created, and can report other causes. Messages the session accepted are kept if the sandbox does not start, so do not send them again. In a session with no S3 resource and no S3 skills folder, the request can wait for the sandbox and fail if it does not start.

#### Path parameters

- `session_id: string`

  Session ID to send events to.

#### Headers

- `"anthropic-version": optional string`

  The version of the Claude API you want to use.

  Read more about versioning and our version history [here](https://platform.claude.com/docs/en/api/versioning?sdk=http).

- `"anthropic-beta": optional array of AnthropicBeta`

  This endpoint is in beta: requests must send `managed-agents-2026-04-01` in this header.

  - `string`

  - `"computer-use-2024-10-22"`

  - `"computer-use-2025-01-24"`

  - `"output-128k-2025-02-19"`

  - `"mcp-client-2025-04-04"`

  - `"mcp-client-2025-11-20"`

  - `"dev-full-thinking-2025-05-14"`

  - `"interleaved-thinking-2025-05-14"`

  - `"code-execution-2025-05-22"`

  - `"context-1m-2025-08-07"`

  - `"context-management-2025-06-27"`

  - `"model-context-window-exceeded-2025-08-26"`

  - `"fast-mode-2026-02-01"`

  - `"output-300k-2026-03-24"`

  - `"user-profiles-2026-03-24"`

  - `"user-profiles-2026-08-18"`

  - `"user-profiles-2026-09-04"`

  - `"advisor-tool-2026-03-01"`

  - `"managed-agents-2026-04-01"`

  - `"dreaming-2026-04-21"`

  - `"thinking-token-count-2026-05-13"`

  - `"server-side-fallback-2026-06-01"`

  - `"server-side-fallback-2026-07-01"`

  - `"fallback-credit-2026-06-01"`

  - `"fallback-credit-2026-07-01"`

  - `"agent-memory-2026-07-22"`

  - `"mid-conversation-tool-changes-2026-07-01"`

  - `"compact-2026-01-12"`

  - `"computer-use-2025-11-24"`

  - `"mcp-tunnels-2026-06-22"`

  - `"structured-outputs-2025-11-13"`

  - `"task-budgets-2026-03-13"`

  - `"thinking-display-updates-2026-08-18"`

  - `"mid-conversation-output-config-2026-07-01"`

  - `"thinking-binding-controls-2026-08-01"`

  - `"mid-conversation-system-clear-at-2026-08-21"`

  - `"compact-2026-09-04"`

  - `"inline-tools-2026-09-15"`

  - `"mcp-client-2026-09-15"`

  - `"ce-plugins-2026-09-01"`

  - `"spend-limit-reads-2026-09-26"`

  - `"telemetry-destinations-2026-08-11"`

  - `"webhooks-2026-10-07"`

  - `"admin-user-sign-out-2026-10-08"`

  - `"message-threads-2026-08-12"`

  - `"analytics-usage-cost-2026-08-24"`

  - `"experimental-claude-tag-2026-10-21"`

  - `"admin-ip-allowlist-2026-10-22"`

  - `"ce-claude-code-managed-settings-2026-10-06"`

  - `"ce-connectors-2026-09-16"`

  - `"ce-project-tags-2026-10-09"`

  - `"efs-2026-10-01"`

  - `"google-managed-data-controls-2026-09-01"`

  - `"mcp-client-2026-11-21"`

  - `"platform-efs-attestation-2026-11-05"`

  - `"resumption-2026-10-08"`

  - `"thinking-display-titles-2026-12-01"`

  - `"user-profiles-billing-2026-10-01"`

#### Body parameters

- `events: array of BetaManagedAgentsBedrockEventParams`

  Events to send to the `session`, applied in order. Maximum 1000 events.

  - `BetaManagedAgentsBedrockUserMessageEventParams object`

    Parameters for sending a user message to the session.

    - `type: "user.message"`

    - `content: array of BetaManagedAgentsBedrockUserContentBlock`

      Array of content blocks for the user message.

      - `BetaManagedAgentsTextBlock object`

        Regular text content.

        - `type: "text"`

        - `text: string`

          The text content.

          minLength: 1

      - `BetaManagedAgentsBedrockImageBlock object`

        Image content, specified directly as base64 data. Amazon Bedrock does not take an image by URL or by file ID.

        - `type: "image"`

        - `source: BetaManagedAgentsBedrockImageSource`

          The source of the image data.

          - `BetaManagedAgentsBase64ImageSource object`

            Base64-encoded image data.

            - `type: "base64"`

            - `data: string`

              Base64-encoded image data.

              minLength: 1

            - `media_type: string`

              MIME type of the image (e.g., "image/png", "image/jpeg", "image/gif", "image/webp").

              minLength: 1

      - `BetaManagedAgentsBedrockDocumentBlock object`

        Document content, specified directly as base64 data or as text. Amazon Bedrock does not take a document by URL or by file ID. A base64 document must be a PDF, with `media_type` set to `application/pdf`.

        - `type: "document"`

        - `source: BetaManagedAgentsBedrockDocumentSource`

          The source of the document data.

          - `BetaManagedAgentsBase64DocumentSource object`

            Base64-encoded document data.

            - `type: "base64"`

            - `data: string`

              Base64-encoded document data.

              minLength: 1

            - `media_type: string`

              MIME type of the document (e.g., "application/pdf").

              minLength: 1

          - `BetaManagedAgentsPlainTextDocumentSource object`

            Plain text document content.

            - `type: "text"`

            - `data: string`

              The plain text content.

              minLength: 1

            - `media_type: "text/plain"`

              MIME type of the text content. Must be "text/plain".

        - `context: optional string or null`

          Additional context about the document for the model.

        - `title: optional string or null`

          The title of the document.

  - `BetaManagedAgentsUserInterruptEventParams object`

    Parameters for sending an interrupt to pause the agent.

    - `type: "user.interrupt"`

    - `session_thread_id: optional string or null`

      If absent, interrupts every non-archived thread in a multiagent session (or the primary alone in a single-agent session). If present, interrupts only the named thread.

  - `BetaManagedAgentsUserToolConfirmationEventParams object`

    Parameters for confirming or denying a tool execution request.

    - `type: "user.tool_confirmation"`

    - `result: "allow" or "deny"`

      The confirmation result: 'allow' or 'deny'.

      - `"allow"`

      - `"deny"`

    - `tool_use_id: string`

      The id of the `agent.tool_use`, `agent.mcp_tool_use` or `agent.custom_tool_use` event this confirmation answers. That event has `evaluated_permission` `ask`. Answer as soon as it arrives. A `session.status_idle` [event's](https://platform.claude.com/docs/en/api/beta/sessions/events/list?sdk=http#beta_managed_agents_session_requires_action.event_ids) `stop_reason.event_ids` field can also list the id, but that event can come much later, or never.

      minLength: 1, maxLength: 128

    - `deny_message: optional string or null`

      Optional message providing context for a 'deny' decision. Only allowed when result is 'deny'.

      maxLength: 10000

  - `BetaManagedAgentsUserCustomToolResultEventParams object`

    Parameters for providing the result of a custom tool execution.

    - `type: "user.custom_tool_result"`

    - `custom_tool_use_id: string`

      The id of the `agent.custom_tool_use` event this result corresponds to. A `session.status_idle` [event's](https://platform.claude.com/docs/en/api/beta/sessions/events/list?sdk=http#beta_managed_agents_session_requires_action.event_ids) `stop_reason.event_ids` field can also list the id, but that event can come much later, or never.

      minLength: 1, maxLength: 128

    - `content: optional array of BetaManagedAgentsTextBlock or BetaManagedAgentsImageBlock or BetaManagedAgentsDocumentBlock or BetaManagedAgentsSearchResultBlock`

      The result content returned by the tool.

      - `BetaManagedAgentsTextBlock object`

        Regular text content.

      - `BetaManagedAgentsImageBlock object`

        Image content specified directly as base64 data or as a reference via a URL.

        - `type: "image"`

        - `source: BetaManagedAgentsBase64ImageSource or BetaManagedAgentsURLImageSource or BetaManagedAgentsFileImageSource`

          The source of the image data.

          - `BetaManagedAgentsBase64ImageSource object`

            Base64-encoded image data.

          - `BetaManagedAgentsURLImageSource object`

            Image referenced by URL.

            - `type: "url"`

            - `url: string`

              URL of the image to fetch.

              minLength: 1

          - `BetaManagedAgentsFileImageSource object`

            Image referenced by file ID.

            - `type: "file"`

            - `file_id: string`

              ID of a previously uploaded file.

              minLength: 1

      - `BetaManagedAgentsDocumentBlock object`

        Document content, either specified directly as base64 data, as text, or as a reference via a URL.

        - `type: "document"`

        - `source: BetaManagedAgentsBase64DocumentSource or BetaManagedAgentsPlainTextDocumentSource or BetaManagedAgentsURLDocumentSource or BetaManagedAgentsFileDocumentSource`

          The source of the document data.

          - `BetaManagedAgentsBase64DocumentSource object`

            Base64-encoded document data.

          - `BetaManagedAgentsPlainTextDocumentSource object`

            Plain text document content.

          - `BetaManagedAgentsURLDocumentSource object`

            Document referenced by URL.

            - `type: "url"`

            - `url: string`

              URL of the document to fetch.

              minLength: 1

          - `BetaManagedAgentsFileDocumentSource object`

            Document referenced by file ID.

            - `type: "file"`

            - `file_id: string`

              ID of a previously uploaded file.

              minLength: 1

        - `context: optional string or null`

          Additional context about the document for the model.

        - `title: optional string or null`

          The title of the document.

      - `BetaManagedAgentsSearchResultBlock object`

        A block containing a web search result.

        - `type: "search_result"`

        - `citations: BetaManagedAgentsSearchResultCitations`

          Citation settings for this search result.

          - `enabled: boolean`

            Whether citations are enabled for this search result.

        - `content: array of BetaManagedAgentsSearchResultContent`

          Array of text content blocks from the search result.

          - `type: "text"`

          - `text: string`

            The text content.

            minLength: 1

        - `source: string`

          The URL source of the search result.

          minLength: 1

        - `title: string`

          The title of the search result.

          minLength: 1

    - `is_error: optional boolean or null`

      Whether the tool execution resulted in an error.

  - `BetaManagedAgentsSystemMessageEventParams object`

    Privileged context for the accompanying turn and all subsequent turns, appended to the session's system context as a `role: "system"` turn rather than replacing the top-level system prompt. At most one per request: it must be the final event and immediately follow the `user.message`, `user.tool_result`, or `user.custom_tool_result` it accompanies. Only supported on models that accept mid-conversation system messages.

    - `type: "system.message"`

    - `content: array of BetaManagedAgentsSystemContentBlock`

      System content blocks to append. Text-only.

      - `type: "text"`

      - `text: string`

        The text content.

        minLength: 1

  - `BetaManagedAgentsBedrockUserMCPElicitationResponseEventParams object`

    Parameters for answering an `agent.mcp_elicitation` event. Your application must send it while signed in as the person who created the session. Signing in at the link does not complete a consent: after it, the browser returns to your application, and your application reports that return on a route that AWS defines, with the credentials of whoever is signed in to your application in that browser.

    Send `accept` after that step, or in the other cases that `accept` lists. Amazon Bedrock can also send `accept` after that step, as the person. A second answer has no effect, so your application can always send its own. Send `decline` if the person says no, and `cancel` if the person leaves without choosing. An answer, an interrupt, an archive or a delete does not disable the link or take back a consent.

    The service applies only the first answer. A 200 response does not show that the service applied your answer. On a session that accepts events, a repeated answer gets a 200 response, and so does an answer after the call has ended. To find the applied answer, look in the session's event list, not a child thread's, for an event with this `mcp_elicitation_id`. If there is none, the elicitation still waits only if its id is in `stop_reason.event_ids` of the latest status event of a thread that is not `terminated`.

    A send-events request that holds this event can also hold other `user.mcp_elicitation_response` events and `user.interrupt` events, and fails with a 400 error if it holds any other type. Events apply in the order sent, so an `accept` followed by a `user.interrupt` that reaches the thread makes no tool call. If the service does not support MCP elicitation, a request that holds this event fails with a 400 error.

    - `type: "user.mcp_elicitation_response"`

    - `mcp_elicitation_id: string`

      The id of the `agent.mcp_elicitation` event to answer. 1-128 characters, starting with `sevt_`. An id that matches no such event in the session fails with a 400 error. When the error has details, `error.details.error_code` is `mcp_elicitation_not_found`.

      minLength: 1, maxLength: 128, pattern: ^sevt_

    - `response: BetaManagedAgentsBedrockMCPElicitationResponse`

      The answer, as an object with `type` set to `accept`, `decline` or `cancel`, for example `{"type": "accept"}`.

      - `BetaManagedAgentsBedrockMCPElicitationAccept object`

        Send this in any of three cases: your application has completed the consent (see the parameters of `user.mcp_elicitation_response`), the person has already given the same consent at a different link, or the person needs a new link. The service then makes the tool call again with the same input, and writes no second `agent.mcp_tool_use` event. If the tool is by then removed or disabled, or the `mcp_servers` entry of that name has changed, the service does not make the call, and the tool call ends with an error result. If the first call already changed something, that change can happen twice. `accept` does not show that the consent succeeded: only the MCP server knows that, and it can ask again with a new `agent.mcp_elicitation`.

        - `type: "accept"`

      - `BetaManagedAgentsBedrockMCPElicitationDecline object`

        The person said no. The tool call ends with an error result.

        - `type: "decline"`

      - `BetaManagedAgentsBedrockMCPElicitationCancel object`

        The person left without choosing. The tool call ends with an error result.

        - `type: "cancel"`

#### Returns

- `BetaManagedAgentsSendBedrockSessionEvents object`

  Events that were successfully sent to the session.

  - `data: array of BetaManagedAgentsBedrockInputEvent`

    Sent events

    - `BetaManagedAgentsBedrockUserMessageEvent object`

      A user message event in the session conversation.

      - `type: "user.message"`

      - `id: string`

        Unique identifier for this event.

        pattern: ^sevt_(local_)?01[1-9A-HJ-NP-Za-km-z]{22}$

      - `content: array of BetaManagedAgentsTextBlock or BetaManagedAgentsImageBlock or BetaManagedAgentsDocumentBlock or BetaManagedAgentsRedactedBlock`

        Array of content blocks comprising the user message.

        - `BetaManagedAgentsTextBlock object`

          Regular text content.

          - `type: "text"`

          - `text: string`

            The text content.

            minLength: 1

        - `BetaManagedAgentsImageBlock object`

          Image content specified directly as base64 data or as a reference via a URL.

          - `type: "image"`

          - `source: BetaManagedAgentsBase64ImageSource or BetaManagedAgentsURLImageSource or BetaManagedAgentsFileImageSource`

            The source of the image data.

            - `BetaManagedAgentsBase64ImageSource object`

              Base64-encoded image data.

              - `type: "base64"`

              - `data: string`

                Base64-encoded image data.

                minLength: 1

              - `media_type: string`

                MIME type of the image (e.g., "image/png", "image/jpeg", "image/gif", "image/webp").

                minLength: 1

            - `BetaManagedAgentsURLImageSource object`

              Image referenced by URL.

              - `type: "url"`

              - `url: string`

                URL of the image to fetch.

                minLength: 1

            - `BetaManagedAgentsFileImageSource object`

              Image referenced by file ID.

              - `type: "file"`

              - `file_id: string`

                ID of a previously uploaded file.

                minLength: 1

        - `BetaManagedAgentsDocumentBlock object`

          Document content, either specified directly as base64 data, as text, or as a reference via a URL.

          - `type: "document"`

          - `source: BetaManagedAgentsBase64DocumentSource or BetaManagedAgentsPlainTextDocumentSource or BetaManagedAgentsURLDocumentSource or BetaManagedAgentsFileDocumentSource`

            The source of the document data.

            - `BetaManagedAgentsBase64DocumentSource object`

              Base64-encoded document data.

              - `type: "base64"`

              - `data: string`

                Base64-encoded document data.

                minLength: 1

              - `media_type: string`

                MIME type of the document (e.g., "application/pdf").

                minLength: 1

            - `BetaManagedAgentsPlainTextDocumentSource object`

              Plain text document content.

              - `type: "text"`

              - `data: string`

                The plain text content.

                minLength: 1

              - `media_type: "text/plain"`

                MIME type of the text content. Must be "text/plain".

            - `BetaManagedAgentsURLDocumentSource object`

              Document referenced by URL.

              - `type: "url"`

              - `url: string`

                URL of the document to fetch.

                minLength: 1

            - `BetaManagedAgentsFileDocumentSource object`

              Document referenced by file ID.

              - `type: "file"`

              - `file_id: string`

                ID of a previously uploaded file.

                minLength: 1

          - `context: optional string or null`

            Additional context about the document for the model.

          - `title: optional string or null`

            The title of the document.

        - `BetaManagedAgentsRedactedBlock object`

          Placeholder for content withheld by Anthropic model policy.

          - `type: "redacted"`

      - `sent_by: BetaManagedAgentsCallerIdentity or null`

        The caller that sent this event. Null when no sender was recorded.

        - `BetaManagedAgentsPersonActor object`

          A person who signed in through an identity provider.

          - `type: "person_actor"`

          - `issuer: string`

            The person's identity provider.

            maxLength: 512

          - `subject: string`

            The person's subject at that identity provider.

            maxLength: 1024

        - `BetaManagedAgentsRoleActor object`

          An IAM role.

          - `type: "role_actor"`

          - `arn: string`

            The IAM role's ARN.

            maxLength: 768

          - `role_id: string`

            The IAM role's unique ID.

            maxLength: 128

        - `BetaManagedAgentsIAMUserActor object`

          An IAM user.

          - `type: "iam_user_actor"`

          - `arn: string`

            The IAM user's ARN at the time of the request. Renaming the user changes its ARN and not its ID.

            maxLength: 768

          - `iam_user_id: string`

            The IAM user's unique ID.

            maxLength: 128

        - `BetaManagedAgentsRootUserActor object`

          The root user of an AWS account.

          - `type: "root_user_actor"`

          - `arn: string`

            The root user's ARN.

            maxLength: 768

      - `processed_at: optional string`

        Timestamp when the agent finished processing this message. Omitted while the event is queued.

        format: date-time

    - `BetaManagedAgentsBedrockUserInterruptEvent object`

      An interrupt event that pauses agent execution and returns control to the user.

      - `type: "user.interrupt"`

      - `id: string`

        Unique identifier for this event.

        pattern: ^sevt_(local_)?01[1-9A-HJ-NP-Za-km-z]{22}$

      - `sent_by: BetaManagedAgentsCallerIdentity or null`

        The caller that sent this event. Null when no sender was recorded.

      - `processed_at: optional string`

        Timestamp when the interrupt was processed. Omitted while the event is queued.

        format: date-time

      - `session_thread_id: optional string`

        If absent, interrupts every non-archived thread in a multiagent session (or the primary alone in a single-agent session). If present, interrupts only the named thread.

        pattern: ^sthr_(local_)?01[1-9A-HJ-NP-Za-km-z]{22}$

    - `BetaManagedAgentsBedrockUserToolConfirmationEvent object`

      A tool confirmation event that approves or denies a pending tool execution.

      - `type: "user.tool_confirmation"`

      - `id: string`

        Unique identifier for this event.

        pattern: ^sevt_(local_)?01[1-9A-HJ-NP-Za-km-z]{22}$

      - `result: "allow" or "deny"`

        The confirmation result: 'allow' or 'deny'.

        - `"allow"`

        - `"deny"`

      - `sent_by: BetaManagedAgentsCallerIdentity or null`

        The caller that sent this event. Null when no sender was recorded.

      - `tool_use_id: string`

        The id of the `agent.tool_use`, `agent.mcp_tool_use` or `agent.custom_tool_use` event this confirmation answers. That event has `evaluated_permission` `ask`. A `session.status_idle` event's `stop_reason.event_ids` field can also list the id, but that event can come much later, or never.

        pattern: ^(sevt_|toolu_)[A-Za-z0-9_-]+$

      - `deny_message: optional string`

        Message providing context for a 'deny' decision.

      - `processed_at: optional string`

        Timestamp when the confirmation was processed. Omitted while the event is queued.

        format: date-time

      - `session_thread_id: optional string`

        Set by the server to the subagent thread this confirmation was routed to. Omitted when it was routed to the primary thread.

        pattern: ^sthr_(local_)?01[1-9A-HJ-NP-Za-km-z]{22}$

    - `BetaManagedAgentsBedrockUserCustomToolResultEvent object`

      Event sent by the client providing the result of a custom tool execution.

      - `type: "user.custom_tool_result"`

      - `id: string`

        Unique identifier for this event.

        pattern: ^sevt_(local_)?01[1-9A-HJ-NP-Za-km-z]{22}$

      - `custom_tool_use_id: string`

        The id of the `agent.custom_tool_use` event this result corresponds to. A `session.status_idle` event's `stop_reason.event_ids` field can also list the id, but that event can come much later, or never.

      - `sent_by: BetaManagedAgentsCallerIdentity or null`

        The caller that sent this event. Null when no sender was recorded.

      - `content: optional array of BetaManagedAgentsTextBlock or BetaManagedAgentsImageBlock or BetaManagedAgentsDocumentBlock or BetaManagedAgentsSearchResultBlock`

        The result content returned by the tool.

        - `BetaManagedAgentsTextBlock object`

          Regular text content.

        - `BetaManagedAgentsImageBlock object`

          Image content specified directly as base64 data or as a reference via a URL.

        - `BetaManagedAgentsDocumentBlock object`

          Document content, either specified directly as base64 data, as text, or as a reference via a URL.

        - `BetaManagedAgentsSearchResultBlock object`

          A block containing a web search result.

          - `type: "search_result"`

          - `citations: BetaManagedAgentsSearchResultCitations`

            Citation settings for this search result.

            - `enabled: boolean`

              Whether citations are enabled for this search result.

          - `content: array of BetaManagedAgentsSearchResultContent`

            Array of text content blocks from the search result.

            - `type: "text"`

            - `text: string`

              The text content.

              minLength: 1

          - `source: string`

            The URL source of the search result.

            minLength: 1

          - `title: string`

            The title of the search result.

            minLength: 1

      - `is_error: optional boolean`

        Whether the tool execution resulted in an error.

      - `processed_at: optional string`

        Timestamp when this result was processed. Omitted while the event is queued.

        format: date-time

      - `session_thread_id: optional string`

        Set by the server to the subagent thread this result was routed to. Omitted when it was routed to the primary thread.

        pattern: ^sthr_(local_)?01[1-9A-HJ-NP-Za-km-z]{22}$

    - `BetaManagedAgentsBedrockSystemMessageEvent object`

      A mid-conversation system message event. Carries system-role content that is appended to the session as a `role: "system"` turn.

      - `type: "system.message"`

      - `id: string`

        Unique identifier for this event.

        pattern: ^sevt_(local_)?01[1-9A-HJ-NP-Za-km-z]{22}$

      - `content: array of BetaManagedAgentsSystemContentBlock`

        System content blocks. Text-only.

        - `type: "text"`

        - `text: string`

          The text content.

          minLength: 1

      - `sent_by: BetaManagedAgentsCallerIdentity or null`

        The caller that sent this event. Null when no sender was recorded.

      - `processed_at: optional string`

        Timestamp when this system message was processed. Omitted while the event is queued.

        format: date-time

    - `BetaManagedAgentsBedrockUserMCPElicitationResponseEvent object`

      An answer to an `agent.mcp_elicitation`, as the service returns it. The event list holds only the answer that the service applied. The response to your send-events request holds this event for every answer, even for an answer that the service did not apply.

      - `type: "user.mcp_elicitation_response"`

      - `id: string`

        Unique identifier for this event.

        pattern: ^sevt_(local_)?01[1-9A-HJ-NP-Za-km-z]{22}$

      - `mcp_elicitation_id: string`

        The id of the `agent.mcp_elicitation` event that this answers.

        pattern: ^sevt_(local_)?01[1-9A-HJ-NP-Za-km-z]{22}$

      - `processed_at: string or null`

        Timestamp when the service applied the answer. Null until then, so it is always null in the response to your send-events request.

        format: date-time

      - `response: BetaManagedAgentsBedrockMCPElicitationResponse`

        The answer. More types can be added: if you read a type that you do not recognize, treat the elicitation as answered.

        - `BetaManagedAgentsBedrockMCPElicitationAccept object`

          Send this in any of three cases: your application has completed the consent (see the parameters of `user.mcp_elicitation_response`), the person has already given the same consent at a different link, or the person needs a new link. The service then makes the tool call again with the same input, and writes no second `agent.mcp_tool_use` event. If the tool is by then removed or disabled, or the `mcp_servers` entry of that name has changed, the service does not make the call, and the tool call ends with an error result. If the first call already changed something, that change can happen twice. `accept` does not show that the consent succeeded: only the MCP server knows that, and it can ask again with a new `agent.mcp_elicitation`.

          - `type: "accept"`

        - `BetaManagedAgentsBedrockMCPElicitationDecline object`

          The person said no. The tool call ends with an error result.

          - `type: "decline"`

        - `BetaManagedAgentsBedrockMCPElicitationCancel object`

          The person left without choosing. The tool call ends with an error result.

          - `type: "cancel"`

      - `sent_by: BetaManagedAgentsCallerIdentity or null`

        The caller that sent this event. Null when no sender was recorded.

      - `session_thread_id: string or null`

        The id of the child thread that waited. Null if the primary thread made the call. It can also be null in the response to your send-events request, for an answer that the service did not apply. This event is in the primary thread's stream.

        pattern: ^sthr_(local_)?01[1-9A-HJ-NP-Za-km-z]{22}$

#### Example

```bash
curl https://bedrock.$AWS_REGION.amazonaws.com/anthropic/v1/sessions/$SESSION_ID/events \
    -H 'Content-Type: application/json' \
    -H 'anthropic-version: 2026-10-21' \
    -H 'anthropic-beta: managed-agents-2026-04-01' \
    --aws-sigv4 "aws:amz:$AWS_REGION:bedrock" \
    --user "$AWS_ACCESS_KEY_ID:$AWS_SECRET_ACCESS_KEY" \
    -H "x-amz-security-token: $AWS_SESSION_TOKEN" \
    -d '{
          "events": [
            {
              "content": [
                {
                  "text": "Summarize claim 2291.",
                  "type": "text"
                }
              ],
              "type": "user.message"
            }
          ]
        }'
```

##### Response (200)

```json
{
  "data": [
    {
      "id": "sevt_011CZkZGPp1iBcp4kaQSihUm",
      "content": [
        {
          "text": "Summarize claim 2291.",
          "type": "text"
        }
      ],
      "sent_by": {
        "arn": "arn:aws:iam::111122223333:role/ExampleRole",
        "role_id": "AROAEXAMPLEID",
        "type": "role_actor"
      },
      "type": "user.message",
      "processed_at": "2026-03-15T10:00:00Z"
    }
  ]
}
```

### Stream Events

**GET** `/anthropic/v1/sessions/{session_id}/events/stream`

Streams the session's events. The result of a built-in tool call can be a `user.tool_result` event or an `agent.tool_result` event, so handle both.

#### Path parameters

- `session_id: string`

  Session ID to stream events from.

#### Query parameters

- `"event_deltas[]": optional array of BetaManagedAgentsBedrockDeltaType`

  When set, this connection also receives streaming deltas (`event_start`, `event_delta`) while an event is being produced, before the event itself arrives. Deltas are best-effort; when the final event is produced it carries the complete content. A model request that ends early (an error or interrupt) produces no final event — its terminal `span.model_request_end` closes the preview. Accepts one or more event types to preview and may be repeated: `agent.message` streams `content_delta` fragments; `agent.thinking` is start-only — a signal that the agent has begun extended thinking, concluded by the `agent.thinking` event itself. Only previews of the requested event types are sent.

  - `"agent.message"`

  - `"agent.thinking"`

#### Headers

- `"anthropic-version": optional string`

  The version of the Claude API you want to use.

  Read more about versioning and our version history [here](https://platform.claude.com/docs/en/api/versioning?sdk=http).

- `"anthropic-beta": optional array of AnthropicBeta`

  This endpoint is in beta: requests must send `managed-agents-2026-04-01` in this header.

  - `string`

  - `"computer-use-2024-10-22"`

  - `"computer-use-2025-01-24"`

  - `"output-128k-2025-02-19"`

  - `"mcp-client-2025-04-04"`

  - `"mcp-client-2025-11-20"`

  - `"dev-full-thinking-2025-05-14"`

  - `"interleaved-thinking-2025-05-14"`

  - `"code-execution-2025-05-22"`

  - `"context-1m-2025-08-07"`

  - `"context-management-2025-06-27"`

  - `"model-context-window-exceeded-2025-08-26"`

  - `"fast-mode-2026-02-01"`

  - `"output-300k-2026-03-24"`

  - `"user-profiles-2026-03-24"`

  - `"user-profiles-2026-08-18"`

  - `"user-profiles-2026-09-04"`

  - `"advisor-tool-2026-03-01"`

  - `"managed-agents-2026-04-01"`

  - `"dreaming-2026-04-21"`

  - `"thinking-token-count-2026-05-13"`

  - `"server-side-fallback-2026-06-01"`

  - `"server-side-fallback-2026-07-01"`

  - `"fallback-credit-2026-06-01"`

  - `"fallback-credit-2026-07-01"`

  - `"agent-memory-2026-07-22"`

  - `"mid-conversation-tool-changes-2026-07-01"`

  - `"compact-2026-01-12"`

  - `"computer-use-2025-11-24"`

  - `"mcp-tunnels-2026-06-22"`

  - `"structured-outputs-2025-11-13"`

  - `"task-budgets-2026-03-13"`

  - `"thinking-display-updates-2026-08-18"`

  - `"mid-conversation-output-config-2026-07-01"`

  - `"thinking-binding-controls-2026-08-01"`

  - `"mid-conversation-system-clear-at-2026-08-21"`

  - `"compact-2026-09-04"`

  - `"inline-tools-2026-09-15"`

  - `"mcp-client-2026-09-15"`

  - `"ce-plugins-2026-09-01"`

  - `"spend-limit-reads-2026-09-26"`

  - `"telemetry-destinations-2026-08-11"`

  - `"webhooks-2026-10-07"`

  - `"admin-user-sign-out-2026-10-08"`

  - `"message-threads-2026-08-12"`

  - `"analytics-usage-cost-2026-08-24"`

  - `"experimental-claude-tag-2026-10-21"`

  - `"admin-ip-allowlist-2026-10-22"`

  - `"ce-claude-code-managed-settings-2026-10-06"`

  - `"ce-connectors-2026-09-16"`

  - `"ce-project-tags-2026-10-09"`

  - `"efs-2026-10-01"`

  - `"google-managed-data-controls-2026-09-01"`

  - `"mcp-client-2026-11-21"`

  - `"platform-efs-attestation-2026-11-05"`

  - `"resumption-2026-10-08"`

  - `"thinking-display-titles-2026-12-01"`

  - `"user-profiles-billing-2026-10-01"`

#### Returns

- `BetaManagedAgentsStreamBedrockSessionEvents = BetaManagedAgentsBedrockUserMessageEvent or BetaManagedAgentsBedrockUserInterruptEvent or BetaManagedAgentsBedrockUserToolConfirmationEvent or 36 more`

  Server-sent event in the session stream.

  - `BetaManagedAgentsBedrockUserMessageEvent object`

    A user message event in the session conversation.

    - `type: "user.message"`

    - `id: string`

      Unique identifier for this event.

      pattern: ^sevt_(local_)?01[1-9A-HJ-NP-Za-km-z]{22}$

    - `content: array of BetaManagedAgentsTextBlock or BetaManagedAgentsImageBlock or BetaManagedAgentsDocumentBlock or BetaManagedAgentsRedactedBlock`

      Array of content blocks comprising the user message.

      - `BetaManagedAgentsTextBlock object`

        Regular text content.

        - `type: "text"`

        - `text: string`

          The text content.

          minLength: 1

      - `BetaManagedAgentsImageBlock object`

        Image content specified directly as base64 data or as a reference via a URL.

        - `type: "image"`

        - `source: BetaManagedAgentsBase64ImageSource or BetaManagedAgentsURLImageSource or BetaManagedAgentsFileImageSource`

          The source of the image data.

          - `BetaManagedAgentsBase64ImageSource object`

            Base64-encoded image data.

            - `type: "base64"`

            - `data: string`

              Base64-encoded image data.

              minLength: 1

            - `media_type: string`

              MIME type of the image (e.g., "image/png", "image/jpeg", "image/gif", "image/webp").

              minLength: 1

          - `BetaManagedAgentsURLImageSource object`

            Image referenced by URL.

            - `type: "url"`

            - `url: string`

              URL of the image to fetch.

              minLength: 1

          - `BetaManagedAgentsFileImageSource object`

            Image referenced by file ID.

            - `type: "file"`

            - `file_id: string`

              ID of a previously uploaded file.

              minLength: 1

      - `BetaManagedAgentsDocumentBlock object`

        Document content, either specified directly as base64 data, as text, or as a reference via a URL.

        - `type: "document"`

        - `source: BetaManagedAgentsBase64DocumentSource or BetaManagedAgentsPlainTextDocumentSource or BetaManagedAgentsURLDocumentSource or BetaManagedAgentsFileDocumentSource`

          The source of the document data.

          - `BetaManagedAgentsBase64DocumentSource object`

            Base64-encoded document data.

            - `type: "base64"`

            - `data: string`

              Base64-encoded document data.

              minLength: 1

            - `media_type: string`

              MIME type of the document (e.g., "application/pdf").

              minLength: 1

          - `BetaManagedAgentsPlainTextDocumentSource object`

            Plain text document content.

            - `type: "text"`

            - `data: string`

              The plain text content.

              minLength: 1

            - `media_type: "text/plain"`

              MIME type of the text content. Must be "text/plain".

          - `BetaManagedAgentsURLDocumentSource object`

            Document referenced by URL.

            - `type: "url"`

            - `url: string`

              URL of the document to fetch.

              minLength: 1

          - `BetaManagedAgentsFileDocumentSource object`

            Document referenced by file ID.

            - `type: "file"`

            - `file_id: string`

              ID of a previously uploaded file.

              minLength: 1

        - `context: optional string or null`

          Additional context about the document for the model.

        - `title: optional string or null`

          The title of the document.

      - `BetaManagedAgentsRedactedBlock object`

        Placeholder for content withheld by Anthropic model policy.

        - `type: "redacted"`

    - `sent_by: BetaManagedAgentsCallerIdentity or null`

      The caller that sent this event. Null when no sender was recorded.

      - `BetaManagedAgentsPersonActor object`

        A person who signed in through an identity provider.

        - `type: "person_actor"`

        - `issuer: string`

          The person's identity provider.

          maxLength: 512

        - `subject: string`

          The person's subject at that identity provider.

          maxLength: 1024

      - `BetaManagedAgentsRoleActor object`

        An IAM role.

        - `type: "role_actor"`

        - `arn: string`

          The IAM role's ARN.

          maxLength: 768

        - `role_id: string`

          The IAM role's unique ID.

          maxLength: 128

      - `BetaManagedAgentsIAMUserActor object`

        An IAM user.

        - `type: "iam_user_actor"`

        - `arn: string`

          The IAM user's ARN at the time of the request. Renaming the user changes its ARN and not its ID.

          maxLength: 768

        - `iam_user_id: string`

          The IAM user's unique ID.

          maxLength: 128

      - `BetaManagedAgentsRootUserActor object`

        The root user of an AWS account.

        - `type: "root_user_actor"`

        - `arn: string`

          The root user's ARN.

          maxLength: 768

    - `processed_at: optional string`

      Timestamp when the agent finished processing this message. Omitted while the event is queued.

      format: date-time

  - `BetaManagedAgentsBedrockUserInterruptEvent object`

    An interrupt event that pauses agent execution and returns control to the user.

    - `type: "user.interrupt"`

    - `id: string`

      Unique identifier for this event.

      pattern: ^sevt_(local_)?01[1-9A-HJ-NP-Za-km-z]{22}$

    - `sent_by: BetaManagedAgentsCallerIdentity or null`

      The caller that sent this event. Null when no sender was recorded.

    - `processed_at: optional string`

      Timestamp when the interrupt was processed. Omitted while the event is queued.

      format: date-time

    - `session_thread_id: optional string`

      If absent, interrupts every non-archived thread in a multiagent session (or the primary alone in a single-agent session). If present, interrupts only the named thread.

      pattern: ^sthr_(local_)?01[1-9A-HJ-NP-Za-km-z]{22}$

  - `BetaManagedAgentsBedrockUserToolConfirmationEvent object`

    A tool confirmation event that approves or denies a pending tool execution.

    - `type: "user.tool_confirmation"`

    - `id: string`

      Unique identifier for this event.

      pattern: ^sevt_(local_)?01[1-9A-HJ-NP-Za-km-z]{22}$

    - `result: "allow" or "deny"`

      The confirmation result: 'allow' or 'deny'.

      - `"allow"`

      - `"deny"`

    - `sent_by: BetaManagedAgentsCallerIdentity or null`

      The caller that sent this event. Null when no sender was recorded.

    - `tool_use_id: string`

      The id of the `agent.tool_use`, `agent.mcp_tool_use` or `agent.custom_tool_use` event this confirmation answers. That event has `evaluated_permission` `ask`. A `session.status_idle` event's `stop_reason.event_ids` field can also list the id, but that event can come much later, or never.

      pattern: ^(sevt_|toolu_)[A-Za-z0-9_-]+$

    - `deny_message: optional string`

      Message providing context for a 'deny' decision.

    - `processed_at: optional string`

      Timestamp when the confirmation was processed. Omitted while the event is queued.

      format: date-time

    - `session_thread_id: optional string`

      Set by the server to the subagent thread this confirmation was routed to. Omitted when it was routed to the primary thread.

      pattern: ^sthr_(local_)?01[1-9A-HJ-NP-Za-km-z]{22}$

  - `BetaManagedAgentsBedrockUserCustomToolResultEvent object`

    Event sent by the client providing the result of a custom tool execution.

    - `type: "user.custom_tool_result"`

    - `id: string`

      Unique identifier for this event.

      pattern: ^sevt_(local_)?01[1-9A-HJ-NP-Za-km-z]{22}$

    - `custom_tool_use_id: string`

      The id of the `agent.custom_tool_use` event this result corresponds to. A `session.status_idle` event's `stop_reason.event_ids` field can also list the id, but that event can come much later, or never.

    - `sent_by: BetaManagedAgentsCallerIdentity or null`

      The caller that sent this event. Null when no sender was recorded.

    - `content: optional array of BetaManagedAgentsTextBlock or BetaManagedAgentsImageBlock or BetaManagedAgentsDocumentBlock or BetaManagedAgentsSearchResultBlock`

      The result content returned by the tool.

      - `BetaManagedAgentsTextBlock object`

        Regular text content.

      - `BetaManagedAgentsImageBlock object`

        Image content specified directly as base64 data or as a reference via a URL.

      - `BetaManagedAgentsDocumentBlock object`

        Document content, either specified directly as base64 data, as text, or as a reference via a URL.

      - `BetaManagedAgentsSearchResultBlock object`

        A block containing a web search result.

        - `type: "search_result"`

        - `citations: BetaManagedAgentsSearchResultCitations`

          Citation settings for this search result.

          - `enabled: boolean`

            Whether citations are enabled for this search result.

        - `content: array of BetaManagedAgentsSearchResultContent`

          Array of text content blocks from the search result.

          - `type: "text"`

          - `text: string`

            The text content.

            minLength: 1

        - `source: string`

          The URL source of the search result.

          minLength: 1

        - `title: string`

          The title of the search result.

          minLength: 1

    - `is_error: optional boolean`

      Whether the tool execution resulted in an error.

    - `processed_at: optional string`

      Timestamp when this result was processed. Omitted while the event is queued.

      format: date-time

    - `session_thread_id: optional string`

      Set by the server to the subagent thread this result was routed to. Omitted when it was routed to the primary thread.

      pattern: ^sthr_(local_)?01[1-9A-HJ-NP-Za-km-z]{22}$

  - `BetaManagedAgentsBedrockUserDefineOutcomeEvent object`

    A stored `user.define_outcome` event. It holds the server-generated `outcome_id` that the `span.outcome_evaluation_*` events reference. Amazon Bedrock does not support outcomes: a request that sends this event fails with a 400 error. When the error has details, `error.details.error_code` is `feature_unsupported_on_platform`.

    - `type: "user.define_outcome"`

    - `id: string`

      Unique identifier for this event.

      pattern: ^sevt_(local_)?01[1-9A-HJ-NP-Za-km-z]{22}$

    - `description: string`

      What the agent should produce. Copied from the input event.

    - `max_iterations: number or null`

      Evaluate-then-revise cycles before giving up. Null when the input event set none.

      format: int32

    - `outcome_id: string`

      Server-generated `outc_` ID for this outcome. Referenced by `span.outcome_evaluation_*` events and the session's `outcome_evaluations` list.

      pattern: ^outc_(local_)?01[1-9A-HJ-NP-Za-km-z]{22}$

    - `processed_at: string`

      The arrival time while the outcome waits, then the time the server processed the event.

      format: date-time

    - `rubric: BetaManagedAgentsFileRubric or BetaManagedAgentsTextRubric`

      How to grade the outcome.

      - `BetaManagedAgentsFileRubric object`

        Rubric referenced by a file uploaded via the Files API.

        - `type: "file"`

        - `file_id: string`

          ID of the rubric file.

      - `BetaManagedAgentsTextRubric object`

        Rubric content provided inline as text.

        - `type: "text"`

        - `content: string`

          Rubric content. Plain text or markdown — the grader treats it as freeform text.

    - `sent_by: BetaManagedAgentsCallerIdentity or null`

      The caller that sent this event. Null when no sender was recorded.

  - `BetaManagedAgentsUserToolResultEvent object`

    Event sent by the client providing the result of an agent-toolset tool execution. Only valid on `self_hosted` environments, where sandbox-routed tools are executed by the client rather than the server.

    - `type: "user.tool_result"`

    - `id: string`

      Unique identifier for this event.

    - `tool_use_id: string`

      The id of the `agent.tool_use` event this result corresponds to, which can be found in the last `session.status_idle` [event's](https://platform.claude.com/docs/en/api/beta/sessions/events/list?sdk=http#beta_managed_agents_session_requires_action.event_ids) `stop_reason.event_ids` field. If the session has `async_tools` enabled, the session may never enter the idle state, so watch for `agent.tool_use` events and not session status. Run a call only if its `evaluated_permission` is `allow`, or after a `user.tool_confirmation` allows it.

    - `content: optional array of BetaManagedAgentsTextBlock or BetaManagedAgentsImageBlock or BetaManagedAgentsDocumentBlock or BetaManagedAgentsSearchResultBlock`

      The result content returned by the tool.

      - `BetaManagedAgentsTextBlock object`

        Regular text content.

      - `BetaManagedAgentsImageBlock object`

        Image content specified directly as base64 data or as a reference via a URL.

      - `BetaManagedAgentsDocumentBlock object`

        Document content, either specified directly as base64 data, as text, or as a reference via a URL.

      - `BetaManagedAgentsSearchResultBlock object`

        A block containing a web search result.

    - `is_error: optional boolean or null`

      Whether the tool execution resulted in an error.

    - `processed_at: optional string or null`

      Timestamp when this result was processed.

      format: date-time

    - `session_thread_id: optional string or null`

      Set by the server to the subagent thread this result was routed to. Omitted when it was routed to the primary thread.

  - `BetaManagedAgentsBedrockSystemMessageEvent object`

    A mid-conversation system message event. Carries system-role content that is appended to the session as a `role: "system"` turn.

    - `type: "system.message"`

    - `id: string`

      Unique identifier for this event.

      pattern: ^sevt_(local_)?01[1-9A-HJ-NP-Za-km-z]{22}$

    - `content: array of BetaManagedAgentsSystemContentBlock`

      System content blocks. Text-only.

      - `type: "text"`

      - `text: string`

        The text content.

        minLength: 1

    - `sent_by: BetaManagedAgentsCallerIdentity or null`

      The caller that sent this event. Null when no sender was recorded.

    - `processed_at: optional string`

      Timestamp when this system message was processed. Omitted while the event is queued.

      format: date-time

  - `BetaManagedAgentsAgentCustomToolUseEvent object`

    Event emitted when the agent calls a custom tool. When `evaluated_permission` is present, act on it as soon as this event arrives, without waiting for `session.status_idle`: on `allow`, run the tool and send `user.custom_tool_result`; on `ask`, send `user.tool_confirmation`; on `deny`, do not run the tool. The session stays `running` while it has other work to do, so an idle event for this call can come much later, or never. When `evaluated_permission` is absent, no decision is shown and the server may have refused the call: run it only once a `session.status_idle` lists its id in `stop_reason.event_ids`, even if that takes a long time or never happens. In either case, the server can close a call before the client answers it, for example at an interrupt: a result for this event's id that the client did not send then appears on the thread that made the call. The call is then over: do not start the tool, stop it if it is running, and send nothing more for this id.

    - `type: "agent.custom_tool_use"`

    - `id: string`

      Unique identifier for this event.

    - `input: map[unknown]`

      Input parameters for the tool call.

    - `name: string`

      Name of the custom tool being called.

    - `processed_at: string`

      Timestamp when this tool use was processed.

      format: date-time

    - `evaluated_permission: optional BetaManagedAgentsAgentEvaluatedPermission`

      The server's permission decision for this call. allow: the call waits for the client to run the tool and send `user.custom_tool_result`. ask: the call waits for a `user.tool_confirmation` naming this event's id; if the client allows the call, it then runs the tool and sends `user.custom_tool_result` for the same id, and no new `agent.custom_tool_use` event comes for it. deny: the call is not for the client to run; the server closes it with an error result itself, and any result the client sends for this id has no effect. Can be absent, for example on events recorded before custom tools carried a permission policy. An absent value is not a decision, and the server may have refused the call: run such a call only once a `session.status_idle` lists its id in `stop_reason.event_ids`. If `evaluated_permission` is present, do not wait for an idle event.

      - `"allow"`

      - `"ask"`

      - `"deny"`

    - `evaluation: optional BetaManagedAgentsAgentToolEvaluation`

      Which resolved permission_policy produced evaluated_permission: always_allow, always_ask, or auto (with the server's per-invocation judgement). Absent when evaluated_permission is absent, and when the server refused the call before any policy applied (for example, the tool was removed from the session); such a refusal has evaluated_permission deny.

      - `BetaManagedAgentsAgentToolEvaluationAlwaysAllow object`

        The resolved permission_policy was always_allow; accompanies evaluated_permission "allow".

        - `type: "always_allow"`

      - `BetaManagedAgentsAgentToolEvaluationAlwaysAsk object`

        The resolved permission_policy was always_ask; accompanies evaluated_permission "ask".

        - `type: "always_ask"`

      - `BetaManagedAgentsAgentToolEvaluationAuto object`

        The resolved permission_policy was auto: the server judged this invocation individually.

        - `type: "auto"`

        - `evaluated_permission: BetaManagedAgentsAgentAutoEvaluatedPermission`

          The server's judgement for this invocation.

          - `BetaManagedAgentsAgentAutoEvaluatedPermissionAllow object`

            The server judged the invocation safe to execute without client approval.

            - `type: "allow"`

          - `BetaManagedAgentsAgentAutoEvaluatedPermissionAsk object`

            The server reached no judgement; the invocation is held for client approval.

            - `type: "ask"`

            - `reason_code: string`

              The judgement's grounds in registry-bound terms, for client branching and audit rather than end-user display. Open registry; currently "indeterminate" (no judgement was reached). Clients must tolerate values outside this set.

              maxLength: 64

          - `BetaManagedAgentsAgentAutoEvaluatedPermissionDeny object`

            The server judged the invocation high-risk, or reached no judgement and did not hold it for client approval (for example, because the organization is out of credits or has reached a spend limit): it is not executed, and an error tool result is appended in its place.

            - `type: "deny"`

            - `reason_code: string`

              The judgement's grounds in registry-bound terms. Open registry; currently "high_risk" (judged high-risk; the call does not run) and "indeterminate" (no judgement was reached; the call does not run). Clients must tolerate values outside this set.

              maxLength: 64

    - `session_thread_id: optional string or null`

      When set, this event was cross-posted from a subagent's thread to surface its custom tool use on the primary thread's stream. Empty on the thread's own events. Informational only: the server routes the matching `user.custom_tool_result` by `custom_tool_use_id`, so clients do not send it back.

  - `BetaManagedAgentsAgentMessageEvent object`

    An agent response event in the session conversation.

    - `type: "agent.message"`

    - `id: string`

      Unique identifier for this event.

    - `content: array of BetaManagedAgentsTextBlock or BetaManagedAgentsRedactedBlock`

      Array of text blocks comprising the agent response.

      - `BetaManagedAgentsTextBlock object`

        Regular text content.

      - `BetaManagedAgentsRedactedBlock object`

        Placeholder for content withheld by Anthropic model policy.

    - `processed_at: string`

      Timestamp when this response was generated.

      format: date-time

  - `BetaManagedAgentsAgentThinkingEvent object`

    Indicates the agent is making forward progress via extended thinking. A progress signal, not a content carrier.

    - `type: "agent.thinking"`

    - `id: string`

      Unique identifier for this event.

    - `processed_at: string`

      Timestamp when this thinking was produced.

      format: date-time

  - `BetaManagedAgentsAgentMCPToolUseEvent object`

    Event emitted when the agent invokes a tool provided by an MCP server.

    - `type: "agent.mcp_tool_use"`

    - `id: string`

      Unique identifier for this event.

    - `input: map[unknown]`

      Input parameters for the tool call.

    - `mcp_server_name: string`

      Name of the MCP server providing the tool.

    - `name: string`

      Name of the MCP tool being used.

    - `processed_at: string`

      Timestamp when this event was processed.

      format: date-time

    - `evaluated_permission: optional BetaManagedAgentsAgentEvaluatedPermission`

      The evaluated permission policy for this tool invocation.

    - `evaluation: optional BetaManagedAgentsAgentToolEvaluation`

      Which resolved permission_policy produced evaluated_permission: always_allow, always_ask, or auto (with the server's per-invocation judgement). Absent only when the server refused the call before any policy applied (for example, the named tool is not enabled in the session); such a refusal has evaluated_permission deny. An event recorded before this field existed reads as the arm its evaluated_permission implies (always_allow for allow, always_ask for ask).

    - `session_thread_id: optional string or null`

      When set, this event was cross-posted from a subagent's thread to surface its permission request on the primary thread's stream. Empty on the thread's own events. Informational only: the server routes the matching `user.tool_confirmation` by `tool_use_id`, so clients do not send it back.

  - `BetaManagedAgentsBedrockAgentMCPToolResultEvent object`

    Event representing the result of an MCP tool execution.

    - `type: "agent.mcp_tool_result"`

    - `id: string`

      Unique identifier for this event.

      pattern: ^sevt_(local_)?01[1-9A-HJ-NP-Za-km-z]{22}$

    - `content: array of BetaManagedAgentsTextBlock or BetaManagedAgentsImageBlock or BetaManagedAgentsDocumentBlock or BetaManagedAgentsSearchResultBlock`

      The result content returned by the tool.

      - `BetaManagedAgentsTextBlock object`

        Regular text content.

      - `BetaManagedAgentsImageBlock object`

        Image content specified directly as base64 data or as a reference via a URL.

      - `BetaManagedAgentsDocumentBlock object`

        Document content, either specified directly as base64 data, as text, or as a reference via a URL.

      - `BetaManagedAgentsSearchResultBlock object`

        A block containing a web search result.

    - `is_error: boolean`

      Whether the tool execution resulted in an error.

    - `mcp_tool_use_id: string`

      The id of the `agent.mcp_tool_use` event this result corresponds to.

      pattern: ^sevt_(local_)?01[1-9A-HJ-NP-Za-km-z]{22}$

    - `processed_at: string or null`

      Timestamp when this event was processed. Null while the result is queued.

      format: date-time

  - `BetaManagedAgentsAgentToolUseEvent object`

    Event emitted when the agent invokes a built-in agent tool.

    - `type: "agent.tool_use"`

    - `id: string`

      Unique identifier for this event.

    - `input: map[unknown]`

      Input parameters for the tool call.

    - `name: string`

      Name of the agent tool being used.

    - `processed_at: string`

      Timestamp when this event was processed.

      format: date-time

    - `evaluated_permission: optional BetaManagedAgentsAgentEvaluatedPermission`

      The evaluated permission policy for this tool invocation.

    - `evaluation: optional BetaManagedAgentsAgentToolEvaluation`

      Which resolved permission_policy produced evaluated_permission: always_allow, always_ask, or auto (with the server's per-invocation judgement). Absent only when the server refused the call before any policy applied (for example, the named tool is not enabled in the session); such a refusal has evaluated_permission deny. An event recorded before this field existed reads as the arm its evaluated_permission implies (always_allow for allow, always_ask for ask).

    - `session_thread_id: optional string or null`

      When set, this event was cross-posted from a subagent's thread to surface its permission request on the primary thread's stream. Empty on the thread's own events. Informational only: the server routes the matching `user.tool_confirmation` or `user.tool_result` by `tool_use_id`, so clients do not send it back.

  - `BetaManagedAgentsBedrockAgentToolResultEvent object`

    The result of a tool call that the service ran or ended itself, such as a memory tool call, or a built-in tool call that was interrupted or denied. A call that goes to the sandbox normally gets a `user.tool_result` event instead, even when the sandbox does not start or stops answering. Clients cannot send either event.

    - `type: "agent.tool_result"`

    - `id: string`

      Unique identifier for this event.

      pattern: ^sevt_(local_)?01[1-9A-HJ-NP-Za-km-z]{22}$

    - `content: array of BetaManagedAgentsTextBlock or BetaManagedAgentsImageBlock or BetaManagedAgentsDocumentBlock or BetaManagedAgentsSearchResultBlock`

      The result content returned by the tool.

      - `BetaManagedAgentsTextBlock object`

        Regular text content.

      - `BetaManagedAgentsImageBlock object`

        Image content specified directly as base64 data or as a reference via a URL.

      - `BetaManagedAgentsDocumentBlock object`

        Document content, either specified directly as base64 data, as text, or as a reference via a URL.

      - `BetaManagedAgentsSearchResultBlock object`

        A block containing a web search result.

    - `is_error: boolean`

      Whether the tool execution resulted in an error.

    - `processed_at: string or null`

      Timestamp when this event was processed. Null while the result is queued.

      format: date-time

    - `tool_use_id: string`

      The id of the `agent.tool_use` event this result corresponds to.

      pattern: ^sevt_(local_)?01[1-9A-HJ-NP-Za-km-z]{22}$

  - `BetaManagedAgentsAgentThreadMessageReceivedEvent object`

    Delivery event written to the target thread's input stream when an agent-to-agent message arrives.

    - `type: "agent.thread_message_received"`

    - `id: string`

      Unique identifier for this event.

    - `content: array of BetaManagedAgentsTextBlock or BetaManagedAgentsImageBlock or BetaManagedAgentsDocumentBlock or BetaManagedAgentsRedactedBlock`

      Message content blocks.

      - `BetaManagedAgentsTextBlock object`

        Regular text content.

      - `BetaManagedAgentsImageBlock object`

        Image content specified directly as base64 data or as a reference via a URL.

      - `BetaManagedAgentsDocumentBlock object`

        Document content, either specified directly as base64 data, as text, or as a reference via a URL.

      - `BetaManagedAgentsRedactedBlock object`

        Placeholder for content withheld by Anthropic model policy.

    - `from_session_thread_id: string`

      Public `sthr_` ID of the thread that sent the message.

    - `processed_at: string`

      Timestamp when the message was received.

      format: date-time

    - `from_agent_name: optional string or null`

      Name of the callable agent this message came from. Absent when received from the primary agent.

  - `BetaManagedAgentsAgentThreadMessageSentEvent object`

    Observability event emitted to the sender's output stream when an agent-to-agent message is sent.

    - `type: "agent.thread_message_sent"`

    - `id: string`

      Unique identifier for this event.

    - `content: array of BetaManagedAgentsTextBlock or BetaManagedAgentsImageBlock or BetaManagedAgentsDocumentBlock or BetaManagedAgentsRedactedBlock`

      Message content blocks.

      - `BetaManagedAgentsTextBlock object`

        Regular text content.

      - `BetaManagedAgentsImageBlock object`

        Image content specified directly as base64 data or as a reference via a URL.

      - `BetaManagedAgentsDocumentBlock object`

        Document content, either specified directly as base64 data, as text, or as a reference via a URL.

      - `BetaManagedAgentsRedactedBlock object`

        Placeholder for content withheld by Anthropic model policy.

    - `processed_at: string`

      Timestamp when the message was sent.

      format: date-time

    - `to_session_thread_id: string`

      Public `sthr_` ID of the thread the message was sent to.

    - `to_agent_name: optional string or null`

      Name of the callable agent this message was sent to. Absent when sent to the primary agent.

  - `BetaManagedAgentsAgentThreadContextCompactedEvent object`

    Indicates that context compaction (summarization) occurred during the session.

    - `type: "agent.thread_context_compacted"`

    - `id: string`

      Unique identifier for this event.

    - `processed_at: string`

      Timestamp when compaction was processed.

      format: date-time

  - `BetaManagedAgentsBedrockSessionErrorEvent object`

    An error event indicating a problem occurred during session execution.

    - `type: "session.error"`

    - `id: string`

      Unique identifier for this event.

      pattern: ^sevt_(local_)?01[1-9A-HJ-NP-Za-km-z]{22}$

    - `error: BetaManagedAgentsUnknownErrorObject or BetaManagedAgentsModelOverloadedErrorObject or BetaManagedAgentsModelRateLimitedErrorObject or 11 more`

      - `BetaManagedAgentsUnknownErrorObject object`

        An unknown or unexpected error occurred during session execution. A fallback variant; clients that don't recognize a new error code can match on `retry_status` and `message` alone.

        - `type: "unknown_error"`

        - `message: string`

          Human-readable error description.

        - `retry_status: BetaManagedAgentsRetryStatusRetrying or BetaManagedAgentsRetryStatusExhausted or BetaManagedAgentsRetryStatusTerminal`

          What the client should do next.

          - `BetaManagedAgentsRetryStatusRetrying object`

            The server is retrying automatically. Client should wait; the same error type may fire again as retrying, then once as exhausted when the retry budget runs out.

            - `type: "retrying"`

          - `BetaManagedAgentsRetryStatusExhausted object`

            This turn is dead and the session returns to idle. Client may send a new prompt. User messages that the agent has not yet read stay queued for a later turn. If the session has `async_tools` enabled, it can stay `running` with no time limit. The client can send a new prompt before it goes idle, which can end open tool calls. It can also go idle with `requires_action` if a tool call still waits on the client.

            - `type: "exhausted"`

          - `BetaManagedAgentsRetryStatusTerminal object`

            The session encountered a terminal error and will transition to `terminated` state.

            - `type: "terminal"`

      - `BetaManagedAgentsModelOverloadedErrorObject object`

        The model is currently overloaded. Emitted after automatic retries are exhausted.

        - `type: "model_overloaded_error"`

        - `message: string`

          Human-readable error description.

        - `retry_status: BetaManagedAgentsRetryStatusRetrying or BetaManagedAgentsRetryStatusExhausted or BetaManagedAgentsRetryStatusTerminal`

          What the client should do next.

          - `BetaManagedAgentsRetryStatusRetrying object`

            The server is retrying automatically. Client should wait; the same error type may fire again as retrying, then once as exhausted when the retry budget runs out.

          - `BetaManagedAgentsRetryStatusExhausted object`

            This turn is dead and the session returns to idle. Client may send a new prompt. User messages that the agent has not yet read stay queued for a later turn. If the session has `async_tools` enabled, it can stay `running` with no time limit. The client can send a new prompt before it goes idle, which can end open tool calls. It can also go idle with `requires_action` if a tool call still waits on the client.

          - `BetaManagedAgentsRetryStatusTerminal object`

            The session encountered a terminal error and will transition to `terminated` state.

      - `BetaManagedAgentsModelRateLimitedErrorObject object`

        The model request was rate-limited.

        - `type: "model_rate_limited_error"`

        - `message: string`

          Human-readable error description.

        - `retry_status: BetaManagedAgentsRetryStatusRetrying or BetaManagedAgentsRetryStatusExhausted or BetaManagedAgentsRetryStatusTerminal`

          What the client should do next.

          - `BetaManagedAgentsRetryStatusRetrying object`

            The server is retrying automatically. Client should wait; the same error type may fire again as retrying, then once as exhausted when the retry budget runs out.

          - `BetaManagedAgentsRetryStatusExhausted object`

            This turn is dead and the session returns to idle. Client may send a new prompt. User messages that the agent has not yet read stay queued for a later turn. If the session has `async_tools` enabled, it can stay `running` with no time limit. The client can send a new prompt before it goes idle, which can end open tool calls. It can also go idle with `requires_action` if a tool call still waits on the client.

          - `BetaManagedAgentsRetryStatusTerminal object`

            The session encountered a terminal error and will transition to `terminated` state.

      - `BetaManagedAgentsModelRequestFailedErrorObject object`

        A model request failed for a reason other than overload or rate-limiting.

        - `type: "model_request_failed_error"`

        - `message: string`

          Human-readable error description.

        - `retry_status: BetaManagedAgentsRetryStatusRetrying or BetaManagedAgentsRetryStatusExhausted or BetaManagedAgentsRetryStatusTerminal`

          What the client should do next.

          - `BetaManagedAgentsRetryStatusRetrying object`

            The server is retrying automatically. Client should wait; the same error type may fire again as retrying, then once as exhausted when the retry budget runs out.

          - `BetaManagedAgentsRetryStatusExhausted object`

            This turn is dead and the session returns to idle. Client may send a new prompt. User messages that the agent has not yet read stay queued for a later turn. If the session has `async_tools` enabled, it can stay `running` with no time limit. The client can send a new prompt before it goes idle, which can end open tool calls. It can also go idle with `requires_action` if a tool call still waits on the client.

          - `BetaManagedAgentsRetryStatusTerminal object`

            The session encountered a terminal error and will transition to `terminated` state.

      - `BetaManagedAgentsMCPConnectionFailedErrorObject object`

        Failed to connect to an MCP server.

        - `type: "mcp_connection_failed_error"`

        - `mcp_server_name: string`

          Name of the MCP server that failed to connect.

        - `message: string`

          Human-readable error description.

        - `retry_status: BetaManagedAgentsRetryStatusRetrying or BetaManagedAgentsRetryStatusExhausted or BetaManagedAgentsRetryStatusTerminal`

          What the client should do next.

          - `BetaManagedAgentsRetryStatusRetrying object`

            The server is retrying automatically. Client should wait; the same error type may fire again as retrying, then once as exhausted when the retry budget runs out.

          - `BetaManagedAgentsRetryStatusExhausted object`

            This turn is dead and the session returns to idle. Client may send a new prompt. User messages that the agent has not yet read stay queued for a later turn. If the session has `async_tools` enabled, it can stay `running` with no time limit. The client can send a new prompt before it goes idle, which can end open tool calls. It can also go idle with `requires_action` if a tool call still waits on the client.

          - `BetaManagedAgentsRetryStatusTerminal object`

            The session encountered a terminal error and will transition to `terminated` state.

      - `BetaManagedAgentsMCPAuthenticationFailedErrorObject object`

        Authentication to an MCP server failed.

        - `type: "mcp_authentication_failed_error"`

        - `mcp_server_name: string`

          Name of the MCP server that failed authentication.

        - `message: string`

          Human-readable error description.

        - `retry_status: BetaManagedAgentsRetryStatusRetrying or BetaManagedAgentsRetryStatusExhausted or BetaManagedAgentsRetryStatusTerminal`

          What the client should do next.

          - `BetaManagedAgentsRetryStatusRetrying object`

            The server is retrying automatically. Client should wait; the same error type may fire again as retrying, then once as exhausted when the retry budget runs out.

          - `BetaManagedAgentsRetryStatusExhausted object`

            This turn is dead and the session returns to idle. Client may send a new prompt. User messages that the agent has not yet read stay queued for a later turn. If the session has `async_tools` enabled, it can stay `running` with no time limit. The client can send a new prompt before it goes idle, which can end open tool calls. It can also go idle with `requires_action` if a tool call still waits on the client.

          - `BetaManagedAgentsRetryStatusTerminal object`

            The session encountered a terminal error and will transition to `terminated` state.

      - `BetaManagedAgentsToolUseLimitReachedErrorObject object`

        The turn stopped at one of two limits on tool use, not because a request failed. One limit is on tool-use rounds (one model response that calls tools, plus running those tools, is one round). The other is on model responses in a row that each request a single tool call and are cut off by the model's output or context limit before the call is complete. None of those calls runs. `message` states the limit that applied. The thread goes idle with `stop_reason: retries_exhausted` (a child thread then terminates); the next `user.message` starts a new turn. If the session has `async_tools` enabled, the thread can stay `running` first. It can also go idle with `requires_action`, without terminating, if a tool call still waits on the client.

        - `type: "tool_use_limit_reached_error"`

        - `message: string`

          Human-readable error description.

        - `retry_status: BetaManagedAgentsRetryStatusRetrying or BetaManagedAgentsRetryStatusExhausted or BetaManagedAgentsRetryStatusTerminal`

          What the client should do next.

          - `BetaManagedAgentsRetryStatusRetrying object`

            The server is retrying automatically. Client should wait; the same error type may fire again as retrying, then once as exhausted when the retry budget runs out.

          - `BetaManagedAgentsRetryStatusExhausted object`

            This turn is dead and the session returns to idle. Client may send a new prompt. User messages that the agent has not yet read stay queued for a later turn. If the session has `async_tools` enabled, it can stay `running` with no time limit. The client can send a new prompt before it goes idle, which can end open tool calls. It can also go idle with `requires_action` if a tool call still waits on the client.

          - `BetaManagedAgentsRetryStatusTerminal object`

            The session encountered a terminal error and will transition to `terminated` state.

      - `BetaManagedAgentsCompactionLimitReachedErrorObject object`

        The turn stopped because the context was compacted the maximum number of times in a row without the model producing a message or a tool call, not because a request failed. The thread goes idle with `stop_reason: retries_exhausted` (a child thread then terminates); the next `user.message` starts a new turn. If the session has `async_tools` enabled, the thread can stay `running` first. It can also go idle with `requires_action`, without terminating, if a tool call still waits on the client.

        - `type: "compaction_limit_reached_error"`

        - `message: string`

          Human-readable error description.

        - `retry_status: BetaManagedAgentsRetryStatusRetrying or BetaManagedAgentsRetryStatusExhausted or BetaManagedAgentsRetryStatusTerminal`

          What the client should do next.

          - `BetaManagedAgentsRetryStatusRetrying object`

            The server is retrying automatically. Client should wait; the same error type may fire again as retrying, then once as exhausted when the retry budget runs out.

          - `BetaManagedAgentsRetryStatusExhausted object`

            This turn is dead and the session returns to idle. Client may send a new prompt. User messages that the agent has not yet read stay queued for a later turn. If the session has `async_tools` enabled, it can stay `running` with no time limit. The client can send a new prompt before it goes idle, which can end open tool calls. It can also go idle with `requires_action` if a tool call still waits on the client.

          - `BetaManagedAgentsRetryStatusTerminal object`

            The session encountered a terminal error and will transition to `terminated` state.

      - `BetaManagedAgentsS3AccessDeniedErrorObject object`

        S3 refused the sandbox's execution role, or the bucket does not belong to the account that created the session. No tool runs in the sandbox until it starts successfully.

        - `type: "s3_access_denied_error"`

        - `message: string`

          Human-readable error description.

        - `path: string or null`

          The `mount_path` of the entry that failed. Null when it could not be identified.

        - `retry_status: BetaManagedAgentsRetryStatusRetrying or BetaManagedAgentsRetryStatusExhausted or BetaManagedAgentsRetryStatusTerminal`

          What the client should do next. Always `exhausted`. Fix the cause before trying again. This error can end a running turn with the stop reason `retries_exhausted`. To retry, send a new message, which tries the mounts and copies again. Messages the session already accepted are kept, so do not send them again. If the session is already idle, it keeps its stop reason, and no `session.status_idle` event follows.

          - `BetaManagedAgentsRetryStatusRetrying object`

            The server is retrying automatically. Client should wait; the same error type may fire again as retrying, then once as exhausted when the retry budget runs out.

          - `BetaManagedAgentsRetryStatusExhausted object`

            This turn is dead and the session returns to idle. Client may send a new prompt. User messages that the agent has not yet read stay queued for a later turn. If the session has `async_tools` enabled, it can stay `running` with no time limit. The client can send a new prompt before it goes idle, which can end open tool calls. It can also go idle with `requires_action` if a tool call still waits on the client.

          - `BetaManagedAgentsRetryStatusTerminal object`

            The session encountered a terminal error and will transition to `terminated` state.

      - `BetaManagedAgentsS3NotFoundErrorObject object`

        The bucket of a mount, or the object of a copy, does not exist. No tool runs in the sandbox until it starts successfully.

        - `type: "s3_not_found_error"`

        - `message: string`

          Human-readable error description.

        - `path: string or null`

          The `mount_path` of the entry that failed. Null when it could not be identified.

        - `retry_status: BetaManagedAgentsRetryStatusRetrying or BetaManagedAgentsRetryStatusExhausted or BetaManagedAgentsRetryStatusTerminal`

          What the client should do next. Always `exhausted`. Fix the cause before trying again. This error can end a running turn with the stop reason `retries_exhausted`. To retry, send a new message, which tries the mounts and copies again. Messages the session already accepted are kept, so do not send them again. If the session is already idle, it keeps its stop reason, and no `session.status_idle` event follows.

          - `BetaManagedAgentsRetryStatusRetrying object`

            The server is retrying automatically. Client should wait; the same error type may fire again as retrying, then once as exhausted when the retry budget runs out.

          - `BetaManagedAgentsRetryStatusExhausted object`

            This turn is dead and the session returns to idle. Client may send a new prompt. User messages that the agent has not yet read stay queued for a later turn. If the session has `async_tools` enabled, it can stay `running` with no time limit. The client can send a new prompt before it goes idle, which can end open tool calls. It can also go idle with `requires_action` if a tool call still waits on the client.

          - `BetaManagedAgentsRetryStatusTerminal object`

            The session encountered a terminal error and will transition to `terminated` state.

      - `BetaManagedAgentsS3MountErrorObject object`

        A mount failed, and no more specific error type describes the cause. It can also be sent, with a null `path`, when the sandbox is not ready in time. No tool runs in the sandbox until it starts successfully.

        - `type: "s3_mount_error"`

        - `message: string`

          Human-readable error description.

        - `path: string or null`

          The `mount_path` of the entry that failed. Null when it could not be identified.

        - `retry_status: BetaManagedAgentsRetryStatusRetrying or BetaManagedAgentsRetryStatusExhausted or BetaManagedAgentsRetryStatusTerminal`

          What the client should do next. Always `exhausted`. Fix the cause, if there is one, before trying again. This error can end a running turn with the stop reason `retries_exhausted`. To retry, send a new message, which tries the mounts and copies again. Messages the session already accepted are kept, so do not send them again. If the session is already idle, it keeps its stop reason, and no `session.status_idle` event follows. If the sandbox stopped while a tool call was running and the retry fails too, create a new session.

          - `BetaManagedAgentsRetryStatusRetrying object`

            The server is retrying automatically. Client should wait; the same error type may fire again as retrying, then once as exhausted when the retry budget runs out.

          - `BetaManagedAgentsRetryStatusExhausted object`

            This turn is dead and the session returns to idle. Client may send a new prompt. User messages that the agent has not yet read stay queued for a later turn. If the session has `async_tools` enabled, it can stay `running` with no time limit. The client can send a new prompt before it goes idle, which can end open tool calls. It can also go idle with `requires_action` if a tool call still waits on the client.

          - `BetaManagedAgentsRetryStatusTerminal object`

            The session encountered a terminal error and will transition to `terminated` state.

      - `BetaManagedAgentsS3CopyErrorObject object`

        A copy failed, and no more specific error type describes the cause. An object over the `s3_object` size limits is one such cause. No tool runs in the sandbox until it starts successfully.

        - `type: "s3_copy_error"`

        - `message: string`

          Human-readable error description.

        - `path: string or null`

          The `mount_path` of the entry that failed. Null when it could not be identified.

        - `retry_status: BetaManagedAgentsRetryStatusRetrying or BetaManagedAgentsRetryStatusExhausted or BetaManagedAgentsRetryStatusTerminal`

          What the client should do next. Always `exhausted`. Fix the cause before trying again. This error can end a running turn with the stop reason `retries_exhausted`. To retry, send a new message, which tries the mounts and copies again. Messages the session already accepted are kept, so do not send them again. If the session is already idle, it keeps its stop reason, and no `session.status_idle` event follows.

          - `BetaManagedAgentsRetryStatusRetrying object`

            The server is retrying automatically. Client should wait; the same error type may fire again as retrying, then once as exhausted when the retry budget runs out.

          - `BetaManagedAgentsRetryStatusExhausted object`

            This turn is dead and the session returns to idle. Client may send a new prompt. User messages that the agent has not yet read stay queued for a later turn. If the session has `async_tools` enabled, it can stay `running` with no time limit. The client can send a new prompt before it goes idle, which can end open tool calls. It can also go idle with `requires_action` if a tool call still waits on the client.

          - `BetaManagedAgentsRetryStatusTerminal object`

            The session encountered a terminal error and will transition to `terminated` state.

      - `BetaManagedAgentsMountPathConflictErrorObject object`

        The `mount_path` of an `s3_mount` or `s3_object` is at, above, or under a mount the sandbox already holds. An `s3_object` under storage kept for this session alone, such as AgentCore session storage, is not a conflict. A retry cannot clear the conflict: create a new session with another path, or change the sandbox.

        - `type: "mount_path_conflict_error"`

        - `message: string`

          Human-readable error description.

        - `path: string or null`

          The `mount_path` of the entry that failed. Null when it could not be identified.

        - `retry_status: BetaManagedAgentsRetryStatusRetrying or BetaManagedAgentsRetryStatusExhausted or BetaManagedAgentsRetryStatusTerminal`

          What the client should do next. Always `exhausted`. Create a new session with another path, or change the sandbox. This error can end a running turn with the stop reason `retries_exhausted`. If the session is already idle, it keeps its stop reason, and no `session.status_idle` event follows.

          - `BetaManagedAgentsRetryStatusRetrying object`

            The server is retrying automatically. Client should wait; the same error type may fire again as retrying, then once as exhausted when the retry budget runs out.

          - `BetaManagedAgentsRetryStatusExhausted object`

            This turn is dead and the session returns to idle. Client may send a new prompt. User messages that the agent has not yet read stay queued for a later turn. If the session has `async_tools` enabled, it can stay `running` with no time limit. The client can send a new prompt before it goes idle, which can end open tool calls. It can also go idle with `requires_action` if a tool call still waits on the client.

          - `BetaManagedAgentsRetryStatusTerminal object`

            The session encountered a terminal error and will transition to `terminated` state.

      - `BetaManagedAgentsWorkingDirectoryErrorObject object`

        `working_directory` does not exist, and the user the session's tools run as may not create it. A retry cannot clear it: create a new session with another path, or change the sandbox.

        - `type: "working_directory_error"`

        - `message: string`

          Human-readable error description.

        - `path: string or null`

          The session's `working_directory`. Null when it could not be identified.

        - `retry_status: BetaManagedAgentsRetryStatusRetrying or BetaManagedAgentsRetryStatusExhausted or BetaManagedAgentsRetryStatusTerminal`

          What the client should do next. Always `exhausted`. Create a new session with another path, or change the sandbox. This error can end a running turn with the stop reason `retries_exhausted`. If the session is already idle, it keeps its stop reason, and no `session.status_idle` event follows.

          - `BetaManagedAgentsRetryStatusRetrying object`

            The server is retrying automatically. Client should wait; the same error type may fire again as retrying, then once as exhausted when the retry budget runs out.

          - `BetaManagedAgentsRetryStatusExhausted object`

            This turn is dead and the session returns to idle. Client may send a new prompt. User messages that the agent has not yet read stay queued for a later turn. If the session has `async_tools` enabled, it can stay `running` with no time limit. The client can send a new prompt before it goes idle, which can end open tool calls. It can also go idle with `requires_action` if a tool call still waits on the client.

          - `BetaManagedAgentsRetryStatusTerminal object`

            The session encountered a terminal error and will transition to `terminated` state.

    - `processed_at: string`

      Timestamp when the error occurred.

      format: date-time

  - `BetaManagedAgentsSessionStatusRescheduledEvent object`

    Indicates the session is recovering from an error state and is rescheduled for execution.

    - `type: "session.status_rescheduled"`

    - `id: string`

      Unique identifier for this event.

    - `processed_at: string`

      Timestamp of status change.

      format: date-time

  - `BetaManagedAgentsSessionStatusRunningEvent object`

    Indicates the session is actively running and the agent is working.

    - `type: "session.status_running"`

    - `id: string`

      Unique identifier for this event.

    - `processed_at: string`

      Timestamp of status change.

      format: date-time

  - `BetaManagedAgentsSessionStatusIdleEvent object`

    Indicates the agent has paused and is awaiting user input.

    - `type: "session.status_idle"`

    - `id: string`

      Unique identifier for this event.

    - `processed_at: string`

      Timestamp of status change.

      format: date-time

    - `stop_details: BetaManagedAgentsSessionRefusalStopDetails or null`

      Structured information about why the session stopped. `null` when there is nothing more to report.

      - `type: "refusal"`

      - `category: "cyber" or "bio" or "frontier_llm" or 3 more or null`

        The policy category that triggered the refusal, or `null` when there is no named category. New values can be added over time.

        - `"cyber"`

        - `"bio"`

        - `"frontier_llm"`

        - `"reasoning_extraction"`

        - `"general_harms"`

        - `"cryptanalysis"`

      - `explanation: string or null`

        Human-readable explanation of the refusal, or `null` when none is available. The wording can change, so do not parse it.

    - `stop_reason: BetaManagedAgentsSessionEndTurn or BetaManagedAgentsSessionRequiresAction or BetaManagedAgentsSessionRetriesExhausted or 2 more`

      - `BetaManagedAgentsSessionEndTurn object`

        The agent completed its turn naturally and is ready for the next user message.

        - `type: "end_turn"`

      - `BetaManagedAgentsSessionRequiresAction object`

        The agent is idle waiting on one or more blocking user-input events (tool confirmation, custom tool result, etc.). Resolving all of them transitions the session back to running. If the session has `async_tools` enabled, it can also go back to running after some of them are resolved, after an accepted `user.message`, or with no input from the client.

        - `type: "requires_action"`

        - `event_ids: array of string`

          The ids of events the agent is blocked on. Resolving fewer than all re-emits `session.status_idle` with the remainder. If the session has `async_tools` enabled, it can go to `running` first, and the next idle event can list other ids. Several idle events can list the same id, so execute each call only once.

      - `BetaManagedAgentsSessionRetriesExhausted object`

        The turn ended because repeated errors exhausted the retry budget or an error escalated to `retry_status: 'exhausted'`.

        - `type: "retries_exhausted"`

      - `BetaManagedAgentsSessionBudgetReached object`

        The agent stopped because the session's tracked list cost reached its budget, or because its usage includes a model with no list price (which the budget cannot measure). Raise the budget to continue — or, if raising is rejected because a model has no list price, remove the budget.

        - `type: "budget_reached"`

      - `BetaManagedAgentsSessionRefusal object`

        The turn ended because the model's response was refused, for example by a safety classifier.

        - `type: "refusal"`

  - `BetaManagedAgentsSessionStatusTerminatedEvent object`

    Indicates the session has terminated, either due to an error or completion.

    - `type: "session.status_terminated"`

    - `id: string`

      Unique identifier for this event.

    - `processed_at: string`

      Timestamp of status change.

      format: date-time

  - `BetaManagedAgentsSessionThreadCreatedEvent object`

    Emitted when a child thread is created. Written to the parent thread's output stream so clients observing the session see child creation.

    - `type: "session.thread_created"`

    - `id: string`

      Unique identifier for this event.

    - `agent_name: string`

      Name of the callable agent the thread runs.

    - `processed_at: string`

      Timestamp when the thread was created.

      format: date-time

    - `session_thread_id: string`

      Public `sthr_` ID of the newly created thread.

    - `workflow_run_id: string or null`

      Identifier of the workflow run that created the thread, or `null` for any other thread.

  - `BetaManagedAgentsSessionThreadStatusRunningEvent object`

    A session thread has begun executing. Emitted on the thread's own stream and cross-posted to the primary stream for child threads.

    - `type: "session.thread_status_running"`

    - `id: string`

      Unique identifier for this event.

    - `agent_name: string`

      Name of the agent the thread runs.

    - `processed_at: string`

      Timestamp of the status transition.

      format: date-time

    - `session_thread_id: string`

      Public sthr_ ID of the thread that started running.

  - `BetaManagedAgentsSessionThreadStatusIdleEvent object`

    A session thread has yielded and is awaiting input. Emitted on the thread's own stream and cross-posted to the primary stream for child threads.

    - `type: "session.thread_status_idle"`

    - `id: string`

      Unique identifier for this event.

    - `agent_name: string`

      Name of the agent the thread runs.

    - `processed_at: string`

      Timestamp of the status transition.

      format: date-time

    - `session_thread_id: string`

      Public sthr_ ID of the thread that went idle.

    - `stop_details: BetaManagedAgentsSessionRefusalStopDetails or null`

      Structured information about why the thread stopped. `null` when there is nothing more to report.

    - `stop_reason: BetaManagedAgentsSessionEndTurn or BetaManagedAgentsSessionRequiresAction or BetaManagedAgentsSessionRetriesExhausted or 2 more`

      - `BetaManagedAgentsSessionEndTurn object`

        The agent completed its turn naturally and is ready for the next user message.

      - `BetaManagedAgentsSessionRequiresAction object`

        The agent is idle waiting on one or more blocking user-input events (tool confirmation, custom tool result, etc.). Resolving all of them transitions the session back to running. If the session has `async_tools` enabled, it can also go back to running after some of them are resolved, after an accepted `user.message`, or with no input from the client.

      - `BetaManagedAgentsSessionRetriesExhausted object`

        The turn ended because repeated errors exhausted the retry budget or an error escalated to `retry_status: 'exhausted'`.

      - `BetaManagedAgentsSessionBudgetReached object`

        The agent stopped because the session's tracked list cost reached its budget, or because its usage includes a model with no list price (which the budget cannot measure). Raise the budget to continue — or, if raising is rejected because a model has no list price, remove the budget.

      - `BetaManagedAgentsSessionRefusal object`

        The turn ended because the model's response was refused, for example by a safety classifier.

  - `BetaManagedAgentsSessionThreadStatusTerminatedEvent object`

    A session thread has terminated and will accept no further input. Emitted on the thread's own stream and cross-posted to the primary stream for child threads.

    - `type: "session.thread_status_terminated"`

    - `id: string`

      Unique identifier for this event.

    - `agent_name: string`

      Name of the agent the thread runs.

    - `processed_at: string`

      Timestamp of the status transition.

      format: date-time

    - `session_thread_id: string`

      Public sthr_ ID of the thread that terminated.

  - `BetaManagedAgentsSessionThreadStatusRescheduledEvent object`

    A session thread hit a transient error and is retrying automatically. Emitted on the thread's own stream and cross-posted to the primary stream for child threads.

    - `type: "session.thread_status_rescheduled"`

    - `id: string`

      Unique identifier for this event.

    - `agent_name: string`

      Name of the agent the thread runs.

    - `processed_at: string`

      Timestamp of the status transition.

      format: date-time

    - `session_thread_id: string`

      Public sthr_ ID of the thread that is retrying.

  - `BetaManagedAgentsBedrockSessionUpdatedEvent object`

    Emitted when a session update changed at least one field. The new configuration applies from the next turn.

    - `type: "session.updated"`

    - `id: string`

      Unique identifier for this event.

      pattern: ^sevt_(local_)?01[1-9A-HJ-NP-Za-km-z]{22}$

    - `processed_at: string`

      Timestamp when the update was applied.

      format: date-time

    - `sent_by: BetaManagedAgentsCallerIdentity or null`

      The caller that made the update. Null when none was recorded.

    - `agent: optional BetaManagedAgentsBedrockSessionAgent`

      The session's effective agent configuration after the update. Present only when the update changed `agent` (tools or mcp_servers); when present it is the full materialised snapshot, not a diff.

      - `type: "agent"`

      - `id: string`

        Unique identifier of the agent.

      - `description: string or null`

        Description of what the agent does. Null if unset.

      - `mcp_servers: array of BetaManagedAgentsGatewayMCPServer`

        MCP servers the agent connects to.

        - `BetaManagedAgentsAWSAgentCoreGatewayMCPServer object`

          MCP server connection through an Amazon Bedrock AgentCore gateway as returned in API responses.

          - `type: "aws_agentcore_gateway"`

          - `gateway_arn: string`

            ARN of the gateway.

          - `name: string`

            Unique name of this server, referenced by mcp_toolset configurations.

      - `model: BetaManagedAgentsModelConfig`

        Model the agent uses.

        - `id: BetaManagedAgentsModel`

          The model that will power your agent.

          See [models](https://docs.anthropic.com/en/docs/models-overview) for additional details and options.

          - `"claude-opus-5-6"`

            Powerful intelligence for coding, knowledge work, and long-running agents

          - `"claude-sonnet-5-6"`

            Efficient model for coding and agents

          - `"claude-fable-5-2"`

            Built for the most ambitious work in coding, enterprise workflows, and the sciences

          - `"claude-haiku-5-5"`

            Fastest model for high-volume, real-time tasks

          - `"claude-sonnet-5-5"`

            Efficient model for coding and agents

          - `"claude-opus-5-5"`

            Powerful intelligence for coding, knowledge work, and long-running agents

          - `"claude-fable-5-1"`

            Frontier intelligence for ambitious tasks across coding, scientific discovery, and enterprise workflows

          - `"claude-sonnet-5"`

            Efficient model for coding and agents

          - `"claude-fable-5"`

            Next generation of intelligence for the hardest knowledge work and coding problems

          - `"claude-opus-5"`

            Powerful intelligence for long-running agents and coding

          - `"claude-opus-4-8"`

            Powerful intelligence for long-running agents and coding

          - `"claude-opus-4-7"`

            Powerful intelligence for long-running agents and coding

          - `"claude-opus-4-6"`

            Powerful intelligence for long-running agents and coding

          - `"claude-sonnet-4-6"`

            Best combination of speed and intelligence

          - `"claude-haiku-4-5"`

          - `"claude-haiku-4-5-20251001"`

          - `"claude-opus-4-5"`

            **Deprecated**: Will reach end-of-life on January 22, 2027. Please migrate to claude-opus-5-5. Visit https://docs.anthropic.com/en/docs/resources/model-deprecations for more information.

            Powerful intelligence for long-running agents and coding

          - `"claude-opus-4-5-20251101"`

            **Deprecated**: Will reach end-of-life on January 22, 2027. Please migrate to claude-opus-5-5. Visit https://docs.anthropic.com/en/docs/resources/model-deprecations for more information.

            Powerful intelligence for long-running agents and coding

          - `string`

        - `effort: optional BetaManagedAgentsEffortLow or BetaManagedAgentsEffortMedium or BetaManagedAgentsEffortHigh or 2 more`

          How hard Claude works on each inference call. One of `low`, `medium`, `high`, `xhigh`, `max`. Always present; resolved to the per-model default at save time when not supplied.

          - `BetaManagedAgentsEffortLow object`

            Low effort. Favors latency over reasoning depth.

            - `type: "low"`

          - `BetaManagedAgentsEffortMedium object`

            Medium effort. Balances latency and reasoning depth.

            - `type: "medium"`

          - `BetaManagedAgentsEffortHigh object`

            High effort. Favors reasoning depth.

            - `type: "high"`

          - `BetaManagedAgentsEffortXHigh object`

            Extra-high effort. Not all models accept this level.

            - `type: "xhigh"`

          - `BetaManagedAgentsEffortMax object`

            Maximum effort. Favors reasoning depth over latency.

            - `type: "max"`

        - `inference_geo: optional string`

          Geographic region for model inference. When unset, requests fall through to the workspace's default_inference_geo.

        - `speed: optional "standard" or "fast"`

          Inference speed mode. `fast` provides significantly faster output token generation at premium pricing. Defaults to `standard`. Not all models support `fast`; invalid combinations are rejected at create time.

          - `"standard"`

          - `"fast"`

      - `multiagent: BetaManagedAgentsBedrockSessionMultiagent or null`

        Resolved multiagent orchestration configuration. Null when the agent is single-threaded.

        - `BetaManagedAgentsBedrockSessionMultiagentCoordinator object`

          Resolved coordinator topology with full agent definitions for each roster member.

          - `type: "coordinator"`

          - `agents: array of BetaManagedAgentsBedrockSessionRosterEntry`

            Full `agent` definitions the coordinator may spawn as session threads.

            - `BetaManagedAgentsBedrockSessionThreadAgent object`

              Resolved `agent` definition for a single `session_thread` on Amazon Bedrock. Snapshot of the agent at thread creation time. The multiagent roster is not repeated here; read it from the session's `agent`.

              - `type: "agent"`

              - `id: string`

                Unique identifier of the agent.

              - `description: string or null`

                Description of what the agent does. Null if unset.

              - `mcp_servers: array of BetaManagedAgentsGatewayMCPServer`

                MCP servers the agent connects to.

                - `BetaManagedAgentsAWSAgentCoreGatewayMCPServer object`

                  MCP server connection through an Amazon Bedrock AgentCore gateway as returned in API responses.

              - `model: BetaManagedAgentsModelConfig`

                Model the agent uses.

              - `name: string`

                Human-readable name of the agent.

              - `skills: array of BetaManagedAgentsSandboxSkill`

                Folders of skills available to the agent, with `{session_id}` filled in.

                - `BetaManagedAgentsSandboxPathSkill object`

                  A folder in the session's sandbox that contains skills, as returned in API responses.

                  - `type: "sandbox_path"`

                  - `path: string`

                    Absolute path of the folder.

                - `BetaManagedAgentsS3MountSkill object`

                  An S3 folder that contains skills, as returned in API responses.

                  - `type: "s3_mount"`

                  - `mount_path: string`

                    Where the folder is mounted in the sandbox.

                  - `region: string`

                    AWS Region of the bucket.

                  - `s3_uri: string`

                    The S3 folder, with exactly one trailing `/`. `{session_id}` is returned as written.

              - `system: string or null`

                System prompt. Null if unset.

              - `tools: array of BetaManagedAgentsBedrockAgentTool`

                Tool configurations available to the agent.

                - `BetaManagedAgentsAgentToolset20260401 object`

                  - `type: "agent_toolset_20260401"`

                  - `configs: array of BetaManagedAgentsAgentToolConfig`

                    - `BetaManagedAgentsBashToolConfig object`

                      Configuration for the bash tool.

                      - `type: "bash"`

                      - `enabled: boolean`

                      - `name: "bash"`

                      - `permission_policy: BetaManagedAgentsAlwaysAllowPolicy or BetaManagedAgentsAlwaysAskPolicy or BetaManagedAgentsAutoPolicy`

                        Permission policy for tool execution.

                        - `BetaManagedAgentsAlwaysAllowPolicy object`

                          Tool calls are automatically approved without user confirmation.

                          - `type: "always_allow"`

                        - `BetaManagedAgentsAlwaysAskPolicy object`

                          Tool calls require user confirmation before execution.

                          - `type: "always_ask"`

                        - `BetaManagedAgentsAutoPolicy object`

                          The server decides each tool call individually: it judges, from the tool, its input, and the session content so far, whether the call is safe to execute or high-risk, and evaluates it to allow when judged safe and to deny when judged high-risk. A call the server cannot reach a judgement on evaluates to ask, or for some causes to deny, for example when the organization is out of credits or has reached a spend limit.

                          - `type: "auto"`

                    - `BetaManagedAgentsEditToolConfig object`

                      Configuration for the edit tool.

                      - `type: "edit"`

                      - `enabled: boolean`

                      - `name: "edit"`

                      - `permission_policy: BetaManagedAgentsAlwaysAllowPolicy or BetaManagedAgentsAlwaysAskPolicy or BetaManagedAgentsAutoPolicy`

                        Permission policy for tool execution.

                        - `BetaManagedAgentsAlwaysAllowPolicy object`

                          Tool calls are automatically approved without user confirmation.

                        - `BetaManagedAgentsAlwaysAskPolicy object`

                          Tool calls require user confirmation before execution.

                        - `BetaManagedAgentsAutoPolicy object`

                          The server decides each tool call individually: it judges, from the tool, its input, and the session content so far, whether the call is safe to execute or high-risk, and evaluates it to allow when judged safe and to deny when judged high-risk. A call the server cannot reach a judgement on evaluates to ask, or for some causes to deny, for example when the organization is out of credits or has reached a spend limit.

                    - `BetaManagedAgentsReadToolConfig object`

                      Configuration for the read tool.

                      - `type: "read"`

                      - `enabled: boolean`

                      - `name: "read"`

                      - `permission_policy: BetaManagedAgentsAlwaysAllowPolicy or BetaManagedAgentsAlwaysAskPolicy or BetaManagedAgentsAutoPolicy`

                        Permission policy for tool execution.

                        - `BetaManagedAgentsAlwaysAllowPolicy object`

                          Tool calls are automatically approved without user confirmation.

                        - `BetaManagedAgentsAlwaysAskPolicy object`

                          Tool calls require user confirmation before execution.

                        - `BetaManagedAgentsAutoPolicy object`

                          The server decides each tool call individually: it judges, from the tool, its input, and the session content so far, whether the call is safe to execute or high-risk, and evaluates it to allow when judged safe and to deny when judged high-risk. A call the server cannot reach a judgement on evaluates to ask, or for some causes to deny, for example when the organization is out of credits or has reached a spend limit.

                    - `BetaManagedAgentsWriteToolConfig object`

                      Configuration for the write tool.

                      - `type: "write"`

                      - `enabled: boolean`

                      - `name: "write"`

                      - `permission_policy: BetaManagedAgentsAlwaysAllowPolicy or BetaManagedAgentsAlwaysAskPolicy or BetaManagedAgentsAutoPolicy`

                        Permission policy for tool execution.

                        - `BetaManagedAgentsAlwaysAllowPolicy object`

                          Tool calls are automatically approved without user confirmation.

                        - `BetaManagedAgentsAlwaysAskPolicy object`

                          Tool calls require user confirmation before execution.

                        - `BetaManagedAgentsAutoPolicy object`

                          The server decides each tool call individually: it judges, from the tool, its input, and the session content so far, whether the call is safe to execute or high-risk, and evaluates it to allow when judged safe and to deny when judged high-risk. A call the server cannot reach a judgement on evaluates to ask, or for some causes to deny, for example when the organization is out of credits or has reached a spend limit.

                    - `BetaManagedAgentsGlobToolConfig object`

                      Configuration for the glob tool.

                      - `type: "glob"`

                      - `enabled: boolean`

                      - `name: "glob"`

                      - `permission_policy: BetaManagedAgentsAlwaysAllowPolicy or BetaManagedAgentsAlwaysAskPolicy or BetaManagedAgentsAutoPolicy`

                        Permission policy for tool execution.

                        - `BetaManagedAgentsAlwaysAllowPolicy object`

                          Tool calls are automatically approved without user confirmation.

                        - `BetaManagedAgentsAlwaysAskPolicy object`

                          Tool calls require user confirmation before execution.

                        - `BetaManagedAgentsAutoPolicy object`

                          The server decides each tool call individually: it judges, from the tool, its input, and the session content so far, whether the call is safe to execute or high-risk, and evaluates it to allow when judged safe and to deny when judged high-risk. A call the server cannot reach a judgement on evaluates to ask, or for some causes to deny, for example when the organization is out of credits or has reached a spend limit.

                    - `BetaManagedAgentsGrepToolConfig object`

                      Configuration for the grep tool.

                      - `type: "grep"`

                      - `enabled: boolean`

                      - `name: "grep"`

                      - `permission_policy: BetaManagedAgentsAlwaysAllowPolicy or BetaManagedAgentsAlwaysAskPolicy or BetaManagedAgentsAutoPolicy`

                        Permission policy for tool execution.

                        - `BetaManagedAgentsAlwaysAllowPolicy object`

                          Tool calls are automatically approved without user confirmation.

                        - `BetaManagedAgentsAlwaysAskPolicy object`

                          Tool calls require user confirmation before execution.

                        - `BetaManagedAgentsAutoPolicy object`

                          The server decides each tool call individually: it judges, from the tool, its input, and the session content so far, whether the call is safe to execute or high-risk, and evaluates it to allow when judged safe and to deny when judged high-risk. A call the server cannot reach a judgement on evaluates to ask, or for some causes to deny, for example when the organization is out of credits or has reached a spend limit.

                    - `BetaManagedAgentsWebFetchToolConfig object`

                      Configuration for the web_fetch tool.

                      - `type: "web_fetch"`

                      - `enabled: boolean`

                      - `name: "web_fetch"`

                      - `permission_policy: BetaManagedAgentsAlwaysAllowPolicy or BetaManagedAgentsAlwaysAskPolicy or BetaManagedAgentsAutoPolicy`

                        Permission policy for tool execution.

                        - `BetaManagedAgentsAlwaysAllowPolicy object`

                          Tool calls are automatically approved without user confirmation.

                        - `BetaManagedAgentsAlwaysAskPolicy object`

                          Tool calls require user confirmation before execution.

                        - `BetaManagedAgentsAutoPolicy object`

                          The server decides each tool call individually: it judges, from the tool, its input, and the session content so far, whether the call is safe to execute or high-risk, and evaluates it to allow when judged safe and to deny when judged high-risk. A call the server cannot reach a judgement on evaluates to ask, or for some causes to deny, for example when the organization is out of credits or has reached a spend limit.

                      - `url_sources: BetaManagedAgentsWebFetchURLSources or null`

                        Which sources contribute URLs the tool may fetch, always in the object form. Null when not set, which allows every source.

                        - `client_tool_results: BetaManagedAgentsWebFetchURLSourceToolFilter or null`

                          Which custom tools' results contribute URLs that may be fetched. Null when not set, which allows every custom tool's results.

                          - `BetaManagedAgentsWebFetchURLSourceAll object`

                            Every URL from this source may be fetched. This is the default.

                            - `type: "all"`

                          - `BetaManagedAgentsWebFetchURLSourceNone object`

                            This source contributes no URLs that may be fetched.

                            - `type: "none"`

                          - `BetaManagedAgentsWebFetchURLSourceOnly object`

                            Only the named tools' results contribute URLs that may be fetched.

                            - `type: "only"`

                            - `tools: array of BetaManagedAgentsWebFetchURLSourceToolReference`

                              The tools whose results contribute. Between 1 and 128 entries, each with a different name. An empty list is rejected; use "none" to allow no tool's results.

                              - `type: "tool_reference"`

                                Must be "tool_reference".

                              - `name: string`

                                Name of the tool. Compared exactly, so upper and lower case letters are different.

                                minLength: 1, maxLength: 128

                          - `BetaManagedAgentsWebFetchURLSourceExcept object`

                            Every tool's results contribute URLs that may be fetched, except the named tools' results.

                            - `type: "except"`

                            - `tools: array of BetaManagedAgentsWebFetchURLSourceToolReference`

                              The tools whose results do not contribute. Between 1 and 128 entries, each with a different name. An empty list is rejected; use "all" to leave out no tool's results.

                              - `type: "tool_reference"`

                                Must be "tool_reference".

                              - `name: string`

                                Name of the tool. Compared exactly, so upper and lower case letters are different.

                                minLength: 1, maxLength: 128

                        - `server_tool_results: BetaManagedAgentsWebFetchURLSourceToolFilter or null`

                          Which of the web_search and web_fetch tools' results contribute URLs that may be fetched. Null when not set, which allows both.

                        - `user_input: BetaManagedAgentsWebFetchURLSourceUserInput or null`

                          Whether URLs in the text of user messages may be fetched. Null when not set, which allows them.

                          - `BetaManagedAgentsWebFetchURLSourceAll object`

                            Every URL from this source may be fetched. This is the default.

                          - `BetaManagedAgentsWebFetchURLSourceNone object`

                            This source contributes no URLs that may be fetched.

                      - `allowed_domains: optional array of string`

                      - `blocked_domains: optional array of string`

                      - `max_content_tokens: optional number or null`

                        format: int32

                    - `BetaManagedAgentsWebSearchToolConfig object`

                      Configuration for the web_search tool.

                      - `type: "web_search"`

                      - `enabled: boolean`

                      - `name: "web_search"`

                      - `permission_policy: BetaManagedAgentsAlwaysAllowPolicy or BetaManagedAgentsAlwaysAskPolicy or BetaManagedAgentsAutoPolicy`

                        Permission policy for tool execution.

                        - `BetaManagedAgentsAlwaysAllowPolicy object`

                          Tool calls are automatically approved without user confirmation.

                        - `BetaManagedAgentsAlwaysAskPolicy object`

                          Tool calls require user confirmation before execution.

                        - `BetaManagedAgentsAutoPolicy object`

                          The server decides each tool call individually: it judges, from the tool, its input, and the session content so far, whether the call is safe to execute or high-risk, and evaluates it to allow when judged safe and to deny when judged high-risk. A call the server cannot reach a judgement on evaluates to ask, or for some causes to deny, for example when the organization is out of credits or has reached a spend limit.

                      - `allowed_domains: optional array of string`

                      - `blocked_domains: optional array of string`

                      - `user_location: optional BetaManagedAgentsUserLocation or null`

                        Approximate user location for search result localization.

                        - `type: "approximate"`

                          Location precision. Only "approximate" is supported.

                        - `city: optional string or null`

                          City name.

                          minLength: 1, maxLength: 255

                        - `country: optional string or null`

                          Two-letter ISO 3166-1 country code, uppercase.

                          pattern: ^[A-Z]{2}$

                        - `region: optional string or null`

                          Region or state name.

                          minLength: 1, maxLength: 255

                        - `timezone: optional string or null`

                          IANA timezone identifier, e.g. "America/Los_Angeles".

                          minLength: 1, maxLength: 255

                  - `default_config: BetaManagedAgentsAgentToolsetDefaultConfig`

                    Resolved default configuration for agent tools.

                    - `enabled: boolean`

                    - `permission_policy: BetaManagedAgentsAlwaysAllowPolicy or BetaManagedAgentsAlwaysAskPolicy or BetaManagedAgentsAutoPolicy`

                      Permission policy for tool execution.

                      - `BetaManagedAgentsAlwaysAllowPolicy object`

                        Tool calls are automatically approved without user confirmation.

                      - `BetaManagedAgentsAlwaysAskPolicy object`

                        Tool calls require user confirmation before execution.

                      - `BetaManagedAgentsAutoPolicy object`

                        The server decides each tool call individually: it judges, from the tool, its input, and the session content so far, whether the call is safe to execute or high-risk, and evaluates it to allow when judged safe and to deny when judged high-risk. A call the server cannot reach a judgement on evaluates to ask, or for some causes to deny, for example when the organization is out of credits or has reached a spend limit.

                - `BetaManagedAgentsMCPToolset object`

                  - `type: "mcp_toolset"`

                  - `configs: array of BetaManagedAgentsMCPToolConfig`

                    - `enabled: boolean`

                    - `name: string`

                    - `permission_policy: BetaManagedAgentsAlwaysAllowPolicy or BetaManagedAgentsAlwaysAskPolicy or BetaManagedAgentsAutoPolicy`

                      Permission policy for tool execution.

                      - `BetaManagedAgentsAlwaysAllowPolicy object`

                        Tool calls are automatically approved without user confirmation.

                      - `BetaManagedAgentsAlwaysAskPolicy object`

                        Tool calls require user confirmation before execution.

                      - `BetaManagedAgentsAutoPolicy object`

                        The server decides each tool call individually: it judges, from the tool, its input, and the session content so far, whether the call is safe to execute or high-risk, and evaluates it to allow when judged safe and to deny when judged high-risk. A call the server cannot reach a judgement on evaluates to ask, or for some causes to deny, for example when the organization is out of credits or has reached a spend limit.

                  - `default_config: BetaManagedAgentsMCPToolsetDefaultConfig`

                    Resolved default configuration for all tools from an MCP server.

                    - `enabled: boolean`

                    - `permission_policy: BetaManagedAgentsAlwaysAllowPolicy or BetaManagedAgentsAlwaysAskPolicy or BetaManagedAgentsAutoPolicy`

                      Permission policy for tool execution.

                      - `BetaManagedAgentsAlwaysAllowPolicy object`

                        Tool calls are automatically approved without user confirmation.

                      - `BetaManagedAgentsAlwaysAskPolicy object`

                        Tool calls require user confirmation before execution.

                      - `BetaManagedAgentsAutoPolicy object`

                        The server decides each tool call individually: it judges, from the tool, its input, and the session content so far, whether the call is safe to execute or high-risk, and evaluates it to allow when judged safe and to deny when judged high-risk. A call the server cannot reach a judgement on evaluates to ask, or for some causes to deny, for example when the organization is out of credits or has reached a spend limit.

                  - `mcp_server_name: string`

                - `BetaManagedAgentsCustomTool object`

                  A custom tool as returned in API responses.

                  - `type: "custom"`

                  - `description: string`

                  - `input_schema: BetaManagedAgentsCustomToolInputSchema`

                    JSON Schema for custom tool input parameters.

                    - `type: "object"`

                    - `properties: optional map[unknown] or null`

                    - `required: optional array of string or null`

                  - `name: string`

                  - `permission_policy: optional BetaManagedAgentsAlwaysAllowPolicy or BetaManagedAgentsAlwaysAskPolicy or BetaManagedAgentsAutoPolicy`

                    Permission policy for this tool. Can be absent when none was set, which means always_allow.

                    - `BetaManagedAgentsAlwaysAllowPolicy object`

                      Tool calls are automatically approved without user confirmation.

                    - `BetaManagedAgentsAlwaysAskPolicy object`

                      Tool calls require user confirmation before execution.

                    - `BetaManagedAgentsAutoPolicy object`

                      The server decides each tool call individually: it judges, from the tool, its input, and the session content so far, whether the call is safe to execute or high-risk, and evaluates it to allow when judged safe and to deny when judged high-risk. A call the server cannot reach a judgement on evaluates to ask, or for some causes to deny, for example when the organization is out of credits or has reached a spend limit.

                - `BetaManagedAgentsMemoryToolset20261030 object`

                  The memory toolset of an agent, with every default filled in.

                  - `type: "memory_toolset_20261030"`

                  - `configs: array of BetaManagedAgentsMemoryToolConfig`

                    The entries the request sent, in its order. Empty if it sent none.

                    - `type: BetaManagedAgentsMemoryToolName`

                      The same value as `name`.

                      - `"memory_list"`

                      - `"memory_read"`

                      - `"memory_search"`

                      - `"memory_write"`

                      - `"memory_str_replace"`

                      - `"memory_append"`

                      - `"memory_delete"`

                    - `enabled: boolean`

                    - `name: BetaManagedAgentsMemoryToolName`

                      Memory tool identifier. `memory_list`, `memory_read` and `memory_search` read. `memory_write`, `memory_str_replace`, `memory_append` and `memory_delete` write.

                    - `permission_policy: BetaManagedAgentsAlwaysAllowPolicy or BetaManagedAgentsAlwaysAskPolicy or BetaManagedAgentsAutoPolicy`

                      Permission policy for tool execution.

                      - `BetaManagedAgentsAlwaysAllowPolicy object`

                        Tool calls are automatically approved without user confirmation.

                      - `BetaManagedAgentsAlwaysAskPolicy object`

                        Tool calls require user confirmation before execution.

                      - `BetaManagedAgentsAutoPolicy object`

                        The server decides each tool call individually: it judges, from the tool, its input, and the session content so far, whether the call is safe to execute or high-risk, and evaluates it to allow when judged safe and to deny when judged high-risk. A call the server cannot reach a judgement on evaluates to ask, or for some causes to deny, for example when the organization is out of credits or has reached a spend limit.

                  - `default_config: BetaManagedAgentsAgentToolsetDefaultConfig`

                    Resolved default configuration for agent tools.

              - `version: number`

                Version of the agent the snapshot was taken from.

                format: int32

      - `name: string`

        Human-readable name of the agent.

      - `skills: array of BetaManagedAgentsSandboxSkill`

        Folders of skills available to the agent, with `{session_id}` filled in.

        - `BetaManagedAgentsSandboxPathSkill object`

          A folder in the session's sandbox that contains skills, as returned in API responses.

        - `BetaManagedAgentsS3MountSkill object`

          An S3 folder that contains skills, as returned in API responses.

      - `system: string or null`

        System prompt. Null if unset.

      - `tools: array of BetaManagedAgentsBedrockAgentTool`

        Tool configurations available to the agent.

        - `BetaManagedAgentsAgentToolset20260401 object`

        - `BetaManagedAgentsMCPToolset object`

        - `BetaManagedAgentsCustomTool object`

          A custom tool as returned in API responses.

        - `BetaManagedAgentsMemoryToolset20261030 object`

          The memory toolset of an agent, with every default filled in.

      - `version: number`

        Version of the agent the session was created from.

        format: int32

    - `budget: optional BetaManagedAgentsBudgetLimit or null`

      The session's budget after the update: the new budget when set or replaced, or null when the update removed it. Present only when the update changed the budget.

      - `type: "limit"`

      - `max_list_cost: BetaMonetaryAmount`

        Maximum list cost the session may accrue. List price is used regardless of any negotiated discount, so the cap fires at or before the actual charge.

        - `amount: string`

          Amount in minor units of the currency, as an integer decimal string with no leading zeros: "2500" is $25.00 and "50" is fifty cents. A string rather than a number so no float rounding is ever applied.

          maxLength: 19, pattern: ^(0|[1-9]\d*)$

        - `currency: BetaCurrency`

          Uppercase ISO-4217 currency code. `USD` is the only currency currently supported; the accepted set is closed and grows only when a new currency is priced.

    - `metadata: optional map[string]`

      The session's full metadata after the update, when this field has entries. If the field is absent or `{}`, the metadata did not change or was cleared. To get the metadata, read the session.

    - `title: optional string`

      The session's new title. Present only when the update changed it.

  - `BetaManagedAgentsSessionDeletedEvent object`

    Emitted when a session has been deleted. Terminates any active event stream — no further events will be emitted for this session.

    - `type: "session.deleted"`

    - `id: string`

      Unique identifier for this event.

    - `processed_at: string`

      Timestamp when the session was deleted.

      format: date-time

  - `BetaManagedAgentsSessionUsageEvent object`

    Periodic snapshot of the session's cumulative usage and tracked list cost.

    - `type: "session.usage"`

    - `id: string`

      Unique identifier for this event.

    - `processed_at: string`

      Timestamp when the snapshot was taken.

      format: date-time

    - `usage: BetaManagedAgentsSessionUsageSnapshot`

      The session's cumulative usage at the snapshot time.

      - `active_seconds: optional number`

        Cumulative time in seconds during which the session had at least one thread in running status. Overlapping activity from concurrent threads is counted once. This is the duration the session's runtime cost is priced on.

        format: double

      - `cache_creation: optional BetaManagedAgentsCacheCreationUsage`

        Tokens used to create prompt cache entries, broken down by cache TTL.

        - `ephemeral_1h_input_tokens: optional number`

          Tokens used to create 1-hour ephemeral cache entries.

          format: int64

        - `ephemeral_5m_input_tokens: optional number`

          Tokens used to create 5-minute ephemeral cache entries.

          format: int64

      - `cache_read_input_tokens: optional number`

        Total tokens read from prompt cache.

        format: int64

      - `input_tokens: optional number`

        Total input tokens consumed across all turns.

        format: int64

      - `list_cost: optional BetaMonetaryAmount`

        Cumulative list cost of the session across all turns, priced at public list rates.

      - `output_tokens: optional number`

        Total output tokens generated across all turns.

        format: int64

      - `server_tool_use: optional BetaManagedAgentsServerToolUsage`

        Cumulative server-executed tool usage across all turns.

        - `web_fetch_requests: optional number`

          Number of server-executed web fetch requests.

          format: int32

        - `web_search_requests: optional number`

          Number of server-executed web search requests.

          format: int32

    - `budget: optional BetaManagedAgentsBudgetLimit or null`

      The session's configured budget at the snapshot time, or null when the session has no budget.

  - `BetaManagedAgentsBedrockAgentMCPElicitationEvent object`

    An MCP server needs a person to act before it can finish a tool call, for example to sign in or give consent at a link. MCP calls this an elicitation. The person is the one who signed in through an identity provider and created the session: the `person_actor` in the session's `created_by`. The service sends this event only on a session that a person created and whose agent names a gateway that takes the person's token. On any other session, for example one whose `created_by` is a `role_actor`, a tool call whose MCP server asks ends with an error result.

    Show the request to the person, then send a `user.mcp_elicitation_response` event. Until then, or until a `user.interrupt` reaches the thread, the call waits. Such an interrupt ends the tool call with an error result, and the service applies no answer after it. The wait has no default answer and no time limit, but you can answer only while the session accepts events: a terminated or archived session accepts none. If the person needs a new link, send `accept`. A new link comes only if the MCP server asks again.

    Act on this event when it arrives. Do not wait for `session.status_idle`, which comes only when every thread is idle. The `session.thread_status_idle` event of the waiting thread has `stop_reason.type` `requires_action`, and its `stop_reason.event_ids` holds this event's id.

    - `type: "agent.mcp_elicitation"`

    - `id: string`

      Identifier for this event. A child thread's event has two copies, one in each stream, with the same id. A `user.mcp_elicitation_response` names it in `mcp_elicitation_id`.

      pattern: ^sevt_(local_)?01[1-9A-HJ-NP-Za-km-z]{22}$

    - `mcp_server_name: string`

      Name of the MCP server that asks. It is the same name as on the `agent.mcp_tool_use` event of the waiting call, and it names an entry of `mcp_servers` on the agent whose thread made the call.

    - `mcp_tool_use_id: string`

      The id of the `agent.mcp_tool_use` event of the waiting call. That event has the tool's name. If a child thread made the call, that event may be in the child thread's stream and not in the primary thread's stream. On the primary thread's copy of this event, `session_thread_id` names that thread.

      pattern: ^sevt_(local_)?01[1-9A-HJ-NP-Za-km-z]{22}$

    - `processed_at: string`

      Timestamp when this event was processed.

      format: date-time

    - `request: BetaManagedAgentsBedrockMCPElicitationRequest`

      What the MCP server asks the person to do.

      - `BetaManagedAgentsBedrockMCPElicitationURLRequest object`

        A link that the MCP server asks the person to open. The MCP server writes both the link and the message, and the service checks the form of the link and its host, not the page that it leads to. Every AWS account shares that host, so the host does not show who made the link or where it leads. Treat the link and the message as untrusted content from the MCP server. Show the person the whole link and which MCP server asks (`mcp_server_name` on the `agent.mcp_elicitation` event). Do not fetch or open the link until the person chooses to. Open it in a browser view that neither your application nor a model can read.

        - `type: "url"`

        - `message: string`

          Plain text from the MCP server, at most 10,000 characters. Empty when the MCP server gave none. The service takes the link out of this text: a word that holds the link's host reads `[link removed]`, and the whole text reads `[link removed]` when another word holds a part of the link that can be secret. Show it as plain text. Do not turn any address in it into a clickable link.

        - `url: string or null`

          The link, an `https` address of at most 8,192 bytes on the host `bedrock-agentcore.{region}.amazonaws.com`, where `{region}` is the AWS Region in the gateway's `gateway_arn`, with no port, user name or password. Only the person who created the session can read it. Every other caller gets null: to get the link, your application must read this event while signed in as that person.

    - `session_thread_id: string or null`

      The id of the child thread that made the call. It has a value only on the copy of this event in the primary thread's stream. Null on the child thread's own stream, and when the primary thread made the call. Both copies have the same `id`, so answer once.

      pattern: ^sthr_(local_)?01[1-9A-HJ-NP-Za-km-z]{22}$

  - `BetaManagedAgentsBedrockUserMCPElicitationResponseEvent object`

    An answer to an `agent.mcp_elicitation`, as the service returns it. The event list holds only the answer that the service applied. The response to your send-events request holds this event for every answer, even for an answer that the service did not apply.

    - `type: "user.mcp_elicitation_response"`

    - `id: string`

      Unique identifier for this event.

      pattern: ^sevt_(local_)?01[1-9A-HJ-NP-Za-km-z]{22}$

    - `mcp_elicitation_id: string`

      The id of the `agent.mcp_elicitation` event that this answers.

      pattern: ^sevt_(local_)?01[1-9A-HJ-NP-Za-km-z]{22}$

    - `processed_at: string or null`

      Timestamp when the service applied the answer. Null until then, so it is always null in the response to your send-events request.

      format: date-time

    - `response: BetaManagedAgentsBedrockMCPElicitationResponse`

      The answer. More types can be added: if you read a type that you do not recognize, treat the elicitation as answered.

      - `BetaManagedAgentsBedrockMCPElicitationAccept object`

        Send this in any of three cases: your application has completed the consent (see the parameters of `user.mcp_elicitation_response`), the person has already given the same consent at a different link, or the person needs a new link. The service then makes the tool call again with the same input, and writes no second `agent.mcp_tool_use` event. If the tool is by then removed or disabled, or the `mcp_servers` entry of that name has changed, the service does not make the call, and the tool call ends with an error result. If the first call already changed something, that change can happen twice. `accept` does not show that the consent succeeded: only the MCP server knows that, and it can ask again with a new `agent.mcp_elicitation`.

        - `type: "accept"`

      - `BetaManagedAgentsBedrockMCPElicitationDecline object`

        The person said no. The tool call ends with an error result.

        - `type: "decline"`

      - `BetaManagedAgentsBedrockMCPElicitationCancel object`

        The person left without choosing. The tool call ends with an error result.

        - `type: "cancel"`

    - `sent_by: BetaManagedAgentsCallerIdentity or null`

      The caller that sent this event. Null when no sender was recorded.

    - `session_thread_id: string or null`

      The id of the child thread that waited. Null if the primary thread made the call. It can also be null in the response to your send-events request, for an answer that the service did not apply. This event is in the primary thread's stream.

      pattern: ^sthr_(local_)?01[1-9A-HJ-NP-Za-km-z]{22}$

  - `BetaManagedAgentsSpanModelRequestStartEvent object`

    Emitted when a model request is initiated by the agent.

    - `type: "span.model_request_start"`

    - `id: string`

      Unique identifier for this event.

    - `processed_at: string`

      Timestamp when the model request started.

      format: date-time

  - `BetaManagedAgentsSpanModelRequestEndEvent object`

    Emitted when a model request completes.

    - `type: "span.model_request_end"`

    - `id: string`

      Unique identifier for this event.

    - `is_error: boolean or null`

      Whether the model request resulted in an error.

    - `model_request_start_id: string`

      The id of the corresponding `span.model_request_start` event.

    - `model_usage: BetaManagedAgentsSpanModelUsage`

      Token usage for this model request.

      - `cache_creation_input_tokens: number`

        Tokens used to create prompt cache in this request.

        format: int32

      - `cache_read_input_tokens: number`

        Tokens read from prompt cache in this request.

        format: int32

      - `input_tokens: number`

        Input tokens consumed by this request.

        format: int32

      - `output_tokens: number`

        Output tokens generated by this request.

        format: int32

      - `speed: optional "standard" or "fast" or null`

        Inference speed tier this request actually ran at. Mirrors `usage.speed` on /v1/messages. Only present when the fast-mode beta is active.

        - `"standard"`

        - `"fast"`

    - `processed_at: string`

      Timestamp when the model request completed.

      format: date-time

  - `BetaManagedAgentsSpanOutcomeEvaluationStartEvent object`

    Emitted when an outcome evaluation cycle begins.

    - `type: "span.outcome_evaluation_start"`

    - `id: string`

      Unique identifier for this event.

    - `iteration: number`

      0-indexed revision cycle. 0 is the first evaluation; 1 is the re-evaluation after the first revision; etc.

      format: int32

    - `outcome_id: string`

      The `outc_` ID of the outcome being evaluated.

    - `processed_at: string`

      Timestamp when outcome evaluation started.

      format: date-time

  - `BetaManagedAgentsSpanOutcomeEvaluationOngoingEvent object`

    Periodic heartbeat emitted while an outcome evaluation cycle is in progress. Distinguishes 'evaluation is actively running' from 'evaluation is stuck' between the corresponding `span.outcome_evaluation_start` and `span.outcome_evaluation_end` events.

    - `type: "span.outcome_evaluation_ongoing"`

    - `id: string`

      Unique identifier for this event.

    - `iteration: number`

      0-indexed revision cycle, matching the corresponding `span.outcome_evaluation_start`.

      format: int32

    - `outcome_id: string`

      The `outc_` ID of the outcome being evaluated.

    - `processed_at: string`

      Timestamp when this heartbeat was emitted.

      format: date-time

  - `BetaManagedAgentsSpanOutcomeEvaluationEndEvent object`

    Emitted when an outcome evaluation cycle completes. Carries the verdict and aggregate token usage. A verdict of `needs_revision` means another evaluation cycle follows; `satisfied`, `max_iterations_reached`, `failed`, or `interrupted` are terminal — no further evaluation cycles follow.

    - `type: "span.outcome_evaluation_end"`

    - `id: string`

      Unique identifier for this event.

    - `explanation: string`

      Human-readable explanation of the verdict. For `needs_revision`, describes which criteria failed and why.

    - `iteration: number`

      0-indexed revision cycle, matching the corresponding `span.outcome_evaluation_start`.

      format: int32

    - `outcome_evaluation_start_id: string`

      The id of the corresponding `span.outcome_evaluation_start` event.

    - `outcome_id: string`

      The `outc_` ID of the outcome being evaluated.

    - `processed_at: string`

      Timestamp when outcome evaluation ended.

      format: date-time

    - `result: string`

      Evaluation verdict. 'satisfied': criteria met, session goes idle. 'needs_revision': criteria not met, another revision cycle follows. 'max_iterations_reached': evaluation budget exhausted with criteria still unmet — one final acknowledgment turn follows before the session goes idle, but no further evaluation runs. 'failed': grader determined the rubric does not apply to the deliverables. 'interrupted': user sent an interrupt while evaluation was in progress.

    - `usage: BetaManagedAgentsSpanModelUsage`

      Aggregate token usage for this evaluation cycle. Sums across all grader model requests within the cycle.

  - `BetaManagedAgentsStartEvent object`

    Opens a preview of a buffered event. Carries the previewed event's type and id only. Followed by zero or more event_delta events with the same event id, normally concluded by the buffered event carrying that id. If the producing model request ends without that event (an error or interrupt mid-stream), its terminal span.model_request_end closes the preview. Only sent on stream connections that opt in via event_deltas; never appears in event history.

    - `type: "event_start"`

    - `event: BetaManagedAgentsStartEventPreview`

      The previewed event's type and id. The event type determines which delta types the preview's event_delta events carry: agent.message events stream content_delta fragments; agent.thinking previews are start-only — no deltas follow, and the buffered agent.thinking with the same id concludes them.

      - `BetaManagedAgentsAgentMessagePreview object`

        - `type: "agent.message"`

        - `id: string`

          The id the buffered agent.message will carry if it is emitted. Matches the event_id on this preview's event_delta events.

      - `BetaManagedAgentsAgentThinkingPreview object`

        - `type: "agent.thinking"`

        - `id: string`

          The id the buffered agent.thinking will carry if it is emitted. Start-only — no event_delta events follow.

  - `BetaManagedAgentsDeltaEvent object`

    An incremental update to an event that is still being streamed. Deltas are best-effort and may stop early; when the buffered event with id == event_id is produced it carries the complete content. A model request that ends early (an error or interrupt) produces no buffered event — its terminal span.model_request_end closes the preview. Only sent on stream connections that opt in via event_deltas; never appears in event history.

    - `type: "event_delta"`

    - `delta: BetaManagedAgentsDeltaContent`

      One fragment of the previewed event. The delta type is named for the previewed event's field it streams into: agent.message events stream content_delta fragments, each a partial element of the content array.

      - `type: "content_delta"`

      - `content: BetaManagedAgentsTextBlock`

        A partial element of the content array at index, typed like the element itself — the same shape the buffered agent.message carries in content.

      - `index: optional number`

        Which entry in the previewed event's content array this fragment lands in. Insert content as that entry when the index is new; append to the existing entry otherwise.

    - `event_id: string`

      The id of the event being previewed. Matches event.id on the corresponding event_start and the buffered event that reconciles the preview.

#### Example

```bash
curl https://bedrock.$AWS_REGION.amazonaws.com/anthropic/v1/sessions/$SESSION_ID/events/stream \
    -H 'anthropic-version: 2026-10-21' \
    -H 'anthropic-beta: managed-agents-2026-04-01' \
    --aws-sigv4 "aws:amz:$AWS_REGION:bedrock" \
    --user "$AWS_ACCESS_KEY_ID:$AWS_SECRET_ACCESS_KEY" \
    -H "x-amz-security-token: $AWS_SESSION_TOKEN"
```

##### Response (200)

```json
{
  "id": "sevt_011CZkZGPp1iBcp4kaQSihUm",
  "content": [
    {
      "text": "Summarize claim 2291.",
      "type": "text"
    }
  ],
  "sent_by": {
    "arn": "arn:aws:iam::111122223333:role/ExampleRole",
    "role_id": "AROAEXAMPLEID",
    "type": "role_actor"
  },
  "type": "user.message",
  "processed_at": "2026-03-15T10:00:00Z"
}
```

## Beta › Bedrock › Sessions › Threads

### List Session Threads

**GET** `/anthropic/v1/sessions/{session_id}/threads`

List Session Threads

#### Path parameters

- `session_id: string`

  Session ID to list threads for.

#### Query parameters

- `limit: optional number`

  Maximum results per page, from 1 to 1000. The default is not fixed, so send this field if you need a known page size.

  format: int32, maximum: 1000

- `page: optional string`

  Opaque pagination cursor from a previous response's `next_page`. Forward-only.

#### Headers

- `"anthropic-version": optional string`

  The version of the Claude API you want to use.

  Read more about versioning and our version history [here](https://platform.claude.com/docs/en/api/versioning?sdk=http).

- `"anthropic-beta": optional array of AnthropicBeta`

  This endpoint is in beta: requests must send `managed-agents-2026-04-01` in this header.

  - `string`

  - `"computer-use-2024-10-22"`

  - `"computer-use-2025-01-24"`

  - `"output-128k-2025-02-19"`

  - `"mcp-client-2025-04-04"`

  - `"mcp-client-2025-11-20"`

  - `"dev-full-thinking-2025-05-14"`

  - `"interleaved-thinking-2025-05-14"`

  - `"code-execution-2025-05-22"`

  - `"context-1m-2025-08-07"`

  - `"context-management-2025-06-27"`

  - `"model-context-window-exceeded-2025-08-26"`

  - `"fast-mode-2026-02-01"`

  - `"output-300k-2026-03-24"`

  - `"user-profiles-2026-03-24"`

  - `"user-profiles-2026-08-18"`

  - `"user-profiles-2026-09-04"`

  - `"advisor-tool-2026-03-01"`

  - `"managed-agents-2026-04-01"`

  - `"dreaming-2026-04-21"`

  - `"thinking-token-count-2026-05-13"`

  - `"server-side-fallback-2026-06-01"`

  - `"server-side-fallback-2026-07-01"`

  - `"fallback-credit-2026-06-01"`

  - `"fallback-credit-2026-07-01"`

  - `"agent-memory-2026-07-22"`

  - `"mid-conversation-tool-changes-2026-07-01"`

  - `"compact-2026-01-12"`

  - `"computer-use-2025-11-24"`

  - `"mcp-tunnels-2026-06-22"`

  - `"structured-outputs-2025-11-13"`

  - `"task-budgets-2026-03-13"`

  - `"thinking-display-updates-2026-08-18"`

  - `"mid-conversation-output-config-2026-07-01"`

  - `"thinking-binding-controls-2026-08-01"`

  - `"mid-conversation-system-clear-at-2026-08-21"`

  - `"compact-2026-09-04"`

  - `"inline-tools-2026-09-15"`

  - `"mcp-client-2026-09-15"`

  - `"ce-plugins-2026-09-01"`

  - `"spend-limit-reads-2026-09-26"`

  - `"telemetry-destinations-2026-08-11"`

  - `"webhooks-2026-10-07"`

  - `"admin-user-sign-out-2026-10-08"`

  - `"message-threads-2026-08-12"`

  - `"analytics-usage-cost-2026-08-24"`

  - `"experimental-claude-tag-2026-10-21"`

  - `"admin-ip-allowlist-2026-10-22"`

  - `"ce-claude-code-managed-settings-2026-10-06"`

  - `"ce-connectors-2026-09-16"`

  - `"ce-project-tags-2026-10-09"`

  - `"efs-2026-10-01"`

  - `"google-managed-data-controls-2026-09-01"`

  - `"mcp-client-2026-11-21"`

  - `"platform-efs-attestation-2026-11-05"`

  - `"resumption-2026-10-08"`

  - `"thinking-display-titles-2026-12-01"`

  - `"user-profiles-billing-2026-10-01"`

#### Returns

- `data: array of BetaManagedAgentsBedrockSessionThread`

  Threads in the session, primary first then children in spawn order.

  - `type: "session_thread"`

  - `id: string`

    Unique identifier for this thread.

    pattern: ^sthr_(local_)?01[1-9A-HJ-NP-Za-km-z]{22}$

  - `agent: BetaManagedAgentsBedrockSessionThreadAgentEntry`

    Resolved agent definition for this thread. Snapshot of the agent at thread creation time.

    - `BetaManagedAgentsBedrockSessionThreadAgent object`

      Resolved `agent` definition for a single `session_thread` on Amazon Bedrock. Snapshot of the agent at thread creation time. The multiagent roster is not repeated here; read it from the session's `agent`.

      - `type: "agent"`

      - `id: string`

        Unique identifier of the agent.

      - `description: string or null`

        Description of what the agent does. Null if unset.

      - `mcp_servers: array of BetaManagedAgentsGatewayMCPServer`

        MCP servers the agent connects to.

        - `BetaManagedAgentsAWSAgentCoreGatewayMCPServer object`

          MCP server connection through an Amazon Bedrock AgentCore gateway as returned in API responses.

          - `type: "aws_agentcore_gateway"`

          - `gateway_arn: string`

            ARN of the gateway.

          - `name: string`

            Unique name of this server, referenced by mcp_toolset configurations.

      - `model: BetaManagedAgentsModelConfig`

        Model the agent uses.

        - `id: BetaManagedAgentsModel`

          The model that will power your agent.

          See [models](https://docs.anthropic.com/en/docs/models-overview) for additional details and options.

          - `"claude-opus-5-6"`

            Powerful intelligence for coding, knowledge work, and long-running agents

          - `"claude-sonnet-5-6"`

            Efficient model for coding and agents

          - `"claude-fable-5-2"`

            Built for the most ambitious work in coding, enterprise workflows, and the sciences

          - `"claude-haiku-5-5"`

            Fastest model for high-volume, real-time tasks

          - `"claude-sonnet-5-5"`

            Efficient model for coding and agents

          - `"claude-opus-5-5"`

            Powerful intelligence for coding, knowledge work, and long-running agents

          - `"claude-fable-5-1"`

            Frontier intelligence for ambitious tasks across coding, scientific discovery, and enterprise workflows

          - `"claude-sonnet-5"`

            Efficient model for coding and agents

          - `"claude-fable-5"`

            Next generation of intelligence for the hardest knowledge work and coding problems

          - `"claude-opus-5"`

            Powerful intelligence for long-running agents and coding

          - `"claude-opus-4-8"`

            Powerful intelligence for long-running agents and coding

          - `"claude-opus-4-7"`

            Powerful intelligence for long-running agents and coding

          - `"claude-opus-4-6"`

            Powerful intelligence for long-running agents and coding

          - `"claude-sonnet-4-6"`

            Best combination of speed and intelligence

          - `"claude-haiku-4-5"`

          - `"claude-haiku-4-5-20251001"`

          - `"claude-opus-4-5"`

            **Deprecated**: Will reach end-of-life on January 22, 2027. Please migrate to claude-opus-5-5. Visit https://docs.anthropic.com/en/docs/resources/model-deprecations for more information.

            Powerful intelligence for long-running agents and coding

          - `"claude-opus-4-5-20251101"`

            **Deprecated**: Will reach end-of-life on January 22, 2027. Please migrate to claude-opus-5-5. Visit https://docs.anthropic.com/en/docs/resources/model-deprecations for more information.

            Powerful intelligence for long-running agents and coding

          - `string`

        - `effort: optional BetaManagedAgentsEffortLow or BetaManagedAgentsEffortMedium or BetaManagedAgentsEffortHigh or 2 more`

          How hard Claude works on each inference call. One of `low`, `medium`, `high`, `xhigh`, `max`. Always present; resolved to the per-model default at save time when not supplied.

          - `BetaManagedAgentsEffortLow object`

            Low effort. Favors latency over reasoning depth.

            - `type: "low"`

          - `BetaManagedAgentsEffortMedium object`

            Medium effort. Balances latency and reasoning depth.

            - `type: "medium"`

          - `BetaManagedAgentsEffortHigh object`

            High effort. Favors reasoning depth.

            - `type: "high"`

          - `BetaManagedAgentsEffortXHigh object`

            Extra-high effort. Not all models accept this level.

            - `type: "xhigh"`

          - `BetaManagedAgentsEffortMax object`

            Maximum effort. Favors reasoning depth over latency.

            - `type: "max"`

        - `inference_geo: optional string`

          Geographic region for model inference. When unset, requests fall through to the workspace's default_inference_geo.

        - `speed: optional "standard" or "fast"`

          Inference speed mode. `fast` provides significantly faster output token generation at premium pricing. Defaults to `standard`. Not all models support `fast`; invalid combinations are rejected at create time.

          - `"standard"`

          - `"fast"`

      - `name: string`

        Human-readable name of the agent.

      - `skills: array of BetaManagedAgentsSandboxSkill`

        Folders of skills available to the agent, with `{session_id}` filled in.

        - `BetaManagedAgentsSandboxPathSkill object`

          A folder in the session's sandbox that contains skills, as returned in API responses.

          - `type: "sandbox_path"`

          - `path: string`

            Absolute path of the folder.

        - `BetaManagedAgentsS3MountSkill object`

          An S3 folder that contains skills, as returned in API responses.

          - `type: "s3_mount"`

          - `mount_path: string`

            Where the folder is mounted in the sandbox.

          - `region: string`

            AWS Region of the bucket.

          - `s3_uri: string`

            The S3 folder, with exactly one trailing `/`. `{session_id}` is returned as written.

      - `system: string or null`

        System prompt. Null if unset.

      - `tools: array of BetaManagedAgentsBedrockAgentTool`

        Tool configurations available to the agent.

        - `BetaManagedAgentsAgentToolset20260401 object`

          - `type: "agent_toolset_20260401"`

          - `configs: array of BetaManagedAgentsAgentToolConfig`

            - `BetaManagedAgentsBashToolConfig object`

              Configuration for the bash tool.

              - `type: "bash"`

              - `enabled: boolean`

              - `name: "bash"`

              - `permission_policy: BetaManagedAgentsAlwaysAllowPolicy or BetaManagedAgentsAlwaysAskPolicy or BetaManagedAgentsAutoPolicy`

                Permission policy for tool execution.

                - `BetaManagedAgentsAlwaysAllowPolicy object`

                  Tool calls are automatically approved without user confirmation.

                  - `type: "always_allow"`

                - `BetaManagedAgentsAlwaysAskPolicy object`

                  Tool calls require user confirmation before execution.

                  - `type: "always_ask"`

                - `BetaManagedAgentsAutoPolicy object`

                  The server decides each tool call individually: it judges, from the tool, its input, and the session content so far, whether the call is safe to execute or high-risk, and evaluates it to allow when judged safe and to deny when judged high-risk. A call the server cannot reach a judgement on evaluates to ask, or for some causes to deny, for example when the organization is out of credits or has reached a spend limit.

                  - `type: "auto"`

            - `BetaManagedAgentsEditToolConfig object`

              Configuration for the edit tool.

              - `type: "edit"`

              - `enabled: boolean`

              - `name: "edit"`

              - `permission_policy: BetaManagedAgentsAlwaysAllowPolicy or BetaManagedAgentsAlwaysAskPolicy or BetaManagedAgentsAutoPolicy`

                Permission policy for tool execution.

                - `BetaManagedAgentsAlwaysAllowPolicy object`

                  Tool calls are automatically approved without user confirmation.

                - `BetaManagedAgentsAlwaysAskPolicy object`

                  Tool calls require user confirmation before execution.

                - `BetaManagedAgentsAutoPolicy object`

                  The server decides each tool call individually: it judges, from the tool, its input, and the session content so far, whether the call is safe to execute or high-risk, and evaluates it to allow when judged safe and to deny when judged high-risk. A call the server cannot reach a judgement on evaluates to ask, or for some causes to deny, for example when the organization is out of credits or has reached a spend limit.

            - `BetaManagedAgentsReadToolConfig object`

              Configuration for the read tool.

              - `type: "read"`

              - `enabled: boolean`

              - `name: "read"`

              - `permission_policy: BetaManagedAgentsAlwaysAllowPolicy or BetaManagedAgentsAlwaysAskPolicy or BetaManagedAgentsAutoPolicy`

                Permission policy for tool execution.

                - `BetaManagedAgentsAlwaysAllowPolicy object`

                  Tool calls are automatically approved without user confirmation.

                - `BetaManagedAgentsAlwaysAskPolicy object`

                  Tool calls require user confirmation before execution.

                - `BetaManagedAgentsAutoPolicy object`

                  The server decides each tool call individually: it judges, from the tool, its input, and the session content so far, whether the call is safe to execute or high-risk, and evaluates it to allow when judged safe and to deny when judged high-risk. A call the server cannot reach a judgement on evaluates to ask, or for some causes to deny, for example when the organization is out of credits or has reached a spend limit.

            - `BetaManagedAgentsWriteToolConfig object`

              Configuration for the write tool.

              - `type: "write"`

              - `enabled: boolean`

              - `name: "write"`

              - `permission_policy: BetaManagedAgentsAlwaysAllowPolicy or BetaManagedAgentsAlwaysAskPolicy or BetaManagedAgentsAutoPolicy`

                Permission policy for tool execution.

                - `BetaManagedAgentsAlwaysAllowPolicy object`

                  Tool calls are automatically approved without user confirmation.

                - `BetaManagedAgentsAlwaysAskPolicy object`

                  Tool calls require user confirmation before execution.

                - `BetaManagedAgentsAutoPolicy object`

                  The server decides each tool call individually: it judges, from the tool, its input, and the session content so far, whether the call is safe to execute or high-risk, and evaluates it to allow when judged safe and to deny when judged high-risk. A call the server cannot reach a judgement on evaluates to ask, or for some causes to deny, for example when the organization is out of credits or has reached a spend limit.

            - `BetaManagedAgentsGlobToolConfig object`

              Configuration for the glob tool.

              - `type: "glob"`

              - `enabled: boolean`

              - `name: "glob"`

              - `permission_policy: BetaManagedAgentsAlwaysAllowPolicy or BetaManagedAgentsAlwaysAskPolicy or BetaManagedAgentsAutoPolicy`

                Permission policy for tool execution.

                - `BetaManagedAgentsAlwaysAllowPolicy object`

                  Tool calls are automatically approved without user confirmation.

                - `BetaManagedAgentsAlwaysAskPolicy object`

                  Tool calls require user confirmation before execution.

                - `BetaManagedAgentsAutoPolicy object`

                  The server decides each tool call individually: it judges, from the tool, its input, and the session content so far, whether the call is safe to execute or high-risk, and evaluates it to allow when judged safe and to deny when judged high-risk. A call the server cannot reach a judgement on evaluates to ask, or for some causes to deny, for example when the organization is out of credits or has reached a spend limit.

            - `BetaManagedAgentsGrepToolConfig object`

              Configuration for the grep tool.

              - `type: "grep"`

              - `enabled: boolean`

              - `name: "grep"`

              - `permission_policy: BetaManagedAgentsAlwaysAllowPolicy or BetaManagedAgentsAlwaysAskPolicy or BetaManagedAgentsAutoPolicy`

                Permission policy for tool execution.

                - `BetaManagedAgentsAlwaysAllowPolicy object`

                  Tool calls are automatically approved without user confirmation.

                - `BetaManagedAgentsAlwaysAskPolicy object`

                  Tool calls require user confirmation before execution.

                - `BetaManagedAgentsAutoPolicy object`

                  The server decides each tool call individually: it judges, from the tool, its input, and the session content so far, whether the call is safe to execute or high-risk, and evaluates it to allow when judged safe and to deny when judged high-risk. A call the server cannot reach a judgement on evaluates to ask, or for some causes to deny, for example when the organization is out of credits or has reached a spend limit.

            - `BetaManagedAgentsWebFetchToolConfig object`

              Configuration for the web_fetch tool.

              - `type: "web_fetch"`

              - `enabled: boolean`

              - `name: "web_fetch"`

              - `permission_policy: BetaManagedAgentsAlwaysAllowPolicy or BetaManagedAgentsAlwaysAskPolicy or BetaManagedAgentsAutoPolicy`

                Permission policy for tool execution.

                - `BetaManagedAgentsAlwaysAllowPolicy object`

                  Tool calls are automatically approved without user confirmation.

                - `BetaManagedAgentsAlwaysAskPolicy object`

                  Tool calls require user confirmation before execution.

                - `BetaManagedAgentsAutoPolicy object`

                  The server decides each tool call individually: it judges, from the tool, its input, and the session content so far, whether the call is safe to execute or high-risk, and evaluates it to allow when judged safe and to deny when judged high-risk. A call the server cannot reach a judgement on evaluates to ask, or for some causes to deny, for example when the organization is out of credits or has reached a spend limit.

              - `url_sources: BetaManagedAgentsWebFetchURLSources or null`

                Which sources contribute URLs the tool may fetch, always in the object form. Null when not set, which allows every source.

                - `client_tool_results: BetaManagedAgentsWebFetchURLSourceToolFilter or null`

                  Which custom tools' results contribute URLs that may be fetched. Null when not set, which allows every custom tool's results.

                  - `BetaManagedAgentsWebFetchURLSourceAll object`

                    Every URL from this source may be fetched. This is the default.

                    - `type: "all"`

                  - `BetaManagedAgentsWebFetchURLSourceNone object`

                    This source contributes no URLs that may be fetched.

                    - `type: "none"`

                  - `BetaManagedAgentsWebFetchURLSourceOnly object`

                    Only the named tools' results contribute URLs that may be fetched.

                    - `type: "only"`

                    - `tools: array of BetaManagedAgentsWebFetchURLSourceToolReference`

                      The tools whose results contribute. Between 1 and 128 entries, each with a different name. An empty list is rejected; use "none" to allow no tool's results.

                      - `type: "tool_reference"`

                        Must be "tool_reference".

                      - `name: string`

                        Name of the tool. Compared exactly, so upper and lower case letters are different.

                        minLength: 1, maxLength: 128

                  - `BetaManagedAgentsWebFetchURLSourceExcept object`

                    Every tool's results contribute URLs that may be fetched, except the named tools' results.

                    - `type: "except"`

                    - `tools: array of BetaManagedAgentsWebFetchURLSourceToolReference`

                      The tools whose results do not contribute. Between 1 and 128 entries, each with a different name. An empty list is rejected; use "all" to leave out no tool's results.

                      - `type: "tool_reference"`

                        Must be "tool_reference".

                      - `name: string`

                        Name of the tool. Compared exactly, so upper and lower case letters are different.

                        minLength: 1, maxLength: 128

                - `server_tool_results: BetaManagedAgentsWebFetchURLSourceToolFilter or null`

                  Which of the web_search and web_fetch tools' results contribute URLs that may be fetched. Null when not set, which allows both.

                - `user_input: BetaManagedAgentsWebFetchURLSourceUserInput or null`

                  Whether URLs in the text of user messages may be fetched. Null when not set, which allows them.

                  - `BetaManagedAgentsWebFetchURLSourceAll object`

                    Every URL from this source may be fetched. This is the default.

                  - `BetaManagedAgentsWebFetchURLSourceNone object`

                    This source contributes no URLs that may be fetched.

              - `allowed_domains: optional array of string`

              - `blocked_domains: optional array of string`

              - `max_content_tokens: optional number or null`

                format: int32

            - `BetaManagedAgentsWebSearchToolConfig object`

              Configuration for the web_search tool.

              - `type: "web_search"`

              - `enabled: boolean`

              - `name: "web_search"`

              - `permission_policy: BetaManagedAgentsAlwaysAllowPolicy or BetaManagedAgentsAlwaysAskPolicy or BetaManagedAgentsAutoPolicy`

                Permission policy for tool execution.

                - `BetaManagedAgentsAlwaysAllowPolicy object`

                  Tool calls are automatically approved without user confirmation.

                - `BetaManagedAgentsAlwaysAskPolicy object`

                  Tool calls require user confirmation before execution.

                - `BetaManagedAgentsAutoPolicy object`

                  The server decides each tool call individually: it judges, from the tool, its input, and the session content so far, whether the call is safe to execute or high-risk, and evaluates it to allow when judged safe and to deny when judged high-risk. A call the server cannot reach a judgement on evaluates to ask, or for some causes to deny, for example when the organization is out of credits or has reached a spend limit.

              - `allowed_domains: optional array of string`

              - `blocked_domains: optional array of string`

              - `user_location: optional BetaManagedAgentsUserLocation or null`

                Approximate user location for search result localization.

                - `type: "approximate"`

                  Location precision. Only "approximate" is supported.

                - `city: optional string or null`

                  City name.

                  minLength: 1, maxLength: 255

                - `country: optional string or null`

                  Two-letter ISO 3166-1 country code, uppercase.

                  pattern: ^[A-Z]{2}$

                - `region: optional string or null`

                  Region or state name.

                  minLength: 1, maxLength: 255

                - `timezone: optional string or null`

                  IANA timezone identifier, e.g. "America/Los_Angeles".

                  minLength: 1, maxLength: 255

          - `default_config: BetaManagedAgentsAgentToolsetDefaultConfig`

            Resolved default configuration for agent tools.

            - `enabled: boolean`

            - `permission_policy: BetaManagedAgentsAlwaysAllowPolicy or BetaManagedAgentsAlwaysAskPolicy or BetaManagedAgentsAutoPolicy`

              Permission policy for tool execution.

              - `BetaManagedAgentsAlwaysAllowPolicy object`

                Tool calls are automatically approved without user confirmation.

              - `BetaManagedAgentsAlwaysAskPolicy object`

                Tool calls require user confirmation before execution.

              - `BetaManagedAgentsAutoPolicy object`

                The server decides each tool call individually: it judges, from the tool, its input, and the session content so far, whether the call is safe to execute or high-risk, and evaluates it to allow when judged safe and to deny when judged high-risk. A call the server cannot reach a judgement on evaluates to ask, or for some causes to deny, for example when the organization is out of credits or has reached a spend limit.

        - `BetaManagedAgentsMCPToolset object`

          - `type: "mcp_toolset"`

          - `configs: array of BetaManagedAgentsMCPToolConfig`

            - `enabled: boolean`

            - `name: string`

            - `permission_policy: BetaManagedAgentsAlwaysAllowPolicy or BetaManagedAgentsAlwaysAskPolicy or BetaManagedAgentsAutoPolicy`

              Permission policy for tool execution.

              - `BetaManagedAgentsAlwaysAllowPolicy object`

                Tool calls are automatically approved without user confirmation.

              - `BetaManagedAgentsAlwaysAskPolicy object`

                Tool calls require user confirmation before execution.

              - `BetaManagedAgentsAutoPolicy object`

                The server decides each tool call individually: it judges, from the tool, its input, and the session content so far, whether the call is safe to execute or high-risk, and evaluates it to allow when judged safe and to deny when judged high-risk. A call the server cannot reach a judgement on evaluates to ask, or for some causes to deny, for example when the organization is out of credits or has reached a spend limit.

          - `default_config: BetaManagedAgentsMCPToolsetDefaultConfig`

            Resolved default configuration for all tools from an MCP server.

            - `enabled: boolean`

            - `permission_policy: BetaManagedAgentsAlwaysAllowPolicy or BetaManagedAgentsAlwaysAskPolicy or BetaManagedAgentsAutoPolicy`

              Permission policy for tool execution.

              - `BetaManagedAgentsAlwaysAllowPolicy object`

                Tool calls are automatically approved without user confirmation.

              - `BetaManagedAgentsAlwaysAskPolicy object`

                Tool calls require user confirmation before execution.

              - `BetaManagedAgentsAutoPolicy object`

                The server decides each tool call individually: it judges, from the tool, its input, and the session content so far, whether the call is safe to execute or high-risk, and evaluates it to allow when judged safe and to deny when judged high-risk. A call the server cannot reach a judgement on evaluates to ask, or for some causes to deny, for example when the organization is out of credits or has reached a spend limit.

          - `mcp_server_name: string`

        - `BetaManagedAgentsCustomTool object`

          A custom tool as returned in API responses.

          - `type: "custom"`

          - `description: string`

          - `input_schema: BetaManagedAgentsCustomToolInputSchema`

            JSON Schema for custom tool input parameters.

            - `type: "object"`

            - `properties: optional map[unknown] or null`

            - `required: optional array of string or null`

          - `name: string`

          - `permission_policy: optional BetaManagedAgentsAlwaysAllowPolicy or BetaManagedAgentsAlwaysAskPolicy or BetaManagedAgentsAutoPolicy`

            Permission policy for this tool. Can be absent when none was set, which means always_allow.

            - `BetaManagedAgentsAlwaysAllowPolicy object`

              Tool calls are automatically approved without user confirmation.

            - `BetaManagedAgentsAlwaysAskPolicy object`

              Tool calls require user confirmation before execution.

            - `BetaManagedAgentsAutoPolicy object`

              The server decides each tool call individually: it judges, from the tool, its input, and the session content so far, whether the call is safe to execute or high-risk, and evaluates it to allow when judged safe and to deny when judged high-risk. A call the server cannot reach a judgement on evaluates to ask, or for some causes to deny, for example when the organization is out of credits or has reached a spend limit.

        - `BetaManagedAgentsMemoryToolset20261030 object`

          The memory toolset of an agent, with every default filled in.

          - `type: "memory_toolset_20261030"`

          - `configs: array of BetaManagedAgentsMemoryToolConfig`

            The entries the request sent, in its order. Empty if it sent none.

            - `type: BetaManagedAgentsMemoryToolName`

              The same value as `name`.

              - `"memory_list"`

              - `"memory_read"`

              - `"memory_search"`

              - `"memory_write"`

              - `"memory_str_replace"`

              - `"memory_append"`

              - `"memory_delete"`

            - `enabled: boolean`

            - `name: BetaManagedAgentsMemoryToolName`

              Memory tool identifier. `memory_list`, `memory_read` and `memory_search` read. `memory_write`, `memory_str_replace`, `memory_append` and `memory_delete` write.

            - `permission_policy: BetaManagedAgentsAlwaysAllowPolicy or BetaManagedAgentsAlwaysAskPolicy or BetaManagedAgentsAutoPolicy`

              Permission policy for tool execution.

              - `BetaManagedAgentsAlwaysAllowPolicy object`

                Tool calls are automatically approved without user confirmation.

              - `BetaManagedAgentsAlwaysAskPolicy object`

                Tool calls require user confirmation before execution.

              - `BetaManagedAgentsAutoPolicy object`

                The server decides each tool call individually: it judges, from the tool, its input, and the session content so far, whether the call is safe to execute or high-risk, and evaluates it to allow when judged safe and to deny when judged high-risk. A call the server cannot reach a judgement on evaluates to ask, or for some causes to deny, for example when the organization is out of credits or has reached a spend limit.

          - `default_config: BetaManagedAgentsAgentToolsetDefaultConfig`

            Resolved default configuration for agent tools.

      - `version: number`

        Version of the agent the snapshot was taken from.

        format: int32

  - `archived_at: string or null`

    When the thread was archived. Null if not archived.

    format: date-time

  - `created_at: string`

    When the thread was created.

    format: date-time

  - `parent_thread_id: string or null`

    Parent thread that spawned this thread. Null for the primary thread.

    pattern: ^sthr_(local_)?01[1-9A-HJ-NP-Za-km-z]{22}$

  - `session_id: string`

    The session this thread belongs to.

  - `stats: BetaManagedAgentsSessionThreadStats or null`

    Timing statistics for this thread. Null until the thread first runs.

    - `active_seconds: optional number`

      Cumulative time in seconds the thread spent actively running. Excludes idle time.

      format: double

    - `duration_seconds: optional number`

      Elapsed time since thread creation in seconds. For archived threads, frozen at the final update.

      format: double

    - `startup_seconds: optional number`

      Time in seconds for the thread to begin running. Zero for child threads, which start immediately.

      format: double

  - `status: BetaManagedAgentsSessionThreadStatus`

    Current execution status of the thread.

    - `"running"`

    - `"idle"`

    - `"rescheduling"`

    - `"terminated"`

  - `updated_at: string`

    When the thread was last updated.

    format: date-time

  - `usage: BetaManagedAgentsSessionThreadUsage or null`

    Cumulative token usage for this thread. Null until the thread first runs.

    - `active_seconds: optional number`

      Cumulative time in seconds this thread spent in running status. Equal to `stats.active_seconds`; surfaced here so a thread's usage carries every quantity its cost is priced on.

      format: double

    - `cache_creation: optional BetaManagedAgentsCacheCreationUsage`

      Tokens used to create prompt cache entries, broken down by cache TTL.

      - `ephemeral_1h_input_tokens: optional number`

        Tokens used to create 1-hour ephemeral cache entries.

        format: int64

      - `ephemeral_5m_input_tokens: optional number`

        Tokens used to create 5-minute ephemeral cache entries.

        format: int64

    - `cache_read_input_tokens: optional number`

      Total tokens read from prompt cache.

      format: int64

    - `input_tokens: optional number`

      Total input tokens consumed across all turns.

      format: int64

    - `list_cost: optional BetaMonetaryAmount or null`

      Cumulative list cost of this thread across all turns, priced at public list rates. Absent until cost tracking is available for the thread. Each figure is rounded to the nearest cent independently and the session's aggregate `usage.list_cost` additionally includes session runtime, so per-thread costs do not sum exactly to the session figure; the session figure is authoritative and is what a budget is enforced against.

      - `amount: string`

        Amount in minor units of the currency, as an integer decimal string with no leading zeros: "2500" is $25.00 and "50" is fifty cents. A string rather than a number so no float rounding is ever applied.

        maxLength: 19, pattern: ^(0|[1-9]\d*)$

      - `currency: BetaCurrency`

        Uppercase ISO-4217 currency code. `USD` is the only currency currently supported; the accepted set is closed and grows only when a new currency is priced.

    - `output_tokens: optional number`

      Total output tokens generated across all turns.

      format: int64

    - `server_tool_use: optional BetaManagedAgentsServerToolUsage or null`

      Cumulative server-executed tool usage across all turns of this thread. Absent until server-tool tracking is available for the thread.

      - `web_fetch_requests: optional number`

        Number of server-executed web fetch requests.

        format: int32

      - `web_search_requests: optional number`

        Number of server-executed web search requests.

        format: int32

- `next_page: optional string`

  Opaque cursor for the next page. Omitted when there are no more results.

  pattern: ^page_[A-Za-z0-9_-]+$

#### Example

```bash
curl https://bedrock.$AWS_REGION.amazonaws.com/anthropic/v1/sessions/$SESSION_ID/threads \
    -H 'anthropic-version: 2026-10-21' \
    -H 'anthropic-beta: managed-agents-2026-04-01' \
    --aws-sigv4 "aws:amz:$AWS_REGION:bedrock" \
    --user "$AWS_ACCESS_KEY_ID:$AWS_SECRET_ACCESS_KEY" \
    -H "x-amz-security-token: $AWS_SESSION_TOKEN"
```

##### Response (200)

```json
{
  "data": [
    {
      "id": "sthr_011CZkZVWa6oJjw1rgXZpnBt",
      "agent": {
        "id": "agent_011CZkYqphY8vELVzwCUpqiQ",
        "description": "A focused research subagent.",
        "mcp_servers": [],
        "model": {
          "id": "us.anthropic.claude-sonnet-5-5",
          "effort": {
            "type": "low"
          },
          "inference_geo": "inference_geo",
          "speed": "standard"
        },
        "name": "Researcher",
        "skills": [],
        "system": "You are a research subagent that gathers and summarises sources for the coordinating agent.",
        "tools": [
          {
            "configs": [],
            "default_config": {
              "enabled": true,
              "permission_policy": {
                "type": "always_ask"
              }
            },
            "type": "agent_toolset_20260401"
          }
        ],
        "type": "agent",
        "version": 1
      },
      "archived_at": null,
      "created_at": "2026-03-15T10:00:00Z",
      "parent_thread_id": null,
      "session_id": "sesn_011CZkZAtmR3yMPDzynEDxu7",
      "stats": {
        "active_seconds": 0,
        "duration_seconds": 0,
        "startup_seconds": 0
      },
      "status": "idle",
      "type": "session_thread",
      "updated_at": "2026-03-15T10:00:00Z",
      "usage": {
        "active_seconds": 0,
        "cache_creation": {
          "ephemeral_1h_input_tokens": 0,
          "ephemeral_5m_input_tokens": 0
        },
        "cache_read_input_tokens": 0,
        "input_tokens": 0,
        "list_cost": {
          "amount": "2500",
          "currency": "USD"
        },
        "output_tokens": 0,
        "server_tool_use": {
          "web_fetch_requests": 0,
          "web_search_requests": 3
        }
      }
    }
  ],
  "next_page": "page_N"
}
```

### Get Session Thread

**GET** `/anthropic/v1/sessions/{session_id}/threads/{thread_id}`

Get Session Thread

#### Path parameters

- `session_id: string`

  Unique identifier of the session the thread belongs to.

- `thread_id: string`

  Unique identifier of the thread to retrieve.

#### Headers

- `"anthropic-version": optional string`

  The version of the Claude API you want to use.

  Read more about versioning and our version history [here](https://platform.claude.com/docs/en/api/versioning?sdk=http).

- `"anthropic-beta": optional array of AnthropicBeta`

  This endpoint is in beta: requests must send `managed-agents-2026-04-01` in this header.

  - `string`

  - `"computer-use-2024-10-22"`

  - `"computer-use-2025-01-24"`

  - `"output-128k-2025-02-19"`

  - `"mcp-client-2025-04-04"`

  - `"mcp-client-2025-11-20"`

  - `"dev-full-thinking-2025-05-14"`

  - `"interleaved-thinking-2025-05-14"`

  - `"code-execution-2025-05-22"`

  - `"context-1m-2025-08-07"`

  - `"context-management-2025-06-27"`

  - `"model-context-window-exceeded-2025-08-26"`

  - `"fast-mode-2026-02-01"`

  - `"output-300k-2026-03-24"`

  - `"user-profiles-2026-03-24"`

  - `"user-profiles-2026-08-18"`

  - `"user-profiles-2026-09-04"`

  - `"advisor-tool-2026-03-01"`

  - `"managed-agents-2026-04-01"`

  - `"dreaming-2026-04-21"`

  - `"thinking-token-count-2026-05-13"`

  - `"server-side-fallback-2026-06-01"`

  - `"server-side-fallback-2026-07-01"`

  - `"fallback-credit-2026-06-01"`

  - `"fallback-credit-2026-07-01"`

  - `"agent-memory-2026-07-22"`

  - `"mid-conversation-tool-changes-2026-07-01"`

  - `"compact-2026-01-12"`

  - `"computer-use-2025-11-24"`

  - `"mcp-tunnels-2026-06-22"`

  - `"structured-outputs-2025-11-13"`

  - `"task-budgets-2026-03-13"`

  - `"thinking-display-updates-2026-08-18"`

  - `"mid-conversation-output-config-2026-07-01"`

  - `"thinking-binding-controls-2026-08-01"`

  - `"mid-conversation-system-clear-at-2026-08-21"`

  - `"compact-2026-09-04"`

  - `"inline-tools-2026-09-15"`

  - `"mcp-client-2026-09-15"`

  - `"ce-plugins-2026-09-01"`

  - `"spend-limit-reads-2026-09-26"`

  - `"telemetry-destinations-2026-08-11"`

  - `"webhooks-2026-10-07"`

  - `"admin-user-sign-out-2026-10-08"`

  - `"message-threads-2026-08-12"`

  - `"analytics-usage-cost-2026-08-24"`

  - `"experimental-claude-tag-2026-10-21"`

  - `"admin-ip-allowlist-2026-10-22"`

  - `"ce-claude-code-managed-settings-2026-10-06"`

  - `"ce-connectors-2026-09-16"`

  - `"ce-project-tags-2026-10-09"`

  - `"efs-2026-10-01"`

  - `"google-managed-data-controls-2026-09-01"`

  - `"mcp-client-2026-11-21"`

  - `"platform-efs-attestation-2026-11-05"`

  - `"resumption-2026-10-08"`

  - `"thinking-display-titles-2026-12-01"`

  - `"user-profiles-billing-2026-10-01"`

#### Returns

- `BetaManagedAgentsBedrockSessionThread object`

  An execution thread within a `session` on Amazon Bedrock. Each session has one primary thread plus zero or more child threads.

  - `type: "session_thread"`

  - `id: string`

    Unique identifier for this thread.

    pattern: ^sthr_(local_)?01[1-9A-HJ-NP-Za-km-z]{22}$

  - `agent: BetaManagedAgentsBedrockSessionThreadAgentEntry`

    Resolved agent definition for this thread. Snapshot of the agent at thread creation time.

    - `BetaManagedAgentsBedrockSessionThreadAgent object`

      Resolved `agent` definition for a single `session_thread` on Amazon Bedrock. Snapshot of the agent at thread creation time. The multiagent roster is not repeated here; read it from the session's `agent`.

      - `type: "agent"`

      - `id: string`

        Unique identifier of the agent.

      - `description: string or null`

        Description of what the agent does. Null if unset.

      - `mcp_servers: array of BetaManagedAgentsGatewayMCPServer`

        MCP servers the agent connects to.

        - `BetaManagedAgentsAWSAgentCoreGatewayMCPServer object`

          MCP server connection through an Amazon Bedrock AgentCore gateway as returned in API responses.

          - `type: "aws_agentcore_gateway"`

          - `gateway_arn: string`

            ARN of the gateway.

          - `name: string`

            Unique name of this server, referenced by mcp_toolset configurations.

      - `model: BetaManagedAgentsModelConfig`

        Model the agent uses.

        - `id: BetaManagedAgentsModel`

          The model that will power your agent.

          See [models](https://docs.anthropic.com/en/docs/models-overview) for additional details and options.

          - `"claude-opus-5-6"`

            Powerful intelligence for coding, knowledge work, and long-running agents

          - `"claude-sonnet-5-6"`

            Efficient model for coding and agents

          - `"claude-fable-5-2"`

            Built for the most ambitious work in coding, enterprise workflows, and the sciences

          - `"claude-haiku-5-5"`

            Fastest model for high-volume, real-time tasks

          - `"claude-sonnet-5-5"`

            Efficient model for coding and agents

          - `"claude-opus-5-5"`

            Powerful intelligence for coding, knowledge work, and long-running agents

          - `"claude-fable-5-1"`

            Frontier intelligence for ambitious tasks across coding, scientific discovery, and enterprise workflows

          - `"claude-sonnet-5"`

            Efficient model for coding and agents

          - `"claude-fable-5"`

            Next generation of intelligence for the hardest knowledge work and coding problems

          - `"claude-opus-5"`

            Powerful intelligence for long-running agents and coding

          - `"claude-opus-4-8"`

            Powerful intelligence for long-running agents and coding

          - `"claude-opus-4-7"`

            Powerful intelligence for long-running agents and coding

          - `"claude-opus-4-6"`

            Powerful intelligence for long-running agents and coding

          - `"claude-sonnet-4-6"`

            Best combination of speed and intelligence

          - `"claude-haiku-4-5"`

          - `"claude-haiku-4-5-20251001"`

          - `"claude-opus-4-5"`

            **Deprecated**: Will reach end-of-life on January 22, 2027. Please migrate to claude-opus-5-5. Visit https://docs.anthropic.com/en/docs/resources/model-deprecations for more information.

            Powerful intelligence for long-running agents and coding

          - `"claude-opus-4-5-20251101"`

            **Deprecated**: Will reach end-of-life on January 22, 2027. Please migrate to claude-opus-5-5. Visit https://docs.anthropic.com/en/docs/resources/model-deprecations for more information.

            Powerful intelligence for long-running agents and coding

          - `string`

        - `effort: optional BetaManagedAgentsEffortLow or BetaManagedAgentsEffortMedium or BetaManagedAgentsEffortHigh or 2 more`

          How hard Claude works on each inference call. One of `low`, `medium`, `high`, `xhigh`, `max`. Always present; resolved to the per-model default at save time when not supplied.

          - `BetaManagedAgentsEffortLow object`

            Low effort. Favors latency over reasoning depth.

            - `type: "low"`

          - `BetaManagedAgentsEffortMedium object`

            Medium effort. Balances latency and reasoning depth.

            - `type: "medium"`

          - `BetaManagedAgentsEffortHigh object`

            High effort. Favors reasoning depth.

            - `type: "high"`

          - `BetaManagedAgentsEffortXHigh object`

            Extra-high effort. Not all models accept this level.

            - `type: "xhigh"`

          - `BetaManagedAgentsEffortMax object`

            Maximum effort. Favors reasoning depth over latency.

            - `type: "max"`

        - `inference_geo: optional string`

          Geographic region for model inference. When unset, requests fall through to the workspace's default_inference_geo.

        - `speed: optional "standard" or "fast"`

          Inference speed mode. `fast` provides significantly faster output token generation at premium pricing. Defaults to `standard`. Not all models support `fast`; invalid combinations are rejected at create time.

          - `"standard"`

          - `"fast"`

      - `name: string`

        Human-readable name of the agent.

      - `skills: array of BetaManagedAgentsSandboxSkill`

        Folders of skills available to the agent, with `{session_id}` filled in.

        - `BetaManagedAgentsSandboxPathSkill object`

          A folder in the session's sandbox that contains skills, as returned in API responses.

          - `type: "sandbox_path"`

          - `path: string`

            Absolute path of the folder.

        - `BetaManagedAgentsS3MountSkill object`

          An S3 folder that contains skills, as returned in API responses.

          - `type: "s3_mount"`

          - `mount_path: string`

            Where the folder is mounted in the sandbox.

          - `region: string`

            AWS Region of the bucket.

          - `s3_uri: string`

            The S3 folder, with exactly one trailing `/`. `{session_id}` is returned as written.

      - `system: string or null`

        System prompt. Null if unset.

      - `tools: array of BetaManagedAgentsBedrockAgentTool`

        Tool configurations available to the agent.

        - `BetaManagedAgentsAgentToolset20260401 object`

          - `type: "agent_toolset_20260401"`

          - `configs: array of BetaManagedAgentsAgentToolConfig`

            - `BetaManagedAgentsBashToolConfig object`

              Configuration for the bash tool.

              - `type: "bash"`

              - `enabled: boolean`

              - `name: "bash"`

              - `permission_policy: BetaManagedAgentsAlwaysAllowPolicy or BetaManagedAgentsAlwaysAskPolicy or BetaManagedAgentsAutoPolicy`

                Permission policy for tool execution.

                - `BetaManagedAgentsAlwaysAllowPolicy object`

                  Tool calls are automatically approved without user confirmation.

                  - `type: "always_allow"`

                - `BetaManagedAgentsAlwaysAskPolicy object`

                  Tool calls require user confirmation before execution.

                  - `type: "always_ask"`

                - `BetaManagedAgentsAutoPolicy object`

                  The server decides each tool call individually: it judges, from the tool, its input, and the session content so far, whether the call is safe to execute or high-risk, and evaluates it to allow when judged safe and to deny when judged high-risk. A call the server cannot reach a judgement on evaluates to ask, or for some causes to deny, for example when the organization is out of credits or has reached a spend limit.

                  - `type: "auto"`

            - `BetaManagedAgentsEditToolConfig object`

              Configuration for the edit tool.

              - `type: "edit"`

              - `enabled: boolean`

              - `name: "edit"`

              - `permission_policy: BetaManagedAgentsAlwaysAllowPolicy or BetaManagedAgentsAlwaysAskPolicy or BetaManagedAgentsAutoPolicy`

                Permission policy for tool execution.

                - `BetaManagedAgentsAlwaysAllowPolicy object`

                  Tool calls are automatically approved without user confirmation.

                - `BetaManagedAgentsAlwaysAskPolicy object`

                  Tool calls require user confirmation before execution.

                - `BetaManagedAgentsAutoPolicy object`

                  The server decides each tool call individually: it judges, from the tool, its input, and the session content so far, whether the call is safe to execute or high-risk, and evaluates it to allow when judged safe and to deny when judged high-risk. A call the server cannot reach a judgement on evaluates to ask, or for some causes to deny, for example when the organization is out of credits or has reached a spend limit.

            - `BetaManagedAgentsReadToolConfig object`

              Configuration for the read tool.

              - `type: "read"`

              - `enabled: boolean`

              - `name: "read"`

              - `permission_policy: BetaManagedAgentsAlwaysAllowPolicy or BetaManagedAgentsAlwaysAskPolicy or BetaManagedAgentsAutoPolicy`

                Permission policy for tool execution.

                - `BetaManagedAgentsAlwaysAllowPolicy object`

                  Tool calls are automatically approved without user confirmation.

                - `BetaManagedAgentsAlwaysAskPolicy object`

                  Tool calls require user confirmation before execution.

                - `BetaManagedAgentsAutoPolicy object`

                  The server decides each tool call individually: it judges, from the tool, its input, and the session content so far, whether the call is safe to execute or high-risk, and evaluates it to allow when judged safe and to deny when judged high-risk. A call the server cannot reach a judgement on evaluates to ask, or for some causes to deny, for example when the organization is out of credits or has reached a spend limit.

            - `BetaManagedAgentsWriteToolConfig object`

              Configuration for the write tool.

              - `type: "write"`

              - `enabled: boolean`

              - `name: "write"`

              - `permission_policy: BetaManagedAgentsAlwaysAllowPolicy or BetaManagedAgentsAlwaysAskPolicy or BetaManagedAgentsAutoPolicy`

                Permission policy for tool execution.

                - `BetaManagedAgentsAlwaysAllowPolicy object`

                  Tool calls are automatically approved without user confirmation.

                - `BetaManagedAgentsAlwaysAskPolicy object`

                  Tool calls require user confirmation before execution.

                - `BetaManagedAgentsAutoPolicy object`

                  The server decides each tool call individually: it judges, from the tool, its input, and the session content so far, whether the call is safe to execute or high-risk, and evaluates it to allow when judged safe and to deny when judged high-risk. A call the server cannot reach a judgement on evaluates to ask, or for some causes to deny, for example when the organization is out of credits or has reached a spend limit.

            - `BetaManagedAgentsGlobToolConfig object`

              Configuration for the glob tool.

              - `type: "glob"`

              - `enabled: boolean`

              - `name: "glob"`

              - `permission_policy: BetaManagedAgentsAlwaysAllowPolicy or BetaManagedAgentsAlwaysAskPolicy or BetaManagedAgentsAutoPolicy`

                Permission policy for tool execution.

                - `BetaManagedAgentsAlwaysAllowPolicy object`

                  Tool calls are automatically approved without user confirmation.

                - `BetaManagedAgentsAlwaysAskPolicy object`

                  Tool calls require user confirmation before execution.

                - `BetaManagedAgentsAutoPolicy object`

                  The server decides each tool call individually: it judges, from the tool, its input, and the session content so far, whether the call is safe to execute or high-risk, and evaluates it to allow when judged safe and to deny when judged high-risk. A call the server cannot reach a judgement on evaluates to ask, or for some causes to deny, for example when the organization is out of credits or has reached a spend limit.

            - `BetaManagedAgentsGrepToolConfig object`

              Configuration for the grep tool.

              - `type: "grep"`

              - `enabled: boolean`

              - `name: "grep"`

              - `permission_policy: BetaManagedAgentsAlwaysAllowPolicy or BetaManagedAgentsAlwaysAskPolicy or BetaManagedAgentsAutoPolicy`

                Permission policy for tool execution.

                - `BetaManagedAgentsAlwaysAllowPolicy object`

                  Tool calls are automatically approved without user confirmation.

                - `BetaManagedAgentsAlwaysAskPolicy object`

                  Tool calls require user confirmation before execution.

                - `BetaManagedAgentsAutoPolicy object`

                  The server decides each tool call individually: it judges, from the tool, its input, and the session content so far, whether the call is safe to execute or high-risk, and evaluates it to allow when judged safe and to deny when judged high-risk. A call the server cannot reach a judgement on evaluates to ask, or for some causes to deny, for example when the organization is out of credits or has reached a spend limit.

            - `BetaManagedAgentsWebFetchToolConfig object`

              Configuration for the web_fetch tool.

              - `type: "web_fetch"`

              - `enabled: boolean`

              - `name: "web_fetch"`

              - `permission_policy: BetaManagedAgentsAlwaysAllowPolicy or BetaManagedAgentsAlwaysAskPolicy or BetaManagedAgentsAutoPolicy`

                Permission policy for tool execution.

                - `BetaManagedAgentsAlwaysAllowPolicy object`

                  Tool calls are automatically approved without user confirmation.

                - `BetaManagedAgentsAlwaysAskPolicy object`

                  Tool calls require user confirmation before execution.

                - `BetaManagedAgentsAutoPolicy object`

                  The server decides each tool call individually: it judges, from the tool, its input, and the session content so far, whether the call is safe to execute or high-risk, and evaluates it to allow when judged safe and to deny when judged high-risk. A call the server cannot reach a judgement on evaluates to ask, or for some causes to deny, for example when the organization is out of credits or has reached a spend limit.

              - `url_sources: BetaManagedAgentsWebFetchURLSources or null`

                Which sources contribute URLs the tool may fetch, always in the object form. Null when not set, which allows every source.

                - `client_tool_results: BetaManagedAgentsWebFetchURLSourceToolFilter or null`

                  Which custom tools' results contribute URLs that may be fetched. Null when not set, which allows every custom tool's results.

                  - `BetaManagedAgentsWebFetchURLSourceAll object`

                    Every URL from this source may be fetched. This is the default.

                    - `type: "all"`

                  - `BetaManagedAgentsWebFetchURLSourceNone object`

                    This source contributes no URLs that may be fetched.

                    - `type: "none"`

                  - `BetaManagedAgentsWebFetchURLSourceOnly object`

                    Only the named tools' results contribute URLs that may be fetched.

                    - `type: "only"`

                    - `tools: array of BetaManagedAgentsWebFetchURLSourceToolReference`

                      The tools whose results contribute. Between 1 and 128 entries, each with a different name. An empty list is rejected; use "none" to allow no tool's results.

                      - `type: "tool_reference"`

                        Must be "tool_reference".

                      - `name: string`

                        Name of the tool. Compared exactly, so upper and lower case letters are different.

                        minLength: 1, maxLength: 128

                  - `BetaManagedAgentsWebFetchURLSourceExcept object`

                    Every tool's results contribute URLs that may be fetched, except the named tools' results.

                    - `type: "except"`

                    - `tools: array of BetaManagedAgentsWebFetchURLSourceToolReference`

                      The tools whose results do not contribute. Between 1 and 128 entries, each with a different name. An empty list is rejected; use "all" to leave out no tool's results.

                      - `type: "tool_reference"`

                        Must be "tool_reference".

                      - `name: string`

                        Name of the tool. Compared exactly, so upper and lower case letters are different.

                        minLength: 1, maxLength: 128

                - `server_tool_results: BetaManagedAgentsWebFetchURLSourceToolFilter or null`

                  Which of the web_search and web_fetch tools' results contribute URLs that may be fetched. Null when not set, which allows both.

                - `user_input: BetaManagedAgentsWebFetchURLSourceUserInput or null`

                  Whether URLs in the text of user messages may be fetched. Null when not set, which allows them.

                  - `BetaManagedAgentsWebFetchURLSourceAll object`

                    Every URL from this source may be fetched. This is the default.

                  - `BetaManagedAgentsWebFetchURLSourceNone object`

                    This source contributes no URLs that may be fetched.

              - `allowed_domains: optional array of string`

              - `blocked_domains: optional array of string`

              - `max_content_tokens: optional number or null`

                format: int32

            - `BetaManagedAgentsWebSearchToolConfig object`

              Configuration for the web_search tool.

              - `type: "web_search"`

              - `enabled: boolean`

              - `name: "web_search"`

              - `permission_policy: BetaManagedAgentsAlwaysAllowPolicy or BetaManagedAgentsAlwaysAskPolicy or BetaManagedAgentsAutoPolicy`

                Permission policy for tool execution.

                - `BetaManagedAgentsAlwaysAllowPolicy object`

                  Tool calls are automatically approved without user confirmation.

                - `BetaManagedAgentsAlwaysAskPolicy object`

                  Tool calls require user confirmation before execution.

                - `BetaManagedAgentsAutoPolicy object`

                  The server decides each tool call individually: it judges, from the tool, its input, and the session content so far, whether the call is safe to execute or high-risk, and evaluates it to allow when judged safe and to deny when judged high-risk. A call the server cannot reach a judgement on evaluates to ask, or for some causes to deny, for example when the organization is out of credits or has reached a spend limit.

              - `allowed_domains: optional array of string`

              - `blocked_domains: optional array of string`

              - `user_location: optional BetaManagedAgentsUserLocation or null`

                Approximate user location for search result localization.

                - `type: "approximate"`

                  Location precision. Only "approximate" is supported.

                - `city: optional string or null`

                  City name.

                  minLength: 1, maxLength: 255

                - `country: optional string or null`

                  Two-letter ISO 3166-1 country code, uppercase.

                  pattern: ^[A-Z]{2}$

                - `region: optional string or null`

                  Region or state name.

                  minLength: 1, maxLength: 255

                - `timezone: optional string or null`

                  IANA timezone identifier, e.g. "America/Los_Angeles".

                  minLength: 1, maxLength: 255

          - `default_config: BetaManagedAgentsAgentToolsetDefaultConfig`

            Resolved default configuration for agent tools.

            - `enabled: boolean`

            - `permission_policy: BetaManagedAgentsAlwaysAllowPolicy or BetaManagedAgentsAlwaysAskPolicy or BetaManagedAgentsAutoPolicy`

              Permission policy for tool execution.

              - `BetaManagedAgentsAlwaysAllowPolicy object`

                Tool calls are automatically approved without user confirmation.

              - `BetaManagedAgentsAlwaysAskPolicy object`

                Tool calls require user confirmation before execution.

              - `BetaManagedAgentsAutoPolicy object`

                The server decides each tool call individually: it judges, from the tool, its input, and the session content so far, whether the call is safe to execute or high-risk, and evaluates it to allow when judged safe and to deny when judged high-risk. A call the server cannot reach a judgement on evaluates to ask, or for some causes to deny, for example when the organization is out of credits or has reached a spend limit.

        - `BetaManagedAgentsMCPToolset object`

          - `type: "mcp_toolset"`

          - `configs: array of BetaManagedAgentsMCPToolConfig`

            - `enabled: boolean`

            - `name: string`

            - `permission_policy: BetaManagedAgentsAlwaysAllowPolicy or BetaManagedAgentsAlwaysAskPolicy or BetaManagedAgentsAutoPolicy`

              Permission policy for tool execution.

              - `BetaManagedAgentsAlwaysAllowPolicy object`

                Tool calls are automatically approved without user confirmation.

              - `BetaManagedAgentsAlwaysAskPolicy object`

                Tool calls require user confirmation before execution.

              - `BetaManagedAgentsAutoPolicy object`

                The server decides each tool call individually: it judges, from the tool, its input, and the session content so far, whether the call is safe to execute or high-risk, and evaluates it to allow when judged safe and to deny when judged high-risk. A call the server cannot reach a judgement on evaluates to ask, or for some causes to deny, for example when the organization is out of credits or has reached a spend limit.

          - `default_config: BetaManagedAgentsMCPToolsetDefaultConfig`

            Resolved default configuration for all tools from an MCP server.

            - `enabled: boolean`

            - `permission_policy: BetaManagedAgentsAlwaysAllowPolicy or BetaManagedAgentsAlwaysAskPolicy or BetaManagedAgentsAutoPolicy`

              Permission policy for tool execution.

              - `BetaManagedAgentsAlwaysAllowPolicy object`

                Tool calls are automatically approved without user confirmation.

              - `BetaManagedAgentsAlwaysAskPolicy object`

                Tool calls require user confirmation before execution.

              - `BetaManagedAgentsAutoPolicy object`

                The server decides each tool call individually: it judges, from the tool, its input, and the session content so far, whether the call is safe to execute or high-risk, and evaluates it to allow when judged safe and to deny when judged high-risk. A call the server cannot reach a judgement on evaluates to ask, or for some causes to deny, for example when the organization is out of credits or has reached a spend limit.

          - `mcp_server_name: string`

        - `BetaManagedAgentsCustomTool object`

          A custom tool as returned in API responses.

          - `type: "custom"`

          - `description: string`

          - `input_schema: BetaManagedAgentsCustomToolInputSchema`

            JSON Schema for custom tool input parameters.

            - `type: "object"`

            - `properties: optional map[unknown] or null`

            - `required: optional array of string or null`

          - `name: string`

          - `permission_policy: optional BetaManagedAgentsAlwaysAllowPolicy or BetaManagedAgentsAlwaysAskPolicy or BetaManagedAgentsAutoPolicy`

            Permission policy for this tool. Can be absent when none was set, which means always_allow.

            - `BetaManagedAgentsAlwaysAllowPolicy object`

              Tool calls are automatically approved without user confirmation.

            - `BetaManagedAgentsAlwaysAskPolicy object`

              Tool calls require user confirmation before execution.

            - `BetaManagedAgentsAutoPolicy object`

              The server decides each tool call individually: it judges, from the tool, its input, and the session content so far, whether the call is safe to execute or high-risk, and evaluates it to allow when judged safe and to deny when judged high-risk. A call the server cannot reach a judgement on evaluates to ask, or for some causes to deny, for example when the organization is out of credits or has reached a spend limit.

        - `BetaManagedAgentsMemoryToolset20261030 object`

          The memory toolset of an agent, with every default filled in.

          - `type: "memory_toolset_20261030"`

          - `configs: array of BetaManagedAgentsMemoryToolConfig`

            The entries the request sent, in its order. Empty if it sent none.

            - `type: BetaManagedAgentsMemoryToolName`

              The same value as `name`.

              - `"memory_list"`

              - `"memory_read"`

              - `"memory_search"`

              - `"memory_write"`

              - `"memory_str_replace"`

              - `"memory_append"`

              - `"memory_delete"`

            - `enabled: boolean`

            - `name: BetaManagedAgentsMemoryToolName`

              Memory tool identifier. `memory_list`, `memory_read` and `memory_search` read. `memory_write`, `memory_str_replace`, `memory_append` and `memory_delete` write.

            - `permission_policy: BetaManagedAgentsAlwaysAllowPolicy or BetaManagedAgentsAlwaysAskPolicy or BetaManagedAgentsAutoPolicy`

              Permission policy for tool execution.

              - `BetaManagedAgentsAlwaysAllowPolicy object`

                Tool calls are automatically approved without user confirmation.

              - `BetaManagedAgentsAlwaysAskPolicy object`

                Tool calls require user confirmation before execution.

              - `BetaManagedAgentsAutoPolicy object`

                The server decides each tool call individually: it judges, from the tool, its input, and the session content so far, whether the call is safe to execute or high-risk, and evaluates it to allow when judged safe and to deny when judged high-risk. A call the server cannot reach a judgement on evaluates to ask, or for some causes to deny, for example when the organization is out of credits or has reached a spend limit.

          - `default_config: BetaManagedAgentsAgentToolsetDefaultConfig`

            Resolved default configuration for agent tools.

      - `version: number`

        Version of the agent the snapshot was taken from.

        format: int32

  - `archived_at: string or null`

    When the thread was archived. Null if not archived.

    format: date-time

  - `created_at: string`

    When the thread was created.

    format: date-time

  - `parent_thread_id: string or null`

    Parent thread that spawned this thread. Null for the primary thread.

    pattern: ^sthr_(local_)?01[1-9A-HJ-NP-Za-km-z]{22}$

  - `session_id: string`

    The session this thread belongs to.

  - `stats: BetaManagedAgentsSessionThreadStats or null`

    Timing statistics for this thread. Null until the thread first runs.

    - `active_seconds: optional number`

      Cumulative time in seconds the thread spent actively running. Excludes idle time.

      format: double

    - `duration_seconds: optional number`

      Elapsed time since thread creation in seconds. For archived threads, frozen at the final update.

      format: double

    - `startup_seconds: optional number`

      Time in seconds for the thread to begin running. Zero for child threads, which start immediately.

      format: double

  - `status: BetaManagedAgentsSessionThreadStatus`

    Current execution status of the thread.

    - `"running"`

    - `"idle"`

    - `"rescheduling"`

    - `"terminated"`

  - `updated_at: string`

    When the thread was last updated.

    format: date-time

  - `usage: BetaManagedAgentsSessionThreadUsage or null`

    Cumulative token usage for this thread. Null until the thread first runs.

    - `active_seconds: optional number`

      Cumulative time in seconds this thread spent in running status. Equal to `stats.active_seconds`; surfaced here so a thread's usage carries every quantity its cost is priced on.

      format: double

    - `cache_creation: optional BetaManagedAgentsCacheCreationUsage`

      Tokens used to create prompt cache entries, broken down by cache TTL.

      - `ephemeral_1h_input_tokens: optional number`

        Tokens used to create 1-hour ephemeral cache entries.

        format: int64

      - `ephemeral_5m_input_tokens: optional number`

        Tokens used to create 5-minute ephemeral cache entries.

        format: int64

    - `cache_read_input_tokens: optional number`

      Total tokens read from prompt cache.

      format: int64

    - `input_tokens: optional number`

      Total input tokens consumed across all turns.

      format: int64

    - `list_cost: optional BetaMonetaryAmount or null`

      Cumulative list cost of this thread across all turns, priced at public list rates. Absent until cost tracking is available for the thread. Each figure is rounded to the nearest cent independently and the session's aggregate `usage.list_cost` additionally includes session runtime, so per-thread costs do not sum exactly to the session figure; the session figure is authoritative and is what a budget is enforced against.

      - `amount: string`

        Amount in minor units of the currency, as an integer decimal string with no leading zeros: "2500" is $25.00 and "50" is fifty cents. A string rather than a number so no float rounding is ever applied.

        maxLength: 19, pattern: ^(0|[1-9]\d*)$

      - `currency: BetaCurrency`

        Uppercase ISO-4217 currency code. `USD` is the only currency currently supported; the accepted set is closed and grows only when a new currency is priced.

    - `output_tokens: optional number`

      Total output tokens generated across all turns.

      format: int64

    - `server_tool_use: optional BetaManagedAgentsServerToolUsage or null`

      Cumulative server-executed tool usage across all turns of this thread. Absent until server-tool tracking is available for the thread.

      - `web_fetch_requests: optional number`

        Number of server-executed web fetch requests.

        format: int32

      - `web_search_requests: optional number`

        Number of server-executed web search requests.

        format: int32

#### Example

```bash
curl https://bedrock.$AWS_REGION.amazonaws.com/anthropic/v1/sessions/$SESSION_ID/threads/$THREAD_ID \
    -H 'anthropic-version: 2026-10-21' \
    -H 'anthropic-beta: managed-agents-2026-04-01' \
    --aws-sigv4 "aws:amz:$AWS_REGION:bedrock" \
    --user "$AWS_ACCESS_KEY_ID:$AWS_SECRET_ACCESS_KEY" \
    -H "x-amz-security-token: $AWS_SESSION_TOKEN"
```

##### Response (200)

```json
{
  "id": "sthr_011CZkZVWa6oJjw1rgXZpnBt",
  "agent": {
    "id": "agent_011CZkYqphY8vELVzwCUpqiQ",
    "description": "A focused research subagent.",
    "mcp_servers": [],
    "model": {
      "id": "us.anthropic.claude-sonnet-5-5",
      "effort": {
        "type": "low"
      },
      "inference_geo": "inference_geo",
      "speed": "standard"
    },
    "name": "Researcher",
    "skills": [],
    "system": "You are a research subagent that gathers and summarises sources for the coordinating agent.",
    "tools": [
      {
        "configs": [],
        "default_config": {
          "enabled": true,
          "permission_policy": {
            "type": "always_ask"
          }
        },
        "type": "agent_toolset_20260401"
      }
    ],
    "type": "agent",
    "version": 1
  },
  "archived_at": null,
  "created_at": "2026-03-15T10:00:00Z",
  "parent_thread_id": null,
  "session_id": "sesn_011CZkZAtmR3yMPDzynEDxu7",
  "stats": {
    "active_seconds": 0,
    "duration_seconds": 0,
    "startup_seconds": 0
  },
  "status": "idle",
  "type": "session_thread",
  "updated_at": "2026-03-15T10:00:00Z",
  "usage": {
    "active_seconds": 0,
    "cache_creation": {
      "ephemeral_1h_input_tokens": 0,
      "ephemeral_5m_input_tokens": 0
    },
    "cache_read_input_tokens": 0,
    "input_tokens": 0,
    "list_cost": {
      "amount": "2500",
      "currency": "USD"
    },
    "output_tokens": 0,
    "server_tool_use": {
      "web_fetch_requests": 0,
      "web_search_requests": 3
    }
  }
}
```

### Archive Session Thread

**POST** `/anthropic/v1/sessions/{session_id}/threads/{thread_id}/archive`

Archive Session Thread

#### Path parameters

- `session_id: string`

  Unique identifier of the session the thread belongs to.

- `thread_id: string`

  Unique identifier of the thread to archive.

#### Headers

- `"anthropic-version": optional string`

  The version of the Claude API you want to use.

  Read more about versioning and our version history [here](https://platform.claude.com/docs/en/api/versioning?sdk=http).

- `"anthropic-beta": optional array of AnthropicBeta`

  This endpoint is in beta: requests must send `managed-agents-2026-04-01` in this header.

  - `string`

  - `"computer-use-2024-10-22"`

  - `"computer-use-2025-01-24"`

  - `"output-128k-2025-02-19"`

  - `"mcp-client-2025-04-04"`

  - `"mcp-client-2025-11-20"`

  - `"dev-full-thinking-2025-05-14"`

  - `"interleaved-thinking-2025-05-14"`

  - `"code-execution-2025-05-22"`

  - `"context-1m-2025-08-07"`

  - `"context-management-2025-06-27"`

  - `"model-context-window-exceeded-2025-08-26"`

  - `"fast-mode-2026-02-01"`

  - `"output-300k-2026-03-24"`

  - `"user-profiles-2026-03-24"`

  - `"user-profiles-2026-08-18"`

  - `"user-profiles-2026-09-04"`

  - `"advisor-tool-2026-03-01"`

  - `"managed-agents-2026-04-01"`

  - `"dreaming-2026-04-21"`

  - `"thinking-token-count-2026-05-13"`

  - `"server-side-fallback-2026-06-01"`

  - `"server-side-fallback-2026-07-01"`

  - `"fallback-credit-2026-06-01"`

  - `"fallback-credit-2026-07-01"`

  - `"agent-memory-2026-07-22"`

  - `"mid-conversation-tool-changes-2026-07-01"`

  - `"compact-2026-01-12"`

  - `"computer-use-2025-11-24"`

  - `"mcp-tunnels-2026-06-22"`

  - `"structured-outputs-2025-11-13"`

  - `"task-budgets-2026-03-13"`

  - `"thinking-display-updates-2026-08-18"`

  - `"mid-conversation-output-config-2026-07-01"`

  - `"thinking-binding-controls-2026-08-01"`

  - `"mid-conversation-system-clear-at-2026-08-21"`

  - `"compact-2026-09-04"`

  - `"inline-tools-2026-09-15"`

  - `"mcp-client-2026-09-15"`

  - `"ce-plugins-2026-09-01"`

  - `"spend-limit-reads-2026-09-26"`

  - `"telemetry-destinations-2026-08-11"`

  - `"webhooks-2026-10-07"`

  - `"admin-user-sign-out-2026-10-08"`

  - `"message-threads-2026-08-12"`

  - `"analytics-usage-cost-2026-08-24"`

  - `"experimental-claude-tag-2026-10-21"`

  - `"admin-ip-allowlist-2026-10-22"`

  - `"ce-claude-code-managed-settings-2026-10-06"`

  - `"ce-connectors-2026-09-16"`

  - `"ce-project-tags-2026-10-09"`

  - `"efs-2026-10-01"`

  - `"google-managed-data-controls-2026-09-01"`

  - `"mcp-client-2026-11-21"`

  - `"platform-efs-attestation-2026-11-05"`

  - `"resumption-2026-10-08"`

  - `"thinking-display-titles-2026-12-01"`

  - `"user-profiles-billing-2026-10-01"`

#### Returns

- `BetaManagedAgentsBedrockSessionThread object`

  An execution thread within a `session` on Amazon Bedrock. Each session has one primary thread plus zero or more child threads.

  - `type: "session_thread"`

  - `id: string`

    Unique identifier for this thread.

    pattern: ^sthr_(local_)?01[1-9A-HJ-NP-Za-km-z]{22}$

  - `agent: BetaManagedAgentsBedrockSessionThreadAgentEntry`

    Resolved agent definition for this thread. Snapshot of the agent at thread creation time.

    - `BetaManagedAgentsBedrockSessionThreadAgent object`

      Resolved `agent` definition for a single `session_thread` on Amazon Bedrock. Snapshot of the agent at thread creation time. The multiagent roster is not repeated here; read it from the session's `agent`.

      - `type: "agent"`

      - `id: string`

        Unique identifier of the agent.

      - `description: string or null`

        Description of what the agent does. Null if unset.

      - `mcp_servers: array of BetaManagedAgentsGatewayMCPServer`

        MCP servers the agent connects to.

        - `BetaManagedAgentsAWSAgentCoreGatewayMCPServer object`

          MCP server connection through an Amazon Bedrock AgentCore gateway as returned in API responses.

          - `type: "aws_agentcore_gateway"`

          - `gateway_arn: string`

            ARN of the gateway.

          - `name: string`

            Unique name of this server, referenced by mcp_toolset configurations.

      - `model: BetaManagedAgentsModelConfig`

        Model the agent uses.

        - `id: BetaManagedAgentsModel`

          The model that will power your agent.

          See [models](https://docs.anthropic.com/en/docs/models-overview) for additional details and options.

          - `"claude-opus-5-6"`

            Powerful intelligence for coding, knowledge work, and long-running agents

          - `"claude-sonnet-5-6"`

            Efficient model for coding and agents

          - `"claude-fable-5-2"`

            Built for the most ambitious work in coding, enterprise workflows, and the sciences

          - `"claude-haiku-5-5"`

            Fastest model for high-volume, real-time tasks

          - `"claude-sonnet-5-5"`

            Efficient model for coding and agents

          - `"claude-opus-5-5"`

            Powerful intelligence for coding, knowledge work, and long-running agents

          - `"claude-fable-5-1"`

            Frontier intelligence for ambitious tasks across coding, scientific discovery, and enterprise workflows

          - `"claude-sonnet-5"`

            Efficient model for coding and agents

          - `"claude-fable-5"`

            Next generation of intelligence for the hardest knowledge work and coding problems

          - `"claude-opus-5"`

            Powerful intelligence for long-running agents and coding

          - `"claude-opus-4-8"`

            Powerful intelligence for long-running agents and coding

          - `"claude-opus-4-7"`

            Powerful intelligence for long-running agents and coding

          - `"claude-opus-4-6"`

            Powerful intelligence for long-running agents and coding

          - `"claude-sonnet-4-6"`

            Best combination of speed and intelligence

          - `"claude-haiku-4-5"`

          - `"claude-haiku-4-5-20251001"`

          - `"claude-opus-4-5"`

            **Deprecated**: Will reach end-of-life on January 22, 2027. Please migrate to claude-opus-5-5. Visit https://docs.anthropic.com/en/docs/resources/model-deprecations for more information.

            Powerful intelligence for long-running agents and coding

          - `"claude-opus-4-5-20251101"`

            **Deprecated**: Will reach end-of-life on January 22, 2027. Please migrate to claude-opus-5-5. Visit https://docs.anthropic.com/en/docs/resources/model-deprecations for more information.

            Powerful intelligence for long-running agents and coding

          - `string`

        - `effort: optional BetaManagedAgentsEffortLow or BetaManagedAgentsEffortMedium or BetaManagedAgentsEffortHigh or 2 more`

          How hard Claude works on each inference call. One of `low`, `medium`, `high`, `xhigh`, `max`. Always present; resolved to the per-model default at save time when not supplied.

          - `BetaManagedAgentsEffortLow object`

            Low effort. Favors latency over reasoning depth.

            - `type: "low"`

          - `BetaManagedAgentsEffortMedium object`

            Medium effort. Balances latency and reasoning depth.

            - `type: "medium"`

          - `BetaManagedAgentsEffortHigh object`

            High effort. Favors reasoning depth.

            - `type: "high"`

          - `BetaManagedAgentsEffortXHigh object`

            Extra-high effort. Not all models accept this level.

            - `type: "xhigh"`

          - `BetaManagedAgentsEffortMax object`

            Maximum effort. Favors reasoning depth over latency.

            - `type: "max"`

        - `inference_geo: optional string`

          Geographic region for model inference. When unset, requests fall through to the workspace's default_inference_geo.

        - `speed: optional "standard" or "fast"`

          Inference speed mode. `fast` provides significantly faster output token generation at premium pricing. Defaults to `standard`. Not all models support `fast`; invalid combinations are rejected at create time.

          - `"standard"`

          - `"fast"`

      - `name: string`

        Human-readable name of the agent.

      - `skills: array of BetaManagedAgentsSandboxSkill`

        Folders of skills available to the agent, with `{session_id}` filled in.

        - `BetaManagedAgentsSandboxPathSkill object`

          A folder in the session's sandbox that contains skills, as returned in API responses.

          - `type: "sandbox_path"`

          - `path: string`

            Absolute path of the folder.

        - `BetaManagedAgentsS3MountSkill object`

          An S3 folder that contains skills, as returned in API responses.

          - `type: "s3_mount"`

          - `mount_path: string`

            Where the folder is mounted in the sandbox.

          - `region: string`

            AWS Region of the bucket.

          - `s3_uri: string`

            The S3 folder, with exactly one trailing `/`. `{session_id}` is returned as written.

      - `system: string or null`

        System prompt. Null if unset.

      - `tools: array of BetaManagedAgentsBedrockAgentTool`

        Tool configurations available to the agent.

        - `BetaManagedAgentsAgentToolset20260401 object`

          - `type: "agent_toolset_20260401"`

          - `configs: array of BetaManagedAgentsAgentToolConfig`

            - `BetaManagedAgentsBashToolConfig object`

              Configuration for the bash tool.

              - `type: "bash"`

              - `enabled: boolean`

              - `name: "bash"`

              - `permission_policy: BetaManagedAgentsAlwaysAllowPolicy or BetaManagedAgentsAlwaysAskPolicy or BetaManagedAgentsAutoPolicy`

                Permission policy for tool execution.

                - `BetaManagedAgentsAlwaysAllowPolicy object`

                  Tool calls are automatically approved without user confirmation.

                  - `type: "always_allow"`

                - `BetaManagedAgentsAlwaysAskPolicy object`

                  Tool calls require user confirmation before execution.

                  - `type: "always_ask"`

                - `BetaManagedAgentsAutoPolicy object`

                  The server decides each tool call individually: it judges, from the tool, its input, and the session content so far, whether the call is safe to execute or high-risk, and evaluates it to allow when judged safe and to deny when judged high-risk. A call the server cannot reach a judgement on evaluates to ask, or for some causes to deny, for example when the organization is out of credits or has reached a spend limit.

                  - `type: "auto"`

            - `BetaManagedAgentsEditToolConfig object`

              Configuration for the edit tool.

              - `type: "edit"`

              - `enabled: boolean`

              - `name: "edit"`

              - `permission_policy: BetaManagedAgentsAlwaysAllowPolicy or BetaManagedAgentsAlwaysAskPolicy or BetaManagedAgentsAutoPolicy`

                Permission policy for tool execution.

                - `BetaManagedAgentsAlwaysAllowPolicy object`

                  Tool calls are automatically approved without user confirmation.

                - `BetaManagedAgentsAlwaysAskPolicy object`

                  Tool calls require user confirmation before execution.

                - `BetaManagedAgentsAutoPolicy object`

                  The server decides each tool call individually: it judges, from the tool, its input, and the session content so far, whether the call is safe to execute or high-risk, and evaluates it to allow when judged safe and to deny when judged high-risk. A call the server cannot reach a judgement on evaluates to ask, or for some causes to deny, for example when the organization is out of credits or has reached a spend limit.

            - `BetaManagedAgentsReadToolConfig object`

              Configuration for the read tool.

              - `type: "read"`

              - `enabled: boolean`

              - `name: "read"`

              - `permission_policy: BetaManagedAgentsAlwaysAllowPolicy or BetaManagedAgentsAlwaysAskPolicy or BetaManagedAgentsAutoPolicy`

                Permission policy for tool execution.

                - `BetaManagedAgentsAlwaysAllowPolicy object`

                  Tool calls are automatically approved without user confirmation.

                - `BetaManagedAgentsAlwaysAskPolicy object`

                  Tool calls require user confirmation before execution.

                - `BetaManagedAgentsAutoPolicy object`

                  The server decides each tool call individually: it judges, from the tool, its input, and the session content so far, whether the call is safe to execute or high-risk, and evaluates it to allow when judged safe and to deny when judged high-risk. A call the server cannot reach a judgement on evaluates to ask, or for some causes to deny, for example when the organization is out of credits or has reached a spend limit.

            - `BetaManagedAgentsWriteToolConfig object`

              Configuration for the write tool.

              - `type: "write"`

              - `enabled: boolean`

              - `name: "write"`

              - `permission_policy: BetaManagedAgentsAlwaysAllowPolicy or BetaManagedAgentsAlwaysAskPolicy or BetaManagedAgentsAutoPolicy`

                Permission policy for tool execution.

                - `BetaManagedAgentsAlwaysAllowPolicy object`

                  Tool calls are automatically approved without user confirmation.

                - `BetaManagedAgentsAlwaysAskPolicy object`

                  Tool calls require user confirmation before execution.

                - `BetaManagedAgentsAutoPolicy object`

                  The server decides each tool call individually: it judges, from the tool, its input, and the session content so far, whether the call is safe to execute or high-risk, and evaluates it to allow when judged safe and to deny when judged high-risk. A call the server cannot reach a judgement on evaluates to ask, or for some causes to deny, for example when the organization is out of credits or has reached a spend limit.

            - `BetaManagedAgentsGlobToolConfig object`

              Configuration for the glob tool.

              - `type: "glob"`

              - `enabled: boolean`

              - `name: "glob"`

              - `permission_policy: BetaManagedAgentsAlwaysAllowPolicy or BetaManagedAgentsAlwaysAskPolicy or BetaManagedAgentsAutoPolicy`

                Permission policy for tool execution.

                - `BetaManagedAgentsAlwaysAllowPolicy object`

                  Tool calls are automatically approved without user confirmation.

                - `BetaManagedAgentsAlwaysAskPolicy object`

                  Tool calls require user confirmation before execution.

                - `BetaManagedAgentsAutoPolicy object`

                  The server decides each tool call individually: it judges, from the tool, its input, and the session content so far, whether the call is safe to execute or high-risk, and evaluates it to allow when judged safe and to deny when judged high-risk. A call the server cannot reach a judgement on evaluates to ask, or for some causes to deny, for example when the organization is out of credits or has reached a spend limit.

            - `BetaManagedAgentsGrepToolConfig object`

              Configuration for the grep tool.

              - `type: "grep"`

              - `enabled: boolean`

              - `name: "grep"`

              - `permission_policy: BetaManagedAgentsAlwaysAllowPolicy or BetaManagedAgentsAlwaysAskPolicy or BetaManagedAgentsAutoPolicy`

                Permission policy for tool execution.

                - `BetaManagedAgentsAlwaysAllowPolicy object`

                  Tool calls are automatically approved without user confirmation.

                - `BetaManagedAgentsAlwaysAskPolicy object`

                  Tool calls require user confirmation before execution.

                - `BetaManagedAgentsAutoPolicy object`

                  The server decides each tool call individually: it judges, from the tool, its input, and the session content so far, whether the call is safe to execute or high-risk, and evaluates it to allow when judged safe and to deny when judged high-risk. A call the server cannot reach a judgement on evaluates to ask, or for some causes to deny, for example when the organization is out of credits or has reached a spend limit.

            - `BetaManagedAgentsWebFetchToolConfig object`

              Configuration for the web_fetch tool.

              - `type: "web_fetch"`

              - `enabled: boolean`

              - `name: "web_fetch"`

              - `permission_policy: BetaManagedAgentsAlwaysAllowPolicy or BetaManagedAgentsAlwaysAskPolicy or BetaManagedAgentsAutoPolicy`

                Permission policy for tool execution.

                - `BetaManagedAgentsAlwaysAllowPolicy object`

                  Tool calls are automatically approved without user confirmation.

                - `BetaManagedAgentsAlwaysAskPolicy object`

                  Tool calls require user confirmation before execution.

                - `BetaManagedAgentsAutoPolicy object`

                  The server decides each tool call individually: it judges, from the tool, its input, and the session content so far, whether the call is safe to execute or high-risk, and evaluates it to allow when judged safe and to deny when judged high-risk. A call the server cannot reach a judgement on evaluates to ask, or for some causes to deny, for example when the organization is out of credits or has reached a spend limit.

              - `url_sources: BetaManagedAgentsWebFetchURLSources or null`

                Which sources contribute URLs the tool may fetch, always in the object form. Null when not set, which allows every source.

                - `client_tool_results: BetaManagedAgentsWebFetchURLSourceToolFilter or null`

                  Which custom tools' results contribute URLs that may be fetched. Null when not set, which allows every custom tool's results.

                  - `BetaManagedAgentsWebFetchURLSourceAll object`

                    Every URL from this source may be fetched. This is the default.

                    - `type: "all"`

                  - `BetaManagedAgentsWebFetchURLSourceNone object`

                    This source contributes no URLs that may be fetched.

                    - `type: "none"`

                  - `BetaManagedAgentsWebFetchURLSourceOnly object`

                    Only the named tools' results contribute URLs that may be fetched.

                    - `type: "only"`

                    - `tools: array of BetaManagedAgentsWebFetchURLSourceToolReference`

                      The tools whose results contribute. Between 1 and 128 entries, each with a different name. An empty list is rejected; use "none" to allow no tool's results.

                      - `type: "tool_reference"`

                        Must be "tool_reference".

                      - `name: string`

                        Name of the tool. Compared exactly, so upper and lower case letters are different.

                        minLength: 1, maxLength: 128

                  - `BetaManagedAgentsWebFetchURLSourceExcept object`

                    Every tool's results contribute URLs that may be fetched, except the named tools' results.

                    - `type: "except"`

                    - `tools: array of BetaManagedAgentsWebFetchURLSourceToolReference`

                      The tools whose results do not contribute. Between 1 and 128 entries, each with a different name. An empty list is rejected; use "all" to leave out no tool's results.

                      - `type: "tool_reference"`

                        Must be "tool_reference".

                      - `name: string`

                        Name of the tool. Compared exactly, so upper and lower case letters are different.

                        minLength: 1, maxLength: 128

                - `server_tool_results: BetaManagedAgentsWebFetchURLSourceToolFilter or null`

                  Which of the web_search and web_fetch tools' results contribute URLs that may be fetched. Null when not set, which allows both.

                - `user_input: BetaManagedAgentsWebFetchURLSourceUserInput or null`

                  Whether URLs in the text of user messages may be fetched. Null when not set, which allows them.

                  - `BetaManagedAgentsWebFetchURLSourceAll object`

                    Every URL from this source may be fetched. This is the default.

                  - `BetaManagedAgentsWebFetchURLSourceNone object`

                    This source contributes no URLs that may be fetched.

              - `allowed_domains: optional array of string`

              - `blocked_domains: optional array of string`

              - `max_content_tokens: optional number or null`

                format: int32

            - `BetaManagedAgentsWebSearchToolConfig object`

              Configuration for the web_search tool.

              - `type: "web_search"`

              - `enabled: boolean`

              - `name: "web_search"`

              - `permission_policy: BetaManagedAgentsAlwaysAllowPolicy or BetaManagedAgentsAlwaysAskPolicy or BetaManagedAgentsAutoPolicy`

                Permission policy for tool execution.

                - `BetaManagedAgentsAlwaysAllowPolicy object`

                  Tool calls are automatically approved without user confirmation.

                - `BetaManagedAgentsAlwaysAskPolicy object`

                  Tool calls require user confirmation before execution.

                - `BetaManagedAgentsAutoPolicy object`

                  The server decides each tool call individually: it judges, from the tool, its input, and the session content so far, whether the call is safe to execute or high-risk, and evaluates it to allow when judged safe and to deny when judged high-risk. A call the server cannot reach a judgement on evaluates to ask, or for some causes to deny, for example when the organization is out of credits or has reached a spend limit.

              - `allowed_domains: optional array of string`

              - `blocked_domains: optional array of string`

              - `user_location: optional BetaManagedAgentsUserLocation or null`

                Approximate user location for search result localization.

                - `type: "approximate"`

                  Location precision. Only "approximate" is supported.

                - `city: optional string or null`

                  City name.

                  minLength: 1, maxLength: 255

                - `country: optional string or null`

                  Two-letter ISO 3166-1 country code, uppercase.

                  pattern: ^[A-Z]{2}$

                - `region: optional string or null`

                  Region or state name.

                  minLength: 1, maxLength: 255

                - `timezone: optional string or null`

                  IANA timezone identifier, e.g. "America/Los_Angeles".

                  minLength: 1, maxLength: 255

          - `default_config: BetaManagedAgentsAgentToolsetDefaultConfig`

            Resolved default configuration for agent tools.

            - `enabled: boolean`

            - `permission_policy: BetaManagedAgentsAlwaysAllowPolicy or BetaManagedAgentsAlwaysAskPolicy or BetaManagedAgentsAutoPolicy`

              Permission policy for tool execution.

              - `BetaManagedAgentsAlwaysAllowPolicy object`

                Tool calls are automatically approved without user confirmation.

              - `BetaManagedAgentsAlwaysAskPolicy object`

                Tool calls require user confirmation before execution.

              - `BetaManagedAgentsAutoPolicy object`

                The server decides each tool call individually: it judges, from the tool, its input, and the session content so far, whether the call is safe to execute or high-risk, and evaluates it to allow when judged safe and to deny when judged high-risk. A call the server cannot reach a judgement on evaluates to ask, or for some causes to deny, for example when the organization is out of credits or has reached a spend limit.

        - `BetaManagedAgentsMCPToolset object`

          - `type: "mcp_toolset"`

          - `configs: array of BetaManagedAgentsMCPToolConfig`

            - `enabled: boolean`

            - `name: string`

            - `permission_policy: BetaManagedAgentsAlwaysAllowPolicy or BetaManagedAgentsAlwaysAskPolicy or BetaManagedAgentsAutoPolicy`

              Permission policy for tool execution.

              - `BetaManagedAgentsAlwaysAllowPolicy object`

                Tool calls are automatically approved without user confirmation.

              - `BetaManagedAgentsAlwaysAskPolicy object`

                Tool calls require user confirmation before execution.

              - `BetaManagedAgentsAutoPolicy object`

                The server decides each tool call individually: it judges, from the tool, its input, and the session content so far, whether the call is safe to execute or high-risk, and evaluates it to allow when judged safe and to deny when judged high-risk. A call the server cannot reach a judgement on evaluates to ask, or for some causes to deny, for example when the organization is out of credits or has reached a spend limit.

          - `default_config: BetaManagedAgentsMCPToolsetDefaultConfig`

            Resolved default configuration for all tools from an MCP server.

            - `enabled: boolean`

            - `permission_policy: BetaManagedAgentsAlwaysAllowPolicy or BetaManagedAgentsAlwaysAskPolicy or BetaManagedAgentsAutoPolicy`

              Permission policy for tool execution.

              - `BetaManagedAgentsAlwaysAllowPolicy object`

                Tool calls are automatically approved without user confirmation.

              - `BetaManagedAgentsAlwaysAskPolicy object`

                Tool calls require user confirmation before execution.

              - `BetaManagedAgentsAutoPolicy object`

                The server decides each tool call individually: it judges, from the tool, its input, and the session content so far, whether the call is safe to execute or high-risk, and evaluates it to allow when judged safe and to deny when judged high-risk. A call the server cannot reach a judgement on evaluates to ask, or for some causes to deny, for example when the organization is out of credits or has reached a spend limit.

          - `mcp_server_name: string`

        - `BetaManagedAgentsCustomTool object`

          A custom tool as returned in API responses.

          - `type: "custom"`

          - `description: string`

          - `input_schema: BetaManagedAgentsCustomToolInputSchema`

            JSON Schema for custom tool input parameters.

            - `type: "object"`

            - `properties: optional map[unknown] or null`

            - `required: optional array of string or null`

          - `name: string`

          - `permission_policy: optional BetaManagedAgentsAlwaysAllowPolicy or BetaManagedAgentsAlwaysAskPolicy or BetaManagedAgentsAutoPolicy`

            Permission policy for this tool. Can be absent when none was set, which means always_allow.

            - `BetaManagedAgentsAlwaysAllowPolicy object`

              Tool calls are automatically approved without user confirmation.

            - `BetaManagedAgentsAlwaysAskPolicy object`

              Tool calls require user confirmation before execution.

            - `BetaManagedAgentsAutoPolicy object`

              The server decides each tool call individually: it judges, from the tool, its input, and the session content so far, whether the call is safe to execute or high-risk, and evaluates it to allow when judged safe and to deny when judged high-risk. A call the server cannot reach a judgement on evaluates to ask, or for some causes to deny, for example when the organization is out of credits or has reached a spend limit.

        - `BetaManagedAgentsMemoryToolset20261030 object`

          The memory toolset of an agent, with every default filled in.

          - `type: "memory_toolset_20261030"`

          - `configs: array of BetaManagedAgentsMemoryToolConfig`

            The entries the request sent, in its order. Empty if it sent none.

            - `type: BetaManagedAgentsMemoryToolName`

              The same value as `name`.

              - `"memory_list"`

              - `"memory_read"`

              - `"memory_search"`

              - `"memory_write"`

              - `"memory_str_replace"`

              - `"memory_append"`

              - `"memory_delete"`

            - `enabled: boolean`

            - `name: BetaManagedAgentsMemoryToolName`

              Memory tool identifier. `memory_list`, `memory_read` and `memory_search` read. `memory_write`, `memory_str_replace`, `memory_append` and `memory_delete` write.

            - `permission_policy: BetaManagedAgentsAlwaysAllowPolicy or BetaManagedAgentsAlwaysAskPolicy or BetaManagedAgentsAutoPolicy`

              Permission policy for tool execution.

              - `BetaManagedAgentsAlwaysAllowPolicy object`

                Tool calls are automatically approved without user confirmation.

              - `BetaManagedAgentsAlwaysAskPolicy object`

                Tool calls require user confirmation before execution.

              - `BetaManagedAgentsAutoPolicy object`

                The server decides each tool call individually: it judges, from the tool, its input, and the session content so far, whether the call is safe to execute or high-risk, and evaluates it to allow when judged safe and to deny when judged high-risk. A call the server cannot reach a judgement on evaluates to ask, or for some causes to deny, for example when the organization is out of credits or has reached a spend limit.

          - `default_config: BetaManagedAgentsAgentToolsetDefaultConfig`

            Resolved default configuration for agent tools.

      - `version: number`

        Version of the agent the snapshot was taken from.

        format: int32

  - `archived_at: string or null`

    When the thread was archived. Null if not archived.

    format: date-time

  - `created_at: string`

    When the thread was created.

    format: date-time

  - `parent_thread_id: string or null`

    Parent thread that spawned this thread. Null for the primary thread.

    pattern: ^sthr_(local_)?01[1-9A-HJ-NP-Za-km-z]{22}$

  - `session_id: string`

    The session this thread belongs to.

  - `stats: BetaManagedAgentsSessionThreadStats or null`

    Timing statistics for this thread. Null until the thread first runs.

    - `active_seconds: optional number`

      Cumulative time in seconds the thread spent actively running. Excludes idle time.

      format: double

    - `duration_seconds: optional number`

      Elapsed time since thread creation in seconds. For archived threads, frozen at the final update.

      format: double

    - `startup_seconds: optional number`

      Time in seconds for the thread to begin running. Zero for child threads, which start immediately.

      format: double

  - `status: BetaManagedAgentsSessionThreadStatus`

    Current execution status of the thread.

    - `"running"`

    - `"idle"`

    - `"rescheduling"`

    - `"terminated"`

  - `updated_at: string`

    When the thread was last updated.

    format: date-time

  - `usage: BetaManagedAgentsSessionThreadUsage or null`

    Cumulative token usage for this thread. Null until the thread first runs.

    - `active_seconds: optional number`

      Cumulative time in seconds this thread spent in running status. Equal to `stats.active_seconds`; surfaced here so a thread's usage carries every quantity its cost is priced on.

      format: double

    - `cache_creation: optional BetaManagedAgentsCacheCreationUsage`

      Tokens used to create prompt cache entries, broken down by cache TTL.

      - `ephemeral_1h_input_tokens: optional number`

        Tokens used to create 1-hour ephemeral cache entries.

        format: int64

      - `ephemeral_5m_input_tokens: optional number`

        Tokens used to create 5-minute ephemeral cache entries.

        format: int64

    - `cache_read_input_tokens: optional number`

      Total tokens read from prompt cache.

      format: int64

    - `input_tokens: optional number`

      Total input tokens consumed across all turns.

      format: int64

    - `list_cost: optional BetaMonetaryAmount or null`

      Cumulative list cost of this thread across all turns, priced at public list rates. Absent until cost tracking is available for the thread. Each figure is rounded to the nearest cent independently and the session's aggregate `usage.list_cost` additionally includes session runtime, so per-thread costs do not sum exactly to the session figure; the session figure is authoritative and is what a budget is enforced against.

      - `amount: string`

        Amount in minor units of the currency, as an integer decimal string with no leading zeros: "2500" is $25.00 and "50" is fifty cents. A string rather than a number so no float rounding is ever applied.

        maxLength: 19, pattern: ^(0|[1-9]\d*)$

      - `currency: BetaCurrency`

        Uppercase ISO-4217 currency code. `USD` is the only currency currently supported; the accepted set is closed and grows only when a new currency is priced.

    - `output_tokens: optional number`

      Total output tokens generated across all turns.

      format: int64

    - `server_tool_use: optional BetaManagedAgentsServerToolUsage or null`

      Cumulative server-executed tool usage across all turns of this thread. Absent until server-tool tracking is available for the thread.

      - `web_fetch_requests: optional number`

        Number of server-executed web fetch requests.

        format: int32

      - `web_search_requests: optional number`

        Number of server-executed web search requests.

        format: int32

#### Example

```bash
curl https://bedrock.$AWS_REGION.amazonaws.com/anthropic/v1/sessions/$SESSION_ID/threads/$THREAD_ID/archive \
    -X POST \
    -H 'anthropic-version: 2026-10-21' \
    -H 'anthropic-beta: managed-agents-2026-04-01' \
    --aws-sigv4 "aws:amz:$AWS_REGION:bedrock" \
    --user "$AWS_ACCESS_KEY_ID:$AWS_SECRET_ACCESS_KEY" \
    -H "x-amz-security-token: $AWS_SESSION_TOKEN"
```

##### Response (200)

```json
{
  "id": "sthr_011CZkZVWa6oJjw1rgXZpnBt",
  "agent": {
    "id": "agent_011CZkYqphY8vELVzwCUpqiQ",
    "description": "A focused research subagent.",
    "mcp_servers": [],
    "model": {
      "id": "us.anthropic.claude-sonnet-5-5",
      "effort": {
        "type": "low"
      },
      "inference_geo": "inference_geo",
      "speed": "standard"
    },
    "name": "Researcher",
    "skills": [],
    "system": "You are a research subagent that gathers and summarises sources for the coordinating agent.",
    "tools": [
      {
        "configs": [],
        "default_config": {
          "enabled": true,
          "permission_policy": {
            "type": "always_ask"
          }
        },
        "type": "agent_toolset_20260401"
      }
    ],
    "type": "agent",
    "version": 1
  },
  "archived_at": null,
  "created_at": "2026-03-15T10:00:00Z",
  "parent_thread_id": null,
  "session_id": "sesn_011CZkZAtmR3yMPDzynEDxu7",
  "stats": {
    "active_seconds": 0,
    "duration_seconds": 0,
    "startup_seconds": 0
  },
  "status": "idle",
  "type": "session_thread",
  "updated_at": "2026-03-15T10:00:00Z",
  "usage": {
    "active_seconds": 0,
    "cache_creation": {
      "ephemeral_1h_input_tokens": 0,
      "ephemeral_5m_input_tokens": 0
    },
    "cache_read_input_tokens": 0,
    "input_tokens": 0,
    "list_cost": {
      "amount": "2500",
      "currency": "USD"
    },
    "output_tokens": 0,
    "server_tool_use": {
      "web_fetch_requests": 0,
      "web_search_requests": 3
    }
  }
}
```

## Beta › Bedrock › Sessions › Threads › Events

### List Session Thread Events

**GET** `/anthropic/v1/sessions/{session_id}/threads/{thread_id}/events`

Lists the thread's events. The result of a built-in tool call can be a `user.tool_result` event or an `agent.tool_result` event, so handle both.

#### Path parameters

- `session_id: string`

  Unique identifier of the session the thread belongs to.

- `thread_id: string`

  Thread ID to list events for.

#### Query parameters

- `limit: optional number`

  Maximum results per page. Default 1000, maximum 1000.

  format: int32, maximum: 1000

- `page: optional string`

  Opaque pagination cursor from a previous response's `next_page`. Forward-only.

#### Headers

- `"anthropic-version": optional string`

  The version of the Claude API you want to use.

  Read more about versioning and our version history [here](https://platform.claude.com/docs/en/api/versioning?sdk=http).

- `"anthropic-beta": optional array of AnthropicBeta`

  This endpoint is in beta: requests must send `managed-agents-2026-04-01` in this header.

  - `string`

  - `"computer-use-2024-10-22"`

  - `"computer-use-2025-01-24"`

  - `"output-128k-2025-02-19"`

  - `"mcp-client-2025-04-04"`

  - `"mcp-client-2025-11-20"`

  - `"dev-full-thinking-2025-05-14"`

  - `"interleaved-thinking-2025-05-14"`

  - `"code-execution-2025-05-22"`

  - `"context-1m-2025-08-07"`

  - `"context-management-2025-06-27"`

  - `"model-context-window-exceeded-2025-08-26"`

  - `"fast-mode-2026-02-01"`

  - `"output-300k-2026-03-24"`

  - `"user-profiles-2026-03-24"`

  - `"user-profiles-2026-08-18"`

  - `"user-profiles-2026-09-04"`

  - `"advisor-tool-2026-03-01"`

  - `"managed-agents-2026-04-01"`

  - `"dreaming-2026-04-21"`

  - `"thinking-token-count-2026-05-13"`

  - `"server-side-fallback-2026-06-01"`

  - `"server-side-fallback-2026-07-01"`

  - `"fallback-credit-2026-06-01"`

  - `"fallback-credit-2026-07-01"`

  - `"agent-memory-2026-07-22"`

  - `"mid-conversation-tool-changes-2026-07-01"`

  - `"compact-2026-01-12"`

  - `"computer-use-2025-11-24"`

  - `"mcp-tunnels-2026-06-22"`

  - `"structured-outputs-2025-11-13"`

  - `"task-budgets-2026-03-13"`

  - `"thinking-display-updates-2026-08-18"`

  - `"mid-conversation-output-config-2026-07-01"`

  - `"thinking-binding-controls-2026-08-01"`

  - `"mid-conversation-system-clear-at-2026-08-21"`

  - `"compact-2026-09-04"`

  - `"inline-tools-2026-09-15"`

  - `"mcp-client-2026-09-15"`

  - `"ce-plugins-2026-09-01"`

  - `"spend-limit-reads-2026-09-26"`

  - `"telemetry-destinations-2026-08-11"`

  - `"webhooks-2026-10-07"`

  - `"admin-user-sign-out-2026-10-08"`

  - `"message-threads-2026-08-12"`

  - `"analytics-usage-cost-2026-08-24"`

  - `"experimental-claude-tag-2026-10-21"`

  - `"admin-ip-allowlist-2026-10-22"`

  - `"ce-claude-code-managed-settings-2026-10-06"`

  - `"ce-connectors-2026-09-16"`

  - `"ce-project-tags-2026-10-09"`

  - `"efs-2026-10-01"`

  - `"google-managed-data-controls-2026-09-01"`

  - `"mcp-client-2026-11-21"`

  - `"platform-efs-attestation-2026-11-05"`

  - `"resumption-2026-10-08"`

  - `"thinking-display-titles-2026-12-01"`

  - `"user-profiles-billing-2026-10-01"`

#### Returns

- `data: array of BetaManagedAgentsBedrockSessionEvent`

  Events for the thread, ordered by `processed_at`.

  - `BetaManagedAgentsBedrockUserMessageEvent object`

    A user message event in the session conversation.

    - `type: "user.message"`

    - `id: string`

      Unique identifier for this event.

      pattern: ^sevt_(local_)?01[1-9A-HJ-NP-Za-km-z]{22}$

    - `content: array of BetaManagedAgentsTextBlock or BetaManagedAgentsImageBlock or BetaManagedAgentsDocumentBlock or BetaManagedAgentsRedactedBlock`

      Array of content blocks comprising the user message.

      - `BetaManagedAgentsTextBlock object`

        Regular text content.

        - `type: "text"`

        - `text: string`

          The text content.

          minLength: 1

      - `BetaManagedAgentsImageBlock object`

        Image content specified directly as base64 data or as a reference via a URL.

        - `type: "image"`

        - `source: BetaManagedAgentsBase64ImageSource or BetaManagedAgentsURLImageSource or BetaManagedAgentsFileImageSource`

          The source of the image data.

          - `BetaManagedAgentsBase64ImageSource object`

            Base64-encoded image data.

            - `type: "base64"`

            - `data: string`

              Base64-encoded image data.

              minLength: 1

            - `media_type: string`

              MIME type of the image (e.g., "image/png", "image/jpeg", "image/gif", "image/webp").

              minLength: 1

          - `BetaManagedAgentsURLImageSource object`

            Image referenced by URL.

            - `type: "url"`

            - `url: string`

              URL of the image to fetch.

              minLength: 1

          - `BetaManagedAgentsFileImageSource object`

            Image referenced by file ID.

            - `type: "file"`

            - `file_id: string`

              ID of a previously uploaded file.

              minLength: 1

      - `BetaManagedAgentsDocumentBlock object`

        Document content, either specified directly as base64 data, as text, or as a reference via a URL.

        - `type: "document"`

        - `source: BetaManagedAgentsBase64DocumentSource or BetaManagedAgentsPlainTextDocumentSource or BetaManagedAgentsURLDocumentSource or BetaManagedAgentsFileDocumentSource`

          The source of the document data.

          - `BetaManagedAgentsBase64DocumentSource object`

            Base64-encoded document data.

            - `type: "base64"`

            - `data: string`

              Base64-encoded document data.

              minLength: 1

            - `media_type: string`

              MIME type of the document (e.g., "application/pdf").

              minLength: 1

          - `BetaManagedAgentsPlainTextDocumentSource object`

            Plain text document content.

            - `type: "text"`

            - `data: string`

              The plain text content.

              minLength: 1

            - `media_type: "text/plain"`

              MIME type of the text content. Must be "text/plain".

          - `BetaManagedAgentsURLDocumentSource object`

            Document referenced by URL.

            - `type: "url"`

            - `url: string`

              URL of the document to fetch.

              minLength: 1

          - `BetaManagedAgentsFileDocumentSource object`

            Document referenced by file ID.

            - `type: "file"`

            - `file_id: string`

              ID of a previously uploaded file.

              minLength: 1

        - `context: optional string or null`

          Additional context about the document for the model.

        - `title: optional string or null`

          The title of the document.

      - `BetaManagedAgentsRedactedBlock object`

        Placeholder for content withheld by Anthropic model policy.

        - `type: "redacted"`

    - `sent_by: BetaManagedAgentsCallerIdentity or null`

      The caller that sent this event. Null when no sender was recorded.

      - `BetaManagedAgentsPersonActor object`

        A person who signed in through an identity provider.

        - `type: "person_actor"`

        - `issuer: string`

          The person's identity provider.

          maxLength: 512

        - `subject: string`

          The person's subject at that identity provider.

          maxLength: 1024

      - `BetaManagedAgentsRoleActor object`

        An IAM role.

        - `type: "role_actor"`

        - `arn: string`

          The IAM role's ARN.

          maxLength: 768

        - `role_id: string`

          The IAM role's unique ID.

          maxLength: 128

      - `BetaManagedAgentsIAMUserActor object`

        An IAM user.

        - `type: "iam_user_actor"`

        - `arn: string`

          The IAM user's ARN at the time of the request. Renaming the user changes its ARN and not its ID.

          maxLength: 768

        - `iam_user_id: string`

          The IAM user's unique ID.

          maxLength: 128

      - `BetaManagedAgentsRootUserActor object`

        The root user of an AWS account.

        - `type: "root_user_actor"`

        - `arn: string`

          The root user's ARN.

          maxLength: 768

    - `processed_at: optional string`

      Timestamp when the agent finished processing this message. Omitted while the event is queued.

      format: date-time

  - `BetaManagedAgentsBedrockUserInterruptEvent object`

    An interrupt event that pauses agent execution and returns control to the user.

    - `type: "user.interrupt"`

    - `id: string`

      Unique identifier for this event.

      pattern: ^sevt_(local_)?01[1-9A-HJ-NP-Za-km-z]{22}$

    - `sent_by: BetaManagedAgentsCallerIdentity or null`

      The caller that sent this event. Null when no sender was recorded.

    - `processed_at: optional string`

      Timestamp when the interrupt was processed. Omitted while the event is queued.

      format: date-time

    - `session_thread_id: optional string`

      If absent, interrupts every non-archived thread in a multiagent session (or the primary alone in a single-agent session). If present, interrupts only the named thread.

      pattern: ^sthr_(local_)?01[1-9A-HJ-NP-Za-km-z]{22}$

  - `BetaManagedAgentsBedrockUserToolConfirmationEvent object`

    A tool confirmation event that approves or denies a pending tool execution.

    - `type: "user.tool_confirmation"`

    - `id: string`

      Unique identifier for this event.

      pattern: ^sevt_(local_)?01[1-9A-HJ-NP-Za-km-z]{22}$

    - `result: "allow" or "deny"`

      The confirmation result: 'allow' or 'deny'.

      - `"allow"`

      - `"deny"`

    - `sent_by: BetaManagedAgentsCallerIdentity or null`

      The caller that sent this event. Null when no sender was recorded.

    - `tool_use_id: string`

      The id of the `agent.tool_use`, `agent.mcp_tool_use` or `agent.custom_tool_use` event this confirmation answers. That event has `evaluated_permission` `ask`. A `session.status_idle` event's `stop_reason.event_ids` field can also list the id, but that event can come much later, or never.

      pattern: ^(sevt_|toolu_)[A-Za-z0-9_-]+$

    - `deny_message: optional string`

      Message providing context for a 'deny' decision.

    - `processed_at: optional string`

      Timestamp when the confirmation was processed. Omitted while the event is queued.

      format: date-time

    - `session_thread_id: optional string`

      Set by the server to the subagent thread this confirmation was routed to. Omitted when it was routed to the primary thread.

      pattern: ^sthr_(local_)?01[1-9A-HJ-NP-Za-km-z]{22}$

  - `BetaManagedAgentsBedrockUserCustomToolResultEvent object`

    Event sent by the client providing the result of a custom tool execution.

    - `type: "user.custom_tool_result"`

    - `id: string`

      Unique identifier for this event.

      pattern: ^sevt_(local_)?01[1-9A-HJ-NP-Za-km-z]{22}$

    - `custom_tool_use_id: string`

      The id of the `agent.custom_tool_use` event this result corresponds to. A `session.status_idle` event's `stop_reason.event_ids` field can also list the id, but that event can come much later, or never.

    - `sent_by: BetaManagedAgentsCallerIdentity or null`

      The caller that sent this event. Null when no sender was recorded.

    - `content: optional array of BetaManagedAgentsTextBlock or BetaManagedAgentsImageBlock or BetaManagedAgentsDocumentBlock or BetaManagedAgentsSearchResultBlock`

      The result content returned by the tool.

      - `BetaManagedAgentsTextBlock object`

        Regular text content.

      - `BetaManagedAgentsImageBlock object`

        Image content specified directly as base64 data or as a reference via a URL.

      - `BetaManagedAgentsDocumentBlock object`

        Document content, either specified directly as base64 data, as text, or as a reference via a URL.

      - `BetaManagedAgentsSearchResultBlock object`

        A block containing a web search result.

        - `type: "search_result"`

        - `citations: BetaManagedAgentsSearchResultCitations`

          Citation settings for this search result.

          - `enabled: boolean`

            Whether citations are enabled for this search result.

        - `content: array of BetaManagedAgentsSearchResultContent`

          Array of text content blocks from the search result.

          - `type: "text"`

          - `text: string`

            The text content.

            minLength: 1

        - `source: string`

          The URL source of the search result.

          minLength: 1

        - `title: string`

          The title of the search result.

          minLength: 1

    - `is_error: optional boolean`

      Whether the tool execution resulted in an error.

    - `processed_at: optional string`

      Timestamp when this result was processed. Omitted while the event is queued.

      format: date-time

    - `session_thread_id: optional string`

      Set by the server to the subagent thread this result was routed to. Omitted when it was routed to the primary thread.

      pattern: ^sthr_(local_)?01[1-9A-HJ-NP-Za-km-z]{22}$

  - `BetaManagedAgentsBedrockUserDefineOutcomeEvent object`

    A stored `user.define_outcome` event. It holds the server-generated `outcome_id` that the `span.outcome_evaluation_*` events reference. Amazon Bedrock does not support outcomes: a request that sends this event fails with a 400 error. When the error has details, `error.details.error_code` is `feature_unsupported_on_platform`.

    - `type: "user.define_outcome"`

    - `id: string`

      Unique identifier for this event.

      pattern: ^sevt_(local_)?01[1-9A-HJ-NP-Za-km-z]{22}$

    - `description: string`

      What the agent should produce. Copied from the input event.

    - `max_iterations: number or null`

      Evaluate-then-revise cycles before giving up. Null when the input event set none.

      format: int32

    - `outcome_id: string`

      Server-generated `outc_` ID for this outcome. Referenced by `span.outcome_evaluation_*` events and the session's `outcome_evaluations` list.

      pattern: ^outc_(local_)?01[1-9A-HJ-NP-Za-km-z]{22}$

    - `processed_at: string`

      The arrival time while the outcome waits, then the time the server processed the event.

      format: date-time

    - `rubric: BetaManagedAgentsFileRubric or BetaManagedAgentsTextRubric`

      How to grade the outcome.

      - `BetaManagedAgentsFileRubric object`

        Rubric referenced by a file uploaded via the Files API.

        - `type: "file"`

        - `file_id: string`

          ID of the rubric file.

      - `BetaManagedAgentsTextRubric object`

        Rubric content provided inline as text.

        - `type: "text"`

        - `content: string`

          Rubric content. Plain text or markdown — the grader treats it as freeform text.

    - `sent_by: BetaManagedAgentsCallerIdentity or null`

      The caller that sent this event. Null when no sender was recorded.

  - `BetaManagedAgentsUserToolResultEvent object`

    Event sent by the client providing the result of an agent-toolset tool execution. Only valid on `self_hosted` environments, where sandbox-routed tools are executed by the client rather than the server.

    - `type: "user.tool_result"`

    - `id: string`

      Unique identifier for this event.

    - `tool_use_id: string`

      The id of the `agent.tool_use` event this result corresponds to, which can be found in the last `session.status_idle` [event's](https://platform.claude.com/docs/en/api/beta/sessions/events/list?sdk=http#beta_managed_agents_session_requires_action.event_ids) `stop_reason.event_ids` field. If the session has `async_tools` enabled, the session may never enter the idle state, so watch for `agent.tool_use` events and not session status. Run a call only if its `evaluated_permission` is `allow`, or after a `user.tool_confirmation` allows it.

    - `content: optional array of BetaManagedAgentsTextBlock or BetaManagedAgentsImageBlock or BetaManagedAgentsDocumentBlock or BetaManagedAgentsSearchResultBlock`

      The result content returned by the tool.

      - `BetaManagedAgentsTextBlock object`

        Regular text content.

      - `BetaManagedAgentsImageBlock object`

        Image content specified directly as base64 data or as a reference via a URL.

      - `BetaManagedAgentsDocumentBlock object`

        Document content, either specified directly as base64 data, as text, or as a reference via a URL.

      - `BetaManagedAgentsSearchResultBlock object`

        A block containing a web search result.

    - `is_error: optional boolean or null`

      Whether the tool execution resulted in an error.

    - `processed_at: optional string or null`

      Timestamp when this result was processed.

      format: date-time

    - `session_thread_id: optional string or null`

      Set by the server to the subagent thread this result was routed to. Omitted when it was routed to the primary thread.

  - `BetaManagedAgentsBedrockSystemMessageEvent object`

    A mid-conversation system message event. Carries system-role content that is appended to the session as a `role: "system"` turn.

    - `type: "system.message"`

    - `id: string`

      Unique identifier for this event.

      pattern: ^sevt_(local_)?01[1-9A-HJ-NP-Za-km-z]{22}$

    - `content: array of BetaManagedAgentsSystemContentBlock`

      System content blocks. Text-only.

      - `type: "text"`

      - `text: string`

        The text content.

        minLength: 1

    - `sent_by: BetaManagedAgentsCallerIdentity or null`

      The caller that sent this event. Null when no sender was recorded.

    - `processed_at: optional string`

      Timestamp when this system message was processed. Omitted while the event is queued.

      format: date-time

  - `BetaManagedAgentsAgentCustomToolUseEvent object`

    Event emitted when the agent calls a custom tool. When `evaluated_permission` is present, act on it as soon as this event arrives, without waiting for `session.status_idle`: on `allow`, run the tool and send `user.custom_tool_result`; on `ask`, send `user.tool_confirmation`; on `deny`, do not run the tool. The session stays `running` while it has other work to do, so an idle event for this call can come much later, or never. When `evaluated_permission` is absent, no decision is shown and the server may have refused the call: run it only once a `session.status_idle` lists its id in `stop_reason.event_ids`, even if that takes a long time or never happens. In either case, the server can close a call before the client answers it, for example at an interrupt: a result for this event's id that the client did not send then appears on the thread that made the call. The call is then over: do not start the tool, stop it if it is running, and send nothing more for this id.

    - `type: "agent.custom_tool_use"`

    - `id: string`

      Unique identifier for this event.

    - `input: map[unknown]`

      Input parameters for the tool call.

    - `name: string`

      Name of the custom tool being called.

    - `processed_at: string`

      Timestamp when this tool use was processed.

      format: date-time

    - `evaluated_permission: optional BetaManagedAgentsAgentEvaluatedPermission`

      The server's permission decision for this call. allow: the call waits for the client to run the tool and send `user.custom_tool_result`. ask: the call waits for a `user.tool_confirmation` naming this event's id; if the client allows the call, it then runs the tool and sends `user.custom_tool_result` for the same id, and no new `agent.custom_tool_use` event comes for it. deny: the call is not for the client to run; the server closes it with an error result itself, and any result the client sends for this id has no effect. Can be absent, for example on events recorded before custom tools carried a permission policy. An absent value is not a decision, and the server may have refused the call: run such a call only once a `session.status_idle` lists its id in `stop_reason.event_ids`. If `evaluated_permission` is present, do not wait for an idle event.

      - `"allow"`

      - `"ask"`

      - `"deny"`

    - `evaluation: optional BetaManagedAgentsAgentToolEvaluation`

      Which resolved permission_policy produced evaluated_permission: always_allow, always_ask, or auto (with the server's per-invocation judgement). Absent when evaluated_permission is absent, and when the server refused the call before any policy applied (for example, the tool was removed from the session); such a refusal has evaluated_permission deny.

      - `BetaManagedAgentsAgentToolEvaluationAlwaysAllow object`

        The resolved permission_policy was always_allow; accompanies evaluated_permission "allow".

        - `type: "always_allow"`

      - `BetaManagedAgentsAgentToolEvaluationAlwaysAsk object`

        The resolved permission_policy was always_ask; accompanies evaluated_permission "ask".

        - `type: "always_ask"`

      - `BetaManagedAgentsAgentToolEvaluationAuto object`

        The resolved permission_policy was auto: the server judged this invocation individually.

        - `type: "auto"`

        - `evaluated_permission: BetaManagedAgentsAgentAutoEvaluatedPermission`

          The server's judgement for this invocation.

          - `BetaManagedAgentsAgentAutoEvaluatedPermissionAllow object`

            The server judged the invocation safe to execute without client approval.

            - `type: "allow"`

          - `BetaManagedAgentsAgentAutoEvaluatedPermissionAsk object`

            The server reached no judgement; the invocation is held for client approval.

            - `type: "ask"`

            - `reason_code: string`

              The judgement's grounds in registry-bound terms, for client branching and audit rather than end-user display. Open registry; currently "indeterminate" (no judgement was reached). Clients must tolerate values outside this set.

              maxLength: 64

          - `BetaManagedAgentsAgentAutoEvaluatedPermissionDeny object`

            The server judged the invocation high-risk, or reached no judgement and did not hold it for client approval (for example, because the organization is out of credits or has reached a spend limit): it is not executed, and an error tool result is appended in its place.

            - `type: "deny"`

            - `reason_code: string`

              The judgement's grounds in registry-bound terms. Open registry; currently "high_risk" (judged high-risk; the call does not run) and "indeterminate" (no judgement was reached; the call does not run). Clients must tolerate values outside this set.

              maxLength: 64

    - `session_thread_id: optional string or null`

      When set, this event was cross-posted from a subagent's thread to surface its custom tool use on the primary thread's stream. Empty on the thread's own events. Informational only: the server routes the matching `user.custom_tool_result` by `custom_tool_use_id`, so clients do not send it back.

  - `BetaManagedAgentsAgentMessageEvent object`

    An agent response event in the session conversation.

    - `type: "agent.message"`

    - `id: string`

      Unique identifier for this event.

    - `content: array of BetaManagedAgentsTextBlock or BetaManagedAgentsRedactedBlock`

      Array of text blocks comprising the agent response.

      - `BetaManagedAgentsTextBlock object`

        Regular text content.

      - `BetaManagedAgentsRedactedBlock object`

        Placeholder for content withheld by Anthropic model policy.

    - `processed_at: string`

      Timestamp when this response was generated.

      format: date-time

  - `BetaManagedAgentsAgentThinkingEvent object`

    Indicates the agent is making forward progress via extended thinking. A progress signal, not a content carrier.

    - `type: "agent.thinking"`

    - `id: string`

      Unique identifier for this event.

    - `processed_at: string`

      Timestamp when this thinking was produced.

      format: date-time

  - `BetaManagedAgentsAgentMCPToolUseEvent object`

    Event emitted when the agent invokes a tool provided by an MCP server.

    - `type: "agent.mcp_tool_use"`

    - `id: string`

      Unique identifier for this event.

    - `input: map[unknown]`

      Input parameters for the tool call.

    - `mcp_server_name: string`

      Name of the MCP server providing the tool.

    - `name: string`

      Name of the MCP tool being used.

    - `processed_at: string`

      Timestamp when this event was processed.

      format: date-time

    - `evaluated_permission: optional BetaManagedAgentsAgentEvaluatedPermission`

      The evaluated permission policy for this tool invocation.

    - `evaluation: optional BetaManagedAgentsAgentToolEvaluation`

      Which resolved permission_policy produced evaluated_permission: always_allow, always_ask, or auto (with the server's per-invocation judgement). Absent only when the server refused the call before any policy applied (for example, the named tool is not enabled in the session); such a refusal has evaluated_permission deny. An event recorded before this field existed reads as the arm its evaluated_permission implies (always_allow for allow, always_ask for ask).

    - `session_thread_id: optional string or null`

      When set, this event was cross-posted from a subagent's thread to surface its permission request on the primary thread's stream. Empty on the thread's own events. Informational only: the server routes the matching `user.tool_confirmation` by `tool_use_id`, so clients do not send it back.

  - `BetaManagedAgentsBedrockAgentMCPToolResultEvent object`

    Event representing the result of an MCP tool execution.

    - `type: "agent.mcp_tool_result"`

    - `id: string`

      Unique identifier for this event.

      pattern: ^sevt_(local_)?01[1-9A-HJ-NP-Za-km-z]{22}$

    - `content: array of BetaManagedAgentsTextBlock or BetaManagedAgentsImageBlock or BetaManagedAgentsDocumentBlock or BetaManagedAgentsSearchResultBlock`

      The result content returned by the tool.

      - `BetaManagedAgentsTextBlock object`

        Regular text content.

      - `BetaManagedAgentsImageBlock object`

        Image content specified directly as base64 data or as a reference via a URL.

      - `BetaManagedAgentsDocumentBlock object`

        Document content, either specified directly as base64 data, as text, or as a reference via a URL.

      - `BetaManagedAgentsSearchResultBlock object`

        A block containing a web search result.

    - `is_error: boolean`

      Whether the tool execution resulted in an error.

    - `mcp_tool_use_id: string`

      The id of the `agent.mcp_tool_use` event this result corresponds to.

      pattern: ^sevt_(local_)?01[1-9A-HJ-NP-Za-km-z]{22}$

    - `processed_at: string or null`

      Timestamp when this event was processed. Null while the result is queued.

      format: date-time

  - `BetaManagedAgentsAgentToolUseEvent object`

    Event emitted when the agent invokes a built-in agent tool.

    - `type: "agent.tool_use"`

    - `id: string`

      Unique identifier for this event.

    - `input: map[unknown]`

      Input parameters for the tool call.

    - `name: string`

      Name of the agent tool being used.

    - `processed_at: string`

      Timestamp when this event was processed.

      format: date-time

    - `evaluated_permission: optional BetaManagedAgentsAgentEvaluatedPermission`

      The evaluated permission policy for this tool invocation.

    - `evaluation: optional BetaManagedAgentsAgentToolEvaluation`

      Which resolved permission_policy produced evaluated_permission: always_allow, always_ask, or auto (with the server's per-invocation judgement). Absent only when the server refused the call before any policy applied (for example, the named tool is not enabled in the session); such a refusal has evaluated_permission deny. An event recorded before this field existed reads as the arm its evaluated_permission implies (always_allow for allow, always_ask for ask).

    - `session_thread_id: optional string or null`

      When set, this event was cross-posted from a subagent's thread to surface its permission request on the primary thread's stream. Empty on the thread's own events. Informational only: the server routes the matching `user.tool_confirmation` or `user.tool_result` by `tool_use_id`, so clients do not send it back.

  - `BetaManagedAgentsBedrockAgentToolResultEvent object`

    The result of a tool call that the service ran or ended itself, such as a memory tool call, or a built-in tool call that was interrupted or denied. A call that goes to the sandbox normally gets a `user.tool_result` event instead, even when the sandbox does not start or stops answering. Clients cannot send either event.

    - `type: "agent.tool_result"`

    - `id: string`

      Unique identifier for this event.

      pattern: ^sevt_(local_)?01[1-9A-HJ-NP-Za-km-z]{22}$

    - `content: array of BetaManagedAgentsTextBlock or BetaManagedAgentsImageBlock or BetaManagedAgentsDocumentBlock or BetaManagedAgentsSearchResultBlock`

      The result content returned by the tool.

      - `BetaManagedAgentsTextBlock object`

        Regular text content.

      - `BetaManagedAgentsImageBlock object`

        Image content specified directly as base64 data or as a reference via a URL.

      - `BetaManagedAgentsDocumentBlock object`

        Document content, either specified directly as base64 data, as text, or as a reference via a URL.

      - `BetaManagedAgentsSearchResultBlock object`

        A block containing a web search result.

    - `is_error: boolean`

      Whether the tool execution resulted in an error.

    - `processed_at: string or null`

      Timestamp when this event was processed. Null while the result is queued.

      format: date-time

    - `tool_use_id: string`

      The id of the `agent.tool_use` event this result corresponds to.

      pattern: ^sevt_(local_)?01[1-9A-HJ-NP-Za-km-z]{22}$

  - `BetaManagedAgentsAgentThreadMessageReceivedEvent object`

    Delivery event written to the target thread's input stream when an agent-to-agent message arrives.

    - `type: "agent.thread_message_received"`

    - `id: string`

      Unique identifier for this event.

    - `content: array of BetaManagedAgentsTextBlock or BetaManagedAgentsImageBlock or BetaManagedAgentsDocumentBlock or BetaManagedAgentsRedactedBlock`

      Message content blocks.

      - `BetaManagedAgentsTextBlock object`

        Regular text content.

      - `BetaManagedAgentsImageBlock object`

        Image content specified directly as base64 data or as a reference via a URL.

      - `BetaManagedAgentsDocumentBlock object`

        Document content, either specified directly as base64 data, as text, or as a reference via a URL.

      - `BetaManagedAgentsRedactedBlock object`

        Placeholder for content withheld by Anthropic model policy.

    - `from_session_thread_id: string`

      Public `sthr_` ID of the thread that sent the message.

    - `processed_at: string`

      Timestamp when the message was received.

      format: date-time

    - `from_agent_name: optional string or null`

      Name of the callable agent this message came from. Absent when received from the primary agent.

  - `BetaManagedAgentsAgentThreadMessageSentEvent object`

    Observability event emitted to the sender's output stream when an agent-to-agent message is sent.

    - `type: "agent.thread_message_sent"`

    - `id: string`

      Unique identifier for this event.

    - `content: array of BetaManagedAgentsTextBlock or BetaManagedAgentsImageBlock or BetaManagedAgentsDocumentBlock or BetaManagedAgentsRedactedBlock`

      Message content blocks.

      - `BetaManagedAgentsTextBlock object`

        Regular text content.

      - `BetaManagedAgentsImageBlock object`

        Image content specified directly as base64 data or as a reference via a URL.

      - `BetaManagedAgentsDocumentBlock object`

        Document content, either specified directly as base64 data, as text, or as a reference via a URL.

      - `BetaManagedAgentsRedactedBlock object`

        Placeholder for content withheld by Anthropic model policy.

    - `processed_at: string`

      Timestamp when the message was sent.

      format: date-time

    - `to_session_thread_id: string`

      Public `sthr_` ID of the thread the message was sent to.

    - `to_agent_name: optional string or null`

      Name of the callable agent this message was sent to. Absent when sent to the primary agent.

  - `BetaManagedAgentsAgentThreadContextCompactedEvent object`

    Indicates that context compaction (summarization) occurred during the session.

    - `type: "agent.thread_context_compacted"`

    - `id: string`

      Unique identifier for this event.

    - `processed_at: string`

      Timestamp when compaction was processed.

      format: date-time

  - `BetaManagedAgentsBedrockSessionErrorEvent object`

    An error event indicating a problem occurred during session execution.

    - `type: "session.error"`

    - `id: string`

      Unique identifier for this event.

      pattern: ^sevt_(local_)?01[1-9A-HJ-NP-Za-km-z]{22}$

    - `error: BetaManagedAgentsUnknownErrorObject or BetaManagedAgentsModelOverloadedErrorObject or BetaManagedAgentsModelRateLimitedErrorObject or 11 more`

      - `BetaManagedAgentsUnknownErrorObject object`

        An unknown or unexpected error occurred during session execution. A fallback variant; clients that don't recognize a new error code can match on `retry_status` and `message` alone.

        - `type: "unknown_error"`

        - `message: string`

          Human-readable error description.

        - `retry_status: BetaManagedAgentsRetryStatusRetrying or BetaManagedAgentsRetryStatusExhausted or BetaManagedAgentsRetryStatusTerminal`

          What the client should do next.

          - `BetaManagedAgentsRetryStatusRetrying object`

            The server is retrying automatically. Client should wait; the same error type may fire again as retrying, then once as exhausted when the retry budget runs out.

            - `type: "retrying"`

          - `BetaManagedAgentsRetryStatusExhausted object`

            This turn is dead and the session returns to idle. Client may send a new prompt. User messages that the agent has not yet read stay queued for a later turn. If the session has `async_tools` enabled, it can stay `running` with no time limit. The client can send a new prompt before it goes idle, which can end open tool calls. It can also go idle with `requires_action` if a tool call still waits on the client.

            - `type: "exhausted"`

          - `BetaManagedAgentsRetryStatusTerminal object`

            The session encountered a terminal error and will transition to `terminated` state.

            - `type: "terminal"`

      - `BetaManagedAgentsModelOverloadedErrorObject object`

        The model is currently overloaded. Emitted after automatic retries are exhausted.

        - `type: "model_overloaded_error"`

        - `message: string`

          Human-readable error description.

        - `retry_status: BetaManagedAgentsRetryStatusRetrying or BetaManagedAgentsRetryStatusExhausted or BetaManagedAgentsRetryStatusTerminal`

          What the client should do next.

          - `BetaManagedAgentsRetryStatusRetrying object`

            The server is retrying automatically. Client should wait; the same error type may fire again as retrying, then once as exhausted when the retry budget runs out.

          - `BetaManagedAgentsRetryStatusExhausted object`

            This turn is dead and the session returns to idle. Client may send a new prompt. User messages that the agent has not yet read stay queued for a later turn. If the session has `async_tools` enabled, it can stay `running` with no time limit. The client can send a new prompt before it goes idle, which can end open tool calls. It can also go idle with `requires_action` if a tool call still waits on the client.

          - `BetaManagedAgentsRetryStatusTerminal object`

            The session encountered a terminal error and will transition to `terminated` state.

      - `BetaManagedAgentsModelRateLimitedErrorObject object`

        The model request was rate-limited.

        - `type: "model_rate_limited_error"`

        - `message: string`

          Human-readable error description.

        - `retry_status: BetaManagedAgentsRetryStatusRetrying or BetaManagedAgentsRetryStatusExhausted or BetaManagedAgentsRetryStatusTerminal`

          What the client should do next.

          - `BetaManagedAgentsRetryStatusRetrying object`

            The server is retrying automatically. Client should wait; the same error type may fire again as retrying, then once as exhausted when the retry budget runs out.

          - `BetaManagedAgentsRetryStatusExhausted object`

            This turn is dead and the session returns to idle. Client may send a new prompt. User messages that the agent has not yet read stay queued for a later turn. If the session has `async_tools` enabled, it can stay `running` with no time limit. The client can send a new prompt before it goes idle, which can end open tool calls. It can also go idle with `requires_action` if a tool call still waits on the client.

          - `BetaManagedAgentsRetryStatusTerminal object`

            The session encountered a terminal error and will transition to `terminated` state.

      - `BetaManagedAgentsModelRequestFailedErrorObject object`

        A model request failed for a reason other than overload or rate-limiting.

        - `type: "model_request_failed_error"`

        - `message: string`

          Human-readable error description.

        - `retry_status: BetaManagedAgentsRetryStatusRetrying or BetaManagedAgentsRetryStatusExhausted or BetaManagedAgentsRetryStatusTerminal`

          What the client should do next.

          - `BetaManagedAgentsRetryStatusRetrying object`

            The server is retrying automatically. Client should wait; the same error type may fire again as retrying, then once as exhausted when the retry budget runs out.

          - `BetaManagedAgentsRetryStatusExhausted object`

            This turn is dead and the session returns to idle. Client may send a new prompt. User messages that the agent has not yet read stay queued for a later turn. If the session has `async_tools` enabled, it can stay `running` with no time limit. The client can send a new prompt before it goes idle, which can end open tool calls. It can also go idle with `requires_action` if a tool call still waits on the client.

          - `BetaManagedAgentsRetryStatusTerminal object`

            The session encountered a terminal error and will transition to `terminated` state.

      - `BetaManagedAgentsMCPConnectionFailedErrorObject object`

        Failed to connect to an MCP server.

        - `type: "mcp_connection_failed_error"`

        - `mcp_server_name: string`

          Name of the MCP server that failed to connect.

        - `message: string`

          Human-readable error description.

        - `retry_status: BetaManagedAgentsRetryStatusRetrying or BetaManagedAgentsRetryStatusExhausted or BetaManagedAgentsRetryStatusTerminal`

          What the client should do next.

          - `BetaManagedAgentsRetryStatusRetrying object`

            The server is retrying automatically. Client should wait; the same error type may fire again as retrying, then once as exhausted when the retry budget runs out.

          - `BetaManagedAgentsRetryStatusExhausted object`

            This turn is dead and the session returns to idle. Client may send a new prompt. User messages that the agent has not yet read stay queued for a later turn. If the session has `async_tools` enabled, it can stay `running` with no time limit. The client can send a new prompt before it goes idle, which can end open tool calls. It can also go idle with `requires_action` if a tool call still waits on the client.

          - `BetaManagedAgentsRetryStatusTerminal object`

            The session encountered a terminal error and will transition to `terminated` state.

      - `BetaManagedAgentsMCPAuthenticationFailedErrorObject object`

        Authentication to an MCP server failed.

        - `type: "mcp_authentication_failed_error"`

        - `mcp_server_name: string`

          Name of the MCP server that failed authentication.

        - `message: string`

          Human-readable error description.

        - `retry_status: BetaManagedAgentsRetryStatusRetrying or BetaManagedAgentsRetryStatusExhausted or BetaManagedAgentsRetryStatusTerminal`

          What the client should do next.

          - `BetaManagedAgentsRetryStatusRetrying object`

            The server is retrying automatically. Client should wait; the same error type may fire again as retrying, then once as exhausted when the retry budget runs out.

          - `BetaManagedAgentsRetryStatusExhausted object`

            This turn is dead and the session returns to idle. Client may send a new prompt. User messages that the agent has not yet read stay queued for a later turn. If the session has `async_tools` enabled, it can stay `running` with no time limit. The client can send a new prompt before it goes idle, which can end open tool calls. It can also go idle with `requires_action` if a tool call still waits on the client.

          - `BetaManagedAgentsRetryStatusTerminal object`

            The session encountered a terminal error and will transition to `terminated` state.

      - `BetaManagedAgentsToolUseLimitReachedErrorObject object`

        The turn stopped at one of two limits on tool use, not because a request failed. One limit is on tool-use rounds (one model response that calls tools, plus running those tools, is one round). The other is on model responses in a row that each request a single tool call and are cut off by the model's output or context limit before the call is complete. None of those calls runs. `message` states the limit that applied. The thread goes idle with `stop_reason: retries_exhausted` (a child thread then terminates); the next `user.message` starts a new turn. If the session has `async_tools` enabled, the thread can stay `running` first. It can also go idle with `requires_action`, without terminating, if a tool call still waits on the client.

        - `type: "tool_use_limit_reached_error"`

        - `message: string`

          Human-readable error description.

        - `retry_status: BetaManagedAgentsRetryStatusRetrying or BetaManagedAgentsRetryStatusExhausted or BetaManagedAgentsRetryStatusTerminal`

          What the client should do next.

          - `BetaManagedAgentsRetryStatusRetrying object`

            The server is retrying automatically. Client should wait; the same error type may fire again as retrying, then once as exhausted when the retry budget runs out.

          - `BetaManagedAgentsRetryStatusExhausted object`

            This turn is dead and the session returns to idle. Client may send a new prompt. User messages that the agent has not yet read stay queued for a later turn. If the session has `async_tools` enabled, it can stay `running` with no time limit. The client can send a new prompt before it goes idle, which can end open tool calls. It can also go idle with `requires_action` if a tool call still waits on the client.

          - `BetaManagedAgentsRetryStatusTerminal object`

            The session encountered a terminal error and will transition to `terminated` state.

      - `BetaManagedAgentsCompactionLimitReachedErrorObject object`

        The turn stopped because the context was compacted the maximum number of times in a row without the model producing a message or a tool call, not because a request failed. The thread goes idle with `stop_reason: retries_exhausted` (a child thread then terminates); the next `user.message` starts a new turn. If the session has `async_tools` enabled, the thread can stay `running` first. It can also go idle with `requires_action`, without terminating, if a tool call still waits on the client.

        - `type: "compaction_limit_reached_error"`

        - `message: string`

          Human-readable error description.

        - `retry_status: BetaManagedAgentsRetryStatusRetrying or BetaManagedAgentsRetryStatusExhausted or BetaManagedAgentsRetryStatusTerminal`

          What the client should do next.

          - `BetaManagedAgentsRetryStatusRetrying object`

            The server is retrying automatically. Client should wait; the same error type may fire again as retrying, then once as exhausted when the retry budget runs out.

          - `BetaManagedAgentsRetryStatusExhausted object`

            This turn is dead and the session returns to idle. Client may send a new prompt. User messages that the agent has not yet read stay queued for a later turn. If the session has `async_tools` enabled, it can stay `running` with no time limit. The client can send a new prompt before it goes idle, which can end open tool calls. It can also go idle with `requires_action` if a tool call still waits on the client.

          - `BetaManagedAgentsRetryStatusTerminal object`

            The session encountered a terminal error and will transition to `terminated` state.

      - `BetaManagedAgentsS3AccessDeniedErrorObject object`

        S3 refused the sandbox's execution role, or the bucket does not belong to the account that created the session. No tool runs in the sandbox until it starts successfully.

        - `type: "s3_access_denied_error"`

        - `message: string`

          Human-readable error description.

        - `path: string or null`

          The `mount_path` of the entry that failed. Null when it could not be identified.

        - `retry_status: BetaManagedAgentsRetryStatusRetrying or BetaManagedAgentsRetryStatusExhausted or BetaManagedAgentsRetryStatusTerminal`

          What the client should do next. Always `exhausted`. Fix the cause before trying again. This error can end a running turn with the stop reason `retries_exhausted`. To retry, send a new message, which tries the mounts and copies again. Messages the session already accepted are kept, so do not send them again. If the session is already idle, it keeps its stop reason, and no `session.status_idle` event follows.

          - `BetaManagedAgentsRetryStatusRetrying object`

            The server is retrying automatically. Client should wait; the same error type may fire again as retrying, then once as exhausted when the retry budget runs out.

          - `BetaManagedAgentsRetryStatusExhausted object`

            This turn is dead and the session returns to idle. Client may send a new prompt. User messages that the agent has not yet read stay queued for a later turn. If the session has `async_tools` enabled, it can stay `running` with no time limit. The client can send a new prompt before it goes idle, which can end open tool calls. It can also go idle with `requires_action` if a tool call still waits on the client.

          - `BetaManagedAgentsRetryStatusTerminal object`

            The session encountered a terminal error and will transition to `terminated` state.

      - `BetaManagedAgentsS3NotFoundErrorObject object`

        The bucket of a mount, or the object of a copy, does not exist. No tool runs in the sandbox until it starts successfully.

        - `type: "s3_not_found_error"`

        - `message: string`

          Human-readable error description.

        - `path: string or null`

          The `mount_path` of the entry that failed. Null when it could not be identified.

        - `retry_status: BetaManagedAgentsRetryStatusRetrying or BetaManagedAgentsRetryStatusExhausted or BetaManagedAgentsRetryStatusTerminal`

          What the client should do next. Always `exhausted`. Fix the cause before trying again. This error can end a running turn with the stop reason `retries_exhausted`. To retry, send a new message, which tries the mounts and copies again. Messages the session already accepted are kept, so do not send them again. If the session is already idle, it keeps its stop reason, and no `session.status_idle` event follows.

          - `BetaManagedAgentsRetryStatusRetrying object`

            The server is retrying automatically. Client should wait; the same error type may fire again as retrying, then once as exhausted when the retry budget runs out.

          - `BetaManagedAgentsRetryStatusExhausted object`

            This turn is dead and the session returns to idle. Client may send a new prompt. User messages that the agent has not yet read stay queued for a later turn. If the session has `async_tools` enabled, it can stay `running` with no time limit. The client can send a new prompt before it goes idle, which can end open tool calls. It can also go idle with `requires_action` if a tool call still waits on the client.

          - `BetaManagedAgentsRetryStatusTerminal object`

            The session encountered a terminal error and will transition to `terminated` state.

      - `BetaManagedAgentsS3MountErrorObject object`

        A mount failed, and no more specific error type describes the cause. It can also be sent, with a null `path`, when the sandbox is not ready in time. No tool runs in the sandbox until it starts successfully.

        - `type: "s3_mount_error"`

        - `message: string`

          Human-readable error description.

        - `path: string or null`

          The `mount_path` of the entry that failed. Null when it could not be identified.

        - `retry_status: BetaManagedAgentsRetryStatusRetrying or BetaManagedAgentsRetryStatusExhausted or BetaManagedAgentsRetryStatusTerminal`

          What the client should do next. Always `exhausted`. Fix the cause, if there is one, before trying again. This error can end a running turn with the stop reason `retries_exhausted`. To retry, send a new message, which tries the mounts and copies again. Messages the session already accepted are kept, so do not send them again. If the session is already idle, it keeps its stop reason, and no `session.status_idle` event follows. If the sandbox stopped while a tool call was running and the retry fails too, create a new session.

          - `BetaManagedAgentsRetryStatusRetrying object`

            The server is retrying automatically. Client should wait; the same error type may fire again as retrying, then once as exhausted when the retry budget runs out.

          - `BetaManagedAgentsRetryStatusExhausted object`

            This turn is dead and the session returns to idle. Client may send a new prompt. User messages that the agent has not yet read stay queued for a later turn. If the session has `async_tools` enabled, it can stay `running` with no time limit. The client can send a new prompt before it goes idle, which can end open tool calls. It can also go idle with `requires_action` if a tool call still waits on the client.

          - `BetaManagedAgentsRetryStatusTerminal object`

            The session encountered a terminal error and will transition to `terminated` state.

      - `BetaManagedAgentsS3CopyErrorObject object`

        A copy failed, and no more specific error type describes the cause. An object over the `s3_object` size limits is one such cause. No tool runs in the sandbox until it starts successfully.

        - `type: "s3_copy_error"`

        - `message: string`

          Human-readable error description.

        - `path: string or null`

          The `mount_path` of the entry that failed. Null when it could not be identified.

        - `retry_status: BetaManagedAgentsRetryStatusRetrying or BetaManagedAgentsRetryStatusExhausted or BetaManagedAgentsRetryStatusTerminal`

          What the client should do next. Always `exhausted`. Fix the cause before trying again. This error can end a running turn with the stop reason `retries_exhausted`. To retry, send a new message, which tries the mounts and copies again. Messages the session already accepted are kept, so do not send them again. If the session is already idle, it keeps its stop reason, and no `session.status_idle` event follows.

          - `BetaManagedAgentsRetryStatusRetrying object`

            The server is retrying automatically. Client should wait; the same error type may fire again as retrying, then once as exhausted when the retry budget runs out.

          - `BetaManagedAgentsRetryStatusExhausted object`

            This turn is dead and the session returns to idle. Client may send a new prompt. User messages that the agent has not yet read stay queued for a later turn. If the session has `async_tools` enabled, it can stay `running` with no time limit. The client can send a new prompt before it goes idle, which can end open tool calls. It can also go idle with `requires_action` if a tool call still waits on the client.

          - `BetaManagedAgentsRetryStatusTerminal object`

            The session encountered a terminal error and will transition to `terminated` state.

      - `BetaManagedAgentsMountPathConflictErrorObject object`

        The `mount_path` of an `s3_mount` or `s3_object` is at, above, or under a mount the sandbox already holds. An `s3_object` under storage kept for this session alone, such as AgentCore session storage, is not a conflict. A retry cannot clear the conflict: create a new session with another path, or change the sandbox.

        - `type: "mount_path_conflict_error"`

        - `message: string`

          Human-readable error description.

        - `path: string or null`

          The `mount_path` of the entry that failed. Null when it could not be identified.

        - `retry_status: BetaManagedAgentsRetryStatusRetrying or BetaManagedAgentsRetryStatusExhausted or BetaManagedAgentsRetryStatusTerminal`

          What the client should do next. Always `exhausted`. Create a new session with another path, or change the sandbox. This error can end a running turn with the stop reason `retries_exhausted`. If the session is already idle, it keeps its stop reason, and no `session.status_idle` event follows.

          - `BetaManagedAgentsRetryStatusRetrying object`

            The server is retrying automatically. Client should wait; the same error type may fire again as retrying, then once as exhausted when the retry budget runs out.

          - `BetaManagedAgentsRetryStatusExhausted object`

            This turn is dead and the session returns to idle. Client may send a new prompt. User messages that the agent has not yet read stay queued for a later turn. If the session has `async_tools` enabled, it can stay `running` with no time limit. The client can send a new prompt before it goes idle, which can end open tool calls. It can also go idle with `requires_action` if a tool call still waits on the client.

          - `BetaManagedAgentsRetryStatusTerminal object`

            The session encountered a terminal error and will transition to `terminated` state.

      - `BetaManagedAgentsWorkingDirectoryErrorObject object`

        `working_directory` does not exist, and the user the session's tools run as may not create it. A retry cannot clear it: create a new session with another path, or change the sandbox.

        - `type: "working_directory_error"`

        - `message: string`

          Human-readable error description.

        - `path: string or null`

          The session's `working_directory`. Null when it could not be identified.

        - `retry_status: BetaManagedAgentsRetryStatusRetrying or BetaManagedAgentsRetryStatusExhausted or BetaManagedAgentsRetryStatusTerminal`

          What the client should do next. Always `exhausted`. Create a new session with another path, or change the sandbox. This error can end a running turn with the stop reason `retries_exhausted`. If the session is already idle, it keeps its stop reason, and no `session.status_idle` event follows.

          - `BetaManagedAgentsRetryStatusRetrying object`

            The server is retrying automatically. Client should wait; the same error type may fire again as retrying, then once as exhausted when the retry budget runs out.

          - `BetaManagedAgentsRetryStatusExhausted object`

            This turn is dead and the session returns to idle. Client may send a new prompt. User messages that the agent has not yet read stay queued for a later turn. If the session has `async_tools` enabled, it can stay `running` with no time limit. The client can send a new prompt before it goes idle, which can end open tool calls. It can also go idle with `requires_action` if a tool call still waits on the client.

          - `BetaManagedAgentsRetryStatusTerminal object`

            The session encountered a terminal error and will transition to `terminated` state.

    - `processed_at: string`

      Timestamp when the error occurred.

      format: date-time

  - `BetaManagedAgentsSessionStatusRescheduledEvent object`

    Indicates the session is recovering from an error state and is rescheduled for execution.

    - `type: "session.status_rescheduled"`

    - `id: string`

      Unique identifier for this event.

    - `processed_at: string`

      Timestamp of status change.

      format: date-time

  - `BetaManagedAgentsSessionStatusRunningEvent object`

    Indicates the session is actively running and the agent is working.

    - `type: "session.status_running"`

    - `id: string`

      Unique identifier for this event.

    - `processed_at: string`

      Timestamp of status change.

      format: date-time

  - `BetaManagedAgentsSessionStatusIdleEvent object`

    Indicates the agent has paused and is awaiting user input.

    - `type: "session.status_idle"`

    - `id: string`

      Unique identifier for this event.

    - `processed_at: string`

      Timestamp of status change.

      format: date-time

    - `stop_details: BetaManagedAgentsSessionRefusalStopDetails or null`

      Structured information about why the session stopped. `null` when there is nothing more to report.

      - `type: "refusal"`

      - `category: "cyber" or "bio" or "frontier_llm" or 3 more or null`

        The policy category that triggered the refusal, or `null` when there is no named category. New values can be added over time.

        - `"cyber"`

        - `"bio"`

        - `"frontier_llm"`

        - `"reasoning_extraction"`

        - `"general_harms"`

        - `"cryptanalysis"`

      - `explanation: string or null`

        Human-readable explanation of the refusal, or `null` when none is available. The wording can change, so do not parse it.

    - `stop_reason: BetaManagedAgentsSessionEndTurn or BetaManagedAgentsSessionRequiresAction or BetaManagedAgentsSessionRetriesExhausted or 2 more`

      - `BetaManagedAgentsSessionEndTurn object`

        The agent completed its turn naturally and is ready for the next user message.

        - `type: "end_turn"`

      - `BetaManagedAgentsSessionRequiresAction object`

        The agent is idle waiting on one or more blocking user-input events (tool confirmation, custom tool result, etc.). Resolving all of them transitions the session back to running. If the session has `async_tools` enabled, it can also go back to running after some of them are resolved, after an accepted `user.message`, or with no input from the client.

        - `type: "requires_action"`

        - `event_ids: array of string`

          The ids of events the agent is blocked on. Resolving fewer than all re-emits `session.status_idle` with the remainder. If the session has `async_tools` enabled, it can go to `running` first, and the next idle event can list other ids. Several idle events can list the same id, so execute each call only once.

      - `BetaManagedAgentsSessionRetriesExhausted object`

        The turn ended because repeated errors exhausted the retry budget or an error escalated to `retry_status: 'exhausted'`.

        - `type: "retries_exhausted"`

      - `BetaManagedAgentsSessionBudgetReached object`

        The agent stopped because the session's tracked list cost reached its budget, or because its usage includes a model with no list price (which the budget cannot measure). Raise the budget to continue — or, if raising is rejected because a model has no list price, remove the budget.

        - `type: "budget_reached"`

      - `BetaManagedAgentsSessionRefusal object`

        The turn ended because the model's response was refused, for example by a safety classifier.

        - `type: "refusal"`

  - `BetaManagedAgentsSessionStatusTerminatedEvent object`

    Indicates the session has terminated, either due to an error or completion.

    - `type: "session.status_terminated"`

    - `id: string`

      Unique identifier for this event.

    - `processed_at: string`

      Timestamp of status change.

      format: date-time

  - `BetaManagedAgentsSessionThreadCreatedEvent object`

    Emitted when a child thread is created. Written to the parent thread's output stream so clients observing the session see child creation.

    - `type: "session.thread_created"`

    - `id: string`

      Unique identifier for this event.

    - `agent_name: string`

      Name of the callable agent the thread runs.

    - `processed_at: string`

      Timestamp when the thread was created.

      format: date-time

    - `session_thread_id: string`

      Public `sthr_` ID of the newly created thread.

    - `workflow_run_id: string or null`

      Identifier of the workflow run that created the thread, or `null` for any other thread.

  - `BetaManagedAgentsSessionThreadStatusRunningEvent object`

    A session thread has begun executing. Emitted on the thread's own stream and cross-posted to the primary stream for child threads.

    - `type: "session.thread_status_running"`

    - `id: string`

      Unique identifier for this event.

    - `agent_name: string`

      Name of the agent the thread runs.

    - `processed_at: string`

      Timestamp of the status transition.

      format: date-time

    - `session_thread_id: string`

      Public sthr_ ID of the thread that started running.

  - `BetaManagedAgentsSessionThreadStatusIdleEvent object`

    A session thread has yielded and is awaiting input. Emitted on the thread's own stream and cross-posted to the primary stream for child threads.

    - `type: "session.thread_status_idle"`

    - `id: string`

      Unique identifier for this event.

    - `agent_name: string`

      Name of the agent the thread runs.

    - `processed_at: string`

      Timestamp of the status transition.

      format: date-time

    - `session_thread_id: string`

      Public sthr_ ID of the thread that went idle.

    - `stop_details: BetaManagedAgentsSessionRefusalStopDetails or null`

      Structured information about why the thread stopped. `null` when there is nothing more to report.

    - `stop_reason: BetaManagedAgentsSessionEndTurn or BetaManagedAgentsSessionRequiresAction or BetaManagedAgentsSessionRetriesExhausted or 2 more`

      - `BetaManagedAgentsSessionEndTurn object`

        The agent completed its turn naturally and is ready for the next user message.

      - `BetaManagedAgentsSessionRequiresAction object`

        The agent is idle waiting on one or more blocking user-input events (tool confirmation, custom tool result, etc.). Resolving all of them transitions the session back to running. If the session has `async_tools` enabled, it can also go back to running after some of them are resolved, after an accepted `user.message`, or with no input from the client.

      - `BetaManagedAgentsSessionRetriesExhausted object`

        The turn ended because repeated errors exhausted the retry budget or an error escalated to `retry_status: 'exhausted'`.

      - `BetaManagedAgentsSessionBudgetReached object`

        The agent stopped because the session's tracked list cost reached its budget, or because its usage includes a model with no list price (which the budget cannot measure). Raise the budget to continue — or, if raising is rejected because a model has no list price, remove the budget.

      - `BetaManagedAgentsSessionRefusal object`

        The turn ended because the model's response was refused, for example by a safety classifier.

  - `BetaManagedAgentsSessionThreadStatusTerminatedEvent object`

    A session thread has terminated and will accept no further input. Emitted on the thread's own stream and cross-posted to the primary stream for child threads.

    - `type: "session.thread_status_terminated"`

    - `id: string`

      Unique identifier for this event.

    - `agent_name: string`

      Name of the agent the thread runs.

    - `processed_at: string`

      Timestamp of the status transition.

      format: date-time

    - `session_thread_id: string`

      Public sthr_ ID of the thread that terminated.

  - `BetaManagedAgentsSessionThreadStatusRescheduledEvent object`

    A session thread hit a transient error and is retrying automatically. Emitted on the thread's own stream and cross-posted to the primary stream for child threads.

    - `type: "session.thread_status_rescheduled"`

    - `id: string`

      Unique identifier for this event.

    - `agent_name: string`

      Name of the agent the thread runs.

    - `processed_at: string`

      Timestamp of the status transition.

      format: date-time

    - `session_thread_id: string`

      Public sthr_ ID of the thread that is retrying.

  - `BetaManagedAgentsBedrockSessionUpdatedEvent object`

    Emitted when a session update changed at least one field. The new configuration applies from the next turn.

    - `type: "session.updated"`

    - `id: string`

      Unique identifier for this event.

      pattern: ^sevt_(local_)?01[1-9A-HJ-NP-Za-km-z]{22}$

    - `processed_at: string`

      Timestamp when the update was applied.

      format: date-time

    - `sent_by: BetaManagedAgentsCallerIdentity or null`

      The caller that made the update. Null when none was recorded.

    - `agent: optional BetaManagedAgentsBedrockSessionAgent`

      The session's effective agent configuration after the update. Present only when the update changed `agent` (tools or mcp_servers); when present it is the full materialised snapshot, not a diff.

      - `type: "agent"`

      - `id: string`

        Unique identifier of the agent.

      - `description: string or null`

        Description of what the agent does. Null if unset.

      - `mcp_servers: array of BetaManagedAgentsGatewayMCPServer`

        MCP servers the agent connects to.

        - `BetaManagedAgentsAWSAgentCoreGatewayMCPServer object`

          MCP server connection through an Amazon Bedrock AgentCore gateway as returned in API responses.

          - `type: "aws_agentcore_gateway"`

          - `gateway_arn: string`

            ARN of the gateway.

          - `name: string`

            Unique name of this server, referenced by mcp_toolset configurations.

      - `model: BetaManagedAgentsModelConfig`

        Model the agent uses.

        - `id: BetaManagedAgentsModel`

          The model that will power your agent.

          See [models](https://docs.anthropic.com/en/docs/models-overview) for additional details and options.

          - `"claude-opus-5-6"`

            Powerful intelligence for coding, knowledge work, and long-running agents

          - `"claude-sonnet-5-6"`

            Efficient model for coding and agents

          - `"claude-fable-5-2"`

            Built for the most ambitious work in coding, enterprise workflows, and the sciences

          - `"claude-haiku-5-5"`

            Fastest model for high-volume, real-time tasks

          - `"claude-sonnet-5-5"`

            Efficient model for coding and agents

          - `"claude-opus-5-5"`

            Powerful intelligence for coding, knowledge work, and long-running agents

          - `"claude-fable-5-1"`

            Frontier intelligence for ambitious tasks across coding, scientific discovery, and enterprise workflows

          - `"claude-sonnet-5"`

            Efficient model for coding and agents

          - `"claude-fable-5"`

            Next generation of intelligence for the hardest knowledge work and coding problems

          - `"claude-opus-5"`

            Powerful intelligence for long-running agents and coding

          - `"claude-opus-4-8"`

            Powerful intelligence for long-running agents and coding

          - `"claude-opus-4-7"`

            Powerful intelligence for long-running agents and coding

          - `"claude-opus-4-6"`

            Powerful intelligence for long-running agents and coding

          - `"claude-sonnet-4-6"`

            Best combination of speed and intelligence

          - `"claude-haiku-4-5"`

          - `"claude-haiku-4-5-20251001"`

          - `"claude-opus-4-5"`

            **Deprecated**: Will reach end-of-life on January 22, 2027. Please migrate to claude-opus-5-5. Visit https://docs.anthropic.com/en/docs/resources/model-deprecations for more information.

            Powerful intelligence for long-running agents and coding

          - `"claude-opus-4-5-20251101"`

            **Deprecated**: Will reach end-of-life on January 22, 2027. Please migrate to claude-opus-5-5. Visit https://docs.anthropic.com/en/docs/resources/model-deprecations for more information.

            Powerful intelligence for long-running agents and coding

          - `string`

        - `effort: optional BetaManagedAgentsEffortLow or BetaManagedAgentsEffortMedium or BetaManagedAgentsEffortHigh or 2 more`

          How hard Claude works on each inference call. One of `low`, `medium`, `high`, `xhigh`, `max`. Always present; resolved to the per-model default at save time when not supplied.

          - `BetaManagedAgentsEffortLow object`

            Low effort. Favors latency over reasoning depth.

            - `type: "low"`

          - `BetaManagedAgentsEffortMedium object`

            Medium effort. Balances latency and reasoning depth.

            - `type: "medium"`

          - `BetaManagedAgentsEffortHigh object`

            High effort. Favors reasoning depth.

            - `type: "high"`

          - `BetaManagedAgentsEffortXHigh object`

            Extra-high effort. Not all models accept this level.

            - `type: "xhigh"`

          - `BetaManagedAgentsEffortMax object`

            Maximum effort. Favors reasoning depth over latency.

            - `type: "max"`

        - `inference_geo: optional string`

          Geographic region for model inference. When unset, requests fall through to the workspace's default_inference_geo.

        - `speed: optional "standard" or "fast"`

          Inference speed mode. `fast` provides significantly faster output token generation at premium pricing. Defaults to `standard`. Not all models support `fast`; invalid combinations are rejected at create time.

          - `"standard"`

          - `"fast"`

      - `multiagent: BetaManagedAgentsBedrockSessionMultiagent or null`

        Resolved multiagent orchestration configuration. Null when the agent is single-threaded.

        - `BetaManagedAgentsBedrockSessionMultiagentCoordinator object`

          Resolved coordinator topology with full agent definitions for each roster member.

          - `type: "coordinator"`

          - `agents: array of BetaManagedAgentsBedrockSessionRosterEntry`

            Full `agent` definitions the coordinator may spawn as session threads.

            - `BetaManagedAgentsBedrockSessionThreadAgent object`

              Resolved `agent` definition for a single `session_thread` on Amazon Bedrock. Snapshot of the agent at thread creation time. The multiagent roster is not repeated here; read it from the session's `agent`.

              - `type: "agent"`

              - `id: string`

                Unique identifier of the agent.

              - `description: string or null`

                Description of what the agent does. Null if unset.

              - `mcp_servers: array of BetaManagedAgentsGatewayMCPServer`

                MCP servers the agent connects to.

                - `BetaManagedAgentsAWSAgentCoreGatewayMCPServer object`

                  MCP server connection through an Amazon Bedrock AgentCore gateway as returned in API responses.

              - `model: BetaManagedAgentsModelConfig`

                Model the agent uses.

              - `name: string`

                Human-readable name of the agent.

              - `skills: array of BetaManagedAgentsSandboxSkill`

                Folders of skills available to the agent, with `{session_id}` filled in.

                - `BetaManagedAgentsSandboxPathSkill object`

                  A folder in the session's sandbox that contains skills, as returned in API responses.

                  - `type: "sandbox_path"`

                  - `path: string`

                    Absolute path of the folder.

                - `BetaManagedAgentsS3MountSkill object`

                  An S3 folder that contains skills, as returned in API responses.

                  - `type: "s3_mount"`

                  - `mount_path: string`

                    Where the folder is mounted in the sandbox.

                  - `region: string`

                    AWS Region of the bucket.

                  - `s3_uri: string`

                    The S3 folder, with exactly one trailing `/`. `{session_id}` is returned as written.

              - `system: string or null`

                System prompt. Null if unset.

              - `tools: array of BetaManagedAgentsBedrockAgentTool`

                Tool configurations available to the agent.

                - `BetaManagedAgentsAgentToolset20260401 object`

                  - `type: "agent_toolset_20260401"`

                  - `configs: array of BetaManagedAgentsAgentToolConfig`

                    - `BetaManagedAgentsBashToolConfig object`

                      Configuration for the bash tool.

                      - `type: "bash"`

                      - `enabled: boolean`

                      - `name: "bash"`

                      - `permission_policy: BetaManagedAgentsAlwaysAllowPolicy or BetaManagedAgentsAlwaysAskPolicy or BetaManagedAgentsAutoPolicy`

                        Permission policy for tool execution.

                        - `BetaManagedAgentsAlwaysAllowPolicy object`

                          Tool calls are automatically approved without user confirmation.

                          - `type: "always_allow"`

                        - `BetaManagedAgentsAlwaysAskPolicy object`

                          Tool calls require user confirmation before execution.

                          - `type: "always_ask"`

                        - `BetaManagedAgentsAutoPolicy object`

                          The server decides each tool call individually: it judges, from the tool, its input, and the session content so far, whether the call is safe to execute or high-risk, and evaluates it to allow when judged safe and to deny when judged high-risk. A call the server cannot reach a judgement on evaluates to ask, or for some causes to deny, for example when the organization is out of credits or has reached a spend limit.

                          - `type: "auto"`

                    - `BetaManagedAgentsEditToolConfig object`

                      Configuration for the edit tool.

                      - `type: "edit"`

                      - `enabled: boolean`

                      - `name: "edit"`

                      - `permission_policy: BetaManagedAgentsAlwaysAllowPolicy or BetaManagedAgentsAlwaysAskPolicy or BetaManagedAgentsAutoPolicy`

                        Permission policy for tool execution.

                        - `BetaManagedAgentsAlwaysAllowPolicy object`

                          Tool calls are automatically approved without user confirmation.

                        - `BetaManagedAgentsAlwaysAskPolicy object`

                          Tool calls require user confirmation before execution.

                        - `BetaManagedAgentsAutoPolicy object`

                          The server decides each tool call individually: it judges, from the tool, its input, and the session content so far, whether the call is safe to execute or high-risk, and evaluates it to allow when judged safe and to deny when judged high-risk. A call the server cannot reach a judgement on evaluates to ask, or for some causes to deny, for example when the organization is out of credits or has reached a spend limit.

                    - `BetaManagedAgentsReadToolConfig object`

                      Configuration for the read tool.

                      - `type: "read"`

                      - `enabled: boolean`

                      - `name: "read"`

                      - `permission_policy: BetaManagedAgentsAlwaysAllowPolicy or BetaManagedAgentsAlwaysAskPolicy or BetaManagedAgentsAutoPolicy`

                        Permission policy for tool execution.

                        - `BetaManagedAgentsAlwaysAllowPolicy object`

                          Tool calls are automatically approved without user confirmation.

                        - `BetaManagedAgentsAlwaysAskPolicy object`

                          Tool calls require user confirmation before execution.

                        - `BetaManagedAgentsAutoPolicy object`

                          The server decides each tool call individually: it judges, from the tool, its input, and the session content so far, whether the call is safe to execute or high-risk, and evaluates it to allow when judged safe and to deny when judged high-risk. A call the server cannot reach a judgement on evaluates to ask, or for some causes to deny, for example when the organization is out of credits or has reached a spend limit.

                    - `BetaManagedAgentsWriteToolConfig object`

                      Configuration for the write tool.

                      - `type: "write"`

                      - `enabled: boolean`

                      - `name: "write"`

                      - `permission_policy: BetaManagedAgentsAlwaysAllowPolicy or BetaManagedAgentsAlwaysAskPolicy or BetaManagedAgentsAutoPolicy`

                        Permission policy for tool execution.

                        - `BetaManagedAgentsAlwaysAllowPolicy object`

                          Tool calls are automatically approved without user confirmation.

                        - `BetaManagedAgentsAlwaysAskPolicy object`

                          Tool calls require user confirmation before execution.

                        - `BetaManagedAgentsAutoPolicy object`

                          The server decides each tool call individually: it judges, from the tool, its input, and the session content so far, whether the call is safe to execute or high-risk, and evaluates it to allow when judged safe and to deny when judged high-risk. A call the server cannot reach a judgement on evaluates to ask, or for some causes to deny, for example when the organization is out of credits or has reached a spend limit.

                    - `BetaManagedAgentsGlobToolConfig object`

                      Configuration for the glob tool.

                      - `type: "glob"`

                      - `enabled: boolean`

                      - `name: "glob"`

                      - `permission_policy: BetaManagedAgentsAlwaysAllowPolicy or BetaManagedAgentsAlwaysAskPolicy or BetaManagedAgentsAutoPolicy`

                        Permission policy for tool execution.

                        - `BetaManagedAgentsAlwaysAllowPolicy object`

                          Tool calls are automatically approved without user confirmation.

                        - `BetaManagedAgentsAlwaysAskPolicy object`

                          Tool calls require user confirmation before execution.

                        - `BetaManagedAgentsAutoPolicy object`

                          The server decides each tool call individually: it judges, from the tool, its input, and the session content so far, whether the call is safe to execute or high-risk, and evaluates it to allow when judged safe and to deny when judged high-risk. A call the server cannot reach a judgement on evaluates to ask, or for some causes to deny, for example when the organization is out of credits or has reached a spend limit.

                    - `BetaManagedAgentsGrepToolConfig object`

                      Configuration for the grep tool.

                      - `type: "grep"`

                      - `enabled: boolean`

                      - `name: "grep"`

                      - `permission_policy: BetaManagedAgentsAlwaysAllowPolicy or BetaManagedAgentsAlwaysAskPolicy or BetaManagedAgentsAutoPolicy`

                        Permission policy for tool execution.

                        - `BetaManagedAgentsAlwaysAllowPolicy object`

                          Tool calls are automatically approved without user confirmation.

                        - `BetaManagedAgentsAlwaysAskPolicy object`

                          Tool calls require user confirmation before execution.

                        - `BetaManagedAgentsAutoPolicy object`

                          The server decides each tool call individually: it judges, from the tool, its input, and the session content so far, whether the call is safe to execute or high-risk, and evaluates it to allow when judged safe and to deny when judged high-risk. A call the server cannot reach a judgement on evaluates to ask, or for some causes to deny, for example when the organization is out of credits or has reached a spend limit.

                    - `BetaManagedAgentsWebFetchToolConfig object`

                      Configuration for the web_fetch tool.

                      - `type: "web_fetch"`

                      - `enabled: boolean`

                      - `name: "web_fetch"`

                      - `permission_policy: BetaManagedAgentsAlwaysAllowPolicy or BetaManagedAgentsAlwaysAskPolicy or BetaManagedAgentsAutoPolicy`

                        Permission policy for tool execution.

                        - `BetaManagedAgentsAlwaysAllowPolicy object`

                          Tool calls are automatically approved without user confirmation.

                        - `BetaManagedAgentsAlwaysAskPolicy object`

                          Tool calls require user confirmation before execution.

                        - `BetaManagedAgentsAutoPolicy object`

                          The server decides each tool call individually: it judges, from the tool, its input, and the session content so far, whether the call is safe to execute or high-risk, and evaluates it to allow when judged safe and to deny when judged high-risk. A call the server cannot reach a judgement on evaluates to ask, or for some causes to deny, for example when the organization is out of credits or has reached a spend limit.

                      - `url_sources: BetaManagedAgentsWebFetchURLSources or null`

                        Which sources contribute URLs the tool may fetch, always in the object form. Null when not set, which allows every source.

                        - `client_tool_results: BetaManagedAgentsWebFetchURLSourceToolFilter or null`

                          Which custom tools' results contribute URLs that may be fetched. Null when not set, which allows every custom tool's results.

                          - `BetaManagedAgentsWebFetchURLSourceAll object`

                            Every URL from this source may be fetched. This is the default.

                            - `type: "all"`

                          - `BetaManagedAgentsWebFetchURLSourceNone object`

                            This source contributes no URLs that may be fetched.

                            - `type: "none"`

                          - `BetaManagedAgentsWebFetchURLSourceOnly object`

                            Only the named tools' results contribute URLs that may be fetched.

                            - `type: "only"`

                            - `tools: array of BetaManagedAgentsWebFetchURLSourceToolReference`

                              The tools whose results contribute. Between 1 and 128 entries, each with a different name. An empty list is rejected; use "none" to allow no tool's results.

                              - `type: "tool_reference"`

                                Must be "tool_reference".

                              - `name: string`

                                Name of the tool. Compared exactly, so upper and lower case letters are different.

                                minLength: 1, maxLength: 128

                          - `BetaManagedAgentsWebFetchURLSourceExcept object`

                            Every tool's results contribute URLs that may be fetched, except the named tools' results.

                            - `type: "except"`

                            - `tools: array of BetaManagedAgentsWebFetchURLSourceToolReference`

                              The tools whose results do not contribute. Between 1 and 128 entries, each with a different name. An empty list is rejected; use "all" to leave out no tool's results.

                              - `type: "tool_reference"`

                                Must be "tool_reference".

                              - `name: string`

                                Name of the tool. Compared exactly, so upper and lower case letters are different.

                                minLength: 1, maxLength: 128

                        - `server_tool_results: BetaManagedAgentsWebFetchURLSourceToolFilter or null`

                          Which of the web_search and web_fetch tools' results contribute URLs that may be fetched. Null when not set, which allows both.

                        - `user_input: BetaManagedAgentsWebFetchURLSourceUserInput or null`

                          Whether URLs in the text of user messages may be fetched. Null when not set, which allows them.

                          - `BetaManagedAgentsWebFetchURLSourceAll object`

                            Every URL from this source may be fetched. This is the default.

                          - `BetaManagedAgentsWebFetchURLSourceNone object`

                            This source contributes no URLs that may be fetched.

                      - `allowed_domains: optional array of string`

                      - `blocked_domains: optional array of string`

                      - `max_content_tokens: optional number or null`

                        format: int32

                    - `BetaManagedAgentsWebSearchToolConfig object`

                      Configuration for the web_search tool.

                      - `type: "web_search"`

                      - `enabled: boolean`

                      - `name: "web_search"`

                      - `permission_policy: BetaManagedAgentsAlwaysAllowPolicy or BetaManagedAgentsAlwaysAskPolicy or BetaManagedAgentsAutoPolicy`

                        Permission policy for tool execution.

                        - `BetaManagedAgentsAlwaysAllowPolicy object`

                          Tool calls are automatically approved without user confirmation.

                        - `BetaManagedAgentsAlwaysAskPolicy object`

                          Tool calls require user confirmation before execution.

                        - `BetaManagedAgentsAutoPolicy object`

                          The server decides each tool call individually: it judges, from the tool, its input, and the session content so far, whether the call is safe to execute or high-risk, and evaluates it to allow when judged safe and to deny when judged high-risk. A call the server cannot reach a judgement on evaluates to ask, or for some causes to deny, for example when the organization is out of credits or has reached a spend limit.

                      - `allowed_domains: optional array of string`

                      - `blocked_domains: optional array of string`

                      - `user_location: optional BetaManagedAgentsUserLocation or null`

                        Approximate user location for search result localization.

                        - `type: "approximate"`

                          Location precision. Only "approximate" is supported.

                        - `city: optional string or null`

                          City name.

                          minLength: 1, maxLength: 255

                        - `country: optional string or null`

                          Two-letter ISO 3166-1 country code, uppercase.

                          pattern: ^[A-Z]{2}$

                        - `region: optional string or null`

                          Region or state name.

                          minLength: 1, maxLength: 255

                        - `timezone: optional string or null`

                          IANA timezone identifier, e.g. "America/Los_Angeles".

                          minLength: 1, maxLength: 255

                  - `default_config: BetaManagedAgentsAgentToolsetDefaultConfig`

                    Resolved default configuration for agent tools.

                    - `enabled: boolean`

                    - `permission_policy: BetaManagedAgentsAlwaysAllowPolicy or BetaManagedAgentsAlwaysAskPolicy or BetaManagedAgentsAutoPolicy`

                      Permission policy for tool execution.

                      - `BetaManagedAgentsAlwaysAllowPolicy object`

                        Tool calls are automatically approved without user confirmation.

                      - `BetaManagedAgentsAlwaysAskPolicy object`

                        Tool calls require user confirmation before execution.

                      - `BetaManagedAgentsAutoPolicy object`

                        The server decides each tool call individually: it judges, from the tool, its input, and the session content so far, whether the call is safe to execute or high-risk, and evaluates it to allow when judged safe and to deny when judged high-risk. A call the server cannot reach a judgement on evaluates to ask, or for some causes to deny, for example when the organization is out of credits or has reached a spend limit.

                - `BetaManagedAgentsMCPToolset object`

                  - `type: "mcp_toolset"`

                  - `configs: array of BetaManagedAgentsMCPToolConfig`

                    - `enabled: boolean`

                    - `name: string`

                    - `permission_policy: BetaManagedAgentsAlwaysAllowPolicy or BetaManagedAgentsAlwaysAskPolicy or BetaManagedAgentsAutoPolicy`

                      Permission policy for tool execution.

                      - `BetaManagedAgentsAlwaysAllowPolicy object`

                        Tool calls are automatically approved without user confirmation.

                      - `BetaManagedAgentsAlwaysAskPolicy object`

                        Tool calls require user confirmation before execution.

                      - `BetaManagedAgentsAutoPolicy object`

                        The server decides each tool call individually: it judges, from the tool, its input, and the session content so far, whether the call is safe to execute or high-risk, and evaluates it to allow when judged safe and to deny when judged high-risk. A call the server cannot reach a judgement on evaluates to ask, or for some causes to deny, for example when the organization is out of credits or has reached a spend limit.

                  - `default_config: BetaManagedAgentsMCPToolsetDefaultConfig`

                    Resolved default configuration for all tools from an MCP server.

                    - `enabled: boolean`

                    - `permission_policy: BetaManagedAgentsAlwaysAllowPolicy or BetaManagedAgentsAlwaysAskPolicy or BetaManagedAgentsAutoPolicy`

                      Permission policy for tool execution.

                      - `BetaManagedAgentsAlwaysAllowPolicy object`

                        Tool calls are automatically approved without user confirmation.

                      - `BetaManagedAgentsAlwaysAskPolicy object`

                        Tool calls require user confirmation before execution.

                      - `BetaManagedAgentsAutoPolicy object`

                        The server decides each tool call individually: it judges, from the tool, its input, and the session content so far, whether the call is safe to execute or high-risk, and evaluates it to allow when judged safe and to deny when judged high-risk. A call the server cannot reach a judgement on evaluates to ask, or for some causes to deny, for example when the organization is out of credits or has reached a spend limit.

                  - `mcp_server_name: string`

                - `BetaManagedAgentsCustomTool object`

                  A custom tool as returned in API responses.

                  - `type: "custom"`

                  - `description: string`

                  - `input_schema: BetaManagedAgentsCustomToolInputSchema`

                    JSON Schema for custom tool input parameters.

                    - `type: "object"`

                    - `properties: optional map[unknown] or null`

                    - `required: optional array of string or null`

                  - `name: string`

                  - `permission_policy: optional BetaManagedAgentsAlwaysAllowPolicy or BetaManagedAgentsAlwaysAskPolicy or BetaManagedAgentsAutoPolicy`

                    Permission policy for this tool. Can be absent when none was set, which means always_allow.

                    - `BetaManagedAgentsAlwaysAllowPolicy object`

                      Tool calls are automatically approved without user confirmation.

                    - `BetaManagedAgentsAlwaysAskPolicy object`

                      Tool calls require user confirmation before execution.

                    - `BetaManagedAgentsAutoPolicy object`

                      The server decides each tool call individually: it judges, from the tool, its input, and the session content so far, whether the call is safe to execute or high-risk, and evaluates it to allow when judged safe and to deny when judged high-risk. A call the server cannot reach a judgement on evaluates to ask, or for some causes to deny, for example when the organization is out of credits or has reached a spend limit.

                - `BetaManagedAgentsMemoryToolset20261030 object`

                  The memory toolset of an agent, with every default filled in.

                  - `type: "memory_toolset_20261030"`

                  - `configs: array of BetaManagedAgentsMemoryToolConfig`

                    The entries the request sent, in its order. Empty if it sent none.

                    - `type: BetaManagedAgentsMemoryToolName`

                      The same value as `name`.

                      - `"memory_list"`

                      - `"memory_read"`

                      - `"memory_search"`

                      - `"memory_write"`

                      - `"memory_str_replace"`

                      - `"memory_append"`

                      - `"memory_delete"`

                    - `enabled: boolean`

                    - `name: BetaManagedAgentsMemoryToolName`

                      Memory tool identifier. `memory_list`, `memory_read` and `memory_search` read. `memory_write`, `memory_str_replace`, `memory_append` and `memory_delete` write.

                    - `permission_policy: BetaManagedAgentsAlwaysAllowPolicy or BetaManagedAgentsAlwaysAskPolicy or BetaManagedAgentsAutoPolicy`

                      Permission policy for tool execution.

                      - `BetaManagedAgentsAlwaysAllowPolicy object`

                        Tool calls are automatically approved without user confirmation.

                      - `BetaManagedAgentsAlwaysAskPolicy object`

                        Tool calls require user confirmation before execution.

                      - `BetaManagedAgentsAutoPolicy object`

                        The server decides each tool call individually: it judges, from the tool, its input, and the session content so far, whether the call is safe to execute or high-risk, and evaluates it to allow when judged safe and to deny when judged high-risk. A call the server cannot reach a judgement on evaluates to ask, or for some causes to deny, for example when the organization is out of credits or has reached a spend limit.

                  - `default_config: BetaManagedAgentsAgentToolsetDefaultConfig`

                    Resolved default configuration for agent tools.

              - `version: number`

                Version of the agent the snapshot was taken from.

                format: int32

      - `name: string`

        Human-readable name of the agent.

      - `skills: array of BetaManagedAgentsSandboxSkill`

        Folders of skills available to the agent, with `{session_id}` filled in.

        - `BetaManagedAgentsSandboxPathSkill object`

          A folder in the session's sandbox that contains skills, as returned in API responses.

        - `BetaManagedAgentsS3MountSkill object`

          An S3 folder that contains skills, as returned in API responses.

      - `system: string or null`

        System prompt. Null if unset.

      - `tools: array of BetaManagedAgentsBedrockAgentTool`

        Tool configurations available to the agent.

        - `BetaManagedAgentsAgentToolset20260401 object`

        - `BetaManagedAgentsMCPToolset object`

        - `BetaManagedAgentsCustomTool object`

          A custom tool as returned in API responses.

        - `BetaManagedAgentsMemoryToolset20261030 object`

          The memory toolset of an agent, with every default filled in.

      - `version: number`

        Version of the agent the session was created from.

        format: int32

    - `budget: optional BetaManagedAgentsBudgetLimit or null`

      The session's budget after the update: the new budget when set or replaced, or null when the update removed it. Present only when the update changed the budget.

      - `type: "limit"`

      - `max_list_cost: BetaMonetaryAmount`

        Maximum list cost the session may accrue. List price is used regardless of any negotiated discount, so the cap fires at or before the actual charge.

        - `amount: string`

          Amount in minor units of the currency, as an integer decimal string with no leading zeros: "2500" is $25.00 and "50" is fifty cents. A string rather than a number so no float rounding is ever applied.

          maxLength: 19, pattern: ^(0|[1-9]\d*)$

        - `currency: BetaCurrency`

          Uppercase ISO-4217 currency code. `USD` is the only currency currently supported; the accepted set is closed and grows only when a new currency is priced.

    - `metadata: optional map[string]`

      The session's full metadata after the update, when this field has entries. If the field is absent or `{}`, the metadata did not change or was cleared. To get the metadata, read the session.

    - `title: optional string`

      The session's new title. Present only when the update changed it.

  - `BetaManagedAgentsSessionDeletedEvent object`

    Emitted when a session has been deleted. Terminates any active event stream — no further events will be emitted for this session.

    - `type: "session.deleted"`

    - `id: string`

      Unique identifier for this event.

    - `processed_at: string`

      Timestamp when the session was deleted.

      format: date-time

  - `BetaManagedAgentsSessionUsageEvent object`

    Periodic snapshot of the session's cumulative usage and tracked list cost.

    - `type: "session.usage"`

    - `id: string`

      Unique identifier for this event.

    - `processed_at: string`

      Timestamp when the snapshot was taken.

      format: date-time

    - `usage: BetaManagedAgentsSessionUsageSnapshot`

      The session's cumulative usage at the snapshot time.

      - `active_seconds: optional number`

        Cumulative time in seconds during which the session had at least one thread in running status. Overlapping activity from concurrent threads is counted once. This is the duration the session's runtime cost is priced on.

        format: double

      - `cache_creation: optional BetaManagedAgentsCacheCreationUsage`

        Tokens used to create prompt cache entries, broken down by cache TTL.

        - `ephemeral_1h_input_tokens: optional number`

          Tokens used to create 1-hour ephemeral cache entries.

          format: int64

        - `ephemeral_5m_input_tokens: optional number`

          Tokens used to create 5-minute ephemeral cache entries.

          format: int64

      - `cache_read_input_tokens: optional number`

        Total tokens read from prompt cache.

        format: int64

      - `input_tokens: optional number`

        Total input tokens consumed across all turns.

        format: int64

      - `list_cost: optional BetaMonetaryAmount`

        Cumulative list cost of the session across all turns, priced at public list rates.

      - `output_tokens: optional number`

        Total output tokens generated across all turns.

        format: int64

      - `server_tool_use: optional BetaManagedAgentsServerToolUsage`

        Cumulative server-executed tool usage across all turns.

        - `web_fetch_requests: optional number`

          Number of server-executed web fetch requests.

          format: int32

        - `web_search_requests: optional number`

          Number of server-executed web search requests.

          format: int32

    - `budget: optional BetaManagedAgentsBudgetLimit or null`

      The session's configured budget at the snapshot time, or null when the session has no budget.

  - `BetaManagedAgentsBedrockAgentMCPElicitationEvent object`

    An MCP server needs a person to act before it can finish a tool call, for example to sign in or give consent at a link. MCP calls this an elicitation. The person is the one who signed in through an identity provider and created the session: the `person_actor` in the session's `created_by`. The service sends this event only on a session that a person created and whose agent names a gateway that takes the person's token. On any other session, for example one whose `created_by` is a `role_actor`, a tool call whose MCP server asks ends with an error result.

    Show the request to the person, then send a `user.mcp_elicitation_response` event. Until then, or until a `user.interrupt` reaches the thread, the call waits. Such an interrupt ends the tool call with an error result, and the service applies no answer after it. The wait has no default answer and no time limit, but you can answer only while the session accepts events: a terminated or archived session accepts none. If the person needs a new link, send `accept`. A new link comes only if the MCP server asks again.

    Act on this event when it arrives. Do not wait for `session.status_idle`, which comes only when every thread is idle. The `session.thread_status_idle` event of the waiting thread has `stop_reason.type` `requires_action`, and its `stop_reason.event_ids` holds this event's id.

    - `type: "agent.mcp_elicitation"`

    - `id: string`

      Identifier for this event. A child thread's event has two copies, one in each stream, with the same id. A `user.mcp_elicitation_response` names it in `mcp_elicitation_id`.

      pattern: ^sevt_(local_)?01[1-9A-HJ-NP-Za-km-z]{22}$

    - `mcp_server_name: string`

      Name of the MCP server that asks. It is the same name as on the `agent.mcp_tool_use` event of the waiting call, and it names an entry of `mcp_servers` on the agent whose thread made the call.

    - `mcp_tool_use_id: string`

      The id of the `agent.mcp_tool_use` event of the waiting call. That event has the tool's name. If a child thread made the call, that event may be in the child thread's stream and not in the primary thread's stream. On the primary thread's copy of this event, `session_thread_id` names that thread.

      pattern: ^sevt_(local_)?01[1-9A-HJ-NP-Za-km-z]{22}$

    - `processed_at: string`

      Timestamp when this event was processed.

      format: date-time

    - `request: BetaManagedAgentsBedrockMCPElicitationRequest`

      What the MCP server asks the person to do.

      - `BetaManagedAgentsBedrockMCPElicitationURLRequest object`

        A link that the MCP server asks the person to open. The MCP server writes both the link and the message, and the service checks the form of the link and its host, not the page that it leads to. Every AWS account shares that host, so the host does not show who made the link or where it leads. Treat the link and the message as untrusted content from the MCP server. Show the person the whole link and which MCP server asks (`mcp_server_name` on the `agent.mcp_elicitation` event). Do not fetch or open the link until the person chooses to. Open it in a browser view that neither your application nor a model can read.

        - `type: "url"`

        - `message: string`

          Plain text from the MCP server, at most 10,000 characters. Empty when the MCP server gave none. The service takes the link out of this text: a word that holds the link's host reads `[link removed]`, and the whole text reads `[link removed]` when another word holds a part of the link that can be secret. Show it as plain text. Do not turn any address in it into a clickable link.

        - `url: string or null`

          The link, an `https` address of at most 8,192 bytes on the host `bedrock-agentcore.{region}.amazonaws.com`, where `{region}` is the AWS Region in the gateway's `gateway_arn`, with no port, user name or password. Only the person who created the session can read it. Every other caller gets null: to get the link, your application must read this event while signed in as that person.

    - `session_thread_id: string or null`

      The id of the child thread that made the call. It has a value only on the copy of this event in the primary thread's stream. Null on the child thread's own stream, and when the primary thread made the call. Both copies have the same `id`, so answer once.

      pattern: ^sthr_(local_)?01[1-9A-HJ-NP-Za-km-z]{22}$

  - `BetaManagedAgentsBedrockUserMCPElicitationResponseEvent object`

    An answer to an `agent.mcp_elicitation`, as the service returns it. The event list holds only the answer that the service applied. The response to your send-events request holds this event for every answer, even for an answer that the service did not apply.

    - `type: "user.mcp_elicitation_response"`

    - `id: string`

      Unique identifier for this event.

      pattern: ^sevt_(local_)?01[1-9A-HJ-NP-Za-km-z]{22}$

    - `mcp_elicitation_id: string`

      The id of the `agent.mcp_elicitation` event that this answers.

      pattern: ^sevt_(local_)?01[1-9A-HJ-NP-Za-km-z]{22}$

    - `processed_at: string or null`

      Timestamp when the service applied the answer. Null until then, so it is always null in the response to your send-events request.

      format: date-time

    - `response: BetaManagedAgentsBedrockMCPElicitationResponse`

      The answer. More types can be added: if you read a type that you do not recognize, treat the elicitation as answered.

      - `BetaManagedAgentsBedrockMCPElicitationAccept object`

        Send this in any of three cases: your application has completed the consent (see the parameters of `user.mcp_elicitation_response`), the person has already given the same consent at a different link, or the person needs a new link. The service then makes the tool call again with the same input, and writes no second `agent.mcp_tool_use` event. If the tool is by then removed or disabled, or the `mcp_servers` entry of that name has changed, the service does not make the call, and the tool call ends with an error result. If the first call already changed something, that change can happen twice. `accept` does not show that the consent succeeded: only the MCP server knows that, and it can ask again with a new `agent.mcp_elicitation`.

        - `type: "accept"`

      - `BetaManagedAgentsBedrockMCPElicitationDecline object`

        The person said no. The tool call ends with an error result.

        - `type: "decline"`

      - `BetaManagedAgentsBedrockMCPElicitationCancel object`

        The person left without choosing. The tool call ends with an error result.

        - `type: "cancel"`

    - `sent_by: BetaManagedAgentsCallerIdentity or null`

      The caller that sent this event. Null when no sender was recorded.

    - `session_thread_id: string or null`

      The id of the child thread that waited. Null if the primary thread made the call. It can also be null in the response to your send-events request, for an answer that the service did not apply. This event is in the primary thread's stream.

      pattern: ^sthr_(local_)?01[1-9A-HJ-NP-Za-km-z]{22}$

  - `BetaManagedAgentsSpanModelRequestStartEvent object`

    Emitted when a model request is initiated by the agent.

    - `type: "span.model_request_start"`

    - `id: string`

      Unique identifier for this event.

    - `processed_at: string`

      Timestamp when the model request started.

      format: date-time

  - `BetaManagedAgentsSpanModelRequestEndEvent object`

    Emitted when a model request completes.

    - `type: "span.model_request_end"`

    - `id: string`

      Unique identifier for this event.

    - `is_error: boolean or null`

      Whether the model request resulted in an error.

    - `model_request_start_id: string`

      The id of the corresponding `span.model_request_start` event.

    - `model_usage: BetaManagedAgentsSpanModelUsage`

      Token usage for this model request.

      - `cache_creation_input_tokens: number`

        Tokens used to create prompt cache in this request.

        format: int32

      - `cache_read_input_tokens: number`

        Tokens read from prompt cache in this request.

        format: int32

      - `input_tokens: number`

        Input tokens consumed by this request.

        format: int32

      - `output_tokens: number`

        Output tokens generated by this request.

        format: int32

      - `speed: optional "standard" or "fast" or null`

        Inference speed tier this request actually ran at. Mirrors `usage.speed` on /v1/messages. Only present when the fast-mode beta is active.

        - `"standard"`

        - `"fast"`

    - `processed_at: string`

      Timestamp when the model request completed.

      format: date-time

  - `BetaManagedAgentsSpanOutcomeEvaluationStartEvent object`

    Emitted when an outcome evaluation cycle begins.

    - `type: "span.outcome_evaluation_start"`

    - `id: string`

      Unique identifier for this event.

    - `iteration: number`

      0-indexed revision cycle. 0 is the first evaluation; 1 is the re-evaluation after the first revision; etc.

      format: int32

    - `outcome_id: string`

      The `outc_` ID of the outcome being evaluated.

    - `processed_at: string`

      Timestamp when outcome evaluation started.

      format: date-time

  - `BetaManagedAgentsSpanOutcomeEvaluationOngoingEvent object`

    Periodic heartbeat emitted while an outcome evaluation cycle is in progress. Distinguishes 'evaluation is actively running' from 'evaluation is stuck' between the corresponding `span.outcome_evaluation_start` and `span.outcome_evaluation_end` events.

    - `type: "span.outcome_evaluation_ongoing"`

    - `id: string`

      Unique identifier for this event.

    - `iteration: number`

      0-indexed revision cycle, matching the corresponding `span.outcome_evaluation_start`.

      format: int32

    - `outcome_id: string`

      The `outc_` ID of the outcome being evaluated.

    - `processed_at: string`

      Timestamp when this heartbeat was emitted.

      format: date-time

  - `BetaManagedAgentsSpanOutcomeEvaluationEndEvent object`

    Emitted when an outcome evaluation cycle completes. Carries the verdict and aggregate token usage. A verdict of `needs_revision` means another evaluation cycle follows; `satisfied`, `max_iterations_reached`, `failed`, or `interrupted` are terminal — no further evaluation cycles follow.

    - `type: "span.outcome_evaluation_end"`

    - `id: string`

      Unique identifier for this event.

    - `explanation: string`

      Human-readable explanation of the verdict. For `needs_revision`, describes which criteria failed and why.

    - `iteration: number`

      0-indexed revision cycle, matching the corresponding `span.outcome_evaluation_start`.

      format: int32

    - `outcome_evaluation_start_id: string`

      The id of the corresponding `span.outcome_evaluation_start` event.

    - `outcome_id: string`

      The `outc_` ID of the outcome being evaluated.

    - `processed_at: string`

      Timestamp when outcome evaluation ended.

      format: date-time

    - `result: string`

      Evaluation verdict. 'satisfied': criteria met, session goes idle. 'needs_revision': criteria not met, another revision cycle follows. 'max_iterations_reached': evaluation budget exhausted with criteria still unmet — one final acknowledgment turn follows before the session goes idle, but no further evaluation runs. 'failed': grader determined the rubric does not apply to the deliverables. 'interrupted': user sent an interrupt while evaluation was in progress.

    - `usage: BetaManagedAgentsSpanModelUsage`

      Aggregate token usage for this evaluation cycle. Sums across all grader model requests within the cycle.

- `next_page: optional string`

  Opaque cursor for the next page. Omitted when there are no more results.

  pattern: ^page_[A-Za-z0-9_-]+$

#### Example

```bash
curl https://bedrock.$AWS_REGION.amazonaws.com/anthropic/v1/sessions/$SESSION_ID/threads/$THREAD_ID/events \
    -H 'anthropic-version: 2026-10-21' \
    -H 'anthropic-beta: managed-agents-2026-04-01' \
    --aws-sigv4 "aws:amz:$AWS_REGION:bedrock" \
    --user "$AWS_ACCESS_KEY_ID:$AWS_SECRET_ACCESS_KEY" \
    -H "x-amz-security-token: $AWS_SESSION_TOKEN"
```

##### Response (200)

```json
{
  "data": [
    {
      "id": "sevt_011CZkZGPp1iBcp4kaQSihUm",
      "content": [
        {
          "text": "Summarize claim 2291.",
          "type": "text"
        }
      ],
      "sent_by": {
        "arn": "arn:aws:iam::111122223333:role/ExampleRole",
        "role_id": "AROAEXAMPLEID",
        "type": "role_actor"
      },
      "type": "user.message",
      "processed_at": "2026-03-15T10:00:00Z"
    }
  ],
  "next_page": "page_N"
}
```

### Stream Session Thread Events

**GET** `/anthropic/v1/sessions/{session_id}/threads/{thread_id}/stream`

Streams the thread's events. The result of a built-in tool call can be a `user.tool_result` event or an `agent.tool_result` event, so handle both.

#### Path parameters

- `session_id: string`

  Unique identifier of the session the thread belongs to.

- `thread_id: string`

  Thread ID to stream events from.

#### Query parameters

- `"event_deltas[]": optional array of BetaManagedAgentsBedrockDeltaType`

  When set, this connection also receives streaming deltas (`event_start`, `event_delta`) while an event is being produced, before the event itself arrives. Deltas are best-effort; when the final event is produced it carries the complete content. A model request that ends early (an error or interrupt) produces no final event — its terminal `span.model_request_end` closes the preview. Accepts one or more event types to preview and may be repeated: `agent.message` streams `content_delta` fragments; `agent.thinking` is start-only — a signal that the agent has begun extended thinking, concluded by the `agent.thinking` event itself. Only previews of the requested event types are sent.

  - `"agent.message"`

  - `"agent.thinking"`

#### Headers

- `"anthropic-version": optional string`

  The version of the Claude API you want to use.

  Read more about versioning and our version history [here](https://platform.claude.com/docs/en/api/versioning?sdk=http).

- `"anthropic-beta": optional array of AnthropicBeta`

  This endpoint is in beta: requests must send `managed-agents-2026-04-01` in this header.

  - `string`

  - `"computer-use-2024-10-22"`

  - `"computer-use-2025-01-24"`

  - `"output-128k-2025-02-19"`

  - `"mcp-client-2025-04-04"`

  - `"mcp-client-2025-11-20"`

  - `"dev-full-thinking-2025-05-14"`

  - `"interleaved-thinking-2025-05-14"`

  - `"code-execution-2025-05-22"`

  - `"context-1m-2025-08-07"`

  - `"context-management-2025-06-27"`

  - `"model-context-window-exceeded-2025-08-26"`

  - `"fast-mode-2026-02-01"`

  - `"output-300k-2026-03-24"`

  - `"user-profiles-2026-03-24"`

  - `"user-profiles-2026-08-18"`

  - `"user-profiles-2026-09-04"`

  - `"advisor-tool-2026-03-01"`

  - `"managed-agents-2026-04-01"`

  - `"dreaming-2026-04-21"`

  - `"thinking-token-count-2026-05-13"`

  - `"server-side-fallback-2026-06-01"`

  - `"server-side-fallback-2026-07-01"`

  - `"fallback-credit-2026-06-01"`

  - `"fallback-credit-2026-07-01"`

  - `"agent-memory-2026-07-22"`

  - `"mid-conversation-tool-changes-2026-07-01"`

  - `"compact-2026-01-12"`

  - `"computer-use-2025-11-24"`

  - `"mcp-tunnels-2026-06-22"`

  - `"structured-outputs-2025-11-13"`

  - `"task-budgets-2026-03-13"`

  - `"thinking-display-updates-2026-08-18"`

  - `"mid-conversation-output-config-2026-07-01"`

  - `"thinking-binding-controls-2026-08-01"`

  - `"mid-conversation-system-clear-at-2026-08-21"`

  - `"compact-2026-09-04"`

  - `"inline-tools-2026-09-15"`

  - `"mcp-client-2026-09-15"`

  - `"ce-plugins-2026-09-01"`

  - `"spend-limit-reads-2026-09-26"`

  - `"telemetry-destinations-2026-08-11"`

  - `"webhooks-2026-10-07"`

  - `"admin-user-sign-out-2026-10-08"`

  - `"message-threads-2026-08-12"`

  - `"analytics-usage-cost-2026-08-24"`

  - `"experimental-claude-tag-2026-10-21"`

  - `"admin-ip-allowlist-2026-10-22"`

  - `"ce-claude-code-managed-settings-2026-10-06"`

  - `"ce-connectors-2026-09-16"`

  - `"ce-project-tags-2026-10-09"`

  - `"efs-2026-10-01"`

  - `"google-managed-data-controls-2026-09-01"`

  - `"mcp-client-2026-11-21"`

  - `"platform-efs-attestation-2026-11-05"`

  - `"resumption-2026-10-08"`

  - `"thinking-display-titles-2026-12-01"`

  - `"user-profiles-billing-2026-10-01"`

#### Returns

- `BetaManagedAgentsStreamBedrockSessionThreadEvents = BetaManagedAgentsBedrockUserMessageEvent or BetaManagedAgentsBedrockUserInterruptEvent or BetaManagedAgentsBedrockUserToolConfirmationEvent or 36 more`

  Server-sent event in a single thread's stream.

  - `BetaManagedAgentsBedrockUserMessageEvent object`

    A user message event in the session conversation.

    - `type: "user.message"`

    - `id: string`

      Unique identifier for this event.

      pattern: ^sevt_(local_)?01[1-9A-HJ-NP-Za-km-z]{22}$

    - `content: array of BetaManagedAgentsTextBlock or BetaManagedAgentsImageBlock or BetaManagedAgentsDocumentBlock or BetaManagedAgentsRedactedBlock`

      Array of content blocks comprising the user message.

      - `BetaManagedAgentsTextBlock object`

        Regular text content.

        - `type: "text"`

        - `text: string`

          The text content.

          minLength: 1

      - `BetaManagedAgentsImageBlock object`

        Image content specified directly as base64 data or as a reference via a URL.

        - `type: "image"`

        - `source: BetaManagedAgentsBase64ImageSource or BetaManagedAgentsURLImageSource or BetaManagedAgentsFileImageSource`

          The source of the image data.

          - `BetaManagedAgentsBase64ImageSource object`

            Base64-encoded image data.

            - `type: "base64"`

            - `data: string`

              Base64-encoded image data.

              minLength: 1

            - `media_type: string`

              MIME type of the image (e.g., "image/png", "image/jpeg", "image/gif", "image/webp").

              minLength: 1

          - `BetaManagedAgentsURLImageSource object`

            Image referenced by URL.

            - `type: "url"`

            - `url: string`

              URL of the image to fetch.

              minLength: 1

          - `BetaManagedAgentsFileImageSource object`

            Image referenced by file ID.

            - `type: "file"`

            - `file_id: string`

              ID of a previously uploaded file.

              minLength: 1

      - `BetaManagedAgentsDocumentBlock object`

        Document content, either specified directly as base64 data, as text, or as a reference via a URL.

        - `type: "document"`

        - `source: BetaManagedAgentsBase64DocumentSource or BetaManagedAgentsPlainTextDocumentSource or BetaManagedAgentsURLDocumentSource or BetaManagedAgentsFileDocumentSource`

          The source of the document data.

          - `BetaManagedAgentsBase64DocumentSource object`

            Base64-encoded document data.

            - `type: "base64"`

            - `data: string`

              Base64-encoded document data.

              minLength: 1

            - `media_type: string`

              MIME type of the document (e.g., "application/pdf").

              minLength: 1

          - `BetaManagedAgentsPlainTextDocumentSource object`

            Plain text document content.

            - `type: "text"`

            - `data: string`

              The plain text content.

              minLength: 1

            - `media_type: "text/plain"`

              MIME type of the text content. Must be "text/plain".

          - `BetaManagedAgentsURLDocumentSource object`

            Document referenced by URL.

            - `type: "url"`

            - `url: string`

              URL of the document to fetch.

              minLength: 1

          - `BetaManagedAgentsFileDocumentSource object`

            Document referenced by file ID.

            - `type: "file"`

            - `file_id: string`

              ID of a previously uploaded file.

              minLength: 1

        - `context: optional string or null`

          Additional context about the document for the model.

        - `title: optional string or null`

          The title of the document.

      - `BetaManagedAgentsRedactedBlock object`

        Placeholder for content withheld by Anthropic model policy.

        - `type: "redacted"`

    - `sent_by: BetaManagedAgentsCallerIdentity or null`

      The caller that sent this event. Null when no sender was recorded.

      - `BetaManagedAgentsPersonActor object`

        A person who signed in through an identity provider.

        - `type: "person_actor"`

        - `issuer: string`

          The person's identity provider.

          maxLength: 512

        - `subject: string`

          The person's subject at that identity provider.

          maxLength: 1024

      - `BetaManagedAgentsRoleActor object`

        An IAM role.

        - `type: "role_actor"`

        - `arn: string`

          The IAM role's ARN.

          maxLength: 768

        - `role_id: string`

          The IAM role's unique ID.

          maxLength: 128

      - `BetaManagedAgentsIAMUserActor object`

        An IAM user.

        - `type: "iam_user_actor"`

        - `arn: string`

          The IAM user's ARN at the time of the request. Renaming the user changes its ARN and not its ID.

          maxLength: 768

        - `iam_user_id: string`

          The IAM user's unique ID.

          maxLength: 128

      - `BetaManagedAgentsRootUserActor object`

        The root user of an AWS account.

        - `type: "root_user_actor"`

        - `arn: string`

          The root user's ARN.

          maxLength: 768

    - `processed_at: optional string`

      Timestamp when the agent finished processing this message. Omitted while the event is queued.

      format: date-time

  - `BetaManagedAgentsBedrockUserInterruptEvent object`

    An interrupt event that pauses agent execution and returns control to the user.

    - `type: "user.interrupt"`

    - `id: string`

      Unique identifier for this event.

      pattern: ^sevt_(local_)?01[1-9A-HJ-NP-Za-km-z]{22}$

    - `sent_by: BetaManagedAgentsCallerIdentity or null`

      The caller that sent this event. Null when no sender was recorded.

    - `processed_at: optional string`

      Timestamp when the interrupt was processed. Omitted while the event is queued.

      format: date-time

    - `session_thread_id: optional string`

      If absent, interrupts every non-archived thread in a multiagent session (or the primary alone in a single-agent session). If present, interrupts only the named thread.

      pattern: ^sthr_(local_)?01[1-9A-HJ-NP-Za-km-z]{22}$

  - `BetaManagedAgentsBedrockUserToolConfirmationEvent object`

    A tool confirmation event that approves or denies a pending tool execution.

    - `type: "user.tool_confirmation"`

    - `id: string`

      Unique identifier for this event.

      pattern: ^sevt_(local_)?01[1-9A-HJ-NP-Za-km-z]{22}$

    - `result: "allow" or "deny"`

      The confirmation result: 'allow' or 'deny'.

      - `"allow"`

      - `"deny"`

    - `sent_by: BetaManagedAgentsCallerIdentity or null`

      The caller that sent this event. Null when no sender was recorded.

    - `tool_use_id: string`

      The id of the `agent.tool_use`, `agent.mcp_tool_use` or `agent.custom_tool_use` event this confirmation answers. That event has `evaluated_permission` `ask`. A `session.status_idle` event's `stop_reason.event_ids` field can also list the id, but that event can come much later, or never.

      pattern: ^(sevt_|toolu_)[A-Za-z0-9_-]+$

    - `deny_message: optional string`

      Message providing context for a 'deny' decision.

    - `processed_at: optional string`

      Timestamp when the confirmation was processed. Omitted while the event is queued.

      format: date-time

    - `session_thread_id: optional string`

      Set by the server to the subagent thread this confirmation was routed to. Omitted when it was routed to the primary thread.

      pattern: ^sthr_(local_)?01[1-9A-HJ-NP-Za-km-z]{22}$

  - `BetaManagedAgentsBedrockUserCustomToolResultEvent object`

    Event sent by the client providing the result of a custom tool execution.

    - `type: "user.custom_tool_result"`

    - `id: string`

      Unique identifier for this event.

      pattern: ^sevt_(local_)?01[1-9A-HJ-NP-Za-km-z]{22}$

    - `custom_tool_use_id: string`

      The id of the `agent.custom_tool_use` event this result corresponds to. A `session.status_idle` event's `stop_reason.event_ids` field can also list the id, but that event can come much later, or never.

    - `sent_by: BetaManagedAgentsCallerIdentity or null`

      The caller that sent this event. Null when no sender was recorded.

    - `content: optional array of BetaManagedAgentsTextBlock or BetaManagedAgentsImageBlock or BetaManagedAgentsDocumentBlock or BetaManagedAgentsSearchResultBlock`

      The result content returned by the tool.

      - `BetaManagedAgentsTextBlock object`

        Regular text content.

      - `BetaManagedAgentsImageBlock object`

        Image content specified directly as base64 data or as a reference via a URL.

      - `BetaManagedAgentsDocumentBlock object`

        Document content, either specified directly as base64 data, as text, or as a reference via a URL.

      - `BetaManagedAgentsSearchResultBlock object`

        A block containing a web search result.

        - `type: "search_result"`

        - `citations: BetaManagedAgentsSearchResultCitations`

          Citation settings for this search result.

          - `enabled: boolean`

            Whether citations are enabled for this search result.

        - `content: array of BetaManagedAgentsSearchResultContent`

          Array of text content blocks from the search result.

          - `type: "text"`

          - `text: string`

            The text content.

            minLength: 1

        - `source: string`

          The URL source of the search result.

          minLength: 1

        - `title: string`

          The title of the search result.

          minLength: 1

    - `is_error: optional boolean`

      Whether the tool execution resulted in an error.

    - `processed_at: optional string`

      Timestamp when this result was processed. Omitted while the event is queued.

      format: date-time

    - `session_thread_id: optional string`

      Set by the server to the subagent thread this result was routed to. Omitted when it was routed to the primary thread.

      pattern: ^sthr_(local_)?01[1-9A-HJ-NP-Za-km-z]{22}$

  - `BetaManagedAgentsBedrockUserDefineOutcomeEvent object`

    A stored `user.define_outcome` event. It holds the server-generated `outcome_id` that the `span.outcome_evaluation_*` events reference. Amazon Bedrock does not support outcomes: a request that sends this event fails with a 400 error. When the error has details, `error.details.error_code` is `feature_unsupported_on_platform`.

    - `type: "user.define_outcome"`

    - `id: string`

      Unique identifier for this event.

      pattern: ^sevt_(local_)?01[1-9A-HJ-NP-Za-km-z]{22}$

    - `description: string`

      What the agent should produce. Copied from the input event.

    - `max_iterations: number or null`

      Evaluate-then-revise cycles before giving up. Null when the input event set none.

      format: int32

    - `outcome_id: string`

      Server-generated `outc_` ID for this outcome. Referenced by `span.outcome_evaluation_*` events and the session's `outcome_evaluations` list.

      pattern: ^outc_(local_)?01[1-9A-HJ-NP-Za-km-z]{22}$

    - `processed_at: string`

      The arrival time while the outcome waits, then the time the server processed the event.

      format: date-time

    - `rubric: BetaManagedAgentsFileRubric or BetaManagedAgentsTextRubric`

      How to grade the outcome.

      - `BetaManagedAgentsFileRubric object`

        Rubric referenced by a file uploaded via the Files API.

        - `type: "file"`

        - `file_id: string`

          ID of the rubric file.

      - `BetaManagedAgentsTextRubric object`

        Rubric content provided inline as text.

        - `type: "text"`

        - `content: string`

          Rubric content. Plain text or markdown — the grader treats it as freeform text.

    - `sent_by: BetaManagedAgentsCallerIdentity or null`

      The caller that sent this event. Null when no sender was recorded.

  - `BetaManagedAgentsUserToolResultEvent object`

    Event sent by the client providing the result of an agent-toolset tool execution. Only valid on `self_hosted` environments, where sandbox-routed tools are executed by the client rather than the server.

    - `type: "user.tool_result"`

    - `id: string`

      Unique identifier for this event.

    - `tool_use_id: string`

      The id of the `agent.tool_use` event this result corresponds to, which can be found in the last `session.status_idle` [event's](https://platform.claude.com/docs/en/api/beta/sessions/events/list?sdk=http#beta_managed_agents_session_requires_action.event_ids) `stop_reason.event_ids` field. If the session has `async_tools` enabled, the session may never enter the idle state, so watch for `agent.tool_use` events and not session status. Run a call only if its `evaluated_permission` is `allow`, or after a `user.tool_confirmation` allows it.

    - `content: optional array of BetaManagedAgentsTextBlock or BetaManagedAgentsImageBlock or BetaManagedAgentsDocumentBlock or BetaManagedAgentsSearchResultBlock`

      The result content returned by the tool.

      - `BetaManagedAgentsTextBlock object`

        Regular text content.

      - `BetaManagedAgentsImageBlock object`

        Image content specified directly as base64 data or as a reference via a URL.

      - `BetaManagedAgentsDocumentBlock object`

        Document content, either specified directly as base64 data, as text, or as a reference via a URL.

      - `BetaManagedAgentsSearchResultBlock object`

        A block containing a web search result.

    - `is_error: optional boolean or null`

      Whether the tool execution resulted in an error.

    - `processed_at: optional string or null`

      Timestamp when this result was processed.

      format: date-time

    - `session_thread_id: optional string or null`

      Set by the server to the subagent thread this result was routed to. Omitted when it was routed to the primary thread.

  - `BetaManagedAgentsBedrockSystemMessageEvent object`

    A mid-conversation system message event. Carries system-role content that is appended to the session as a `role: "system"` turn.

    - `type: "system.message"`

    - `id: string`

      Unique identifier for this event.

      pattern: ^sevt_(local_)?01[1-9A-HJ-NP-Za-km-z]{22}$

    - `content: array of BetaManagedAgentsSystemContentBlock`

      System content blocks. Text-only.

      - `type: "text"`

      - `text: string`

        The text content.

        minLength: 1

    - `sent_by: BetaManagedAgentsCallerIdentity or null`

      The caller that sent this event. Null when no sender was recorded.

    - `processed_at: optional string`

      Timestamp when this system message was processed. Omitted while the event is queued.

      format: date-time

  - `BetaManagedAgentsAgentCustomToolUseEvent object`

    Event emitted when the agent calls a custom tool. When `evaluated_permission` is present, act on it as soon as this event arrives, without waiting for `session.status_idle`: on `allow`, run the tool and send `user.custom_tool_result`; on `ask`, send `user.tool_confirmation`; on `deny`, do not run the tool. The session stays `running` while it has other work to do, so an idle event for this call can come much later, or never. When `evaluated_permission` is absent, no decision is shown and the server may have refused the call: run it only once a `session.status_idle` lists its id in `stop_reason.event_ids`, even if that takes a long time or never happens. In either case, the server can close a call before the client answers it, for example at an interrupt: a result for this event's id that the client did not send then appears on the thread that made the call. The call is then over: do not start the tool, stop it if it is running, and send nothing more for this id.

    - `type: "agent.custom_tool_use"`

    - `id: string`

      Unique identifier for this event.

    - `input: map[unknown]`

      Input parameters for the tool call.

    - `name: string`

      Name of the custom tool being called.

    - `processed_at: string`

      Timestamp when this tool use was processed.

      format: date-time

    - `evaluated_permission: optional BetaManagedAgentsAgentEvaluatedPermission`

      The server's permission decision for this call. allow: the call waits for the client to run the tool and send `user.custom_tool_result`. ask: the call waits for a `user.tool_confirmation` naming this event's id; if the client allows the call, it then runs the tool and sends `user.custom_tool_result` for the same id, and no new `agent.custom_tool_use` event comes for it. deny: the call is not for the client to run; the server closes it with an error result itself, and any result the client sends for this id has no effect. Can be absent, for example on events recorded before custom tools carried a permission policy. An absent value is not a decision, and the server may have refused the call: run such a call only once a `session.status_idle` lists its id in `stop_reason.event_ids`. If `evaluated_permission` is present, do not wait for an idle event.

      - `"allow"`

      - `"ask"`

      - `"deny"`

    - `evaluation: optional BetaManagedAgentsAgentToolEvaluation`

      Which resolved permission_policy produced evaluated_permission: always_allow, always_ask, or auto (with the server's per-invocation judgement). Absent when evaluated_permission is absent, and when the server refused the call before any policy applied (for example, the tool was removed from the session); such a refusal has evaluated_permission deny.

      - `BetaManagedAgentsAgentToolEvaluationAlwaysAllow object`

        The resolved permission_policy was always_allow; accompanies evaluated_permission "allow".

        - `type: "always_allow"`

      - `BetaManagedAgentsAgentToolEvaluationAlwaysAsk object`

        The resolved permission_policy was always_ask; accompanies evaluated_permission "ask".

        - `type: "always_ask"`

      - `BetaManagedAgentsAgentToolEvaluationAuto object`

        The resolved permission_policy was auto: the server judged this invocation individually.

        - `type: "auto"`

        - `evaluated_permission: BetaManagedAgentsAgentAutoEvaluatedPermission`

          The server's judgement for this invocation.

          - `BetaManagedAgentsAgentAutoEvaluatedPermissionAllow object`

            The server judged the invocation safe to execute without client approval.

            - `type: "allow"`

          - `BetaManagedAgentsAgentAutoEvaluatedPermissionAsk object`

            The server reached no judgement; the invocation is held for client approval.

            - `type: "ask"`

            - `reason_code: string`

              The judgement's grounds in registry-bound terms, for client branching and audit rather than end-user display. Open registry; currently "indeterminate" (no judgement was reached). Clients must tolerate values outside this set.

              maxLength: 64

          - `BetaManagedAgentsAgentAutoEvaluatedPermissionDeny object`

            The server judged the invocation high-risk, or reached no judgement and did not hold it for client approval (for example, because the organization is out of credits or has reached a spend limit): it is not executed, and an error tool result is appended in its place.

            - `type: "deny"`

            - `reason_code: string`

              The judgement's grounds in registry-bound terms. Open registry; currently "high_risk" (judged high-risk; the call does not run) and "indeterminate" (no judgement was reached; the call does not run). Clients must tolerate values outside this set.

              maxLength: 64

    - `session_thread_id: optional string or null`

      When set, this event was cross-posted from a subagent's thread to surface its custom tool use on the primary thread's stream. Empty on the thread's own events. Informational only: the server routes the matching `user.custom_tool_result` by `custom_tool_use_id`, so clients do not send it back.

  - `BetaManagedAgentsAgentMessageEvent object`

    An agent response event in the session conversation.

    - `type: "agent.message"`

    - `id: string`

      Unique identifier for this event.

    - `content: array of BetaManagedAgentsTextBlock or BetaManagedAgentsRedactedBlock`

      Array of text blocks comprising the agent response.

      - `BetaManagedAgentsTextBlock object`

        Regular text content.

      - `BetaManagedAgentsRedactedBlock object`

        Placeholder for content withheld by Anthropic model policy.

    - `processed_at: string`

      Timestamp when this response was generated.

      format: date-time

  - `BetaManagedAgentsAgentThinkingEvent object`

    Indicates the agent is making forward progress via extended thinking. A progress signal, not a content carrier.

    - `type: "agent.thinking"`

    - `id: string`

      Unique identifier for this event.

    - `processed_at: string`

      Timestamp when this thinking was produced.

      format: date-time

  - `BetaManagedAgentsAgentMCPToolUseEvent object`

    Event emitted when the agent invokes a tool provided by an MCP server.

    - `type: "agent.mcp_tool_use"`

    - `id: string`

      Unique identifier for this event.

    - `input: map[unknown]`

      Input parameters for the tool call.

    - `mcp_server_name: string`

      Name of the MCP server providing the tool.

    - `name: string`

      Name of the MCP tool being used.

    - `processed_at: string`

      Timestamp when this event was processed.

      format: date-time

    - `evaluated_permission: optional BetaManagedAgentsAgentEvaluatedPermission`

      The evaluated permission policy for this tool invocation.

    - `evaluation: optional BetaManagedAgentsAgentToolEvaluation`

      Which resolved permission_policy produced evaluated_permission: always_allow, always_ask, or auto (with the server's per-invocation judgement). Absent only when the server refused the call before any policy applied (for example, the named tool is not enabled in the session); such a refusal has evaluated_permission deny. An event recorded before this field existed reads as the arm its evaluated_permission implies (always_allow for allow, always_ask for ask).

    - `session_thread_id: optional string or null`

      When set, this event was cross-posted from a subagent's thread to surface its permission request on the primary thread's stream. Empty on the thread's own events. Informational only: the server routes the matching `user.tool_confirmation` by `tool_use_id`, so clients do not send it back.

  - `BetaManagedAgentsBedrockAgentMCPToolResultEvent object`

    Event representing the result of an MCP tool execution.

    - `type: "agent.mcp_tool_result"`

    - `id: string`

      Unique identifier for this event.

      pattern: ^sevt_(local_)?01[1-9A-HJ-NP-Za-km-z]{22}$

    - `content: array of BetaManagedAgentsTextBlock or BetaManagedAgentsImageBlock or BetaManagedAgentsDocumentBlock or BetaManagedAgentsSearchResultBlock`

      The result content returned by the tool.

      - `BetaManagedAgentsTextBlock object`

        Regular text content.

      - `BetaManagedAgentsImageBlock object`

        Image content specified directly as base64 data or as a reference via a URL.

      - `BetaManagedAgentsDocumentBlock object`

        Document content, either specified directly as base64 data, as text, or as a reference via a URL.

      - `BetaManagedAgentsSearchResultBlock object`

        A block containing a web search result.

    - `is_error: boolean`

      Whether the tool execution resulted in an error.

    - `mcp_tool_use_id: string`

      The id of the `agent.mcp_tool_use` event this result corresponds to.

      pattern: ^sevt_(local_)?01[1-9A-HJ-NP-Za-km-z]{22}$

    - `processed_at: string or null`

      Timestamp when this event was processed. Null while the result is queued.

      format: date-time

  - `BetaManagedAgentsAgentToolUseEvent object`

    Event emitted when the agent invokes a built-in agent tool.

    - `type: "agent.tool_use"`

    - `id: string`

      Unique identifier for this event.

    - `input: map[unknown]`

      Input parameters for the tool call.

    - `name: string`

      Name of the agent tool being used.

    - `processed_at: string`

      Timestamp when this event was processed.

      format: date-time

    - `evaluated_permission: optional BetaManagedAgentsAgentEvaluatedPermission`

      The evaluated permission policy for this tool invocation.

    - `evaluation: optional BetaManagedAgentsAgentToolEvaluation`

      Which resolved permission_policy produced evaluated_permission: always_allow, always_ask, or auto (with the server's per-invocation judgement). Absent only when the server refused the call before any policy applied (for example, the named tool is not enabled in the session); such a refusal has evaluated_permission deny. An event recorded before this field existed reads as the arm its evaluated_permission implies (always_allow for allow, always_ask for ask).

    - `session_thread_id: optional string or null`

      When set, this event was cross-posted from a subagent's thread to surface its permission request on the primary thread's stream. Empty on the thread's own events. Informational only: the server routes the matching `user.tool_confirmation` or `user.tool_result` by `tool_use_id`, so clients do not send it back.

  - `BetaManagedAgentsBedrockAgentToolResultEvent object`

    The result of a tool call that the service ran or ended itself, such as a memory tool call, or a built-in tool call that was interrupted or denied. A call that goes to the sandbox normally gets a `user.tool_result` event instead, even when the sandbox does not start or stops answering. Clients cannot send either event.

    - `type: "agent.tool_result"`

    - `id: string`

      Unique identifier for this event.

      pattern: ^sevt_(local_)?01[1-9A-HJ-NP-Za-km-z]{22}$

    - `content: array of BetaManagedAgentsTextBlock or BetaManagedAgentsImageBlock or BetaManagedAgentsDocumentBlock or BetaManagedAgentsSearchResultBlock`

      The result content returned by the tool.

      - `BetaManagedAgentsTextBlock object`

        Regular text content.

      - `BetaManagedAgentsImageBlock object`

        Image content specified directly as base64 data or as a reference via a URL.

      - `BetaManagedAgentsDocumentBlock object`

        Document content, either specified directly as base64 data, as text, or as a reference via a URL.

      - `BetaManagedAgentsSearchResultBlock object`

        A block containing a web search result.

    - `is_error: boolean`

      Whether the tool execution resulted in an error.

    - `processed_at: string or null`

      Timestamp when this event was processed. Null while the result is queued.

      format: date-time

    - `tool_use_id: string`

      The id of the `agent.tool_use` event this result corresponds to.

      pattern: ^sevt_(local_)?01[1-9A-HJ-NP-Za-km-z]{22}$

  - `BetaManagedAgentsAgentThreadMessageReceivedEvent object`

    Delivery event written to the target thread's input stream when an agent-to-agent message arrives.

    - `type: "agent.thread_message_received"`

    - `id: string`

      Unique identifier for this event.

    - `content: array of BetaManagedAgentsTextBlock or BetaManagedAgentsImageBlock or BetaManagedAgentsDocumentBlock or BetaManagedAgentsRedactedBlock`

      Message content blocks.

      - `BetaManagedAgentsTextBlock object`

        Regular text content.

      - `BetaManagedAgentsImageBlock object`

        Image content specified directly as base64 data or as a reference via a URL.

      - `BetaManagedAgentsDocumentBlock object`

        Document content, either specified directly as base64 data, as text, or as a reference via a URL.

      - `BetaManagedAgentsRedactedBlock object`

        Placeholder for content withheld by Anthropic model policy.

    - `from_session_thread_id: string`

      Public `sthr_` ID of the thread that sent the message.

    - `processed_at: string`

      Timestamp when the message was received.

      format: date-time

    - `from_agent_name: optional string or null`

      Name of the callable agent this message came from. Absent when received from the primary agent.

  - `BetaManagedAgentsAgentThreadMessageSentEvent object`

    Observability event emitted to the sender's output stream when an agent-to-agent message is sent.

    - `type: "agent.thread_message_sent"`

    - `id: string`

      Unique identifier for this event.

    - `content: array of BetaManagedAgentsTextBlock or BetaManagedAgentsImageBlock or BetaManagedAgentsDocumentBlock or BetaManagedAgentsRedactedBlock`

      Message content blocks.

      - `BetaManagedAgentsTextBlock object`

        Regular text content.

      - `BetaManagedAgentsImageBlock object`

        Image content specified directly as base64 data or as a reference via a URL.

      - `BetaManagedAgentsDocumentBlock object`

        Document content, either specified directly as base64 data, as text, or as a reference via a URL.

      - `BetaManagedAgentsRedactedBlock object`

        Placeholder for content withheld by Anthropic model policy.

    - `processed_at: string`

      Timestamp when the message was sent.

      format: date-time

    - `to_session_thread_id: string`

      Public `sthr_` ID of the thread the message was sent to.

    - `to_agent_name: optional string or null`

      Name of the callable agent this message was sent to. Absent when sent to the primary agent.

  - `BetaManagedAgentsAgentThreadContextCompactedEvent object`

    Indicates that context compaction (summarization) occurred during the session.

    - `type: "agent.thread_context_compacted"`

    - `id: string`

      Unique identifier for this event.

    - `processed_at: string`

      Timestamp when compaction was processed.

      format: date-time

  - `BetaManagedAgentsBedrockSessionErrorEvent object`

    An error event indicating a problem occurred during session execution.

    - `type: "session.error"`

    - `id: string`

      Unique identifier for this event.

      pattern: ^sevt_(local_)?01[1-9A-HJ-NP-Za-km-z]{22}$

    - `error: BetaManagedAgentsUnknownErrorObject or BetaManagedAgentsModelOverloadedErrorObject or BetaManagedAgentsModelRateLimitedErrorObject or 11 more`

      - `BetaManagedAgentsUnknownErrorObject object`

        An unknown or unexpected error occurred during session execution. A fallback variant; clients that don't recognize a new error code can match on `retry_status` and `message` alone.

        - `type: "unknown_error"`

        - `message: string`

          Human-readable error description.

        - `retry_status: BetaManagedAgentsRetryStatusRetrying or BetaManagedAgentsRetryStatusExhausted or BetaManagedAgentsRetryStatusTerminal`

          What the client should do next.

          - `BetaManagedAgentsRetryStatusRetrying object`

            The server is retrying automatically. Client should wait; the same error type may fire again as retrying, then once as exhausted when the retry budget runs out.

            - `type: "retrying"`

          - `BetaManagedAgentsRetryStatusExhausted object`

            This turn is dead and the session returns to idle. Client may send a new prompt. User messages that the agent has not yet read stay queued for a later turn. If the session has `async_tools` enabled, it can stay `running` with no time limit. The client can send a new prompt before it goes idle, which can end open tool calls. It can also go idle with `requires_action` if a tool call still waits on the client.

            - `type: "exhausted"`

          - `BetaManagedAgentsRetryStatusTerminal object`

            The session encountered a terminal error and will transition to `terminated` state.

            - `type: "terminal"`

      - `BetaManagedAgentsModelOverloadedErrorObject object`

        The model is currently overloaded. Emitted after automatic retries are exhausted.

        - `type: "model_overloaded_error"`

        - `message: string`

          Human-readable error description.

        - `retry_status: BetaManagedAgentsRetryStatusRetrying or BetaManagedAgentsRetryStatusExhausted or BetaManagedAgentsRetryStatusTerminal`

          What the client should do next.

          - `BetaManagedAgentsRetryStatusRetrying object`

            The server is retrying automatically. Client should wait; the same error type may fire again as retrying, then once as exhausted when the retry budget runs out.

          - `BetaManagedAgentsRetryStatusExhausted object`

            This turn is dead and the session returns to idle. Client may send a new prompt. User messages that the agent has not yet read stay queued for a later turn. If the session has `async_tools` enabled, it can stay `running` with no time limit. The client can send a new prompt before it goes idle, which can end open tool calls. It can also go idle with `requires_action` if a tool call still waits on the client.

          - `BetaManagedAgentsRetryStatusTerminal object`

            The session encountered a terminal error and will transition to `terminated` state.

      - `BetaManagedAgentsModelRateLimitedErrorObject object`

        The model request was rate-limited.

        - `type: "model_rate_limited_error"`

        - `message: string`

          Human-readable error description.

        - `retry_status: BetaManagedAgentsRetryStatusRetrying or BetaManagedAgentsRetryStatusExhausted or BetaManagedAgentsRetryStatusTerminal`

          What the client should do next.

          - `BetaManagedAgentsRetryStatusRetrying object`

            The server is retrying automatically. Client should wait; the same error type may fire again as retrying, then once as exhausted when the retry budget runs out.

          - `BetaManagedAgentsRetryStatusExhausted object`

            This turn is dead and the session returns to idle. Client may send a new prompt. User messages that the agent has not yet read stay queued for a later turn. If the session has `async_tools` enabled, it can stay `running` with no time limit. The client can send a new prompt before it goes idle, which can end open tool calls. It can also go idle with `requires_action` if a tool call still waits on the client.

          - `BetaManagedAgentsRetryStatusTerminal object`

            The session encountered a terminal error and will transition to `terminated` state.

      - `BetaManagedAgentsModelRequestFailedErrorObject object`

        A model request failed for a reason other than overload or rate-limiting.

        - `type: "model_request_failed_error"`

        - `message: string`

          Human-readable error description.

        - `retry_status: BetaManagedAgentsRetryStatusRetrying or BetaManagedAgentsRetryStatusExhausted or BetaManagedAgentsRetryStatusTerminal`

          What the client should do next.

          - `BetaManagedAgentsRetryStatusRetrying object`

            The server is retrying automatically. Client should wait; the same error type may fire again as retrying, then once as exhausted when the retry budget runs out.

          - `BetaManagedAgentsRetryStatusExhausted object`

            This turn is dead and the session returns to idle. Client may send a new prompt. User messages that the agent has not yet read stay queued for a later turn. If the session has `async_tools` enabled, it can stay `running` with no time limit. The client can send a new prompt before it goes idle, which can end open tool calls. It can also go idle with `requires_action` if a tool call still waits on the client.

          - `BetaManagedAgentsRetryStatusTerminal object`

            The session encountered a terminal error and will transition to `terminated` state.

      - `BetaManagedAgentsMCPConnectionFailedErrorObject object`

        Failed to connect to an MCP server.

        - `type: "mcp_connection_failed_error"`

        - `mcp_server_name: string`

          Name of the MCP server that failed to connect.

        - `message: string`

          Human-readable error description.

        - `retry_status: BetaManagedAgentsRetryStatusRetrying or BetaManagedAgentsRetryStatusExhausted or BetaManagedAgentsRetryStatusTerminal`

          What the client should do next.

          - `BetaManagedAgentsRetryStatusRetrying object`

            The server is retrying automatically. Client should wait; the same error type may fire again as retrying, then once as exhausted when the retry budget runs out.

          - `BetaManagedAgentsRetryStatusExhausted object`

            This turn is dead and the session returns to idle. Client may send a new prompt. User messages that the agent has not yet read stay queued for a later turn. If the session has `async_tools` enabled, it can stay `running` with no time limit. The client can send a new prompt before it goes idle, which can end open tool calls. It can also go idle with `requires_action` if a tool call still waits on the client.

          - `BetaManagedAgentsRetryStatusTerminal object`

            The session encountered a terminal error and will transition to `terminated` state.

      - `BetaManagedAgentsMCPAuthenticationFailedErrorObject object`

        Authentication to an MCP server failed.

        - `type: "mcp_authentication_failed_error"`

        - `mcp_server_name: string`

          Name of the MCP server that failed authentication.

        - `message: string`

          Human-readable error description.

        - `retry_status: BetaManagedAgentsRetryStatusRetrying or BetaManagedAgentsRetryStatusExhausted or BetaManagedAgentsRetryStatusTerminal`

          What the client should do next.

          - `BetaManagedAgentsRetryStatusRetrying object`

            The server is retrying automatically. Client should wait; the same error type may fire again as retrying, then once as exhausted when the retry budget runs out.

          - `BetaManagedAgentsRetryStatusExhausted object`

            This turn is dead and the session returns to idle. Client may send a new prompt. User messages that the agent has not yet read stay queued for a later turn. If the session has `async_tools` enabled, it can stay `running` with no time limit. The client can send a new prompt before it goes idle, which can end open tool calls. It can also go idle with `requires_action` if a tool call still waits on the client.

          - `BetaManagedAgentsRetryStatusTerminal object`

            The session encountered a terminal error and will transition to `terminated` state.

      - `BetaManagedAgentsToolUseLimitReachedErrorObject object`

        The turn stopped at one of two limits on tool use, not because a request failed. One limit is on tool-use rounds (one model response that calls tools, plus running those tools, is one round). The other is on model responses in a row that each request a single tool call and are cut off by the model's output or context limit before the call is complete. None of those calls runs. `message` states the limit that applied. The thread goes idle with `stop_reason: retries_exhausted` (a child thread then terminates); the next `user.message` starts a new turn. If the session has `async_tools` enabled, the thread can stay `running` first. It can also go idle with `requires_action`, without terminating, if a tool call still waits on the client.

        - `type: "tool_use_limit_reached_error"`

        - `message: string`

          Human-readable error description.

        - `retry_status: BetaManagedAgentsRetryStatusRetrying or BetaManagedAgentsRetryStatusExhausted or BetaManagedAgentsRetryStatusTerminal`

          What the client should do next.

          - `BetaManagedAgentsRetryStatusRetrying object`

            The server is retrying automatically. Client should wait; the same error type may fire again as retrying, then once as exhausted when the retry budget runs out.

          - `BetaManagedAgentsRetryStatusExhausted object`

            This turn is dead and the session returns to idle. Client may send a new prompt. User messages that the agent has not yet read stay queued for a later turn. If the session has `async_tools` enabled, it can stay `running` with no time limit. The client can send a new prompt before it goes idle, which can end open tool calls. It can also go idle with `requires_action` if a tool call still waits on the client.

          - `BetaManagedAgentsRetryStatusTerminal object`

            The session encountered a terminal error and will transition to `terminated` state.

      - `BetaManagedAgentsCompactionLimitReachedErrorObject object`

        The turn stopped because the context was compacted the maximum number of times in a row without the model producing a message or a tool call, not because a request failed. The thread goes idle with `stop_reason: retries_exhausted` (a child thread then terminates); the next `user.message` starts a new turn. If the session has `async_tools` enabled, the thread can stay `running` first. It can also go idle with `requires_action`, without terminating, if a tool call still waits on the client.

        - `type: "compaction_limit_reached_error"`

        - `message: string`

          Human-readable error description.

        - `retry_status: BetaManagedAgentsRetryStatusRetrying or BetaManagedAgentsRetryStatusExhausted or BetaManagedAgentsRetryStatusTerminal`

          What the client should do next.

          - `BetaManagedAgentsRetryStatusRetrying object`

            The server is retrying automatically. Client should wait; the same error type may fire again as retrying, then once as exhausted when the retry budget runs out.

          - `BetaManagedAgentsRetryStatusExhausted object`

            This turn is dead and the session returns to idle. Client may send a new prompt. User messages that the agent has not yet read stay queued for a later turn. If the session has `async_tools` enabled, it can stay `running` with no time limit. The client can send a new prompt before it goes idle, which can end open tool calls. It can also go idle with `requires_action` if a tool call still waits on the client.

          - `BetaManagedAgentsRetryStatusTerminal object`

            The session encountered a terminal error and will transition to `terminated` state.

      - `BetaManagedAgentsS3AccessDeniedErrorObject object`

        S3 refused the sandbox's execution role, or the bucket does not belong to the account that created the session. No tool runs in the sandbox until it starts successfully.

        - `type: "s3_access_denied_error"`

        - `message: string`

          Human-readable error description.

        - `path: string or null`

          The `mount_path` of the entry that failed. Null when it could not be identified.

        - `retry_status: BetaManagedAgentsRetryStatusRetrying or BetaManagedAgentsRetryStatusExhausted or BetaManagedAgentsRetryStatusTerminal`

          What the client should do next. Always `exhausted`. Fix the cause before trying again. This error can end a running turn with the stop reason `retries_exhausted`. To retry, send a new message, which tries the mounts and copies again. Messages the session already accepted are kept, so do not send them again. If the session is already idle, it keeps its stop reason, and no `session.status_idle` event follows.

          - `BetaManagedAgentsRetryStatusRetrying object`

            The server is retrying automatically. Client should wait; the same error type may fire again as retrying, then once as exhausted when the retry budget runs out.

          - `BetaManagedAgentsRetryStatusExhausted object`

            This turn is dead and the session returns to idle. Client may send a new prompt. User messages that the agent has not yet read stay queued for a later turn. If the session has `async_tools` enabled, it can stay `running` with no time limit. The client can send a new prompt before it goes idle, which can end open tool calls. It can also go idle with `requires_action` if a tool call still waits on the client.

          - `BetaManagedAgentsRetryStatusTerminal object`

            The session encountered a terminal error and will transition to `terminated` state.

      - `BetaManagedAgentsS3NotFoundErrorObject object`

        The bucket of a mount, or the object of a copy, does not exist. No tool runs in the sandbox until it starts successfully.

        - `type: "s3_not_found_error"`

        - `message: string`

          Human-readable error description.

        - `path: string or null`

          The `mount_path` of the entry that failed. Null when it could not be identified.

        - `retry_status: BetaManagedAgentsRetryStatusRetrying or BetaManagedAgentsRetryStatusExhausted or BetaManagedAgentsRetryStatusTerminal`

          What the client should do next. Always `exhausted`. Fix the cause before trying again. This error can end a running turn with the stop reason `retries_exhausted`. To retry, send a new message, which tries the mounts and copies again. Messages the session already accepted are kept, so do not send them again. If the session is already idle, it keeps its stop reason, and no `session.status_idle` event follows.

          - `BetaManagedAgentsRetryStatusRetrying object`

            The server is retrying automatically. Client should wait; the same error type may fire again as retrying, then once as exhausted when the retry budget runs out.

          - `BetaManagedAgentsRetryStatusExhausted object`

            This turn is dead and the session returns to idle. Client may send a new prompt. User messages that the agent has not yet read stay queued for a later turn. If the session has `async_tools` enabled, it can stay `running` with no time limit. The client can send a new prompt before it goes idle, which can end open tool calls. It can also go idle with `requires_action` if a tool call still waits on the client.

          - `BetaManagedAgentsRetryStatusTerminal object`

            The session encountered a terminal error and will transition to `terminated` state.

      - `BetaManagedAgentsS3MountErrorObject object`

        A mount failed, and no more specific error type describes the cause. It can also be sent, with a null `path`, when the sandbox is not ready in time. No tool runs in the sandbox until it starts successfully.

        - `type: "s3_mount_error"`

        - `message: string`

          Human-readable error description.

        - `path: string or null`

          The `mount_path` of the entry that failed. Null when it could not be identified.

        - `retry_status: BetaManagedAgentsRetryStatusRetrying or BetaManagedAgentsRetryStatusExhausted or BetaManagedAgentsRetryStatusTerminal`

          What the client should do next. Always `exhausted`. Fix the cause, if there is one, before trying again. This error can end a running turn with the stop reason `retries_exhausted`. To retry, send a new message, which tries the mounts and copies again. Messages the session already accepted are kept, so do not send them again. If the session is already idle, it keeps its stop reason, and no `session.status_idle` event follows. If the sandbox stopped while a tool call was running and the retry fails too, create a new session.

          - `BetaManagedAgentsRetryStatusRetrying object`

            The server is retrying automatically. Client should wait; the same error type may fire again as retrying, then once as exhausted when the retry budget runs out.

          - `BetaManagedAgentsRetryStatusExhausted object`

            This turn is dead and the session returns to idle. Client may send a new prompt. User messages that the agent has not yet read stay queued for a later turn. If the session has `async_tools` enabled, it can stay `running` with no time limit. The client can send a new prompt before it goes idle, which can end open tool calls. It can also go idle with `requires_action` if a tool call still waits on the client.

          - `BetaManagedAgentsRetryStatusTerminal object`

            The session encountered a terminal error and will transition to `terminated` state.

      - `BetaManagedAgentsS3CopyErrorObject object`

        A copy failed, and no more specific error type describes the cause. An object over the `s3_object` size limits is one such cause. No tool runs in the sandbox until it starts successfully.

        - `type: "s3_copy_error"`

        - `message: string`

          Human-readable error description.

        - `path: string or null`

          The `mount_path` of the entry that failed. Null when it could not be identified.

        - `retry_status: BetaManagedAgentsRetryStatusRetrying or BetaManagedAgentsRetryStatusExhausted or BetaManagedAgentsRetryStatusTerminal`

          What the client should do next. Always `exhausted`. Fix the cause before trying again. This error can end a running turn with the stop reason `retries_exhausted`. To retry, send a new message, which tries the mounts and copies again. Messages the session already accepted are kept, so do not send them again. If the session is already idle, it keeps its stop reason, and no `session.status_idle` event follows.

          - `BetaManagedAgentsRetryStatusRetrying object`

            The server is retrying automatically. Client should wait; the same error type may fire again as retrying, then once as exhausted when the retry budget runs out.

          - `BetaManagedAgentsRetryStatusExhausted object`

            This turn is dead and the session returns to idle. Client may send a new prompt. User messages that the agent has not yet read stay queued for a later turn. If the session has `async_tools` enabled, it can stay `running` with no time limit. The client can send a new prompt before it goes idle, which can end open tool calls. It can also go idle with `requires_action` if a tool call still waits on the client.

          - `BetaManagedAgentsRetryStatusTerminal object`

            The session encountered a terminal error and will transition to `terminated` state.

      - `BetaManagedAgentsMountPathConflictErrorObject object`

        The `mount_path` of an `s3_mount` or `s3_object` is at, above, or under a mount the sandbox already holds. An `s3_object` under storage kept for this session alone, such as AgentCore session storage, is not a conflict. A retry cannot clear the conflict: create a new session with another path, or change the sandbox.

        - `type: "mount_path_conflict_error"`

        - `message: string`

          Human-readable error description.

        - `path: string or null`

          The `mount_path` of the entry that failed. Null when it could not be identified.

        - `retry_status: BetaManagedAgentsRetryStatusRetrying or BetaManagedAgentsRetryStatusExhausted or BetaManagedAgentsRetryStatusTerminal`

          What the client should do next. Always `exhausted`. Create a new session with another path, or change the sandbox. This error can end a running turn with the stop reason `retries_exhausted`. If the session is already idle, it keeps its stop reason, and no `session.status_idle` event follows.

          - `BetaManagedAgentsRetryStatusRetrying object`

            The server is retrying automatically. Client should wait; the same error type may fire again as retrying, then once as exhausted when the retry budget runs out.

          - `BetaManagedAgentsRetryStatusExhausted object`

            This turn is dead and the session returns to idle. Client may send a new prompt. User messages that the agent has not yet read stay queued for a later turn. If the session has `async_tools` enabled, it can stay `running` with no time limit. The client can send a new prompt before it goes idle, which can end open tool calls. It can also go idle with `requires_action` if a tool call still waits on the client.

          - `BetaManagedAgentsRetryStatusTerminal object`

            The session encountered a terminal error and will transition to `terminated` state.

      - `BetaManagedAgentsWorkingDirectoryErrorObject object`

        `working_directory` does not exist, and the user the session's tools run as may not create it. A retry cannot clear it: create a new session with another path, or change the sandbox.

        - `type: "working_directory_error"`

        - `message: string`

          Human-readable error description.

        - `path: string or null`

          The session's `working_directory`. Null when it could not be identified.

        - `retry_status: BetaManagedAgentsRetryStatusRetrying or BetaManagedAgentsRetryStatusExhausted or BetaManagedAgentsRetryStatusTerminal`

          What the client should do next. Always `exhausted`. Create a new session with another path, or change the sandbox. This error can end a running turn with the stop reason `retries_exhausted`. If the session is already idle, it keeps its stop reason, and no `session.status_idle` event follows.

          - `BetaManagedAgentsRetryStatusRetrying object`

            The server is retrying automatically. Client should wait; the same error type may fire again as retrying, then once as exhausted when the retry budget runs out.

          - `BetaManagedAgentsRetryStatusExhausted object`

            This turn is dead and the session returns to idle. Client may send a new prompt. User messages that the agent has not yet read stay queued for a later turn. If the session has `async_tools` enabled, it can stay `running` with no time limit. The client can send a new prompt before it goes idle, which can end open tool calls. It can also go idle with `requires_action` if a tool call still waits on the client.

          - `BetaManagedAgentsRetryStatusTerminal object`

            The session encountered a terminal error and will transition to `terminated` state.

    - `processed_at: string`

      Timestamp when the error occurred.

      format: date-time

  - `BetaManagedAgentsSessionStatusRescheduledEvent object`

    Indicates the session is recovering from an error state and is rescheduled for execution.

    - `type: "session.status_rescheduled"`

    - `id: string`

      Unique identifier for this event.

    - `processed_at: string`

      Timestamp of status change.

      format: date-time

  - `BetaManagedAgentsSessionStatusRunningEvent object`

    Indicates the session is actively running and the agent is working.

    - `type: "session.status_running"`

    - `id: string`

      Unique identifier for this event.

    - `processed_at: string`

      Timestamp of status change.

      format: date-time

  - `BetaManagedAgentsSessionStatusIdleEvent object`

    Indicates the agent has paused and is awaiting user input.

    - `type: "session.status_idle"`

    - `id: string`

      Unique identifier for this event.

    - `processed_at: string`

      Timestamp of status change.

      format: date-time

    - `stop_details: BetaManagedAgentsSessionRefusalStopDetails or null`

      Structured information about why the session stopped. `null` when there is nothing more to report.

      - `type: "refusal"`

      - `category: "cyber" or "bio" or "frontier_llm" or 3 more or null`

        The policy category that triggered the refusal, or `null` when there is no named category. New values can be added over time.

        - `"cyber"`

        - `"bio"`

        - `"frontier_llm"`

        - `"reasoning_extraction"`

        - `"general_harms"`

        - `"cryptanalysis"`

      - `explanation: string or null`

        Human-readable explanation of the refusal, or `null` when none is available. The wording can change, so do not parse it.

    - `stop_reason: BetaManagedAgentsSessionEndTurn or BetaManagedAgentsSessionRequiresAction or BetaManagedAgentsSessionRetriesExhausted or 2 more`

      - `BetaManagedAgentsSessionEndTurn object`

        The agent completed its turn naturally and is ready for the next user message.

        - `type: "end_turn"`

      - `BetaManagedAgentsSessionRequiresAction object`

        The agent is idle waiting on one or more blocking user-input events (tool confirmation, custom tool result, etc.). Resolving all of them transitions the session back to running. If the session has `async_tools` enabled, it can also go back to running after some of them are resolved, after an accepted `user.message`, or with no input from the client.

        - `type: "requires_action"`

        - `event_ids: array of string`

          The ids of events the agent is blocked on. Resolving fewer than all re-emits `session.status_idle` with the remainder. If the session has `async_tools` enabled, it can go to `running` first, and the next idle event can list other ids. Several idle events can list the same id, so execute each call only once.

      - `BetaManagedAgentsSessionRetriesExhausted object`

        The turn ended because repeated errors exhausted the retry budget or an error escalated to `retry_status: 'exhausted'`.

        - `type: "retries_exhausted"`

      - `BetaManagedAgentsSessionBudgetReached object`

        The agent stopped because the session's tracked list cost reached its budget, or because its usage includes a model with no list price (which the budget cannot measure). Raise the budget to continue — or, if raising is rejected because a model has no list price, remove the budget.

        - `type: "budget_reached"`

      - `BetaManagedAgentsSessionRefusal object`

        The turn ended because the model's response was refused, for example by a safety classifier.

        - `type: "refusal"`

  - `BetaManagedAgentsSessionStatusTerminatedEvent object`

    Indicates the session has terminated, either due to an error or completion.

    - `type: "session.status_terminated"`

    - `id: string`

      Unique identifier for this event.

    - `processed_at: string`

      Timestamp of status change.

      format: date-time

  - `BetaManagedAgentsSessionThreadCreatedEvent object`

    Emitted when a child thread is created. Written to the parent thread's output stream so clients observing the session see child creation.

    - `type: "session.thread_created"`

    - `id: string`

      Unique identifier for this event.

    - `agent_name: string`

      Name of the callable agent the thread runs.

    - `processed_at: string`

      Timestamp when the thread was created.

      format: date-time

    - `session_thread_id: string`

      Public `sthr_` ID of the newly created thread.

    - `workflow_run_id: string or null`

      Identifier of the workflow run that created the thread, or `null` for any other thread.

  - `BetaManagedAgentsSessionThreadStatusRunningEvent object`

    A session thread has begun executing. Emitted on the thread's own stream and cross-posted to the primary stream for child threads.

    - `type: "session.thread_status_running"`

    - `id: string`

      Unique identifier for this event.

    - `agent_name: string`

      Name of the agent the thread runs.

    - `processed_at: string`

      Timestamp of the status transition.

      format: date-time

    - `session_thread_id: string`

      Public sthr_ ID of the thread that started running.

  - `BetaManagedAgentsSessionThreadStatusIdleEvent object`

    A session thread has yielded and is awaiting input. Emitted on the thread's own stream and cross-posted to the primary stream for child threads.

    - `type: "session.thread_status_idle"`

    - `id: string`

      Unique identifier for this event.

    - `agent_name: string`

      Name of the agent the thread runs.

    - `processed_at: string`

      Timestamp of the status transition.

      format: date-time

    - `session_thread_id: string`

      Public sthr_ ID of the thread that went idle.

    - `stop_details: BetaManagedAgentsSessionRefusalStopDetails or null`

      Structured information about why the thread stopped. `null` when there is nothing more to report.

    - `stop_reason: BetaManagedAgentsSessionEndTurn or BetaManagedAgentsSessionRequiresAction or BetaManagedAgentsSessionRetriesExhausted or 2 more`

      - `BetaManagedAgentsSessionEndTurn object`

        The agent completed its turn naturally and is ready for the next user message.

      - `BetaManagedAgentsSessionRequiresAction object`

        The agent is idle waiting on one or more blocking user-input events (tool confirmation, custom tool result, etc.). Resolving all of them transitions the session back to running. If the session has `async_tools` enabled, it can also go back to running after some of them are resolved, after an accepted `user.message`, or with no input from the client.

      - `BetaManagedAgentsSessionRetriesExhausted object`

        The turn ended because repeated errors exhausted the retry budget or an error escalated to `retry_status: 'exhausted'`.

      - `BetaManagedAgentsSessionBudgetReached object`

        The agent stopped because the session's tracked list cost reached its budget, or because its usage includes a model with no list price (which the budget cannot measure). Raise the budget to continue — or, if raising is rejected because a model has no list price, remove the budget.

      - `BetaManagedAgentsSessionRefusal object`

        The turn ended because the model's response was refused, for example by a safety classifier.

  - `BetaManagedAgentsSessionThreadStatusTerminatedEvent object`

    A session thread has terminated and will accept no further input. Emitted on the thread's own stream and cross-posted to the primary stream for child threads.

    - `type: "session.thread_status_terminated"`

    - `id: string`

      Unique identifier for this event.

    - `agent_name: string`

      Name of the agent the thread runs.

    - `processed_at: string`

      Timestamp of the status transition.

      format: date-time

    - `session_thread_id: string`

      Public sthr_ ID of the thread that terminated.

  - `BetaManagedAgentsSessionThreadStatusRescheduledEvent object`

    A session thread hit a transient error and is retrying automatically. Emitted on the thread's own stream and cross-posted to the primary stream for child threads.

    - `type: "session.thread_status_rescheduled"`

    - `id: string`

      Unique identifier for this event.

    - `agent_name: string`

      Name of the agent the thread runs.

    - `processed_at: string`

      Timestamp of the status transition.

      format: date-time

    - `session_thread_id: string`

      Public sthr_ ID of the thread that is retrying.

  - `BetaManagedAgentsBedrockSessionUpdatedEvent object`

    Emitted when a session update changed at least one field. The new configuration applies from the next turn.

    - `type: "session.updated"`

    - `id: string`

      Unique identifier for this event.

      pattern: ^sevt_(local_)?01[1-9A-HJ-NP-Za-km-z]{22}$

    - `processed_at: string`

      Timestamp when the update was applied.

      format: date-time

    - `sent_by: BetaManagedAgentsCallerIdentity or null`

      The caller that made the update. Null when none was recorded.

    - `agent: optional BetaManagedAgentsBedrockSessionAgent`

      The session's effective agent configuration after the update. Present only when the update changed `agent` (tools or mcp_servers); when present it is the full materialised snapshot, not a diff.

      - `type: "agent"`

      - `id: string`

        Unique identifier of the agent.

      - `description: string or null`

        Description of what the agent does. Null if unset.

      - `mcp_servers: array of BetaManagedAgentsGatewayMCPServer`

        MCP servers the agent connects to.

        - `BetaManagedAgentsAWSAgentCoreGatewayMCPServer object`

          MCP server connection through an Amazon Bedrock AgentCore gateway as returned in API responses.

          - `type: "aws_agentcore_gateway"`

          - `gateway_arn: string`

            ARN of the gateway.

          - `name: string`

            Unique name of this server, referenced by mcp_toolset configurations.

      - `model: BetaManagedAgentsModelConfig`

        Model the agent uses.

        - `id: BetaManagedAgentsModel`

          The model that will power your agent.

          See [models](https://docs.anthropic.com/en/docs/models-overview) for additional details and options.

          - `"claude-opus-5-6"`

            Powerful intelligence for coding, knowledge work, and long-running agents

          - `"claude-sonnet-5-6"`

            Efficient model for coding and agents

          - `"claude-fable-5-2"`

            Built for the most ambitious work in coding, enterprise workflows, and the sciences

          - `"claude-haiku-5-5"`

            Fastest model for high-volume, real-time tasks

          - `"claude-sonnet-5-5"`

            Efficient model for coding and agents

          - `"claude-opus-5-5"`

            Powerful intelligence for coding, knowledge work, and long-running agents

          - `"claude-fable-5-1"`

            Frontier intelligence for ambitious tasks across coding, scientific discovery, and enterprise workflows

          - `"claude-sonnet-5"`

            Efficient model for coding and agents

          - `"claude-fable-5"`

            Next generation of intelligence for the hardest knowledge work and coding problems

          - `"claude-opus-5"`

            Powerful intelligence for long-running agents and coding

          - `"claude-opus-4-8"`

            Powerful intelligence for long-running agents and coding

          - `"claude-opus-4-7"`

            Powerful intelligence for long-running agents and coding

          - `"claude-opus-4-6"`

            Powerful intelligence for long-running agents and coding

          - `"claude-sonnet-4-6"`

            Best combination of speed and intelligence

          - `"claude-haiku-4-5"`

          - `"claude-haiku-4-5-20251001"`

          - `"claude-opus-4-5"`

            **Deprecated**: Will reach end-of-life on January 22, 2027. Please migrate to claude-opus-5-5. Visit https://docs.anthropic.com/en/docs/resources/model-deprecations for more information.

            Powerful intelligence for long-running agents and coding

          - `"claude-opus-4-5-20251101"`

            **Deprecated**: Will reach end-of-life on January 22, 2027. Please migrate to claude-opus-5-5. Visit https://docs.anthropic.com/en/docs/resources/model-deprecations for more information.

            Powerful intelligence for long-running agents and coding

          - `string`

        - `effort: optional BetaManagedAgentsEffortLow or BetaManagedAgentsEffortMedium or BetaManagedAgentsEffortHigh or 2 more`

          How hard Claude works on each inference call. One of `low`, `medium`, `high`, `xhigh`, `max`. Always present; resolved to the per-model default at save time when not supplied.

          - `BetaManagedAgentsEffortLow object`

            Low effort. Favors latency over reasoning depth.

            - `type: "low"`

          - `BetaManagedAgentsEffortMedium object`

            Medium effort. Balances latency and reasoning depth.

            - `type: "medium"`

          - `BetaManagedAgentsEffortHigh object`

            High effort. Favors reasoning depth.

            - `type: "high"`

          - `BetaManagedAgentsEffortXHigh object`

            Extra-high effort. Not all models accept this level.

            - `type: "xhigh"`

          - `BetaManagedAgentsEffortMax object`

            Maximum effort. Favors reasoning depth over latency.

            - `type: "max"`

        - `inference_geo: optional string`

          Geographic region for model inference. When unset, requests fall through to the workspace's default_inference_geo.

        - `speed: optional "standard" or "fast"`

          Inference speed mode. `fast` provides significantly faster output token generation at premium pricing. Defaults to `standard`. Not all models support `fast`; invalid combinations are rejected at create time.

          - `"standard"`

          - `"fast"`

      - `multiagent: BetaManagedAgentsBedrockSessionMultiagent or null`

        Resolved multiagent orchestration configuration. Null when the agent is single-threaded.

        - `BetaManagedAgentsBedrockSessionMultiagentCoordinator object`

          Resolved coordinator topology with full agent definitions for each roster member.

          - `type: "coordinator"`

          - `agents: array of BetaManagedAgentsBedrockSessionRosterEntry`

            Full `agent` definitions the coordinator may spawn as session threads.

            - `BetaManagedAgentsBedrockSessionThreadAgent object`

              Resolved `agent` definition for a single `session_thread` on Amazon Bedrock. Snapshot of the agent at thread creation time. The multiagent roster is not repeated here; read it from the session's `agent`.

              - `type: "agent"`

              - `id: string`

                Unique identifier of the agent.

              - `description: string or null`

                Description of what the agent does. Null if unset.

              - `mcp_servers: array of BetaManagedAgentsGatewayMCPServer`

                MCP servers the agent connects to.

                - `BetaManagedAgentsAWSAgentCoreGatewayMCPServer object`

                  MCP server connection through an Amazon Bedrock AgentCore gateway as returned in API responses.

              - `model: BetaManagedAgentsModelConfig`

                Model the agent uses.

              - `name: string`

                Human-readable name of the agent.

              - `skills: array of BetaManagedAgentsSandboxSkill`

                Folders of skills available to the agent, with `{session_id}` filled in.

                - `BetaManagedAgentsSandboxPathSkill object`

                  A folder in the session's sandbox that contains skills, as returned in API responses.

                  - `type: "sandbox_path"`

                  - `path: string`

                    Absolute path of the folder.

                - `BetaManagedAgentsS3MountSkill object`

                  An S3 folder that contains skills, as returned in API responses.

                  - `type: "s3_mount"`

                  - `mount_path: string`

                    Where the folder is mounted in the sandbox.

                  - `region: string`

                    AWS Region of the bucket.

                  - `s3_uri: string`

                    The S3 folder, with exactly one trailing `/`. `{session_id}` is returned as written.

              - `system: string or null`

                System prompt. Null if unset.

              - `tools: array of BetaManagedAgentsBedrockAgentTool`

                Tool configurations available to the agent.

                - `BetaManagedAgentsAgentToolset20260401 object`

                  - `type: "agent_toolset_20260401"`

                  - `configs: array of BetaManagedAgentsAgentToolConfig`

                    - `BetaManagedAgentsBashToolConfig object`

                      Configuration for the bash tool.

                      - `type: "bash"`

                      - `enabled: boolean`

                      - `name: "bash"`

                      - `permission_policy: BetaManagedAgentsAlwaysAllowPolicy or BetaManagedAgentsAlwaysAskPolicy or BetaManagedAgentsAutoPolicy`

                        Permission policy for tool execution.

                        - `BetaManagedAgentsAlwaysAllowPolicy object`

                          Tool calls are automatically approved without user confirmation.

                          - `type: "always_allow"`

                        - `BetaManagedAgentsAlwaysAskPolicy object`

                          Tool calls require user confirmation before execution.

                          - `type: "always_ask"`

                        - `BetaManagedAgentsAutoPolicy object`

                          The server decides each tool call individually: it judges, from the tool, its input, and the session content so far, whether the call is safe to execute or high-risk, and evaluates it to allow when judged safe and to deny when judged high-risk. A call the server cannot reach a judgement on evaluates to ask, or for some causes to deny, for example when the organization is out of credits or has reached a spend limit.

                          - `type: "auto"`

                    - `BetaManagedAgentsEditToolConfig object`

                      Configuration for the edit tool.

                      - `type: "edit"`

                      - `enabled: boolean`

                      - `name: "edit"`

                      - `permission_policy: BetaManagedAgentsAlwaysAllowPolicy or BetaManagedAgentsAlwaysAskPolicy or BetaManagedAgentsAutoPolicy`

                        Permission policy for tool execution.

                        - `BetaManagedAgentsAlwaysAllowPolicy object`

                          Tool calls are automatically approved without user confirmation.

                        - `BetaManagedAgentsAlwaysAskPolicy object`

                          Tool calls require user confirmation before execution.

                        - `BetaManagedAgentsAutoPolicy object`

                          The server decides each tool call individually: it judges, from the tool, its input, and the session content so far, whether the call is safe to execute or high-risk, and evaluates it to allow when judged safe and to deny when judged high-risk. A call the server cannot reach a judgement on evaluates to ask, or for some causes to deny, for example when the organization is out of credits or has reached a spend limit.

                    - `BetaManagedAgentsReadToolConfig object`

                      Configuration for the read tool.

                      - `type: "read"`

                      - `enabled: boolean`

                      - `name: "read"`

                      - `permission_policy: BetaManagedAgentsAlwaysAllowPolicy or BetaManagedAgentsAlwaysAskPolicy or BetaManagedAgentsAutoPolicy`

                        Permission policy for tool execution.

                        - `BetaManagedAgentsAlwaysAllowPolicy object`

                          Tool calls are automatically approved without user confirmation.

                        - `BetaManagedAgentsAlwaysAskPolicy object`

                          Tool calls require user confirmation before execution.

                        - `BetaManagedAgentsAutoPolicy object`

                          The server decides each tool call individually: it judges, from the tool, its input, and the session content so far, whether the call is safe to execute or high-risk, and evaluates it to allow when judged safe and to deny when judged high-risk. A call the server cannot reach a judgement on evaluates to ask, or for some causes to deny, for example when the organization is out of credits or has reached a spend limit.

                    - `BetaManagedAgentsWriteToolConfig object`

                      Configuration for the write tool.

                      - `type: "write"`

                      - `enabled: boolean`

                      - `name: "write"`

                      - `permission_policy: BetaManagedAgentsAlwaysAllowPolicy or BetaManagedAgentsAlwaysAskPolicy or BetaManagedAgentsAutoPolicy`

                        Permission policy for tool execution.

                        - `BetaManagedAgentsAlwaysAllowPolicy object`

                          Tool calls are automatically approved without user confirmation.

                        - `BetaManagedAgentsAlwaysAskPolicy object`

                          Tool calls require user confirmation before execution.

                        - `BetaManagedAgentsAutoPolicy object`

                          The server decides each tool call individually: it judges, from the tool, its input, and the session content so far, whether the call is safe to execute or high-risk, and evaluates it to allow when judged safe and to deny when judged high-risk. A call the server cannot reach a judgement on evaluates to ask, or for some causes to deny, for example when the organization is out of credits or has reached a spend limit.

                    - `BetaManagedAgentsGlobToolConfig object`

                      Configuration for the glob tool.

                      - `type: "glob"`

                      - `enabled: boolean`

                      - `name: "glob"`

                      - `permission_policy: BetaManagedAgentsAlwaysAllowPolicy or BetaManagedAgentsAlwaysAskPolicy or BetaManagedAgentsAutoPolicy`

                        Permission policy for tool execution.

                        - `BetaManagedAgentsAlwaysAllowPolicy object`

                          Tool calls are automatically approved without user confirmation.

                        - `BetaManagedAgentsAlwaysAskPolicy object`

                          Tool calls require user confirmation before execution.

                        - `BetaManagedAgentsAutoPolicy object`

                          The server decides each tool call individually: it judges, from the tool, its input, and the session content so far, whether the call is safe to execute or high-risk, and evaluates it to allow when judged safe and to deny when judged high-risk. A call the server cannot reach a judgement on evaluates to ask, or for some causes to deny, for example when the organization is out of credits or has reached a spend limit.

                    - `BetaManagedAgentsGrepToolConfig object`

                      Configuration for the grep tool.

                      - `type: "grep"`

                      - `enabled: boolean`

                      - `name: "grep"`

                      - `permission_policy: BetaManagedAgentsAlwaysAllowPolicy or BetaManagedAgentsAlwaysAskPolicy or BetaManagedAgentsAutoPolicy`

                        Permission policy for tool execution.

                        - `BetaManagedAgentsAlwaysAllowPolicy object`

                          Tool calls are automatically approved without user confirmation.

                        - `BetaManagedAgentsAlwaysAskPolicy object`

                          Tool calls require user confirmation before execution.

                        - `BetaManagedAgentsAutoPolicy object`

                          The server decides each tool call individually: it judges, from the tool, its input, and the session content so far, whether the call is safe to execute or high-risk, and evaluates it to allow when judged safe and to deny when judged high-risk. A call the server cannot reach a judgement on evaluates to ask, or for some causes to deny, for example when the organization is out of credits or has reached a spend limit.

                    - `BetaManagedAgentsWebFetchToolConfig object`

                      Configuration for the web_fetch tool.

                      - `type: "web_fetch"`

                      - `enabled: boolean`

                      - `name: "web_fetch"`

                      - `permission_policy: BetaManagedAgentsAlwaysAllowPolicy or BetaManagedAgentsAlwaysAskPolicy or BetaManagedAgentsAutoPolicy`

                        Permission policy for tool execution.

                        - `BetaManagedAgentsAlwaysAllowPolicy object`

                          Tool calls are automatically approved without user confirmation.

                        - `BetaManagedAgentsAlwaysAskPolicy object`

                          Tool calls require user confirmation before execution.

                        - `BetaManagedAgentsAutoPolicy object`

                          The server decides each tool call individually: it judges, from the tool, its input, and the session content so far, whether the call is safe to execute or high-risk, and evaluates it to allow when judged safe and to deny when judged high-risk. A call the server cannot reach a judgement on evaluates to ask, or for some causes to deny, for example when the organization is out of credits or has reached a spend limit.

                      - `url_sources: BetaManagedAgentsWebFetchURLSources or null`

                        Which sources contribute URLs the tool may fetch, always in the object form. Null when not set, which allows every source.

                        - `client_tool_results: BetaManagedAgentsWebFetchURLSourceToolFilter or null`

                          Which custom tools' results contribute URLs that may be fetched. Null when not set, which allows every custom tool's results.

                          - `BetaManagedAgentsWebFetchURLSourceAll object`

                            Every URL from this source may be fetched. This is the default.

                            - `type: "all"`

                          - `BetaManagedAgentsWebFetchURLSourceNone object`

                            This source contributes no URLs that may be fetched.

                            - `type: "none"`

                          - `BetaManagedAgentsWebFetchURLSourceOnly object`

                            Only the named tools' results contribute URLs that may be fetched.

                            - `type: "only"`

                            - `tools: array of BetaManagedAgentsWebFetchURLSourceToolReference`

                              The tools whose results contribute. Between 1 and 128 entries, each with a different name. An empty list is rejected; use "none" to allow no tool's results.

                              - `type: "tool_reference"`

                                Must be "tool_reference".

                              - `name: string`

                                Name of the tool. Compared exactly, so upper and lower case letters are different.

                                minLength: 1, maxLength: 128

                          - `BetaManagedAgentsWebFetchURLSourceExcept object`

                            Every tool's results contribute URLs that may be fetched, except the named tools' results.

                            - `type: "except"`

                            - `tools: array of BetaManagedAgentsWebFetchURLSourceToolReference`

                              The tools whose results do not contribute. Between 1 and 128 entries, each with a different name. An empty list is rejected; use "all" to leave out no tool's results.

                              - `type: "tool_reference"`

                                Must be "tool_reference".

                              - `name: string`

                                Name of the tool. Compared exactly, so upper and lower case letters are different.

                                minLength: 1, maxLength: 128

                        - `server_tool_results: BetaManagedAgentsWebFetchURLSourceToolFilter or null`

                          Which of the web_search and web_fetch tools' results contribute URLs that may be fetched. Null when not set, which allows both.

                        - `user_input: BetaManagedAgentsWebFetchURLSourceUserInput or null`

                          Whether URLs in the text of user messages may be fetched. Null when not set, which allows them.

                          - `BetaManagedAgentsWebFetchURLSourceAll object`

                            Every URL from this source may be fetched. This is the default.

                          - `BetaManagedAgentsWebFetchURLSourceNone object`

                            This source contributes no URLs that may be fetched.

                      - `allowed_domains: optional array of string`

                      - `blocked_domains: optional array of string`

                      - `max_content_tokens: optional number or null`

                        format: int32

                    - `BetaManagedAgentsWebSearchToolConfig object`

                      Configuration for the web_search tool.

                      - `type: "web_search"`

                      - `enabled: boolean`

                      - `name: "web_search"`

                      - `permission_policy: BetaManagedAgentsAlwaysAllowPolicy or BetaManagedAgentsAlwaysAskPolicy or BetaManagedAgentsAutoPolicy`

                        Permission policy for tool execution.

                        - `BetaManagedAgentsAlwaysAllowPolicy object`

                          Tool calls are automatically approved without user confirmation.

                        - `BetaManagedAgentsAlwaysAskPolicy object`

                          Tool calls require user confirmation before execution.

                        - `BetaManagedAgentsAutoPolicy object`

                          The server decides each tool call individually: it judges, from the tool, its input, and the session content so far, whether the call is safe to execute or high-risk, and evaluates it to allow when judged safe and to deny when judged high-risk. A call the server cannot reach a judgement on evaluates to ask, or for some causes to deny, for example when the organization is out of credits or has reached a spend limit.

                      - `allowed_domains: optional array of string`

                      - `blocked_domains: optional array of string`

                      - `user_location: optional BetaManagedAgentsUserLocation or null`

                        Approximate user location for search result localization.

                        - `type: "approximate"`

                          Location precision. Only "approximate" is supported.

                        - `city: optional string or null`

                          City name.

                          minLength: 1, maxLength: 255

                        - `country: optional string or null`

                          Two-letter ISO 3166-1 country code, uppercase.

                          pattern: ^[A-Z]{2}$

                        - `region: optional string or null`

                          Region or state name.

                          minLength: 1, maxLength: 255

                        - `timezone: optional string or null`

                          IANA timezone identifier, e.g. "America/Los_Angeles".

                          minLength: 1, maxLength: 255

                  - `default_config: BetaManagedAgentsAgentToolsetDefaultConfig`

                    Resolved default configuration for agent tools.

                    - `enabled: boolean`

                    - `permission_policy: BetaManagedAgentsAlwaysAllowPolicy or BetaManagedAgentsAlwaysAskPolicy or BetaManagedAgentsAutoPolicy`

                      Permission policy for tool execution.

                      - `BetaManagedAgentsAlwaysAllowPolicy object`

                        Tool calls are automatically approved without user confirmation.

                      - `BetaManagedAgentsAlwaysAskPolicy object`

                        Tool calls require user confirmation before execution.

                      - `BetaManagedAgentsAutoPolicy object`

                        The server decides each tool call individually: it judges, from the tool, its input, and the session content so far, whether the call is safe to execute or high-risk, and evaluates it to allow when judged safe and to deny when judged high-risk. A call the server cannot reach a judgement on evaluates to ask, or for some causes to deny, for example when the organization is out of credits or has reached a spend limit.

                - `BetaManagedAgentsMCPToolset object`

                  - `type: "mcp_toolset"`

                  - `configs: array of BetaManagedAgentsMCPToolConfig`

                    - `enabled: boolean`

                    - `name: string`

                    - `permission_policy: BetaManagedAgentsAlwaysAllowPolicy or BetaManagedAgentsAlwaysAskPolicy or BetaManagedAgentsAutoPolicy`

                      Permission policy for tool execution.

                      - `BetaManagedAgentsAlwaysAllowPolicy object`

                        Tool calls are automatically approved without user confirmation.

                      - `BetaManagedAgentsAlwaysAskPolicy object`

                        Tool calls require user confirmation before execution.

                      - `BetaManagedAgentsAutoPolicy object`

                        The server decides each tool call individually: it judges, from the tool, its input, and the session content so far, whether the call is safe to execute or high-risk, and evaluates it to allow when judged safe and to deny when judged high-risk. A call the server cannot reach a judgement on evaluates to ask, or for some causes to deny, for example when the organization is out of credits or has reached a spend limit.

                  - `default_config: BetaManagedAgentsMCPToolsetDefaultConfig`

                    Resolved default configuration for all tools from an MCP server.

                    - `enabled: boolean`

                    - `permission_policy: BetaManagedAgentsAlwaysAllowPolicy or BetaManagedAgentsAlwaysAskPolicy or BetaManagedAgentsAutoPolicy`

                      Permission policy for tool execution.

                      - `BetaManagedAgentsAlwaysAllowPolicy object`

                        Tool calls are automatically approved without user confirmation.

                      - `BetaManagedAgentsAlwaysAskPolicy object`

                        Tool calls require user confirmation before execution.

                      - `BetaManagedAgentsAutoPolicy object`

                        The server decides each tool call individually: it judges, from the tool, its input, and the session content so far, whether the call is safe to execute or high-risk, and evaluates it to allow when judged safe and to deny when judged high-risk. A call the server cannot reach a judgement on evaluates to ask, or for some causes to deny, for example when the organization is out of credits or has reached a spend limit.

                  - `mcp_server_name: string`

                - `BetaManagedAgentsCustomTool object`

                  A custom tool as returned in API responses.

                  - `type: "custom"`

                  - `description: string`

                  - `input_schema: BetaManagedAgentsCustomToolInputSchema`

                    JSON Schema for custom tool input parameters.

                    - `type: "object"`

                    - `properties: optional map[unknown] or null`

                    - `required: optional array of string or null`

                  - `name: string`

                  - `permission_policy: optional BetaManagedAgentsAlwaysAllowPolicy or BetaManagedAgentsAlwaysAskPolicy or BetaManagedAgentsAutoPolicy`

                    Permission policy for this tool. Can be absent when none was set, which means always_allow.

                    - `BetaManagedAgentsAlwaysAllowPolicy object`

                      Tool calls are automatically approved without user confirmation.

                    - `BetaManagedAgentsAlwaysAskPolicy object`

                      Tool calls require user confirmation before execution.

                    - `BetaManagedAgentsAutoPolicy object`

                      The server decides each tool call individually: it judges, from the tool, its input, and the session content so far, whether the call is safe to execute or high-risk, and evaluates it to allow when judged safe and to deny when judged high-risk. A call the server cannot reach a judgement on evaluates to ask, or for some causes to deny, for example when the organization is out of credits or has reached a spend limit.

                - `BetaManagedAgentsMemoryToolset20261030 object`

                  The memory toolset of an agent, with every default filled in.

                  - `type: "memory_toolset_20261030"`

                  - `configs: array of BetaManagedAgentsMemoryToolConfig`

                    The entries the request sent, in its order. Empty if it sent none.

                    - `type: BetaManagedAgentsMemoryToolName`

                      The same value as `name`.

                      - `"memory_list"`

                      - `"memory_read"`

                      - `"memory_search"`

                      - `"memory_write"`

                      - `"memory_str_replace"`

                      - `"memory_append"`

                      - `"memory_delete"`

                    - `enabled: boolean`

                    - `name: BetaManagedAgentsMemoryToolName`

                      Memory tool identifier. `memory_list`, `memory_read` and `memory_search` read. `memory_write`, `memory_str_replace`, `memory_append` and `memory_delete` write.

                    - `permission_policy: BetaManagedAgentsAlwaysAllowPolicy or BetaManagedAgentsAlwaysAskPolicy or BetaManagedAgentsAutoPolicy`

                      Permission policy for tool execution.

                      - `BetaManagedAgentsAlwaysAllowPolicy object`

                        Tool calls are automatically approved without user confirmation.

                      - `BetaManagedAgentsAlwaysAskPolicy object`

                        Tool calls require user confirmation before execution.

                      - `BetaManagedAgentsAutoPolicy object`

                        The server decides each tool call individually: it judges, from the tool, its input, and the session content so far, whether the call is safe to execute or high-risk, and evaluates it to allow when judged safe and to deny when judged high-risk. A call the server cannot reach a judgement on evaluates to ask, or for some causes to deny, for example when the organization is out of credits or has reached a spend limit.

                  - `default_config: BetaManagedAgentsAgentToolsetDefaultConfig`

                    Resolved default configuration for agent tools.

              - `version: number`

                Version of the agent the snapshot was taken from.

                format: int32

      - `name: string`

        Human-readable name of the agent.

      - `skills: array of BetaManagedAgentsSandboxSkill`

        Folders of skills available to the agent, with `{session_id}` filled in.

        - `BetaManagedAgentsSandboxPathSkill object`

          A folder in the session's sandbox that contains skills, as returned in API responses.

        - `BetaManagedAgentsS3MountSkill object`

          An S3 folder that contains skills, as returned in API responses.

      - `system: string or null`

        System prompt. Null if unset.

      - `tools: array of BetaManagedAgentsBedrockAgentTool`

        Tool configurations available to the agent.

        - `BetaManagedAgentsAgentToolset20260401 object`

        - `BetaManagedAgentsMCPToolset object`

        - `BetaManagedAgentsCustomTool object`

          A custom tool as returned in API responses.

        - `BetaManagedAgentsMemoryToolset20261030 object`

          The memory toolset of an agent, with every default filled in.

      - `version: number`

        Version of the agent the session was created from.

        format: int32

    - `budget: optional BetaManagedAgentsBudgetLimit or null`

      The session's budget after the update: the new budget when set or replaced, or null when the update removed it. Present only when the update changed the budget.

      - `type: "limit"`

      - `max_list_cost: BetaMonetaryAmount`

        Maximum list cost the session may accrue. List price is used regardless of any negotiated discount, so the cap fires at or before the actual charge.

        - `amount: string`

          Amount in minor units of the currency, as an integer decimal string with no leading zeros: "2500" is $25.00 and "50" is fifty cents. A string rather than a number so no float rounding is ever applied.

          maxLength: 19, pattern: ^(0|[1-9]\d*)$

        - `currency: BetaCurrency`

          Uppercase ISO-4217 currency code. `USD` is the only currency currently supported; the accepted set is closed and grows only when a new currency is priced.

    - `metadata: optional map[string]`

      The session's full metadata after the update, when this field has entries. If the field is absent or `{}`, the metadata did not change or was cleared. To get the metadata, read the session.

    - `title: optional string`

      The session's new title. Present only when the update changed it.

  - `BetaManagedAgentsSessionDeletedEvent object`

    Emitted when a session has been deleted. Terminates any active event stream — no further events will be emitted for this session.

    - `type: "session.deleted"`

    - `id: string`

      Unique identifier for this event.

    - `processed_at: string`

      Timestamp when the session was deleted.

      format: date-time

  - `BetaManagedAgentsSessionUsageEvent object`

    Periodic snapshot of the session's cumulative usage and tracked list cost.

    - `type: "session.usage"`

    - `id: string`

      Unique identifier for this event.

    - `processed_at: string`

      Timestamp when the snapshot was taken.

      format: date-time

    - `usage: BetaManagedAgentsSessionUsageSnapshot`

      The session's cumulative usage at the snapshot time.

      - `active_seconds: optional number`

        Cumulative time in seconds during which the session had at least one thread in running status. Overlapping activity from concurrent threads is counted once. This is the duration the session's runtime cost is priced on.

        format: double

      - `cache_creation: optional BetaManagedAgentsCacheCreationUsage`

        Tokens used to create prompt cache entries, broken down by cache TTL.

        - `ephemeral_1h_input_tokens: optional number`

          Tokens used to create 1-hour ephemeral cache entries.

          format: int64

        - `ephemeral_5m_input_tokens: optional number`

          Tokens used to create 5-minute ephemeral cache entries.

          format: int64

      - `cache_read_input_tokens: optional number`

        Total tokens read from prompt cache.

        format: int64

      - `input_tokens: optional number`

        Total input tokens consumed across all turns.

        format: int64

      - `list_cost: optional BetaMonetaryAmount`

        Cumulative list cost of the session across all turns, priced at public list rates.

      - `output_tokens: optional number`

        Total output tokens generated across all turns.

        format: int64

      - `server_tool_use: optional BetaManagedAgentsServerToolUsage`

        Cumulative server-executed tool usage across all turns.

        - `web_fetch_requests: optional number`

          Number of server-executed web fetch requests.

          format: int32

        - `web_search_requests: optional number`

          Number of server-executed web search requests.

          format: int32

    - `budget: optional BetaManagedAgentsBudgetLimit or null`

      The session's configured budget at the snapshot time, or null when the session has no budget.

  - `BetaManagedAgentsBedrockAgentMCPElicitationEvent object`

    An MCP server needs a person to act before it can finish a tool call, for example to sign in or give consent at a link. MCP calls this an elicitation. The person is the one who signed in through an identity provider and created the session: the `person_actor` in the session's `created_by`. The service sends this event only on a session that a person created and whose agent names a gateway that takes the person's token. On any other session, for example one whose `created_by` is a `role_actor`, a tool call whose MCP server asks ends with an error result.

    Show the request to the person, then send a `user.mcp_elicitation_response` event. Until then, or until a `user.interrupt` reaches the thread, the call waits. Such an interrupt ends the tool call with an error result, and the service applies no answer after it. The wait has no default answer and no time limit, but you can answer only while the session accepts events: a terminated or archived session accepts none. If the person needs a new link, send `accept`. A new link comes only if the MCP server asks again.

    Act on this event when it arrives. Do not wait for `session.status_idle`, which comes only when every thread is idle. The `session.thread_status_idle` event of the waiting thread has `stop_reason.type` `requires_action`, and its `stop_reason.event_ids` holds this event's id.

    - `type: "agent.mcp_elicitation"`

    - `id: string`

      Identifier for this event. A child thread's event has two copies, one in each stream, with the same id. A `user.mcp_elicitation_response` names it in `mcp_elicitation_id`.

      pattern: ^sevt_(local_)?01[1-9A-HJ-NP-Za-km-z]{22}$

    - `mcp_server_name: string`

      Name of the MCP server that asks. It is the same name as on the `agent.mcp_tool_use` event of the waiting call, and it names an entry of `mcp_servers` on the agent whose thread made the call.

    - `mcp_tool_use_id: string`

      The id of the `agent.mcp_tool_use` event of the waiting call. That event has the tool's name. If a child thread made the call, that event may be in the child thread's stream and not in the primary thread's stream. On the primary thread's copy of this event, `session_thread_id` names that thread.

      pattern: ^sevt_(local_)?01[1-9A-HJ-NP-Za-km-z]{22}$

    - `processed_at: string`

      Timestamp when this event was processed.

      format: date-time

    - `request: BetaManagedAgentsBedrockMCPElicitationRequest`

      What the MCP server asks the person to do.

      - `BetaManagedAgentsBedrockMCPElicitationURLRequest object`

        A link that the MCP server asks the person to open. The MCP server writes both the link and the message, and the service checks the form of the link and its host, not the page that it leads to. Every AWS account shares that host, so the host does not show who made the link or where it leads. Treat the link and the message as untrusted content from the MCP server. Show the person the whole link and which MCP server asks (`mcp_server_name` on the `agent.mcp_elicitation` event). Do not fetch or open the link until the person chooses to. Open it in a browser view that neither your application nor a model can read.

        - `type: "url"`

        - `message: string`

          Plain text from the MCP server, at most 10,000 characters. Empty when the MCP server gave none. The service takes the link out of this text: a word that holds the link's host reads `[link removed]`, and the whole text reads `[link removed]` when another word holds a part of the link that can be secret. Show it as plain text. Do not turn any address in it into a clickable link.

        - `url: string or null`

          The link, an `https` address of at most 8,192 bytes on the host `bedrock-agentcore.{region}.amazonaws.com`, where `{region}` is the AWS Region in the gateway's `gateway_arn`, with no port, user name or password. Only the person who created the session can read it. Every other caller gets null: to get the link, your application must read this event while signed in as that person.

    - `session_thread_id: string or null`

      The id of the child thread that made the call. It has a value only on the copy of this event in the primary thread's stream. Null on the child thread's own stream, and when the primary thread made the call. Both copies have the same `id`, so answer once.

      pattern: ^sthr_(local_)?01[1-9A-HJ-NP-Za-km-z]{22}$

  - `BetaManagedAgentsBedrockUserMCPElicitationResponseEvent object`

    An answer to an `agent.mcp_elicitation`, as the service returns it. The event list holds only the answer that the service applied. The response to your send-events request holds this event for every answer, even for an answer that the service did not apply.

    - `type: "user.mcp_elicitation_response"`

    - `id: string`

      Unique identifier for this event.

      pattern: ^sevt_(local_)?01[1-9A-HJ-NP-Za-km-z]{22}$

    - `mcp_elicitation_id: string`

      The id of the `agent.mcp_elicitation` event that this answers.

      pattern: ^sevt_(local_)?01[1-9A-HJ-NP-Za-km-z]{22}$

    - `processed_at: string or null`

      Timestamp when the service applied the answer. Null until then, so it is always null in the response to your send-events request.

      format: date-time

    - `response: BetaManagedAgentsBedrockMCPElicitationResponse`

      The answer. More types can be added: if you read a type that you do not recognize, treat the elicitation as answered.

      - `BetaManagedAgentsBedrockMCPElicitationAccept object`

        Send this in any of three cases: your application has completed the consent (see the parameters of `user.mcp_elicitation_response`), the person has already given the same consent at a different link, or the person needs a new link. The service then makes the tool call again with the same input, and writes no second `agent.mcp_tool_use` event. If the tool is by then removed or disabled, or the `mcp_servers` entry of that name has changed, the service does not make the call, and the tool call ends with an error result. If the first call already changed something, that change can happen twice. `accept` does not show that the consent succeeded: only the MCP server knows that, and it can ask again with a new `agent.mcp_elicitation`.

        - `type: "accept"`

      - `BetaManagedAgentsBedrockMCPElicitationDecline object`

        The person said no. The tool call ends with an error result.

        - `type: "decline"`

      - `BetaManagedAgentsBedrockMCPElicitationCancel object`

        The person left without choosing. The tool call ends with an error result.

        - `type: "cancel"`

    - `sent_by: BetaManagedAgentsCallerIdentity or null`

      The caller that sent this event. Null when no sender was recorded.

    - `session_thread_id: string or null`

      The id of the child thread that waited. Null if the primary thread made the call. It can also be null in the response to your send-events request, for an answer that the service did not apply. This event is in the primary thread's stream.

      pattern: ^sthr_(local_)?01[1-9A-HJ-NP-Za-km-z]{22}$

  - `BetaManagedAgentsSpanModelRequestStartEvent object`

    Emitted when a model request is initiated by the agent.

    - `type: "span.model_request_start"`

    - `id: string`

      Unique identifier for this event.

    - `processed_at: string`

      Timestamp when the model request started.

      format: date-time

  - `BetaManagedAgentsSpanModelRequestEndEvent object`

    Emitted when a model request completes.

    - `type: "span.model_request_end"`

    - `id: string`

      Unique identifier for this event.

    - `is_error: boolean or null`

      Whether the model request resulted in an error.

    - `model_request_start_id: string`

      The id of the corresponding `span.model_request_start` event.

    - `model_usage: BetaManagedAgentsSpanModelUsage`

      Token usage for this model request.

      - `cache_creation_input_tokens: number`

        Tokens used to create prompt cache in this request.

        format: int32

      - `cache_read_input_tokens: number`

        Tokens read from prompt cache in this request.

        format: int32

      - `input_tokens: number`

        Input tokens consumed by this request.

        format: int32

      - `output_tokens: number`

        Output tokens generated by this request.

        format: int32

      - `speed: optional "standard" or "fast" or null`

        Inference speed tier this request actually ran at. Mirrors `usage.speed` on /v1/messages. Only present when the fast-mode beta is active.

        - `"standard"`

        - `"fast"`

    - `processed_at: string`

      Timestamp when the model request completed.

      format: date-time

  - `BetaManagedAgentsSpanOutcomeEvaluationStartEvent object`

    Emitted when an outcome evaluation cycle begins.

    - `type: "span.outcome_evaluation_start"`

    - `id: string`

      Unique identifier for this event.

    - `iteration: number`

      0-indexed revision cycle. 0 is the first evaluation; 1 is the re-evaluation after the first revision; etc.

      format: int32

    - `outcome_id: string`

      The `outc_` ID of the outcome being evaluated.

    - `processed_at: string`

      Timestamp when outcome evaluation started.

      format: date-time

  - `BetaManagedAgentsSpanOutcomeEvaluationOngoingEvent object`

    Periodic heartbeat emitted while an outcome evaluation cycle is in progress. Distinguishes 'evaluation is actively running' from 'evaluation is stuck' between the corresponding `span.outcome_evaluation_start` and `span.outcome_evaluation_end` events.

    - `type: "span.outcome_evaluation_ongoing"`

    - `id: string`

      Unique identifier for this event.

    - `iteration: number`

      0-indexed revision cycle, matching the corresponding `span.outcome_evaluation_start`.

      format: int32

    - `outcome_id: string`

      The `outc_` ID of the outcome being evaluated.

    - `processed_at: string`

      Timestamp when this heartbeat was emitted.

      format: date-time

  - `BetaManagedAgentsSpanOutcomeEvaluationEndEvent object`

    Emitted when an outcome evaluation cycle completes. Carries the verdict and aggregate token usage. A verdict of `needs_revision` means another evaluation cycle follows; `satisfied`, `max_iterations_reached`, `failed`, or `interrupted` are terminal — no further evaluation cycles follow.

    - `type: "span.outcome_evaluation_end"`

    - `id: string`

      Unique identifier for this event.

    - `explanation: string`

      Human-readable explanation of the verdict. For `needs_revision`, describes which criteria failed and why.

    - `iteration: number`

      0-indexed revision cycle, matching the corresponding `span.outcome_evaluation_start`.

      format: int32

    - `outcome_evaluation_start_id: string`

      The id of the corresponding `span.outcome_evaluation_start` event.

    - `outcome_id: string`

      The `outc_` ID of the outcome being evaluated.

    - `processed_at: string`

      Timestamp when outcome evaluation ended.

      format: date-time

    - `result: string`

      Evaluation verdict. 'satisfied': criteria met, session goes idle. 'needs_revision': criteria not met, another revision cycle follows. 'max_iterations_reached': evaluation budget exhausted with criteria still unmet — one final acknowledgment turn follows before the session goes idle, but no further evaluation runs. 'failed': grader determined the rubric does not apply to the deliverables. 'interrupted': user sent an interrupt while evaluation was in progress.

    - `usage: BetaManagedAgentsSpanModelUsage`

      Aggregate token usage for this evaluation cycle. Sums across all grader model requests within the cycle.

  - `BetaManagedAgentsStartEvent object`

    Opens a preview of a buffered event. Carries the previewed event's type and id only. Followed by zero or more event_delta events with the same event id, normally concluded by the buffered event carrying that id. If the producing model request ends without that event (an error or interrupt mid-stream), its terminal span.model_request_end closes the preview. Only sent on stream connections that opt in via event_deltas; never appears in event history.

    - `type: "event_start"`

    - `event: BetaManagedAgentsStartEventPreview`

      The previewed event's type and id. The event type determines which delta types the preview's event_delta events carry: agent.message events stream content_delta fragments; agent.thinking previews are start-only — no deltas follow, and the buffered agent.thinking with the same id concludes them.

      - `BetaManagedAgentsAgentMessagePreview object`

        - `type: "agent.message"`

        - `id: string`

          The id the buffered agent.message will carry if it is emitted. Matches the event_id on this preview's event_delta events.

      - `BetaManagedAgentsAgentThinkingPreview object`

        - `type: "agent.thinking"`

        - `id: string`

          The id the buffered agent.thinking will carry if it is emitted. Start-only — no event_delta events follow.

  - `BetaManagedAgentsDeltaEvent object`

    An incremental update to an event that is still being streamed. Deltas are best-effort and may stop early; when the buffered event with id == event_id is produced it carries the complete content. A model request that ends early (an error or interrupt) produces no buffered event — its terminal span.model_request_end closes the preview. Only sent on stream connections that opt in via event_deltas; never appears in event history.

    - `type: "event_delta"`

    - `delta: BetaManagedAgentsDeltaContent`

      One fragment of the previewed event. The delta type is named for the previewed event's field it streams into: agent.message events stream content_delta fragments, each a partial element of the content array.

      - `type: "content_delta"`

      - `content: BetaManagedAgentsTextBlock`

        A partial element of the content array at index, typed like the element itself — the same shape the buffered agent.message carries in content.

      - `index: optional number`

        Which entry in the previewed event's content array this fragment lands in. Insert content as that entry when the index is new; append to the existing entry otherwise.

    - `event_id: string`

      The id of the event being previewed. Matches event.id on the corresponding event_start and the buffered event that reconciles the preview.

#### Example

```bash
curl https://bedrock.$AWS_REGION.amazonaws.com/anthropic/v1/sessions/$SESSION_ID/threads/$THREAD_ID/stream \
    -H 'anthropic-version: 2026-10-21' \
    -H 'anthropic-beta: managed-agents-2026-04-01' \
    --aws-sigv4 "aws:amz:$AWS_REGION:bedrock" \
    --user "$AWS_ACCESS_KEY_ID:$AWS_SECRET_ACCESS_KEY" \
    -H "x-amz-security-token: $AWS_SESSION_TOKEN"
```

##### Response (200)

```json
{
  "id": "sevt_011CZkZGPp1iBcp4kaQSihUm",
  "content": [
    {
      "text": "Summarize claim 2291.",
      "type": "text"
    }
  ],
  "sent_by": {
    "arn": "arn:aws:iam::111122223333:role/ExampleRole",
    "role_id": "AROAEXAMPLEID",
    "type": "role_actor"
  },
  "type": "user.message",
  "processed_at": "2026-03-15T10:00:00Z"
}
```

## Beta › Bedrock › Memory Stores

To set up the client, see [Claude Managed Agents for Amazon Bedrock](https://platform.claude.com/docs/en/managed-agents/amazon-bedrock?sdk=http).

### Create a Memory Store

**POST** `/anthropic/v1/memory_stores`

Create a Memory Store

#### Headers

- `"anthropic-version": optional string`

  The version of the Claude API you want to use.

  Read more about versioning and our version history [here](https://platform.claude.com/docs/en/api/versioning?sdk=http).

- `"anthropic-beta": optional array of AnthropicBeta`

  This endpoint is in beta: requests must send `managed-agents-2026-04-01` in this header.

  - `string`

  - `"computer-use-2024-10-22"`

  - `"computer-use-2025-01-24"`

  - `"output-128k-2025-02-19"`

  - `"mcp-client-2025-04-04"`

  - `"mcp-client-2025-11-20"`

  - `"dev-full-thinking-2025-05-14"`

  - `"interleaved-thinking-2025-05-14"`

  - `"code-execution-2025-05-22"`

  - `"context-1m-2025-08-07"`

  - `"context-management-2025-06-27"`

  - `"model-context-window-exceeded-2025-08-26"`

  - `"fast-mode-2026-02-01"`

  - `"output-300k-2026-03-24"`

  - `"user-profiles-2026-03-24"`

  - `"user-profiles-2026-08-18"`

  - `"user-profiles-2026-09-04"`

  - `"advisor-tool-2026-03-01"`

  - `"managed-agents-2026-04-01"`

  - `"dreaming-2026-04-21"`

  - `"thinking-token-count-2026-05-13"`

  - `"server-side-fallback-2026-06-01"`

  - `"server-side-fallback-2026-07-01"`

  - `"fallback-credit-2026-06-01"`

  - `"fallback-credit-2026-07-01"`

  - `"agent-memory-2026-07-22"`

  - `"mid-conversation-tool-changes-2026-07-01"`

  - `"compact-2026-01-12"`

  - `"computer-use-2025-11-24"`

  - `"mcp-tunnels-2026-06-22"`

  - `"structured-outputs-2025-11-13"`

  - `"task-budgets-2026-03-13"`

  - `"thinking-display-updates-2026-08-18"`

  - `"mid-conversation-output-config-2026-07-01"`

  - `"thinking-binding-controls-2026-08-01"`

  - `"mid-conversation-system-clear-at-2026-08-21"`

  - `"compact-2026-09-04"`

  - `"inline-tools-2026-09-15"`

  - `"mcp-client-2026-09-15"`

  - `"ce-plugins-2026-09-01"`

  - `"spend-limit-reads-2026-09-26"`

  - `"telemetry-destinations-2026-08-11"`

  - `"webhooks-2026-10-07"`

  - `"admin-user-sign-out-2026-10-08"`

  - `"message-threads-2026-08-12"`

  - `"analytics-usage-cost-2026-08-24"`

  - `"experimental-claude-tag-2026-10-21"`

  - `"admin-ip-allowlist-2026-10-22"`

  - `"ce-claude-code-managed-settings-2026-10-06"`

  - `"ce-connectors-2026-09-16"`

  - `"ce-project-tags-2026-10-09"`

  - `"efs-2026-10-01"`

  - `"google-managed-data-controls-2026-09-01"`

  - `"mcp-client-2026-11-21"`

  - `"platform-efs-attestation-2026-11-05"`

  - `"resumption-2026-10-08"`

  - `"thinking-display-titles-2026-12-01"`

  - `"user-profiles-billing-2026-10-01"`

#### Body parameters

- `name: string`

  The name of the memory store, 1 to 255 characters long, without control characters. Names don't have to be unique. Shown to the agent in sessions that attach the store.

  minLength: 1, maxLength: 255

- `backend: optional BetaManagedAgentsMemoryStoreBackend or null`

  Where the store's memories are kept. Omitted and null mean `{"type": "managed"}`. Can't be changed after create.

  - `BetaManagedAgentsManagedMemoryStoreBackend object`

    The service manages the memories. You supply no S3 bucket, and nothing is mounted in the sandbox.

    - `type: "managed"`

- `description: optional string`

  Free-text description of what the store contains, up to 1,024 characters. Shown to the agent in sessions that attach the store, so word it to be useful to the agent.

  maxLength: 1024

- `metadata: optional map[string]`

  Key-value pairs for your own use. At most 16 pairs, keys up to 64 characters, values up to 512 characters.

#### Returns

- `BetaManagedAgentsBedrockMemoryStore object`

  A `memory_store` on Amazon Bedrock: a named container for agent memories. Attach a store to a session via `resources[]`.

  - `type: "memory_store"`

  - `id: string`

    The unique ID of the memory store (`memstore_...`). Use it to attach the store to a session.

    pattern: ^memstore_(local_)?[0-9A-Za-z]{24}$

  - `archived_at: string or null`

    When the memory store was archived. Null if it hasn't been.

    format: date-time

  - `backend: BetaManagedAgentsMemoryStoreBackend`

    Where the store's memories are kept. It never changes.

    - `BetaManagedAgentsManagedMemoryStoreBackend object`

      The service manages the memories. You supply no S3 bucket, and nothing is mounted in the sandbox.

      - `type: "managed"`

  - `created_at: string`

    When the memory store was created.

    format: date-time

  - `created_by: BetaManagedAgentsCallerIdentity or null`

    The caller that created the memory store. Null when no creator was recorded.

    - `BetaManagedAgentsPersonActor object`

      A person who signed in through an identity provider.

      - `type: "person_actor"`

      - `issuer: string`

        The person's identity provider.

        maxLength: 512

      - `subject: string`

        The person's subject at that identity provider.

        maxLength: 1024

    - `BetaManagedAgentsRoleActor object`

      An IAM role.

      - `type: "role_actor"`

      - `arn: string`

        The IAM role's ARN.

        maxLength: 768

      - `role_id: string`

        The IAM role's unique ID.

        maxLength: 128

    - `BetaManagedAgentsIAMUserActor object`

      An IAM user.

      - `type: "iam_user_actor"`

      - `arn: string`

        The IAM user's ARN at the time of the request. Renaming the user changes its ARN and not its ID.

        maxLength: 768

      - `iam_user_id: string`

        The IAM user's unique ID.

        maxLength: 128

    - `BetaManagedAgentsRootUserActor object`

      The root user of an AWS account.

      - `type: "root_user_actor"`

      - `arn: string`

        The root user's ARN.

        maxLength: 768

  - `description: string`

    Free-text description of what the store contains. Empty string when unset.

  - `metadata: map[string]`

    Key-value pairs for your own use.

  - `name: string`

    Human-readable name for the store.

  - `resource_arn: string or null`

    ARN of the memory store itself, not of an IAM role. It never changes. Null for a store that was created without one.

    maxLength: 512

  - `updated_at: string`

    When the memory store was last changed. Archiving the store sets it too, the first time only.

    format: date-time

#### Example

```bash
curl https://bedrock.$AWS_REGION.amazonaws.com/anthropic/v1/memory_stores \
    -H 'Content-Type: application/json' \
    -H 'anthropic-version: 2026-10-21' \
    -H 'anthropic-beta: managed-agents-2026-04-01' \
    --aws-sigv4 "aws:amz:$AWS_REGION:bedrock" \
    --user "$AWS_ACCESS_KEY_ID:$AWS_SECRET_ACCESS_KEY" \
    -H "x-amz-security-token: $AWS_SESSION_TOKEN" \
    -d '{
          "name": "User Preferences",
          "description": "Per-user preferences and project context."
        }'
```

##### Response (200)

```json
{
  "id": "memstore_01Wf3kQ8tZxB2mVr7HcJ4aNd",
  "archived_at": null,
  "backend": {
    "type": "managed"
  },
  "created_at": "2026-03-15T10:00:00Z",
  "created_by": {
    "arn": "arn:aws:iam::111122223333:role/ExampleRole",
    "role_id": "AROAEXAMPLEID",
    "type": "role_actor"
  },
  "description": "Per-user preferences and project context.",
  "metadata": {},
  "name": "User Preferences",
  "resource_arn": null,
  "type": "memory_store",
  "updated_at": "2026-03-15T10:00:00Z"
}
```

### List Memory Stores

**GET** `/anthropic/v1/memory_stores`

List Memory Stores

#### Query parameters

- `"created_at[gte]": optional string`

  Return only memory stores created at or after this time (inclusive).

  format: date-time

- `"created_at[lte]": optional string`

  Return only memory stores created at or before this time.

  format: date-time

- `created_by_me: optional boolean`

  When true, returns only memory stores that the caller created. Default: false.

- `include_archived: optional boolean`

  Include archived stores in results. Defaults to false.

- `limit: optional number`

  Maximum number of stores to return per page. Default 20, maximum 100.

  format: int32, maximum: 100

- `page: optional string`

  Opaque pagination cursor from a previous response. It doesn't carry filters: resend them with every request.

#### Headers

- `"anthropic-version": optional string`

  The version of the Claude API you want to use.

  Read more about versioning and our version history [here](https://platform.claude.com/docs/en/api/versioning?sdk=http).

- `"anthropic-beta": optional array of AnthropicBeta`

  This endpoint is in beta: requests must send `managed-agents-2026-04-01` in this header.

  - `string`

  - `"computer-use-2024-10-22"`

  - `"computer-use-2025-01-24"`

  - `"output-128k-2025-02-19"`

  - `"mcp-client-2025-04-04"`

  - `"mcp-client-2025-11-20"`

  - `"dev-full-thinking-2025-05-14"`

  - `"interleaved-thinking-2025-05-14"`

  - `"code-execution-2025-05-22"`

  - `"context-1m-2025-08-07"`

  - `"context-management-2025-06-27"`

  - `"model-context-window-exceeded-2025-08-26"`

  - `"fast-mode-2026-02-01"`

  - `"output-300k-2026-03-24"`

  - `"user-profiles-2026-03-24"`

  - `"user-profiles-2026-08-18"`

  - `"user-profiles-2026-09-04"`

  - `"advisor-tool-2026-03-01"`

  - `"managed-agents-2026-04-01"`

  - `"dreaming-2026-04-21"`

  - `"thinking-token-count-2026-05-13"`

  - `"server-side-fallback-2026-06-01"`

  - `"server-side-fallback-2026-07-01"`

  - `"fallback-credit-2026-06-01"`

  - `"fallback-credit-2026-07-01"`

  - `"agent-memory-2026-07-22"`

  - `"mid-conversation-tool-changes-2026-07-01"`

  - `"compact-2026-01-12"`

  - `"computer-use-2025-11-24"`

  - `"mcp-tunnels-2026-06-22"`

  - `"structured-outputs-2025-11-13"`

  - `"task-budgets-2026-03-13"`

  - `"thinking-display-updates-2026-08-18"`

  - `"mid-conversation-output-config-2026-07-01"`

  - `"thinking-binding-controls-2026-08-01"`

  - `"mid-conversation-system-clear-at-2026-08-21"`

  - `"compact-2026-09-04"`

  - `"inline-tools-2026-09-15"`

  - `"mcp-client-2026-09-15"`

  - `"ce-plugins-2026-09-01"`

  - `"spend-limit-reads-2026-09-26"`

  - `"telemetry-destinations-2026-08-11"`

  - `"webhooks-2026-10-07"`

  - `"admin-user-sign-out-2026-10-08"`

  - `"message-threads-2026-08-12"`

  - `"analytics-usage-cost-2026-08-24"`

  - `"experimental-claude-tag-2026-10-21"`

  - `"admin-ip-allowlist-2026-10-22"`

  - `"ce-claude-code-managed-settings-2026-10-06"`

  - `"ce-connectors-2026-09-16"`

  - `"ce-project-tags-2026-10-09"`

  - `"efs-2026-10-01"`

  - `"google-managed-data-controls-2026-09-01"`

  - `"mcp-client-2026-11-21"`

  - `"platform-efs-attestation-2026-11-05"`

  - `"resumption-2026-10-08"`

  - `"thinking-display-titles-2026-12-01"`

  - `"user-profiles-billing-2026-10-01"`

#### Returns

- `data: array of BetaManagedAgentsBedrockMemoryStoreListItem`

  Memory stores on this page, newest first.

  - `type: "memory_store"`

  - `id: string`

    The unique ID of the memory store (`memstore_...`). Use it to attach the store to a session.

    pattern: ^memstore_(local_)?[0-9A-Za-z]{24}$

  - `archived_at: string or null`

    When the memory store was archived. Null if it hasn't been.

    format: date-time

  - `created_at: string`

    When the memory store was created.

    format: date-time

  - `created_by_me: boolean`

    True when the caller that made this list request created the memory store. Otherwise false.

  - `name: string`

    Human-readable name for the store.

  - `resource_arn: string or null`

    ARN of the memory store itself, not of an IAM role. It never changes. Null for a store that was created without one.

    maxLength: 512

  - `updated_at: string`

    When the memory store was last changed. Archiving the store sets it too, the first time only.

    format: date-time

- `next_page: string or null`

  Opaque cursor for the next page, or `null` if there are no more results.

  pattern: ^page_[A-Za-z0-9_-]+$

#### Example

```bash
curl https://bedrock.$AWS_REGION.amazonaws.com/anthropic/v1/memory_stores \
    -H 'anthropic-version: 2026-10-21' \
    -H 'anthropic-beta: managed-agents-2026-04-01' \
    --aws-sigv4 "aws:amz:$AWS_REGION:bedrock" \
    --user "$AWS_ACCESS_KEY_ID:$AWS_SECRET_ACCESS_KEY" \
    -H "x-amz-security-token: $AWS_SESSION_TOKEN"
```

##### Response (200)

```json
{
  "data": [
    {
      "id": "memstore_01Wf3kQ8tZxB2mVr7HcJ4aNd",
      "archived_at": null,
      "created_at": "2026-03-15T10:00:00Z",
      "created_by_me": true,
      "name": "User Preferences",
      "resource_arn": null,
      "type": "memory_store",
      "updated_at": "2026-03-15T10:00:00Z"
    }
  ],
  "next_page": "page_N"
}
```

### Retrieve a Memory Store

**GET** `/anthropic/v1/memory_stores/{memory_store_id}`

Retrieve a Memory Store

#### Path parameters

- `memory_store_id: string`

  The ID of the memory store to retrieve (`memstore_...`).

#### Headers

- `"anthropic-version": optional string`

  The version of the Claude API you want to use.

  Read more about versioning and our version history [here](https://platform.claude.com/docs/en/api/versioning?sdk=http).

- `"anthropic-beta": optional array of AnthropicBeta`

  This endpoint is in beta: requests must send `managed-agents-2026-04-01` in this header.

  - `string`

  - `"computer-use-2024-10-22"`

  - `"computer-use-2025-01-24"`

  - `"output-128k-2025-02-19"`

  - `"mcp-client-2025-04-04"`

  - `"mcp-client-2025-11-20"`

  - `"dev-full-thinking-2025-05-14"`

  - `"interleaved-thinking-2025-05-14"`

  - `"code-execution-2025-05-22"`

  - `"context-1m-2025-08-07"`

  - `"context-management-2025-06-27"`

  - `"model-context-window-exceeded-2025-08-26"`

  - `"fast-mode-2026-02-01"`

  - `"output-300k-2026-03-24"`

  - `"user-profiles-2026-03-24"`

  - `"user-profiles-2026-08-18"`

  - `"user-profiles-2026-09-04"`

  - `"advisor-tool-2026-03-01"`

  - `"managed-agents-2026-04-01"`

  - `"dreaming-2026-04-21"`

  - `"thinking-token-count-2026-05-13"`

  - `"server-side-fallback-2026-06-01"`

  - `"server-side-fallback-2026-07-01"`

  - `"fallback-credit-2026-06-01"`

  - `"fallback-credit-2026-07-01"`

  - `"agent-memory-2026-07-22"`

  - `"mid-conversation-tool-changes-2026-07-01"`

  - `"compact-2026-01-12"`

  - `"computer-use-2025-11-24"`

  - `"mcp-tunnels-2026-06-22"`

  - `"structured-outputs-2025-11-13"`

  - `"task-budgets-2026-03-13"`

  - `"thinking-display-updates-2026-08-18"`

  - `"mid-conversation-output-config-2026-07-01"`

  - `"thinking-binding-controls-2026-08-01"`

  - `"mid-conversation-system-clear-at-2026-08-21"`

  - `"compact-2026-09-04"`

  - `"inline-tools-2026-09-15"`

  - `"mcp-client-2026-09-15"`

  - `"ce-plugins-2026-09-01"`

  - `"spend-limit-reads-2026-09-26"`

  - `"telemetry-destinations-2026-08-11"`

  - `"webhooks-2026-10-07"`

  - `"admin-user-sign-out-2026-10-08"`

  - `"message-threads-2026-08-12"`

  - `"analytics-usage-cost-2026-08-24"`

  - `"experimental-claude-tag-2026-10-21"`

  - `"admin-ip-allowlist-2026-10-22"`

  - `"ce-claude-code-managed-settings-2026-10-06"`

  - `"ce-connectors-2026-09-16"`

  - `"ce-project-tags-2026-10-09"`

  - `"efs-2026-10-01"`

  - `"google-managed-data-controls-2026-09-01"`

  - `"mcp-client-2026-11-21"`

  - `"platform-efs-attestation-2026-11-05"`

  - `"resumption-2026-10-08"`

  - `"thinking-display-titles-2026-12-01"`

  - `"user-profiles-billing-2026-10-01"`

#### Returns

- `BetaManagedAgentsBedrockMemoryStore object`

  A `memory_store` on Amazon Bedrock: a named container for agent memories. Attach a store to a session via `resources[]`.

  - `type: "memory_store"`

  - `id: string`

    The unique ID of the memory store (`memstore_...`). Use it to attach the store to a session.

    pattern: ^memstore_(local_)?[0-9A-Za-z]{24}$

  - `archived_at: string or null`

    When the memory store was archived. Null if it hasn't been.

    format: date-time

  - `backend: BetaManagedAgentsMemoryStoreBackend`

    Where the store's memories are kept. It never changes.

    - `BetaManagedAgentsManagedMemoryStoreBackend object`

      The service manages the memories. You supply no S3 bucket, and nothing is mounted in the sandbox.

      - `type: "managed"`

  - `created_at: string`

    When the memory store was created.

    format: date-time

  - `created_by: BetaManagedAgentsCallerIdentity or null`

    The caller that created the memory store. Null when no creator was recorded.

    - `BetaManagedAgentsPersonActor object`

      A person who signed in through an identity provider.

      - `type: "person_actor"`

      - `issuer: string`

        The person's identity provider.

        maxLength: 512

      - `subject: string`

        The person's subject at that identity provider.

        maxLength: 1024

    - `BetaManagedAgentsRoleActor object`

      An IAM role.

      - `type: "role_actor"`

      - `arn: string`

        The IAM role's ARN.

        maxLength: 768

      - `role_id: string`

        The IAM role's unique ID.

        maxLength: 128

    - `BetaManagedAgentsIAMUserActor object`

      An IAM user.

      - `type: "iam_user_actor"`

      - `arn: string`

        The IAM user's ARN at the time of the request. Renaming the user changes its ARN and not its ID.

        maxLength: 768

      - `iam_user_id: string`

        The IAM user's unique ID.

        maxLength: 128

    - `BetaManagedAgentsRootUserActor object`

      The root user of an AWS account.

      - `type: "root_user_actor"`

      - `arn: string`

        The root user's ARN.

        maxLength: 768

  - `description: string`

    Free-text description of what the store contains. Empty string when unset.

  - `metadata: map[string]`

    Key-value pairs for your own use.

  - `name: string`

    Human-readable name for the store.

  - `resource_arn: string or null`

    ARN of the memory store itself, not of an IAM role. It never changes. Null for a store that was created without one.

    maxLength: 512

  - `updated_at: string`

    When the memory store was last changed. Archiving the store sets it too, the first time only.

    format: date-time

#### Example

```bash
curl https://bedrock.$AWS_REGION.amazonaws.com/anthropic/v1/memory_stores/$MEMORY_STORE_ID \
    -H 'anthropic-version: 2026-10-21' \
    -H 'anthropic-beta: managed-agents-2026-04-01' \
    --aws-sigv4 "aws:amz:$AWS_REGION:bedrock" \
    --user "$AWS_ACCESS_KEY_ID:$AWS_SECRET_ACCESS_KEY" \
    -H "x-amz-security-token: $AWS_SESSION_TOKEN"
```

##### Response (200)

```json
{
  "id": "memstore_01Wf3kQ8tZxB2mVr7HcJ4aNd",
  "archived_at": null,
  "backend": {
    "type": "managed"
  },
  "created_at": "2026-03-15T10:00:00Z",
  "created_by": {
    "arn": "arn:aws:iam::111122223333:role/ExampleRole",
    "role_id": "AROAEXAMPLEID",
    "type": "role_actor"
  },
  "description": "Per-user preferences and project context.",
  "metadata": {},
  "name": "User Preferences",
  "resource_arn": null,
  "type": "memory_store",
  "updated_at": "2026-03-15T10:00:00Z"
}
```

### Update a Memory Store

**POST** `/anthropic/v1/memory_stores/{memory_store_id}`

Update a Memory Store

#### Path parameters

- `memory_store_id: string`

  The ID of the memory store to update (`memstore_...`). The request fails with HTTP status 400 if the store is archived.

#### Headers

- `"anthropic-version": optional string`

  The version of the Claude API you want to use.

  Read more about versioning and our version history [here](https://platform.claude.com/docs/en/api/versioning?sdk=http).

- `"anthropic-beta": optional array of AnthropicBeta`

  This endpoint is in beta: requests must send `managed-agents-2026-04-01` in this header.

  - `string`

  - `"computer-use-2024-10-22"`

  - `"computer-use-2025-01-24"`

  - `"output-128k-2025-02-19"`

  - `"mcp-client-2025-04-04"`

  - `"mcp-client-2025-11-20"`

  - `"dev-full-thinking-2025-05-14"`

  - `"interleaved-thinking-2025-05-14"`

  - `"code-execution-2025-05-22"`

  - `"context-1m-2025-08-07"`

  - `"context-management-2025-06-27"`

  - `"model-context-window-exceeded-2025-08-26"`

  - `"fast-mode-2026-02-01"`

  - `"output-300k-2026-03-24"`

  - `"user-profiles-2026-03-24"`

  - `"user-profiles-2026-08-18"`

  - `"user-profiles-2026-09-04"`

  - `"advisor-tool-2026-03-01"`

  - `"managed-agents-2026-04-01"`

  - `"dreaming-2026-04-21"`

  - `"thinking-token-count-2026-05-13"`

  - `"server-side-fallback-2026-06-01"`

  - `"server-side-fallback-2026-07-01"`

  - `"fallback-credit-2026-06-01"`

  - `"fallback-credit-2026-07-01"`

  - `"agent-memory-2026-07-22"`

  - `"mid-conversation-tool-changes-2026-07-01"`

  - `"compact-2026-01-12"`

  - `"computer-use-2025-11-24"`

  - `"mcp-tunnels-2026-06-22"`

  - `"structured-outputs-2025-11-13"`

  - `"task-budgets-2026-03-13"`

  - `"thinking-display-updates-2026-08-18"`

  - `"mid-conversation-output-config-2026-07-01"`

  - `"thinking-binding-controls-2026-08-01"`

  - `"mid-conversation-system-clear-at-2026-08-21"`

  - `"compact-2026-09-04"`

  - `"inline-tools-2026-09-15"`

  - `"mcp-client-2026-09-15"`

  - `"ce-plugins-2026-09-01"`

  - `"spend-limit-reads-2026-09-26"`

  - `"telemetry-destinations-2026-08-11"`

  - `"webhooks-2026-10-07"`

  - `"admin-user-sign-out-2026-10-08"`

  - `"message-threads-2026-08-12"`

  - `"analytics-usage-cost-2026-08-24"`

  - `"experimental-claude-tag-2026-10-21"`

  - `"admin-ip-allowlist-2026-10-22"`

  - `"ce-claude-code-managed-settings-2026-10-06"`

  - `"ce-connectors-2026-09-16"`

  - `"ce-project-tags-2026-10-09"`

  - `"efs-2026-10-01"`

  - `"google-managed-data-controls-2026-09-01"`

  - `"mcp-client-2026-11-21"`

  - `"platform-efs-attestation-2026-11-05"`

  - `"resumption-2026-10-08"`

  - `"thinking-display-titles-2026-12-01"`

  - `"user-profiles-billing-2026-10-01"`

#### Body parameters

- `description: optional string or null`

  New description for the store, up to 1,024 characters. Pass an empty string to clear it.

  maxLength: 1024

- `metadata: optional map[string] or null`

  Changes to apply to the memory store's metadata. Keys you leave out keep their values.

  Set a key to a string to add or replace it, or to `null` to remove it. After the change, the metadata can hold at most 16 key-value pairs. Keys are 1 to 64 characters long and values at most 512 characters.

- `name: optional string or null`

  The new name of the memory store, 1 to 255 characters long, without control characters.

  Sessions created after the change use the new name for the store's directory under `/mnt/memory/`.

  minLength: 1, maxLength: 255

#### Returns

- `BetaManagedAgentsBedrockMemoryStore object`

  A `memory_store` on Amazon Bedrock: a named container for agent memories. Attach a store to a session via `resources[]`.

  - `type: "memory_store"`

  - `id: string`

    The unique ID of the memory store (`memstore_...`). Use it to attach the store to a session.

    pattern: ^memstore_(local_)?[0-9A-Za-z]{24}$

  - `archived_at: string or null`

    When the memory store was archived. Null if it hasn't been.

    format: date-time

  - `backend: BetaManagedAgentsMemoryStoreBackend`

    Where the store's memories are kept. It never changes.

    - `BetaManagedAgentsManagedMemoryStoreBackend object`

      The service manages the memories. You supply no S3 bucket, and nothing is mounted in the sandbox.

      - `type: "managed"`

  - `created_at: string`

    When the memory store was created.

    format: date-time

  - `created_by: BetaManagedAgentsCallerIdentity or null`

    The caller that created the memory store. Null when no creator was recorded.

    - `BetaManagedAgentsPersonActor object`

      A person who signed in through an identity provider.

      - `type: "person_actor"`

      - `issuer: string`

        The person's identity provider.

        maxLength: 512

      - `subject: string`

        The person's subject at that identity provider.

        maxLength: 1024

    - `BetaManagedAgentsRoleActor object`

      An IAM role.

      - `type: "role_actor"`

      - `arn: string`

        The IAM role's ARN.

        maxLength: 768

      - `role_id: string`

        The IAM role's unique ID.

        maxLength: 128

    - `BetaManagedAgentsIAMUserActor object`

      An IAM user.

      - `type: "iam_user_actor"`

      - `arn: string`

        The IAM user's ARN at the time of the request. Renaming the user changes its ARN and not its ID.

        maxLength: 768

      - `iam_user_id: string`

        The IAM user's unique ID.

        maxLength: 128

    - `BetaManagedAgentsRootUserActor object`

      The root user of an AWS account.

      - `type: "root_user_actor"`

      - `arn: string`

        The root user's ARN.

        maxLength: 768

  - `description: string`

    Free-text description of what the store contains. Empty string when unset.

  - `metadata: map[string]`

    Key-value pairs for your own use.

  - `name: string`

    Human-readable name for the store.

  - `resource_arn: string or null`

    ARN of the memory store itself, not of an IAM role. It never changes. Null for a store that was created without one.

    maxLength: 512

  - `updated_at: string`

    When the memory store was last changed. Archiving the store sets it too, the first time only.

    format: date-time

#### Example

```bash
curl https://bedrock.$AWS_REGION.amazonaws.com/anthropic/v1/memory_stores/$MEMORY_STORE_ID \
    -H 'Content-Type: application/json' \
    -H 'anthropic-version: 2026-10-21' \
    -H 'anthropic-beta: managed-agents-2026-04-01' \
    --aws-sigv4 "aws:amz:$AWS_REGION:bedrock" \
    --user "$AWS_ACCESS_KEY_ID:$AWS_SECRET_ACCESS_KEY" \
    -H "x-amz-security-token: $AWS_SESSION_TOKEN" \
    -d '{}'
```

##### Response (200)

```json
{
  "id": "memstore_01Wf3kQ8tZxB2mVr7HcJ4aNd",
  "archived_at": null,
  "backend": {
    "type": "managed"
  },
  "created_at": "2026-03-15T10:00:00Z",
  "created_by": {
    "arn": "arn:aws:iam::111122223333:role/ExampleRole",
    "role_id": "AROAEXAMPLEID",
    "type": "role_actor"
  },
  "description": "Per-user preferences and project context.",
  "metadata": {},
  "name": "User Preferences",
  "resource_arn": null,
  "type": "memory_store",
  "updated_at": "2026-03-15T10:00:00Z"
}
```

### Delete a Memory Store

**DELETE** `/anthropic/v1/memory_stores/{memory_store_id}`

Delete a Memory Store

#### Path parameters

- `memory_store_id: string`

  The ID of the memory store to delete (`memstore_...`). Deleting a store can't be undone, and no other store can take its ID.

#### Headers

- `"anthropic-version": optional string`

  The version of the Claude API you want to use.

  Read more about versioning and our version history [here](https://platform.claude.com/docs/en/api/versioning?sdk=http).

- `"anthropic-beta": optional array of AnthropicBeta`

  This endpoint is in beta: requests must send `managed-agents-2026-04-01` in this header.

  - `string`

  - `"computer-use-2024-10-22"`

  - `"computer-use-2025-01-24"`

  - `"output-128k-2025-02-19"`

  - `"mcp-client-2025-04-04"`

  - `"mcp-client-2025-11-20"`

  - `"dev-full-thinking-2025-05-14"`

  - `"interleaved-thinking-2025-05-14"`

  - `"code-execution-2025-05-22"`

  - `"context-1m-2025-08-07"`

  - `"context-management-2025-06-27"`

  - `"model-context-window-exceeded-2025-08-26"`

  - `"fast-mode-2026-02-01"`

  - `"output-300k-2026-03-24"`

  - `"user-profiles-2026-03-24"`

  - `"user-profiles-2026-08-18"`

  - `"user-profiles-2026-09-04"`

  - `"advisor-tool-2026-03-01"`

  - `"managed-agents-2026-04-01"`

  - `"dreaming-2026-04-21"`

  - `"thinking-token-count-2026-05-13"`

  - `"server-side-fallback-2026-06-01"`

  - `"server-side-fallback-2026-07-01"`

  - `"fallback-credit-2026-06-01"`

  - `"fallback-credit-2026-07-01"`

  - `"agent-memory-2026-07-22"`

  - `"mid-conversation-tool-changes-2026-07-01"`

  - `"compact-2026-01-12"`

  - `"computer-use-2025-11-24"`

  - `"mcp-tunnels-2026-06-22"`

  - `"structured-outputs-2025-11-13"`

  - `"task-budgets-2026-03-13"`

  - `"thinking-display-updates-2026-08-18"`

  - `"mid-conversation-output-config-2026-07-01"`

  - `"thinking-binding-controls-2026-08-01"`

  - `"mid-conversation-system-clear-at-2026-08-21"`

  - `"compact-2026-09-04"`

  - `"inline-tools-2026-09-15"`

  - `"mcp-client-2026-09-15"`

  - `"ce-plugins-2026-09-01"`

  - `"spend-limit-reads-2026-09-26"`

  - `"telemetry-destinations-2026-08-11"`

  - `"webhooks-2026-10-07"`

  - `"admin-user-sign-out-2026-10-08"`

  - `"message-threads-2026-08-12"`

  - `"analytics-usage-cost-2026-08-24"`

  - `"experimental-claude-tag-2026-10-21"`

  - `"admin-ip-allowlist-2026-10-22"`

  - `"ce-claude-code-managed-settings-2026-10-06"`

  - `"ce-connectors-2026-09-16"`

  - `"ce-project-tags-2026-10-09"`

  - `"efs-2026-10-01"`

  - `"google-managed-data-controls-2026-09-01"`

  - `"mcp-client-2026-11-21"`

  - `"platform-efs-attestation-2026-11-05"`

  - `"resumption-2026-10-08"`

  - `"thinking-display-titles-2026-12-01"`

  - `"user-profiles-billing-2026-10-01"`

#### Returns

- `BetaManagedAgentsDeletedMemoryStore object`

  Confirmation that a `memory_store` was deleted.

  - `type: "memory_store_deleted"`

  - `memory_store_id: string`

    ID of the deleted memory store (a `memstore_...` identifier). The store and all its memories and versions are no longer retrievable.

  - `id: string`

    **Deprecated**: Use `memory_store_id` instead.

    ID of the deleted memory store (a `memstore_...` identifier). The store and all its memories and versions are no longer retrievable.

#### Example

```bash
curl https://bedrock.$AWS_REGION.amazonaws.com/anthropic/v1/memory_stores/$MEMORY_STORE_ID \
    -X DELETE \
    -H 'anthropic-version: 2026-10-21' \
    -H 'anthropic-beta: managed-agents-2026-04-01' \
    --aws-sigv4 "aws:amz:$AWS_REGION:bedrock" \
    --user "$AWS_ACCESS_KEY_ID:$AWS_SECRET_ACCESS_KEY" \
    -H "x-amz-security-token: $AWS_SESSION_TOKEN"
```

##### Response (200)

```json
{
  "id": "id",
  "memory_store_id": "memory_store_id",
  "type": "memory_store_deleted"
}
```

### Archive a Memory Store

**POST** `/anthropic/v1/memory_stores/{memory_store_id}/archive`

Archive a Memory Store

#### Path parameters

- `memory_store_id: string`

  The ID of the memory store to archive (`memstore_...`). Archiving can't be undone. Archiving a store that is already archived returns it unchanged.

#### Headers

- `"anthropic-version": optional string`

  The version of the Claude API you want to use.

  Read more about versioning and our version history [here](https://platform.claude.com/docs/en/api/versioning?sdk=http).

- `"anthropic-beta": optional array of AnthropicBeta`

  This endpoint is in beta: requests must send `managed-agents-2026-04-01` in this header.

  - `string`

  - `"computer-use-2024-10-22"`

  - `"computer-use-2025-01-24"`

  - `"output-128k-2025-02-19"`

  - `"mcp-client-2025-04-04"`

  - `"mcp-client-2025-11-20"`

  - `"dev-full-thinking-2025-05-14"`

  - `"interleaved-thinking-2025-05-14"`

  - `"code-execution-2025-05-22"`

  - `"context-1m-2025-08-07"`

  - `"context-management-2025-06-27"`

  - `"model-context-window-exceeded-2025-08-26"`

  - `"fast-mode-2026-02-01"`

  - `"output-300k-2026-03-24"`

  - `"user-profiles-2026-03-24"`

  - `"user-profiles-2026-08-18"`

  - `"user-profiles-2026-09-04"`

  - `"advisor-tool-2026-03-01"`

  - `"managed-agents-2026-04-01"`

  - `"dreaming-2026-04-21"`

  - `"thinking-token-count-2026-05-13"`

  - `"server-side-fallback-2026-06-01"`

  - `"server-side-fallback-2026-07-01"`

  - `"fallback-credit-2026-06-01"`

  - `"fallback-credit-2026-07-01"`

  - `"agent-memory-2026-07-22"`

  - `"mid-conversation-tool-changes-2026-07-01"`

  - `"compact-2026-01-12"`

  - `"computer-use-2025-11-24"`

  - `"mcp-tunnels-2026-06-22"`

  - `"structured-outputs-2025-11-13"`

  - `"task-budgets-2026-03-13"`

  - `"thinking-display-updates-2026-08-18"`

  - `"mid-conversation-output-config-2026-07-01"`

  - `"thinking-binding-controls-2026-08-01"`

  - `"mid-conversation-system-clear-at-2026-08-21"`

  - `"compact-2026-09-04"`

  - `"inline-tools-2026-09-15"`

  - `"mcp-client-2026-09-15"`

  - `"ce-plugins-2026-09-01"`

  - `"spend-limit-reads-2026-09-26"`

  - `"telemetry-destinations-2026-08-11"`

  - `"webhooks-2026-10-07"`

  - `"admin-user-sign-out-2026-10-08"`

  - `"message-threads-2026-08-12"`

  - `"analytics-usage-cost-2026-08-24"`

  - `"experimental-claude-tag-2026-10-21"`

  - `"admin-ip-allowlist-2026-10-22"`

  - `"ce-claude-code-managed-settings-2026-10-06"`

  - `"ce-connectors-2026-09-16"`

  - `"ce-project-tags-2026-10-09"`

  - `"efs-2026-10-01"`

  - `"google-managed-data-controls-2026-09-01"`

  - `"mcp-client-2026-11-21"`

  - `"platform-efs-attestation-2026-11-05"`

  - `"resumption-2026-10-08"`

  - `"thinking-display-titles-2026-12-01"`

  - `"user-profiles-billing-2026-10-01"`

#### Returns

- `BetaManagedAgentsBedrockMemoryStore object`

  A `memory_store` on Amazon Bedrock: a named container for agent memories. Attach a store to a session via `resources[]`.

  - `type: "memory_store"`

  - `id: string`

    The unique ID of the memory store (`memstore_...`). Use it to attach the store to a session.

    pattern: ^memstore_(local_)?[0-9A-Za-z]{24}$

  - `archived_at: string or null`

    When the memory store was archived. Null if it hasn't been.

    format: date-time

  - `backend: BetaManagedAgentsMemoryStoreBackend`

    Where the store's memories are kept. It never changes.

    - `BetaManagedAgentsManagedMemoryStoreBackend object`

      The service manages the memories. You supply no S3 bucket, and nothing is mounted in the sandbox.

      - `type: "managed"`

  - `created_at: string`

    When the memory store was created.

    format: date-time

  - `created_by: BetaManagedAgentsCallerIdentity or null`

    The caller that created the memory store. Null when no creator was recorded.

    - `BetaManagedAgentsPersonActor object`

      A person who signed in through an identity provider.

      - `type: "person_actor"`

      - `issuer: string`

        The person's identity provider.

        maxLength: 512

      - `subject: string`

        The person's subject at that identity provider.

        maxLength: 1024

    - `BetaManagedAgentsRoleActor object`

      An IAM role.

      - `type: "role_actor"`

      - `arn: string`

        The IAM role's ARN.

        maxLength: 768

      - `role_id: string`

        The IAM role's unique ID.

        maxLength: 128

    - `BetaManagedAgentsIAMUserActor object`

      An IAM user.

      - `type: "iam_user_actor"`

      - `arn: string`

        The IAM user's ARN at the time of the request. Renaming the user changes its ARN and not its ID.

        maxLength: 768

      - `iam_user_id: string`

        The IAM user's unique ID.

        maxLength: 128

    - `BetaManagedAgentsRootUserActor object`

      The root user of an AWS account.

      - `type: "root_user_actor"`

      - `arn: string`

        The root user's ARN.

        maxLength: 768

  - `description: string`

    Free-text description of what the store contains. Empty string when unset.

  - `metadata: map[string]`

    Key-value pairs for your own use.

  - `name: string`

    Human-readable name for the store.

  - `resource_arn: string or null`

    ARN of the memory store itself, not of an IAM role. It never changes. Null for a store that was created without one.

    maxLength: 512

  - `updated_at: string`

    When the memory store was last changed. Archiving the store sets it too, the first time only.

    format: date-time

#### Example

```bash
curl https://bedrock.$AWS_REGION.amazonaws.com/anthropic/v1/memory_stores/$MEMORY_STORE_ID/archive \
    -X POST \
    -H 'anthropic-version: 2026-10-21' \
    -H 'anthropic-beta: managed-agents-2026-04-01' \
    --aws-sigv4 "aws:amz:$AWS_REGION:bedrock" \
    --user "$AWS_ACCESS_KEY_ID:$AWS_SECRET_ACCESS_KEY" \
    -H "x-amz-security-token: $AWS_SESSION_TOKEN"
```

##### Response (200)

```json
{
  "id": "memstore_01Wf3kQ8tZxB2mVr7HcJ4aNd",
  "archived_at": null,
  "backend": {
    "type": "managed"
  },
  "created_at": "2026-03-15T10:00:00Z",
  "created_by": {
    "arn": "arn:aws:iam::111122223333:role/ExampleRole",
    "role_id": "AROAEXAMPLEID",
    "type": "role_actor"
  },
  "description": "Per-user preferences and project context.",
  "metadata": {},
  "name": "User Preferences",
  "resource_arn": null,
  "type": "memory_store",
  "updated_at": "2026-03-15T10:00:00Z"
}
```

## Beta › Bedrock › Memory Stores › Memories

### Create a Memory

**POST** `/anthropic/v1/memory_stores/{memory_store_id}/memories`

Create a Memory

#### Path parameters

- `memory_store_id: string`

  The ID of the memory store to create the memory in (`memstore_...`).

#### Query parameters

- `view: optional BetaManagedAgentsMemoryView`

  Whether a `memory` or `memory_version` in the response includes its `content`. Defaults to `full` on retrieve operations and to `basic` on list, create, and update operations.

  With `full`, list operations return at most 20 items per page.

  - `"basic"`

    Return the object with `content` set to `null`. The `content_size_bytes` and `content_sha256` fields remain populated, so sync clients can diff without fetching content.

  - `"full"`

    Return the object with `content` populated. On list endpoints, `view=full` caps `limit` at 20.

#### Headers

- `"anthropic-version": optional string`

  The version of the Claude API you want to use.

  Read more about versioning and our version history [here](https://platform.claude.com/docs/en/api/versioning?sdk=http).

- `"anthropic-beta": optional array of AnthropicBeta`

  This endpoint is in beta: requests must send `managed-agents-2026-04-01` in this header.

  - `string`

  - `"computer-use-2024-10-22"`

  - `"computer-use-2025-01-24"`

  - `"output-128k-2025-02-19"`

  - `"mcp-client-2025-04-04"`

  - `"mcp-client-2025-11-20"`

  - `"dev-full-thinking-2025-05-14"`

  - `"interleaved-thinking-2025-05-14"`

  - `"code-execution-2025-05-22"`

  - `"context-1m-2025-08-07"`

  - `"context-management-2025-06-27"`

  - `"model-context-window-exceeded-2025-08-26"`

  - `"fast-mode-2026-02-01"`

  - `"output-300k-2026-03-24"`

  - `"user-profiles-2026-03-24"`

  - `"user-profiles-2026-08-18"`

  - `"user-profiles-2026-09-04"`

  - `"advisor-tool-2026-03-01"`

  - `"managed-agents-2026-04-01"`

  - `"dreaming-2026-04-21"`

  - `"thinking-token-count-2026-05-13"`

  - `"server-side-fallback-2026-06-01"`

  - `"server-side-fallback-2026-07-01"`

  - `"fallback-credit-2026-06-01"`

  - `"fallback-credit-2026-07-01"`

  - `"agent-memory-2026-07-22"`

  - `"mid-conversation-tool-changes-2026-07-01"`

  - `"compact-2026-01-12"`

  - `"computer-use-2025-11-24"`

  - `"mcp-tunnels-2026-06-22"`

  - `"structured-outputs-2025-11-13"`

  - `"task-budgets-2026-03-13"`

  - `"thinking-display-updates-2026-08-18"`

  - `"mid-conversation-output-config-2026-07-01"`

  - `"thinking-binding-controls-2026-08-01"`

  - `"mid-conversation-system-clear-at-2026-08-21"`

  - `"compact-2026-09-04"`

  - `"inline-tools-2026-09-15"`

  - `"mcp-client-2026-09-15"`

  - `"ce-plugins-2026-09-01"`

  - `"spend-limit-reads-2026-09-26"`

  - `"telemetry-destinations-2026-08-11"`

  - `"webhooks-2026-10-07"`

  - `"admin-user-sign-out-2026-10-08"`

  - `"message-threads-2026-08-12"`

  - `"analytics-usage-cost-2026-08-24"`

  - `"experimental-claude-tag-2026-10-21"`

  - `"admin-ip-allowlist-2026-10-22"`

  - `"ce-claude-code-managed-settings-2026-10-06"`

  - `"ce-connectors-2026-09-16"`

  - `"ce-project-tags-2026-10-09"`

  - `"efs-2026-10-01"`

  - `"google-managed-data-controls-2026-09-01"`

  - `"mcp-client-2026-11-21"`

  - `"platform-efs-attestation-2026-11-05"`

  - `"resumption-2026-10-08"`

  - `"thinking-display-titles-2026-12-01"`

  - `"user-profiles-billing-2026-10-01"`

#### Body parameters

- `content: string or null`

  The UTF-8 text content of the new memory. Pass `""` to create an empty memory.

  The maximum size is 100 kB (102,400 bytes).

- `path: string`

  The path of the new memory, such as `/projects/foo/notes.md`. Paths are case-sensitive.

  A path starts with `/` and has 1 to 20 segments. A segment can't be empty and can't be `.` or `..`. A path can't contain control characters, format characters, or the line and paragraph separators U+2028 and U+2029. It must be in Unicode Normalization Form C and at most 1,024 bytes long.

  minLength: 2, maxLength: 1024, pattern: ^(/[^/ ]+)+$

#### Returns

- `BetaManagedAgentsMemory object`

  A text document at a path inside a memory store.

  `content` is `null` when the response uses `view=basic`. `content_size_bytes` and `content_sha256` are always set, so you can detect changes without fetching the content. To retrieve, update, or delete a memory, pass its ID, which stays the same when its path changes.

  See the [memory guide](https://platform.claude.com/docs/en/managed-agents/memory?sdk=http#view-and-edit-memories) to learn more about working with memories.

  - `type: "memory"`

  - `id: string`

    The unique ID of the memory (`mem_...`). It stays the same when the memory's path changes.

    To retrieve, update, or delete the memory, pass this ID.

  - `content_sha256: string`

    Lowercase hex SHA-256 digest of the UTF-8 `content` bytes (64 characters). The server applies no normalization, so clients can compute the same hash locally for staleness checks and as the value for a `content_sha256` precondition on update. Always populated, regardless of `view`.

  - `content_size_bytes: number`

    The size of the memory's `content` in UTF-8 bytes. It is set regardless of `view`.

    format: int32

  - `created_at: string`

    When this memory was created, in RFC 3339 format.

    format: date-time

  - `memory_store_id: string`

    ID of the memory store this memory belongs to (a `memstore_...` value).

  - `memory_version_id: string`

    The ID of the memory version that holds the memory's current content (`memver_...`).

    Memory versions don't have a flag that marks the latest one. Compare their IDs with this field instead.

    See the [memory guide](https://platform.claude.com/docs/en/managed-agents/memory?sdk=http#audit-memory-changes) to learn more about memory versions.

  - `path: string`

    Hierarchical path of the memory within the store, e.g. `/projects/foo/notes.md`. Always starts with `/`. Paths are case-sensitive and unique within a store. Maximum 1,024 bytes.

  - `updated_at: string`

    When the memory was last changed, in RFC 3339.

    To find out who made the change, look at `created_by` on the memory version that `memory_version_id` references.

    format: date-time

  - `content: optional string or null`

    The memory's UTF-8 text content, or `null` when the response uses `view=basic`.

    The maximum size is 100 kB (102,400 bytes).

#### Example

```bash
curl https://bedrock.$AWS_REGION.amazonaws.com/anthropic/v1/memory_stores/$MEMORY_STORE_ID/memories \
    -H 'Content-Type: application/json' \
    -H 'anthropic-version: 2026-10-21' \
    -H 'anthropic-beta: managed-agents-2026-04-01' \
    --aws-sigv4 "aws:amz:$AWS_REGION:bedrock" \
    --user "$AWS_ACCESS_KEY_ID:$AWS_SECRET_ACCESS_KEY" \
    -H "x-amz-security-token: $AWS_SESSION_TOKEN" \
    -d '{
          "content": "content",
          "path": "/P"
        }'
```

##### Response (200)

```json
{
  "id": "id",
  "content_sha256": "content_sha256",
  "content_size_bytes": 0,
  "created_at": "2019-12-27T18:11:19.117Z",
  "memory_store_id": "memory_store_id",
  "memory_version_id": "memory_version_id",
  "path": "path",
  "type": "memory",
  "updated_at": "2019-12-27T18:11:19.117Z",
  "content": "content"
}
```

### List Memories

**GET** `/anthropic/v1/memory_stores/{memory_store_id}/memories`

List Memories

#### Path parameters

- `memory_store_id: string`

  The ID of the memory store to list memories from (`memstore_...`).

#### Query parameters

- `depth: optional number`

  How far below `path_prefix` to list. Defaults to `0`, which lists every memory below the prefix.

  Pass `1` to list only the direct children. Deeper memories are then grouped into `memory_prefix` items.

  format: int32, maximum: 1

- `limit: optional number`

  The maximum number of items to return per page, from 1 to 100. Defaults to 20.

  With `view=full`, a page holds at most 20 items. `memory` and `memory_prefix` items both count toward the limit.

  format: int32

- `page: optional string`

  The `next_page` value from a previous response, to get the next page. Omit it to get the first page.

- `path_prefix: optional string`

  Return only memories whose path starts with this prefix, such as `/notes/`. This value appears in request URLs. Do not include secrets or personally identifiable information.

  Omit it to list the whole store. The prefix must end with `/` and matches whole segments, so `/notes/` matches `/notes/todo.md` but not `/notes-archive/todo.md`.

- `view: optional BetaManagedAgentsMemoryView`

  Whether each memory in the response includes `content`. Defaults to `basic`, which sets it to `null`.

  With `full`, a page holds at most 20 items.

  - `"basic"`

    Return the object with `content` set to `null`. The `content_size_bytes` and `content_sha256` fields remain populated, so sync clients can diff without fetching content.

  - `"full"`

    Return the object with `content` populated. On list endpoints, `view=full` caps `limit` at 20.

#### Headers

- `"anthropic-version": optional string`

  The version of the Claude API you want to use.

  Read more about versioning and our version history [here](https://platform.claude.com/docs/en/api/versioning?sdk=http).

- `"anthropic-beta": optional array of AnthropicBeta`

  This endpoint is in beta: requests must send `managed-agents-2026-04-01` in this header.

  - `string`

  - `"computer-use-2024-10-22"`

  - `"computer-use-2025-01-24"`

  - `"output-128k-2025-02-19"`

  - `"mcp-client-2025-04-04"`

  - `"mcp-client-2025-11-20"`

  - `"dev-full-thinking-2025-05-14"`

  - `"interleaved-thinking-2025-05-14"`

  - `"code-execution-2025-05-22"`

  - `"context-1m-2025-08-07"`

  - `"context-management-2025-06-27"`

  - `"model-context-window-exceeded-2025-08-26"`

  - `"fast-mode-2026-02-01"`

  - `"output-300k-2026-03-24"`

  - `"user-profiles-2026-03-24"`

  - `"user-profiles-2026-08-18"`

  - `"user-profiles-2026-09-04"`

  - `"advisor-tool-2026-03-01"`

  - `"managed-agents-2026-04-01"`

  - `"dreaming-2026-04-21"`

  - `"thinking-token-count-2026-05-13"`

  - `"server-side-fallback-2026-06-01"`

  - `"server-side-fallback-2026-07-01"`

  - `"fallback-credit-2026-06-01"`

  - `"fallback-credit-2026-07-01"`

  - `"agent-memory-2026-07-22"`

  - `"mid-conversation-tool-changes-2026-07-01"`

  - `"compact-2026-01-12"`

  - `"computer-use-2025-11-24"`

  - `"mcp-tunnels-2026-06-22"`

  - `"structured-outputs-2025-11-13"`

  - `"task-budgets-2026-03-13"`

  - `"thinking-display-updates-2026-08-18"`

  - `"mid-conversation-output-config-2026-07-01"`

  - `"thinking-binding-controls-2026-08-01"`

  - `"mid-conversation-system-clear-at-2026-08-21"`

  - `"compact-2026-09-04"`

  - `"inline-tools-2026-09-15"`

  - `"mcp-client-2026-09-15"`

  - `"ce-plugins-2026-09-01"`

  - `"spend-limit-reads-2026-09-26"`

  - `"telemetry-destinations-2026-08-11"`

  - `"webhooks-2026-10-07"`

  - `"admin-user-sign-out-2026-10-08"`

  - `"message-threads-2026-08-12"`

  - `"analytics-usage-cost-2026-08-24"`

  - `"experimental-claude-tag-2026-10-21"`

  - `"admin-ip-allowlist-2026-10-22"`

  - `"ce-claude-code-managed-settings-2026-10-06"`

  - `"ce-connectors-2026-09-16"`

  - `"ce-project-tags-2026-10-09"`

  - `"efs-2026-10-01"`

  - `"google-managed-data-controls-2026-09-01"`

  - `"mcp-client-2026-11-21"`

  - `"platform-efs-attestation-2026-11-05"`

  - `"resumption-2026-10-08"`

  - `"thinking-display-titles-2026-12-01"`

  - `"user-profiles-billing-2026-10-01"`

#### Returns

- `data: optional array of BetaManagedAgentsMemoryListItem`

  One page of results. Each item is either a `memory` object or, when `depth` was set, a `memory_prefix` rollup marker. Items are returned in a stable, server-defined order.

  - `BetaManagedAgentsMemory object`

    A text document at a path inside a memory store.

    `content` is `null` when the response uses `view=basic`. `content_size_bytes` and `content_sha256` are always set, so you can detect changes without fetching the content. To retrieve, update, or delete a memory, pass its ID, which stays the same when its path changes.

    See the [memory guide](https://platform.claude.com/docs/en/managed-agents/memory?sdk=http#view-and-edit-memories) to learn more about working with memories.

    - `type: "memory"`

    - `id: string`

      The unique ID of the memory (`mem_...`). It stays the same when the memory's path changes.

      To retrieve, update, or delete the memory, pass this ID.

    - `content_sha256: string`

      Lowercase hex SHA-256 digest of the UTF-8 `content` bytes (64 characters). The server applies no normalization, so clients can compute the same hash locally for staleness checks and as the value for a `content_sha256` precondition on update. Always populated, regardless of `view`.

    - `content_size_bytes: number`

      The size of the memory's `content` in UTF-8 bytes. It is set regardless of `view`.

      format: int32

    - `created_at: string`

      When this memory was created, in RFC 3339 format.

      format: date-time

    - `memory_store_id: string`

      ID of the memory store this memory belongs to (a `memstore_...` value).

    - `memory_version_id: string`

      The ID of the memory version that holds the memory's current content (`memver_...`).

      Memory versions don't have a flag that marks the latest one. Compare their IDs with this field instead.

      See the [memory guide](https://platform.claude.com/docs/en/managed-agents/memory?sdk=http#audit-memory-changes) to learn more about memory versions.

    - `path: string`

      Hierarchical path of the memory within the store, e.g. `/projects/foo/notes.md`. Always starts with `/`. Paths are case-sensitive and unique within a store. Maximum 1,024 bytes.

    - `updated_at: string`

      When the memory was last changed, in RFC 3339.

      To find out who made the change, look at `created_by` on the memory version that `memory_version_id` references.

      format: date-time

    - `content: optional string or null`

      The memory's UTF-8 text content, or `null` when the response uses `view=basic`.

      The maximum size is 100 kB (102,400 bytes).

  - `BetaManagedAgentsMemoryPrefix object`

    A directory marker that [List Memories](https://platform.claude.com/docs/en/api/beta/memory_stores/memories/list?sdk=http) returns instead of the memories below the requested `depth`.

    It stands for one or more memories whose paths start with `path`. It isn't a stored object and doesn't have an ID. Each marker counts toward the page `limit`.

    - `type: "memory_prefix"`

    - `path: string`

      The rolled-up path prefix, including a trailing `/` (e.g. `/projects/foo/`). Pass this value as `path_prefix` on a subsequent list call to drill into the directory.

- `next_page: optional string or null`

  The value to pass as `page` to get the next page, or `null` if there are no more results.

#### Example

```bash
curl https://bedrock.$AWS_REGION.amazonaws.com/anthropic/v1/memory_stores/$MEMORY_STORE_ID/memories \
    -H 'anthropic-version: 2026-10-21' \
    -H 'anthropic-beta: managed-agents-2026-04-01' \
    --aws-sigv4 "aws:amz:$AWS_REGION:bedrock" \
    --user "$AWS_ACCESS_KEY_ID:$AWS_SECRET_ACCESS_KEY" \
    -H "x-amz-security-token: $AWS_SESSION_TOKEN"
```

##### Response (200)

```json
{
  "data": [
    {
      "id": "mem_011CZkZ9X2dpNyB6YbtxvB6e",
      "content_sha256": "ba7936d94c84d948a2232088f78228f175df6a8353b2d5bc9228eee5794a0024",
      "content_size_bytes": 28,
      "created_at": "2026-03-15T10:00:00Z",
      "memory_store_id": "memstore_01Wf3kQ8tZxB2mVr7HcJ4aNd",
      "memory_version_id": "memver_011CZkZBJq5dWxk9fVLNcPht",
      "path": "/preferences/formatting.md",
      "type": "memory",
      "updated_at": "2026-03-15T10:00:00Z",
      "content": null
    }
  ],
  "next_page": "page_MjAyNS0wNS0xNFQwMDowMDowMFo="
}
```

### Retrieve a Memory

**GET** `/anthropic/v1/memory_stores/{memory_store_id}/memories/{memory_id}`

Retrieve a Memory

#### Path parameters

- `memory_store_id: string`

  The ID of the memory store that holds the memory (`memstore_...`).

- `memory_id: string`

  The ID of the memory to retrieve (`mem_...`).

#### Query parameters

- `view: optional BetaManagedAgentsMemoryView`

  Whether a `memory` or `memory_version` in the response includes its `content`. Defaults to `full` on retrieve operations and to `basic` on list, create, and update operations.

  With `full`, list operations return at most 20 items per page.

  - `"basic"`

    Return the object with `content` set to `null`. The `content_size_bytes` and `content_sha256` fields remain populated, so sync clients can diff without fetching content.

  - `"full"`

    Return the object with `content` populated. On list endpoints, `view=full` caps `limit` at 20.

#### Headers

- `"anthropic-version": optional string`

  The version of the Claude API you want to use.

  Read more about versioning and our version history [here](https://platform.claude.com/docs/en/api/versioning?sdk=http).

- `"anthropic-beta": optional array of AnthropicBeta`

  This endpoint is in beta: requests must send `managed-agents-2026-04-01` in this header.

  - `string`

  - `"computer-use-2024-10-22"`

  - `"computer-use-2025-01-24"`

  - `"output-128k-2025-02-19"`

  - `"mcp-client-2025-04-04"`

  - `"mcp-client-2025-11-20"`

  - `"dev-full-thinking-2025-05-14"`

  - `"interleaved-thinking-2025-05-14"`

  - `"code-execution-2025-05-22"`

  - `"context-1m-2025-08-07"`

  - `"context-management-2025-06-27"`

  - `"model-context-window-exceeded-2025-08-26"`

  - `"fast-mode-2026-02-01"`

  - `"output-300k-2026-03-24"`

  - `"user-profiles-2026-03-24"`

  - `"user-profiles-2026-08-18"`

  - `"user-profiles-2026-09-04"`

  - `"advisor-tool-2026-03-01"`

  - `"managed-agents-2026-04-01"`

  - `"dreaming-2026-04-21"`

  - `"thinking-token-count-2026-05-13"`

  - `"server-side-fallback-2026-06-01"`

  - `"server-side-fallback-2026-07-01"`

  - `"fallback-credit-2026-06-01"`

  - `"fallback-credit-2026-07-01"`

  - `"agent-memory-2026-07-22"`

  - `"mid-conversation-tool-changes-2026-07-01"`

  - `"compact-2026-01-12"`

  - `"computer-use-2025-11-24"`

  - `"mcp-tunnels-2026-06-22"`

  - `"structured-outputs-2025-11-13"`

  - `"task-budgets-2026-03-13"`

  - `"thinking-display-updates-2026-08-18"`

  - `"mid-conversation-output-config-2026-07-01"`

  - `"thinking-binding-controls-2026-08-01"`

  - `"mid-conversation-system-clear-at-2026-08-21"`

  - `"compact-2026-09-04"`

  - `"inline-tools-2026-09-15"`

  - `"mcp-client-2026-09-15"`

  - `"ce-plugins-2026-09-01"`

  - `"spend-limit-reads-2026-09-26"`

  - `"telemetry-destinations-2026-08-11"`

  - `"webhooks-2026-10-07"`

  - `"admin-user-sign-out-2026-10-08"`

  - `"message-threads-2026-08-12"`

  - `"analytics-usage-cost-2026-08-24"`

  - `"experimental-claude-tag-2026-10-21"`

  - `"admin-ip-allowlist-2026-10-22"`

  - `"ce-claude-code-managed-settings-2026-10-06"`

  - `"ce-connectors-2026-09-16"`

  - `"ce-project-tags-2026-10-09"`

  - `"efs-2026-10-01"`

  - `"google-managed-data-controls-2026-09-01"`

  - `"mcp-client-2026-11-21"`

  - `"platform-efs-attestation-2026-11-05"`

  - `"resumption-2026-10-08"`

  - `"thinking-display-titles-2026-12-01"`

  - `"user-profiles-billing-2026-10-01"`

#### Returns

- `BetaManagedAgentsMemory object`

  A text document at a path inside a memory store.

  `content` is `null` when the response uses `view=basic`. `content_size_bytes` and `content_sha256` are always set, so you can detect changes without fetching the content. To retrieve, update, or delete a memory, pass its ID, which stays the same when its path changes.

  See the [memory guide](https://platform.claude.com/docs/en/managed-agents/memory?sdk=http#view-and-edit-memories) to learn more about working with memories.

  - `type: "memory"`

  - `id: string`

    The unique ID of the memory (`mem_...`). It stays the same when the memory's path changes.

    To retrieve, update, or delete the memory, pass this ID.

  - `content_sha256: string`

    Lowercase hex SHA-256 digest of the UTF-8 `content` bytes (64 characters). The server applies no normalization, so clients can compute the same hash locally for staleness checks and as the value for a `content_sha256` precondition on update. Always populated, regardless of `view`.

  - `content_size_bytes: number`

    The size of the memory's `content` in UTF-8 bytes. It is set regardless of `view`.

    format: int32

  - `created_at: string`

    When this memory was created, in RFC 3339 format.

    format: date-time

  - `memory_store_id: string`

    ID of the memory store this memory belongs to (a `memstore_...` value).

  - `memory_version_id: string`

    The ID of the memory version that holds the memory's current content (`memver_...`).

    Memory versions don't have a flag that marks the latest one. Compare their IDs with this field instead.

    See the [memory guide](https://platform.claude.com/docs/en/managed-agents/memory?sdk=http#audit-memory-changes) to learn more about memory versions.

  - `path: string`

    Hierarchical path of the memory within the store, e.g. `/projects/foo/notes.md`. Always starts with `/`. Paths are case-sensitive and unique within a store. Maximum 1,024 bytes.

  - `updated_at: string`

    When the memory was last changed, in RFC 3339.

    To find out who made the change, look at `created_by` on the memory version that `memory_version_id` references.

    format: date-time

  - `content: optional string or null`

    The memory's UTF-8 text content, or `null` when the response uses `view=basic`.

    The maximum size is 100 kB (102,400 bytes).

#### Example

```bash
curl https://bedrock.$AWS_REGION.amazonaws.com/anthropic/v1/memory_stores/$MEMORY_STORE_ID/memories/$MEMORY_ID \
    -H 'anthropic-version: 2026-10-21' \
    -H 'anthropic-beta: managed-agents-2026-04-01' \
    --aws-sigv4 "aws:amz:$AWS_REGION:bedrock" \
    --user "$AWS_ACCESS_KEY_ID:$AWS_SECRET_ACCESS_KEY" \
    -H "x-amz-security-token: $AWS_SESSION_TOKEN"
```

##### Response (200)

```json
{
  "id": "id",
  "content_sha256": "content_sha256",
  "content_size_bytes": 0,
  "created_at": "2019-12-27T18:11:19.117Z",
  "memory_store_id": "memory_store_id",
  "memory_version_id": "memory_version_id",
  "path": "path",
  "type": "memory",
  "updated_at": "2019-12-27T18:11:19.117Z",
  "content": "content"
}
```

### Update a Memory

**POST** `/anthropic/v1/memory_stores/{memory_store_id}/memories/{memory_id}`

Update a Memory

#### Path parameters

- `memory_store_id: string`

  The ID of the memory store that holds the memory (`memstore_...`).

- `memory_id: string`

  The ID of the memory to update (`mem_...`).

#### Query parameters

- `view: optional BetaManagedAgentsMemoryView`

  Whether a `memory` or `memory_version` in the response includes its `content`. Defaults to `full` on retrieve operations and to `basic` on list, create, and update operations.

  With `full`, list operations return at most 20 items per page.

  - `"basic"`

    Return the object with `content` set to `null`. The `content_size_bytes` and `content_sha256` fields remain populated, so sync clients can diff without fetching content.

  - `"full"`

    Return the object with `content` populated. On list endpoints, `view=full` caps `limit` at 20.

#### Headers

- `"anthropic-version": optional string`

  The version of the Claude API you want to use.

  Read more about versioning and our version history [here](https://platform.claude.com/docs/en/api/versioning?sdk=http).

- `"anthropic-beta": optional array of AnthropicBeta`

  This endpoint is in beta: requests must send `managed-agents-2026-04-01` in this header.

  - `string`

  - `"computer-use-2024-10-22"`

  - `"computer-use-2025-01-24"`

  - `"output-128k-2025-02-19"`

  - `"mcp-client-2025-04-04"`

  - `"mcp-client-2025-11-20"`

  - `"dev-full-thinking-2025-05-14"`

  - `"interleaved-thinking-2025-05-14"`

  - `"code-execution-2025-05-22"`

  - `"context-1m-2025-08-07"`

  - `"context-management-2025-06-27"`

  - `"model-context-window-exceeded-2025-08-26"`

  - `"fast-mode-2026-02-01"`

  - `"output-300k-2026-03-24"`

  - `"user-profiles-2026-03-24"`

  - `"user-profiles-2026-08-18"`

  - `"user-profiles-2026-09-04"`

  - `"advisor-tool-2026-03-01"`

  - `"managed-agents-2026-04-01"`

  - `"dreaming-2026-04-21"`

  - `"thinking-token-count-2026-05-13"`

  - `"server-side-fallback-2026-06-01"`

  - `"server-side-fallback-2026-07-01"`

  - `"fallback-credit-2026-06-01"`

  - `"fallback-credit-2026-07-01"`

  - `"agent-memory-2026-07-22"`

  - `"mid-conversation-tool-changes-2026-07-01"`

  - `"compact-2026-01-12"`

  - `"computer-use-2025-11-24"`

  - `"mcp-tunnels-2026-06-22"`

  - `"structured-outputs-2025-11-13"`

  - `"task-budgets-2026-03-13"`

  - `"thinking-display-updates-2026-08-18"`

  - `"mid-conversation-output-config-2026-07-01"`

  - `"thinking-binding-controls-2026-08-01"`

  - `"mid-conversation-system-clear-at-2026-08-21"`

  - `"compact-2026-09-04"`

  - `"inline-tools-2026-09-15"`

  - `"mcp-client-2026-09-15"`

  - `"ce-plugins-2026-09-01"`

  - `"spend-limit-reads-2026-09-26"`

  - `"telemetry-destinations-2026-08-11"`

  - `"webhooks-2026-10-07"`

  - `"admin-user-sign-out-2026-10-08"`

  - `"message-threads-2026-08-12"`

  - `"analytics-usage-cost-2026-08-24"`

  - `"experimental-claude-tag-2026-10-21"`

  - `"admin-ip-allowlist-2026-10-22"`

  - `"ce-claude-code-managed-settings-2026-10-06"`

  - `"ce-connectors-2026-09-16"`

  - `"ce-project-tags-2026-10-09"`

  - `"efs-2026-10-01"`

  - `"google-managed-data-controls-2026-09-01"`

  - `"mcp-client-2026-11-21"`

  - `"platform-efs-attestation-2026-11-05"`

  - `"resumption-2026-10-08"`

  - `"thinking-display-titles-2026-12-01"`

  - `"user-profiles-billing-2026-10-01"`

#### Body parameters

- `content: optional string or null`

  New UTF-8 text content for the memory. Maximum 100 kB (102,400 bytes). Omit to leave the content unchanged (e.g., for a rename-only update).

- `path: optional string or null`

  The new path of the memory, which renames it. Omit it to keep the current path.

  The memory keeps its `id`. A path starts with `/` and has 1 to 20 segments. A segment can't be empty and can't be `.` or `..`. A path can't contain control characters, format characters, or the line and paragraph separators U+2028 and U+2029. It must be in Unicode Normalization Form C and at most 1,024 bytes long. Paths are case-sensitive.

  minLength: 2, maxLength: 1024, pattern: ^(/[^/ ]+)+$

- `precondition: optional BetaManagedAgentsPrecondition`

  The condition that the memory must meet for the update to apply. Omit it to update unconditionally.

  If the condition fails, the request fails with HTTP status 409.

  - `type: "content_sha256"`

  - `content_sha256: optional string`

    Expected `content_sha256` of the stored memory (64 lowercase hexadecimal characters). Typically the `content_sha256` returned by a prior read or list call. Because the server applies no content normalization, clients can also compute this locally as the SHA-256 of the UTF-8 content bytes.

    pattern: ^[a-f0-9]{64}$

#### Returns

- `BetaManagedAgentsMemory object`

  A text document at a path inside a memory store.

  `content` is `null` when the response uses `view=basic`. `content_size_bytes` and `content_sha256` are always set, so you can detect changes without fetching the content. To retrieve, update, or delete a memory, pass its ID, which stays the same when its path changes.

  See the [memory guide](https://platform.claude.com/docs/en/managed-agents/memory?sdk=http#view-and-edit-memories) to learn more about working with memories.

  - `type: "memory"`

  - `id: string`

    The unique ID of the memory (`mem_...`). It stays the same when the memory's path changes.

    To retrieve, update, or delete the memory, pass this ID.

  - `content_sha256: string`

    Lowercase hex SHA-256 digest of the UTF-8 `content` bytes (64 characters). The server applies no normalization, so clients can compute the same hash locally for staleness checks and as the value for a `content_sha256` precondition on update. Always populated, regardless of `view`.

  - `content_size_bytes: number`

    The size of the memory's `content` in UTF-8 bytes. It is set regardless of `view`.

    format: int32

  - `created_at: string`

    When this memory was created, in RFC 3339 format.

    format: date-time

  - `memory_store_id: string`

    ID of the memory store this memory belongs to (a `memstore_...` value).

  - `memory_version_id: string`

    The ID of the memory version that holds the memory's current content (`memver_...`).

    Memory versions don't have a flag that marks the latest one. Compare their IDs with this field instead.

    See the [memory guide](https://platform.claude.com/docs/en/managed-agents/memory?sdk=http#audit-memory-changes) to learn more about memory versions.

  - `path: string`

    Hierarchical path of the memory within the store, e.g. `/projects/foo/notes.md`. Always starts with `/`. Paths are case-sensitive and unique within a store. Maximum 1,024 bytes.

  - `updated_at: string`

    When the memory was last changed, in RFC 3339.

    To find out who made the change, look at `created_by` on the memory version that `memory_version_id` references.

    format: date-time

  - `content: optional string or null`

    The memory's UTF-8 text content, or `null` when the response uses `view=basic`.

    The maximum size is 100 kB (102,400 bytes).

#### Example

```bash
curl https://bedrock.$AWS_REGION.amazonaws.com/anthropic/v1/memory_stores/$MEMORY_STORE_ID/memories/$MEMORY_ID \
    -H 'Content-Type: application/json' \
    -H 'anthropic-version: 2026-10-21' \
    -H 'anthropic-beta: managed-agents-2026-04-01' \
    --aws-sigv4 "aws:amz:$AWS_REGION:bedrock" \
    --user "$AWS_ACCESS_KEY_ID:$AWS_SECRET_ACCESS_KEY" \
    -H "x-amz-security-token: $AWS_SESSION_TOKEN" \
    -d '{}'
```

##### Response (200)

```json
{
  "id": "id",
  "content_sha256": "content_sha256",
  "content_size_bytes": 0,
  "created_at": "2019-12-27T18:11:19.117Z",
  "memory_store_id": "memory_store_id",
  "memory_version_id": "memory_version_id",
  "path": "path",
  "type": "memory",
  "updated_at": "2019-12-27T18:11:19.117Z",
  "content": "content"
}
```

### Delete a Memory

**DELETE** `/anthropic/v1/memory_stores/{memory_store_id}/memories/{memory_id}`

Delete a Memory

#### Path parameters

- `memory_store_id: string`

  The ID of the memory store that holds the memory (`memstore_...`).

- `memory_id: string`

  The ID of the memory to delete (`mem_...`).

#### Query parameters

- `expected_content_sha256: optional string`

  Delete the memory only if its current `content_sha256` equals this value, given as 64 lowercase hexadecimal characters. Omit it to delete unconditionally. If the hashes differ, the request fails with HTTP status 409 and nothing is deleted.

#### Headers

- `"anthropic-version": optional string`

  The version of the Claude API you want to use.

  Read more about versioning and our version history [here](https://platform.claude.com/docs/en/api/versioning?sdk=http).

- `"anthropic-beta": optional array of AnthropicBeta`

  This endpoint is in beta: requests must send `managed-agents-2026-04-01` in this header.

  - `string`

  - `"computer-use-2024-10-22"`

  - `"computer-use-2025-01-24"`

  - `"output-128k-2025-02-19"`

  - `"mcp-client-2025-04-04"`

  - `"mcp-client-2025-11-20"`

  - `"dev-full-thinking-2025-05-14"`

  - `"interleaved-thinking-2025-05-14"`

  - `"code-execution-2025-05-22"`

  - `"context-1m-2025-08-07"`

  - `"context-management-2025-06-27"`

  - `"model-context-window-exceeded-2025-08-26"`

  - `"fast-mode-2026-02-01"`

  - `"output-300k-2026-03-24"`

  - `"user-profiles-2026-03-24"`

  - `"user-profiles-2026-08-18"`

  - `"user-profiles-2026-09-04"`

  - `"advisor-tool-2026-03-01"`

  - `"managed-agents-2026-04-01"`

  - `"dreaming-2026-04-21"`

  - `"thinking-token-count-2026-05-13"`

  - `"server-side-fallback-2026-06-01"`

  - `"server-side-fallback-2026-07-01"`

  - `"fallback-credit-2026-06-01"`

  - `"fallback-credit-2026-07-01"`

  - `"agent-memory-2026-07-22"`

  - `"mid-conversation-tool-changes-2026-07-01"`

  - `"compact-2026-01-12"`

  - `"computer-use-2025-11-24"`

  - `"mcp-tunnels-2026-06-22"`

  - `"structured-outputs-2025-11-13"`

  - `"task-budgets-2026-03-13"`

  - `"thinking-display-updates-2026-08-18"`

  - `"mid-conversation-output-config-2026-07-01"`

  - `"thinking-binding-controls-2026-08-01"`

  - `"mid-conversation-system-clear-at-2026-08-21"`

  - `"compact-2026-09-04"`

  - `"inline-tools-2026-09-15"`

  - `"mcp-client-2026-09-15"`

  - `"ce-plugins-2026-09-01"`

  - `"spend-limit-reads-2026-09-26"`

  - `"telemetry-destinations-2026-08-11"`

  - `"webhooks-2026-10-07"`

  - `"admin-user-sign-out-2026-10-08"`

  - `"message-threads-2026-08-12"`

  - `"analytics-usage-cost-2026-08-24"`

  - `"experimental-claude-tag-2026-10-21"`

  - `"admin-ip-allowlist-2026-10-22"`

  - `"ce-claude-code-managed-settings-2026-10-06"`

  - `"ce-connectors-2026-09-16"`

  - `"ce-project-tags-2026-10-09"`

  - `"efs-2026-10-01"`

  - `"google-managed-data-controls-2026-09-01"`

  - `"mcp-client-2026-11-21"`

  - `"platform-efs-attestation-2026-11-05"`

  - `"resumption-2026-10-08"`

  - `"thinking-display-titles-2026-12-01"`

  - `"user-profiles-billing-2026-10-01"`

#### Returns

- `BetaManagedAgentsDeletedMemory object`

  The confirmation that [Delete a Memory](https://platform.claude.com/docs/en/api/beta/memory_stores/memories/delete?sdk=http) returns.

  Deleting a memory doesn't delete its versions. [List Memory Versions](https://platform.claude.com/docs/en/api/beta/memory_stores/memory_versions/list?sdk=http) returns them while they are retained: each version is kept for at least the version retention period after it was written, unless the store itself is deleted.

  See the [memory guide](https://platform.claude.com/docs/en/managed-agents/memory?sdk=http#audit-memory-changes) to learn more about how long versions are kept.

  - `type: "memory_deleted"`

  - `memory_id: string`

    ID of the deleted memory (a `mem_...` value).

  - `id: string`

    **Deprecated**: Use `memory_id` instead.

    ID of the deleted memory (a `mem_...` value).

#### Example

```bash
curl https://bedrock.$AWS_REGION.amazonaws.com/anthropic/v1/memory_stores/$MEMORY_STORE_ID/memories/$MEMORY_ID \
    -X DELETE \
    -H 'anthropic-version: 2026-10-21' \
    -H 'anthropic-beta: managed-agents-2026-04-01' \
    --aws-sigv4 "aws:amz:$AWS_REGION:bedrock" \
    --user "$AWS_ACCESS_KEY_ID:$AWS_SECRET_ACCESS_KEY" \
    -H "x-amz-security-token: $AWS_SESSION_TOKEN"
```

##### Response (200)

```json
{
  "id": "id",
  "memory_id": "memory_id",
  "type": "memory_deleted"
}
```

## Beta › Bedrock › Memory Stores › Memory Versions

### List Memory Versions

**GET** `/anthropic/v1/memory_stores/{memory_store_id}/memory_versions`

List Memory Versions

#### Path parameters

- `memory_store_id: string`

  The ID of the memory store whose version history to list (`memstore_...`).

#### Query parameters

- `"created_at[gte]": optional string`

  Return versions created at or after this time (inclusive).

  format: date-time

- `"created_at[lte]": optional string`

  Return versions created at or before this time (inclusive).

  format: date-time

- `created_by_me: optional boolean`

  When true, returns only versions that the caller wrote through the API. Default: false.

- `limit: optional number`

  The maximum number of versions to return per page, from 1 to 100. Defaults to 20. With `view=full`, a page holds at most 20 versions.

  format: int32

- `memory_id: optional string`

  Return only versions of the memory with this ID (`mem_...`). The filter follows renames and still works after the memory is deleted.

- `operation: optional BetaManagedAgentsMemoryVersionOperation`

  Return only versions that record this kind of change.

  - `"created"`

    The memory was created. The first version in any memory's lineage.

  - `"modified"`

    The memory's `content`, `path`, or both were changed via update. Writes the agent makes through the filesystem mount also appear as `modified`.

  - `"deleted"`

    The memory was deleted. The `content`, `content_size_bytes`, and `content_sha256` fields are `null` on this version. The preceding version, while it is retained, records the deleted content's size and hash.

- `page: optional string`

  Opaque pagination cursor from a previous response.

- `session_id: optional string`

  Return only versions that an agent of the session with this ID wrote.

- `session_thread_id: optional string`

  Return only versions that the agent of the thread with this ID wrote.

- `tool_use_id: optional string`

  Return only the version that the tool call with this `agent.tool_use` event ID appended, if it appended one.

- `view: optional BetaManagedAgentsMemoryView`

  Whether a `memory` or `memory_version` in the response includes its `content`. Defaults to `full` on retrieve operations and to `basic` on list, create, and update operations.

  With `full`, list operations return at most 20 items per page.

  - `"basic"`

    Return the object with `content` set to `null`. The `content_size_bytes` and `content_sha256` fields remain populated, so sync clients can diff without fetching content.

  - `"full"`

    Return the object with `content` populated. On list endpoints, `view=full` caps `limit` at 20.

#### Headers

- `"anthropic-version": optional string`

  The version of the Claude API you want to use.

  Read more about versioning and our version history [here](https://platform.claude.com/docs/en/api/versioning?sdk=http).

- `"anthropic-beta": optional array of AnthropicBeta`

  This endpoint is in beta: requests must send `managed-agents-2026-04-01` in this header.

  - `string`

  - `"computer-use-2024-10-22"`

  - `"computer-use-2025-01-24"`

  - `"output-128k-2025-02-19"`

  - `"mcp-client-2025-04-04"`

  - `"mcp-client-2025-11-20"`

  - `"dev-full-thinking-2025-05-14"`

  - `"interleaved-thinking-2025-05-14"`

  - `"code-execution-2025-05-22"`

  - `"context-1m-2025-08-07"`

  - `"context-management-2025-06-27"`

  - `"model-context-window-exceeded-2025-08-26"`

  - `"fast-mode-2026-02-01"`

  - `"output-300k-2026-03-24"`

  - `"user-profiles-2026-03-24"`

  - `"user-profiles-2026-08-18"`

  - `"user-profiles-2026-09-04"`

  - `"advisor-tool-2026-03-01"`

  - `"managed-agents-2026-04-01"`

  - `"dreaming-2026-04-21"`

  - `"thinking-token-count-2026-05-13"`

  - `"server-side-fallback-2026-06-01"`

  - `"server-side-fallback-2026-07-01"`

  - `"fallback-credit-2026-06-01"`

  - `"fallback-credit-2026-07-01"`

  - `"agent-memory-2026-07-22"`

  - `"mid-conversation-tool-changes-2026-07-01"`

  - `"compact-2026-01-12"`

  - `"computer-use-2025-11-24"`

  - `"mcp-tunnels-2026-06-22"`

  - `"structured-outputs-2025-11-13"`

  - `"task-budgets-2026-03-13"`

  - `"thinking-display-updates-2026-08-18"`

  - `"mid-conversation-output-config-2026-07-01"`

  - `"thinking-binding-controls-2026-08-01"`

  - `"mid-conversation-system-clear-at-2026-08-21"`

  - `"compact-2026-09-04"`

  - `"inline-tools-2026-09-15"`

  - `"mcp-client-2026-09-15"`

  - `"ce-plugins-2026-09-01"`

  - `"spend-limit-reads-2026-09-26"`

  - `"telemetry-destinations-2026-08-11"`

  - `"webhooks-2026-10-07"`

  - `"admin-user-sign-out-2026-10-08"`

  - `"message-threads-2026-08-12"`

  - `"analytics-usage-cost-2026-08-24"`

  - `"experimental-claude-tag-2026-10-21"`

  - `"admin-ip-allowlist-2026-10-22"`

  - `"ce-claude-code-managed-settings-2026-10-06"`

  - `"ce-connectors-2026-09-16"`

  - `"ce-project-tags-2026-10-09"`

  - `"efs-2026-10-01"`

  - `"google-managed-data-controls-2026-09-01"`

  - `"mcp-client-2026-11-21"`

  - `"platform-efs-attestation-2026-11-05"`

  - `"resumption-2026-10-08"`

  - `"thinking-display-titles-2026-12-01"`

  - `"user-profiles-billing-2026-10-01"`

#### Returns

- `data: array of BetaManagedAgentsBedrockMemoryVersion`

  Memory versions on this page, newest first.

  - `type: "memory_version"`

  - `id: string`

    Unique identifier for this version (a `memver_...` value).

    pattern: ^memver_(local_)?[0-9A-Za-z]{24}$

  - `content: string or null`

    The memory's UTF-8 text content as of this version. `null` when `view=basic`, when `operation` is `deleted`, or when redacted.

  - `content_sha256: string or null`

    Lowercase hex SHA-256 digest of `content` as of this version (64 characters). `null` when `operation` is `deleted` or when redacted.

  - `content_size_bytes: number or null`

    Size of `content` in bytes as of this version. `null` when `operation` is `deleted` or when redacted.

    format: int32

  - `created_at: string`

    When this version was written.

    format: date-time

  - `created_by: BetaManagedAgentsBedrockMemoryActor`

    Who made this change to the memory. Redacting the version doesn't change this field.

    - `BetaManagedAgentsBedrockSessionActor object`

      A write that an agent made through a memory tool.

      - `type: "session_actor"`

      - `session_id: string`

        ID of the session (`sesn_...`).

      - `session_thread_id: string`

        ID of the thread whose agent made the call (`sthr_...`).

        pattern: ^sthr_(local_)?01[1-9A-HJ-NP-Za-km-z]{22}$

      - `tool_use_id: string`

        The `id` of the call's `agent.tool_use` event (`sevt_...`).

        pattern: ^sevt_(local_)?01[1-9A-HJ-NP-Za-km-z]{22}$

    - `BetaManagedAgentsPersonActor object`

      A person who signed in through an identity provider.

      - `type: "person_actor"`

      - `issuer: string`

        The person's identity provider.

        maxLength: 512

      - `subject: string`

        The person's subject at that identity provider.

        maxLength: 1024

    - `BetaManagedAgentsRoleActor object`

      An IAM role.

      - `type: "role_actor"`

      - `arn: string`

        The IAM role's ARN.

        maxLength: 768

      - `role_id: string`

        The IAM role's unique ID.

        maxLength: 128

    - `BetaManagedAgentsIAMUserActor object`

      An IAM user.

      - `type: "iam_user_actor"`

      - `arn: string`

        The IAM user's ARN at the time of the request. Renaming the user changes its ARN and not its ID.

        maxLength: 768

      - `iam_user_id: string`

        The IAM user's unique ID.

        maxLength: 128

    - `BetaManagedAgentsRootUserActor object`

      The root user of an AWS account.

      - `type: "root_user_actor"`

      - `arn: string`

        The root user's ARN.

        maxLength: 768

  - `memory_id: string`

    The ID of the memory that this version belongs to (`mem_...`). It stays valid as a filter after the memory is deleted.

    pattern: ^mem_(local_)?[0-9A-Za-z]{24}$

  - `memory_store_id: string`

    ID of the memory store this version belongs to (a `memstore_...` value).

    pattern: ^memstore_(local_)?[0-9A-Za-z]{24}$

  - `operation: BetaManagedAgentsMemoryVersionOperation`

    The kind of change this version records: `created`, `modified`, or `deleted`.

    - `"created"`

      The memory was created. The first version in any memory's lineage.

    - `"modified"`

      The memory's `content`, `path`, or both were changed via update. Writes the agent makes through the filesystem mount also appear as `modified`.

    - `"deleted"`

      The memory was deleted. The `content`, `content_size_bytes`, and `content_sha256` fields are `null` on this version. The preceding version, while it is retained, records the deleted content's size and hash.

  - `path: string or null`

    The memory's path at the time of this write. `null` when redacted.

  - `redacted_at: string or null`

    When the version was redacted, or `null` if it hasn't been.

    format: date-time

  - `redacted_by: BetaManagedAgentsCallerIdentity or null`

    The caller that redacted this version, or `null` if it has not been redacted. Never a session: no memory tool redacts.

    - `BetaManagedAgentsPersonActor object`

      A person who signed in through an identity provider.

    - `BetaManagedAgentsRoleActor object`

      An IAM role.

    - `BetaManagedAgentsIAMUserActor object`

      An IAM user.

    - `BetaManagedAgentsRootUserActor object`

      The root user of an AWS account.

- `next_page: string or null`

  Opaque cursor for the next page, or `null` if there are no more results.

  pattern: ^page_[A-Za-z0-9_-]+$

#### Example

```bash
curl https://bedrock.$AWS_REGION.amazonaws.com/anthropic/v1/memory_stores/$MEMORY_STORE_ID/memory_versions \
    -H 'anthropic-version: 2026-10-21' \
    -H 'anthropic-beta: managed-agents-2026-04-01' \
    --aws-sigv4 "aws:amz:$AWS_REGION:bedrock" \
    --user "$AWS_ACCESS_KEY_ID:$AWS_SECRET_ACCESS_KEY" \
    -H "x-amz-security-token: $AWS_SESSION_TOKEN"
```

##### Response (200)

```json
{
  "data": [
    {
      "id": "memver_011CZkZBJq5dWxk9fVLNcPht",
      "content": null,
      "content_sha256": "ba7936d94c84d948a2232088f78228f175df6a8353b2d5bc9228eee5794a0024",
      "content_size_bytes": 28,
      "created_at": "2026-03-15T10:00:00Z",
      "created_by": {
        "session_id": "sesn_011CZkZAtmR3yMPDzynEDxu7",
        "session_thread_id": "sthr_011CZkZVWa6oJjw1rgXZpnBt",
        "tool_use_id": "sevt_011CZkZHLu7fYzm1hXNPeRjv",
        "type": "session_actor"
      },
      "memory_id": "mem_011CZkZ9X2dpNyB6YbtxvB6e",
      "memory_store_id": "memstore_01Wf3kQ8tZxB2mVr7HcJ4aNd",
      "operation": "created",
      "path": "/preferences/formatting.md",
      "redacted_at": null,
      "redacted_by": null,
      "type": "memory_version"
    }
  ],
  "next_page": "page_N"
}
```

### Retrieve a Memory Version

**GET** `/anthropic/v1/memory_stores/{memory_store_id}/memory_versions/{memory_version_id}`

Retrieve a Memory Version

#### Path parameters

- `memory_store_id: string`

  The ID of the memory store that holds the version (`memstore_...`).

- `memory_version_id: string`

  The ID of the memory version to retrieve (`memver_...`).

#### Query parameters

- `view: optional BetaManagedAgentsMemoryView`

  Whether a `memory` or `memory_version` in the response includes its `content`. Defaults to `full` on retrieve operations and to `basic` on list, create, and update operations.

  With `full`, list operations return at most 20 items per page.

  - `"basic"`

    Return the object with `content` set to `null`. The `content_size_bytes` and `content_sha256` fields remain populated, so sync clients can diff without fetching content.

  - `"full"`

    Return the object with `content` populated. On list endpoints, `view=full` caps `limit` at 20.

#### Headers

- `"anthropic-version": optional string`

  The version of the Claude API you want to use.

  Read more about versioning and our version history [here](https://platform.claude.com/docs/en/api/versioning?sdk=http).

- `"anthropic-beta": optional array of AnthropicBeta`

  This endpoint is in beta: requests must send `managed-agents-2026-04-01` in this header.

  - `string`

  - `"computer-use-2024-10-22"`

  - `"computer-use-2025-01-24"`

  - `"output-128k-2025-02-19"`

  - `"mcp-client-2025-04-04"`

  - `"mcp-client-2025-11-20"`

  - `"dev-full-thinking-2025-05-14"`

  - `"interleaved-thinking-2025-05-14"`

  - `"code-execution-2025-05-22"`

  - `"context-1m-2025-08-07"`

  - `"context-management-2025-06-27"`

  - `"model-context-window-exceeded-2025-08-26"`

  - `"fast-mode-2026-02-01"`

  - `"output-300k-2026-03-24"`

  - `"user-profiles-2026-03-24"`

  - `"user-profiles-2026-08-18"`

  - `"user-profiles-2026-09-04"`

  - `"advisor-tool-2026-03-01"`

  - `"managed-agents-2026-04-01"`

  - `"dreaming-2026-04-21"`

  - `"thinking-token-count-2026-05-13"`

  - `"server-side-fallback-2026-06-01"`

  - `"server-side-fallback-2026-07-01"`

  - `"fallback-credit-2026-06-01"`

  - `"fallback-credit-2026-07-01"`

  - `"agent-memory-2026-07-22"`

  - `"mid-conversation-tool-changes-2026-07-01"`

  - `"compact-2026-01-12"`

  - `"computer-use-2025-11-24"`

  - `"mcp-tunnels-2026-06-22"`

  - `"structured-outputs-2025-11-13"`

  - `"task-budgets-2026-03-13"`

  - `"thinking-display-updates-2026-08-18"`

  - `"mid-conversation-output-config-2026-07-01"`

  - `"thinking-binding-controls-2026-08-01"`

  - `"mid-conversation-system-clear-at-2026-08-21"`

  - `"compact-2026-09-04"`

  - `"inline-tools-2026-09-15"`

  - `"mcp-client-2026-09-15"`

  - `"ce-plugins-2026-09-01"`

  - `"spend-limit-reads-2026-09-26"`

  - `"telemetry-destinations-2026-08-11"`

  - `"webhooks-2026-10-07"`

  - `"admin-user-sign-out-2026-10-08"`

  - `"message-threads-2026-08-12"`

  - `"analytics-usage-cost-2026-08-24"`

  - `"experimental-claude-tag-2026-10-21"`

  - `"admin-ip-allowlist-2026-10-22"`

  - `"ce-claude-code-managed-settings-2026-10-06"`

  - `"ce-connectors-2026-09-16"`

  - `"ce-project-tags-2026-10-09"`

  - `"efs-2026-10-01"`

  - `"google-managed-data-controls-2026-09-01"`

  - `"mcp-client-2026-11-21"`

  - `"platform-efs-attestation-2026-11-05"`

  - `"resumption-2026-10-08"`

  - `"thinking-display-titles-2026-12-01"`

  - `"user-profiles-billing-2026-10-01"`

#### Returns

- `BetaManagedAgentsBedrockMemoryVersion object`

  One entry in a memory's history on Amazon Bedrock, recording a single change and who made it.

  Every change to a memory adds one version, whether it came through the API or through a memory tool. Retrieving a redacted version succeeds, with `content`, `path`, `content_size_bytes`, and `content_sha256` set to `null`. Check `redacted_at` to find out whether a version was redacted.

  - `type: "memory_version"`

  - `id: string`

    Unique identifier for this version (a `memver_...` value).

    pattern: ^memver_(local_)?[0-9A-Za-z]{24}$

  - `content: string or null`

    The memory's UTF-8 text content as of this version. `null` when `view=basic`, when `operation` is `deleted`, or when redacted.

  - `content_sha256: string or null`

    Lowercase hex SHA-256 digest of `content` as of this version (64 characters). `null` when `operation` is `deleted` or when redacted.

  - `content_size_bytes: number or null`

    Size of `content` in bytes as of this version. `null` when `operation` is `deleted` or when redacted.

    format: int32

  - `created_at: string`

    When this version was written.

    format: date-time

  - `created_by: BetaManagedAgentsBedrockMemoryActor`

    Who made this change to the memory. Redacting the version doesn't change this field.

    - `BetaManagedAgentsBedrockSessionActor object`

      A write that an agent made through a memory tool.

      - `type: "session_actor"`

      - `session_id: string`

        ID of the session (`sesn_...`).

      - `session_thread_id: string`

        ID of the thread whose agent made the call (`sthr_...`).

        pattern: ^sthr_(local_)?01[1-9A-HJ-NP-Za-km-z]{22}$

      - `tool_use_id: string`

        The `id` of the call's `agent.tool_use` event (`sevt_...`).

        pattern: ^sevt_(local_)?01[1-9A-HJ-NP-Za-km-z]{22}$

    - `BetaManagedAgentsPersonActor object`

      A person who signed in through an identity provider.

      - `type: "person_actor"`

      - `issuer: string`

        The person's identity provider.

        maxLength: 512

      - `subject: string`

        The person's subject at that identity provider.

        maxLength: 1024

    - `BetaManagedAgentsRoleActor object`

      An IAM role.

      - `type: "role_actor"`

      - `arn: string`

        The IAM role's ARN.

        maxLength: 768

      - `role_id: string`

        The IAM role's unique ID.

        maxLength: 128

    - `BetaManagedAgentsIAMUserActor object`

      An IAM user.

      - `type: "iam_user_actor"`

      - `arn: string`

        The IAM user's ARN at the time of the request. Renaming the user changes its ARN and not its ID.

        maxLength: 768

      - `iam_user_id: string`

        The IAM user's unique ID.

        maxLength: 128

    - `BetaManagedAgentsRootUserActor object`

      The root user of an AWS account.

      - `type: "root_user_actor"`

      - `arn: string`

        The root user's ARN.

        maxLength: 768

  - `memory_id: string`

    The ID of the memory that this version belongs to (`mem_...`). It stays valid as a filter after the memory is deleted.

    pattern: ^mem_(local_)?[0-9A-Za-z]{24}$

  - `memory_store_id: string`

    ID of the memory store this version belongs to (a `memstore_...` value).

    pattern: ^memstore_(local_)?[0-9A-Za-z]{24}$

  - `operation: BetaManagedAgentsMemoryVersionOperation`

    The kind of change this version records: `created`, `modified`, or `deleted`.

    - `"created"`

      The memory was created. The first version in any memory's lineage.

    - `"modified"`

      The memory's `content`, `path`, or both were changed via update. Writes the agent makes through the filesystem mount also appear as `modified`.

    - `"deleted"`

      The memory was deleted. The `content`, `content_size_bytes`, and `content_sha256` fields are `null` on this version. The preceding version, while it is retained, records the deleted content's size and hash.

  - `path: string or null`

    The memory's path at the time of this write. `null` when redacted.

  - `redacted_at: string or null`

    When the version was redacted, or `null` if it hasn't been.

    format: date-time

  - `redacted_by: BetaManagedAgentsCallerIdentity or null`

    The caller that redacted this version, or `null` if it has not been redacted. Never a session: no memory tool redacts.

    - `BetaManagedAgentsPersonActor object`

      A person who signed in through an identity provider.

    - `BetaManagedAgentsRoleActor object`

      An IAM role.

    - `BetaManagedAgentsIAMUserActor object`

      An IAM user.

    - `BetaManagedAgentsRootUserActor object`

      The root user of an AWS account.

#### Example

```bash
curl https://bedrock.$AWS_REGION.amazonaws.com/anthropic/v1/memory_stores/$MEMORY_STORE_ID/memory_versions/$MEMORY_VERSION_ID \
    -H 'anthropic-version: 2026-10-21' \
    -H 'anthropic-beta: managed-agents-2026-04-01' \
    --aws-sigv4 "aws:amz:$AWS_REGION:bedrock" \
    --user "$AWS_ACCESS_KEY_ID:$AWS_SECRET_ACCESS_KEY" \
    -H "x-amz-security-token: $AWS_SESSION_TOKEN"
```

##### Response (200)

```json
{
  "id": "memver_011CZkZBJq5dWxk9fVLNcPht",
  "content": null,
  "content_sha256": "ba7936d94c84d948a2232088f78228f175df6a8353b2d5bc9228eee5794a0024",
  "content_size_bytes": 28,
  "created_at": "2026-03-15T10:00:00Z",
  "created_by": {
    "session_id": "sesn_011CZkZAtmR3yMPDzynEDxu7",
    "session_thread_id": "sthr_011CZkZVWa6oJjw1rgXZpnBt",
    "tool_use_id": "sevt_011CZkZHLu7fYzm1hXNPeRjv",
    "type": "session_actor"
  },
  "memory_id": "mem_011CZkZ9X2dpNyB6YbtxvB6e",
  "memory_store_id": "memstore_01Wf3kQ8tZxB2mVr7HcJ4aNd",
  "operation": "created",
  "path": "/preferences/formatting.md",
  "redacted_at": null,
  "redacted_by": null,
  "type": "memory_version"
}
```

### Redact a Memory Version

**POST** `/anthropic/v1/memory_stores/{memory_store_id}/memory_versions/{memory_version_id}/redact`

Redact a Memory Version

#### Path parameters

- `memory_store_id: string`

  The ID of the memory store that holds the version (`memstore_...`).

- `memory_version_id: string`

  The ID of the memory version to redact (`memver_...`).

#### Headers

- `"anthropic-version": optional string`

  The version of the Claude API you want to use.

  Read more about versioning and our version history [here](https://platform.claude.com/docs/en/api/versioning?sdk=http).

- `"anthropic-beta": optional array of AnthropicBeta`

  This endpoint is in beta: requests must send `managed-agents-2026-04-01` in this header.

  - `string`

  - `"computer-use-2024-10-22"`

  - `"computer-use-2025-01-24"`

  - `"output-128k-2025-02-19"`

  - `"mcp-client-2025-04-04"`

  - `"mcp-client-2025-11-20"`

  - `"dev-full-thinking-2025-05-14"`

  - `"interleaved-thinking-2025-05-14"`

  - `"code-execution-2025-05-22"`

  - `"context-1m-2025-08-07"`

  - `"context-management-2025-06-27"`

  - `"model-context-window-exceeded-2025-08-26"`

  - `"fast-mode-2026-02-01"`

  - `"output-300k-2026-03-24"`

  - `"user-profiles-2026-03-24"`

  - `"user-profiles-2026-08-18"`

  - `"user-profiles-2026-09-04"`

  - `"advisor-tool-2026-03-01"`

  - `"managed-agents-2026-04-01"`

  - `"dreaming-2026-04-21"`

  - `"thinking-token-count-2026-05-13"`

  - `"server-side-fallback-2026-06-01"`

  - `"server-side-fallback-2026-07-01"`

  - `"fallback-credit-2026-06-01"`

  - `"fallback-credit-2026-07-01"`

  - `"agent-memory-2026-07-22"`

  - `"mid-conversation-tool-changes-2026-07-01"`

  - `"compact-2026-01-12"`

  - `"computer-use-2025-11-24"`

  - `"mcp-tunnels-2026-06-22"`

  - `"structured-outputs-2025-11-13"`

  - `"task-budgets-2026-03-13"`

  - `"thinking-display-updates-2026-08-18"`

  - `"mid-conversation-output-config-2026-07-01"`

  - `"thinking-binding-controls-2026-08-01"`

  - `"mid-conversation-system-clear-at-2026-08-21"`

  - `"compact-2026-09-04"`

  - `"inline-tools-2026-09-15"`

  - `"mcp-client-2026-09-15"`

  - `"ce-plugins-2026-09-01"`

  - `"spend-limit-reads-2026-09-26"`

  - `"telemetry-destinations-2026-08-11"`

  - `"webhooks-2026-10-07"`

  - `"admin-user-sign-out-2026-10-08"`

  - `"message-threads-2026-08-12"`

  - `"analytics-usage-cost-2026-08-24"`

  - `"experimental-claude-tag-2026-10-21"`

  - `"admin-ip-allowlist-2026-10-22"`

  - `"ce-claude-code-managed-settings-2026-10-06"`

  - `"ce-connectors-2026-09-16"`

  - `"ce-project-tags-2026-10-09"`

  - `"efs-2026-10-01"`

  - `"google-managed-data-controls-2026-09-01"`

  - `"mcp-client-2026-11-21"`

  - `"platform-efs-attestation-2026-11-05"`

  - `"resumption-2026-10-08"`

  - `"thinking-display-titles-2026-12-01"`

  - `"user-profiles-billing-2026-10-01"`

#### Returns

- `BetaManagedAgentsBedrockMemoryVersion object`

  One entry in a memory's history on Amazon Bedrock, recording a single change and who made it.

  Every change to a memory adds one version, whether it came through the API or through a memory tool. Retrieving a redacted version succeeds, with `content`, `path`, `content_size_bytes`, and `content_sha256` set to `null`. Check `redacted_at` to find out whether a version was redacted.

  - `type: "memory_version"`

  - `id: string`

    Unique identifier for this version (a `memver_...` value).

    pattern: ^memver_(local_)?[0-9A-Za-z]{24}$

  - `content: string or null`

    The memory's UTF-8 text content as of this version. `null` when `view=basic`, when `operation` is `deleted`, or when redacted.

  - `content_sha256: string or null`

    Lowercase hex SHA-256 digest of `content` as of this version (64 characters). `null` when `operation` is `deleted` or when redacted.

  - `content_size_bytes: number or null`

    Size of `content` in bytes as of this version. `null` when `operation` is `deleted` or when redacted.

    format: int32

  - `created_at: string`

    When this version was written.

    format: date-time

  - `created_by: BetaManagedAgentsBedrockMemoryActor`

    Who made this change to the memory. Redacting the version doesn't change this field.

    - `BetaManagedAgentsBedrockSessionActor object`

      A write that an agent made through a memory tool.

      - `type: "session_actor"`

      - `session_id: string`

        ID of the session (`sesn_...`).

      - `session_thread_id: string`

        ID of the thread whose agent made the call (`sthr_...`).

        pattern: ^sthr_(local_)?01[1-9A-HJ-NP-Za-km-z]{22}$

      - `tool_use_id: string`

        The `id` of the call's `agent.tool_use` event (`sevt_...`).

        pattern: ^sevt_(local_)?01[1-9A-HJ-NP-Za-km-z]{22}$

    - `BetaManagedAgentsPersonActor object`

      A person who signed in through an identity provider.

      - `type: "person_actor"`

      - `issuer: string`

        The person's identity provider.

        maxLength: 512

      - `subject: string`

        The person's subject at that identity provider.

        maxLength: 1024

    - `BetaManagedAgentsRoleActor object`

      An IAM role.

      - `type: "role_actor"`

      - `arn: string`

        The IAM role's ARN.

        maxLength: 768

      - `role_id: string`

        The IAM role's unique ID.

        maxLength: 128

    - `BetaManagedAgentsIAMUserActor object`

      An IAM user.

      - `type: "iam_user_actor"`

      - `arn: string`

        The IAM user's ARN at the time of the request. Renaming the user changes its ARN and not its ID.

        maxLength: 768

      - `iam_user_id: string`

        The IAM user's unique ID.

        maxLength: 128

    - `BetaManagedAgentsRootUserActor object`

      The root user of an AWS account.

      - `type: "root_user_actor"`

      - `arn: string`

        The root user's ARN.

        maxLength: 768

  - `memory_id: string`

    The ID of the memory that this version belongs to (`mem_...`). It stays valid as a filter after the memory is deleted.

    pattern: ^mem_(local_)?[0-9A-Za-z]{24}$

  - `memory_store_id: string`

    ID of the memory store this version belongs to (a `memstore_...` value).

    pattern: ^memstore_(local_)?[0-9A-Za-z]{24}$

  - `operation: BetaManagedAgentsMemoryVersionOperation`

    The kind of change this version records: `created`, `modified`, or `deleted`.

    - `"created"`

      The memory was created. The first version in any memory's lineage.

    - `"modified"`

      The memory's `content`, `path`, or both were changed via update. Writes the agent makes through the filesystem mount also appear as `modified`.

    - `"deleted"`

      The memory was deleted. The `content`, `content_size_bytes`, and `content_sha256` fields are `null` on this version. The preceding version, while it is retained, records the deleted content's size and hash.

  - `path: string or null`

    The memory's path at the time of this write. `null` when redacted.

  - `redacted_at: string or null`

    When the version was redacted, or `null` if it hasn't been.

    format: date-time

  - `redacted_by: BetaManagedAgentsCallerIdentity or null`

    The caller that redacted this version, or `null` if it has not been redacted. Never a session: no memory tool redacts.

    - `BetaManagedAgentsPersonActor object`

      A person who signed in through an identity provider.

    - `BetaManagedAgentsRoleActor object`

      An IAM role.

    - `BetaManagedAgentsIAMUserActor object`

      An IAM user.

    - `BetaManagedAgentsRootUserActor object`

      The root user of an AWS account.

#### Example

```bash
curl https://bedrock.$AWS_REGION.amazonaws.com/anthropic/v1/memory_stores/$MEMORY_STORE_ID/memory_versions/$MEMORY_VERSION_ID/redact \
    -X POST \
    -H 'anthropic-version: 2026-10-21' \
    -H 'anthropic-beta: managed-agents-2026-04-01' \
    --aws-sigv4 "aws:amz:$AWS_REGION:bedrock" \
    --user "$AWS_ACCESS_KEY_ID:$AWS_SECRET_ACCESS_KEY" \
    -H "x-amz-security-token: $AWS_SESSION_TOKEN"
```

##### Response (200)

```json
{
  "id": "memver_011CZkZBJq5dWxk9fVLNcPht",
  "content": null,
  "content_sha256": "ba7936d94c84d948a2232088f78228f175df6a8353b2d5bc9228eee5794a0024",
  "content_size_bytes": 28,
  "created_at": "2026-03-15T10:00:00Z",
  "created_by": {
    "session_id": "sesn_011CZkZAtmR3yMPDzynEDxu7",
    "session_thread_id": "sthr_011CZkZVWa6oJjw1rgXZpnBt",
    "tool_use_id": "sevt_011CZkZHLu7fYzm1hXNPeRjv",
    "type": "session_actor"
  },
  "memory_id": "mem_011CZkZ9X2dpNyB6YbtxvB6e",
  "memory_store_id": "memstore_01Wf3kQ8tZxB2mVr7HcJ4aNd",
  "operation": "created",
  "path": "/preferences/formatting.md",
  "redacted_at": null,
  "redacted_by": null,
  "type": "memory_version"
}
```